---
title: Projects
url: https://platform.claude.com/docs/en/api/beta/organization/providers/google/projects
---

# Projects

## Projects › Data Controls

### Get Google-Managed Project Data Controls

**GET** `/v1/organizations/providers/google/projects/{project_number}/data_controls`

Get a Google Cloud project's encryption keys and storage buckets for Claude on Google Cloud's Agent Platform, with each region's status.

Your organization must have proved that it owns the project.

#### Path parameters

- `project_number: string`

  The Google Cloud project's number, such as `123456789012`, not its project ID.

#### Headers

- `"anthropic-version": optional string`

  The version of the Claude API you want to use.

  Read more about versioning and our version history [here](https://platform.claude.com/docs/en/api/versioning?sdk=http).

- `"anthropic-beta": array of AnthropicBeta`

  This endpoint is in beta: requests must send `google-managed-data-controls-2026-09-01` in this header.

  - `string`

  - `"computer-use-2024-10-22"`

  - `"computer-use-2025-01-24"`

  - `"output-128k-2025-02-19"`

  - `"mcp-client-2025-04-04"`

  - `"mcp-client-2025-11-20"`

  - `"dev-full-thinking-2025-05-14"`

  - `"interleaved-thinking-2025-05-14"`

  - `"code-execution-2025-05-22"`

  - `"context-1m-2025-08-07"`

  - `"context-management-2025-06-27"`

  - `"model-context-window-exceeded-2025-08-26"`

  - `"fast-mode-2026-02-01"`

  - `"output-300k-2026-03-24"`

  - `"user-profiles-2026-03-24"`

  - `"user-profiles-2026-08-18"`

  - `"user-profiles-2026-09-04"`

  - `"advisor-tool-2026-03-01"`

  - `"managed-agents-2026-04-01"`

  - `"dreaming-2026-04-21"`

  - `"thinking-token-count-2026-05-13"`

  - `"server-side-fallback-2026-06-01"`

  - `"server-side-fallback-2026-07-01"`

  - `"fallback-credit-2026-06-01"`

  - `"fallback-credit-2026-07-01"`

  - `"agent-memory-2026-07-22"`

  - `"mid-conversation-tool-changes-2026-07-01"`

  - `"compact-2026-01-12"`

  - `"computer-use-2025-11-24"`

  - `"mcp-tunnels-2026-06-22"`

  - `"structured-outputs-2025-11-13"`

  - `"task-budgets-2026-03-13"`

  - `"thinking-display-updates-2026-08-18"`

  - `"mid-conversation-output-config-2026-07-01"`

  - `"thinking-binding-controls-2026-08-01"`

  - `"mid-conversation-system-clear-at-2026-08-21"`

  - `"compact-2026-09-04"`

  - `"inline-tools-2026-09-15"`

  - `"mcp-client-2026-09-15"`

  - `"ce-plugins-2026-09-01"`

  - `"spend-limit-reads-2026-09-26"`

  - `"telemetry-destinations-2026-08-11"`

  - `"webhooks-2026-10-07"`

  - `"admin-user-sign-out-2026-10-08"`

  - `"message-threads-2026-08-12"`

  - `"analytics-usage-cost-2026-08-24"`

  - `"experimental-claude-tag-2026-10-21"`

  - `"admin-ip-allowlist-2026-10-22"`

  - `"ce-claude-code-managed-settings-2026-10-06"`

  - `"ce-connectors-2026-09-16"`

  - `"ce-project-tags-2026-10-09"`

  - `"efs-2026-10-01"`

  - `"google-managed-data-controls-2026-09-01"`

  - `"mcp-client-2026-11-21"`

  - `"platform-efs-attestation-2026-11-05"`

  - `"resumption-2026-10-08"`

  - `"thinking-display-titles-2026-12-01"`

  - `"user-profiles-billing-2026-10-01"`

#### Returns

- `BetaGoogleManagedProjectDataControls object`

  A Google Cloud project's encryption key and storage bucket settings for Claude on Google Cloud's Agent Platform. Your organization has one of these objects for each Google Cloud project that it has proved it owns. You can read and update it, but not create or delete it. Keys and buckets are set for each region. A request's region depends on the Google endpoint it is sent to: `us` is the US multi-region endpoint and the regional endpoint of every location whose name starts with `us-`, `eu` is the EU multi-region endpoint and the regional endpoint of every location whose name starts with `europe-`, `sg` is the `asia-southeast1` regional endpoint, and `global` is the global endpoint, wherever Google serves the request. Anthropic may add regions.

  - `type: "google_managed_project_data_controls"`

    Object type. Always `google_managed_project_data_controls`.

    default: google_managed_project_data_controls

  - `cmek: BetaGoogleManagedProjectCMEKControl`

    The customer-managed encryption key control: the key in your Google Cloud KMS that is set for each region. It covers the project's requests that name no user profile, or a user profile that has no key of its own for the project.

    - `BetaGoogleManagedProjectCMEKDisabled object`

      The control is off and has no keys.

      - `type: "disabled"`

        default: disabled

      - `retired_keys: array of BetaGoogleManagedProjectRetiredKey`

        Keys that a region has retired, earliest `expires_at` first.

        - `expires_at: string`

          When this entry is removed, in RFC 3339 format.

          format: date-time

        - `external_key_id: string`

          The ID of the retired External Key (`ekey_...`).

        - `region: string`

          The code of the region that retired the key.

    - `BetaGoogleManagedProjectCMEKEnabled object`

      The control is on and has a key for at least one region.

      - `type: "enabled"`

        default: enabled

      - `external_key_ids: map[string]`

        The ID of the External Key configured for each region (`ekey_...`), keyed by region code. A region with no key is left out.

      - `retired_keys: array of BetaGoogleManagedProjectRetiredKey`

        Keys that a region has retired, earliest `expires_at` first.

        - `expires_at: string`

          When this entry is removed, in RFC 3339 format.

          format: date-time

        - `external_key_id: string`

          The ID of the retired External Key (`ekey_...`).

        - `region: string`

          The code of the region that retired the key.

      - `status: map[BetaGoogleManagedProjectCMEKRegionStatus]`

        Each region's status for the control, keyed by region code. A region that your organization is not offered may have no entry, and Anthropic may add regions.

        - `BetaGoogleManagedProjectCMEKRegionNotConfigured object`

          No key is set for this region.

          - `type: "not_configured"`

            default: not_configured

          - `effective_external_key_id: string or null`

            The ID of the External Key that the region applies now (`ekey_...`). While a replacement key is `pending` or `failed`, this is the previous key. `null` when the region applies no key.

        - `BetaGoogleManagedProjectCMEKRegionPending object`

          The region is validating the configured key, or the key has passed validation and the region has not started to apply it.

          - `type: "pending"`

            default: pending

          - `effective_external_key_id: string or null`

            The ID of the External Key that the region applies now (`ekey_...`). While a replacement key is `pending` or `failed`, this is the previous key. `null` when the region applies no key.

          - `error: string or null`

            Why the latest validation attempt failed. `null` when no attempt has failed.

        - `BetaGoogleManagedProjectCMEKRegionActive object`

          The configured key passed validation, and the region applies it.

          - `type: "active"`

            default: active

          - `effective_external_key_id: string or null`

            The ID of the External Key that the region applies now (`ekey_...`). While a replacement key is `pending` or `failed`, this is the previous key. `null` when the region applies no key.

          - `error: string or null`

            Why Google Cloud KMS refused the region's latest use of the key. `null` when the region has no refusal to report. A `null` does not mean that the key works.

          - `last_checked_at: string or null`

            When the region last got a successful answer from Google Cloud KMS for the key, in RFC 3339 format. `null` when it has none to report.

            format: date-time

          - `validated_at: string`

            When the status last became `active`, in RFC 3339 format.

            format: date-time

        - `BetaGoogleManagedProjectCMEKRegionFailed object`

          The region stopped retrying validation before the configured key passed. To restart validation, send the region a key again. It can be the same key.

          - `type: "failed"`

            default: failed

          - `effective_external_key_id: string or null`

            The ID of the External Key that the region applies now (`ekey_...`). While a replacement key is `pending` or `failed`, this is the previous key. `null` when the region applies no key.

          - `error: string`

            Why the region cannot use the configured key.

        - `BetaGoogleManagedProjectCMEKRegionSuspended object`

          Anthropic has withdrawn or paused its approval of customer-managed keys for this project, so the region does not apply the control.

          - `type: "suspended"`

            default: suspended

          - `effective_external_key_id: string or null`

            The ID of the External Key that the region applies now (`ekey_...`). While a replacement key is `pending` or `failed`, this is the previous key. `null` when the region applies no key.

  - `project_number: string`

    The number of the Google Cloud project that these controls belong to, in decimal.

  - `storage: BetaGoogleManagedProjectStorageControl`

    The customer-owned storage control: your Cloud Storage bucket that is set for each region. It covers the project's requests that name no user profile, or a user profile that has no bucket of its own for the project.

    - `BetaGoogleManagedProjectStorageDisabled object`

      The control is off and has no buckets.

      - `type: "disabled"`

        default: disabled

      - `retired_buckets: array of BetaGoogleManagedProjectRetiredBucket`

        Buckets that a region has retired, earliest `expires_at` first.

        - `bucket_name: string`

          The bucket's Cloud Storage name.

        - `expires_at: string`

          When this entry is removed, in RFC 3339 format.

          format: date-time

        - `project_number: string`

          The number of the Google Cloud project that holds the bucket, in decimal.

        - `region: string`

          The code of the region that retired the bucket.

    - `BetaGoogleManagedProjectStorageEnabled object`

      The control is on and has a bucket for at least one region.

      - `type: "enabled"`

        default: enabled

      - `buckets: map[BetaGoogleManagedProjectStorageBucket]`

        The bucket configured for each region, keyed by region code. A region with no bucket is left out.

        - `bucket_name: string`

          The bucket's Cloud Storage name.

        - `kms_key_name: string or null`

          The resource name of the Cloud KMS key that the bucket encrypts objects under by default. `null` until the region has confirmed the bucket, and when the bucket has no default key.

        - `location: string or null`

          The bucket's location, as Cloud Storage reports it. `null` until the region has confirmed the bucket.

        - `project_id: string or null`

          The ID of the project that holds the bucket. `null` until the region has confirmed the bucket.

        - `project_number: string`

          The number of the Google Cloud project that holds the bucket, in decimal.

      - `retired_buckets: array of BetaGoogleManagedProjectRetiredBucket`

        Buckets that a region has retired, earliest `expires_at` first.

        - `bucket_name: string`

          The bucket's Cloud Storage name.

        - `expires_at: string`

          When this entry is removed, in RFC 3339 format.

          format: date-time

        - `project_number: string`

          The number of the Google Cloud project that holds the bucket, in decimal.

        - `region: string`

          The code of the region that retired the bucket.

      - `status: map[BetaGoogleManagedProjectStorageRegionStatus]`

        Each region's status for the control, keyed by region code. A region that your organization is not offered may have no entry, and Anthropic may add regions.

        - `BetaGoogleManagedProjectStorageRegionNotConfigured object`

          No bucket is set for this region.

          - `type: "not_configured"`

            default: not_configured

          - `effective_bucket: BetaGoogleManagedProjectEffectiveBucket or null`

            The bucket that the region applies now. While a replacement bucket is `pending` or `failed`, this is the previous bucket. `null` when the region applies no bucket.

            - `bucket_name: string`

              The bucket's Cloud Storage name.

            - `project_number: string`

              The number of the Google Cloud project that holds the bucket, in decimal.

        - `BetaGoogleManagedProjectStorageRegionPending object`

          The region is verifying the configured bucket.

          - `type: "pending"`

            default: pending

          - `effective_bucket: BetaGoogleManagedProjectEffectiveBucket or null`

            The bucket that the region applies now. While a replacement bucket is `pending` or `failed`, this is the previous bucket. `null` when the region applies no bucket.

          - `failed_checks: array of BetaGoogleManagedProjectStorageFailedCheck`

            The checks that the latest reported verification attempt failed. Empty when none has failed.

            - `check: "bucket_settings" or "deletion_policy" or "encryption" or 8 more`

              Which check failed, such as `label_mismatch` or `grant_mismatch`. Anthropic may add values.

              - `"bucket_settings"`

              - `"deletion_policy"`

              - `"encryption"`

              - `"grant_mismatch"`

              - `"kms_key_refused"`

              - `"label_mismatch"`

              - `"lifecycle_rules"`

              - `"location_mismatch"`

              - `"probe_failed"`

              - `"project_not_verified"`

              - `"versioning"`

            - `message: string`

              What failed and, where you can fix it, what to change.

            - `role: "ingest" or "maintenance" or "media_erasure" or 2 more or null`

              On a check about one of the accounts that Anthropic uses to reach the bucket, that account's kind of access, such as `ingest`. `null` on any other check. Anthropic may add values.

              - `"ingest"`

              - `"maintenance"`

              - `"media_erasure"`

              - `"read"`

              - `"verify"`

        - `BetaGoogleManagedProjectStorageRegionActive object`

          The configured bucket passed verification, and the region applies it.

          - `type: "active"`

            default: active

          - `effective_bucket: BetaGoogleManagedProjectEffectiveBucket or null`

            The bucket that the region applies now. While a replacement bucket is `pending` or `failed`, this is the previous bucket. `null` when the region applies no bucket.

          - `failed_checks: array of BetaGoogleManagedProjectStorageFailedCheck`

            The checks that the latest reported daily verification failed. Empty when it passed.

            - `check: "bucket_settings" or "deletion_policy" or "encryption" or 8 more`

              Which check failed, such as `label_mismatch` or `grant_mismatch`. Anthropic may add values.

            - `message: string`

              What failed and, where you can fix it, what to change.

            - `role: "ingest" or "maintenance" or "media_erasure" or 2 more or null`

              On a check about one of the accounts that Anthropic uses to reach the bucket, that account's kind of access, such as `ingest`. `null` on any other check. Anthropic may add values.

          - `validated_at: string`

            When the status last became `active`, in RFC 3339 format.

            format: date-time

        - `BetaGoogleManagedProjectStorageRegionFailed object`

          The region stopped retrying verification before the configured bucket passed. To restart verification, send the region a bucket again. It can be the same bucket.

          - `type: "failed"`

            default: failed

          - `effective_bucket: BetaGoogleManagedProjectEffectiveBucket or null`

            The bucket that the region applies now. While a replacement bucket is `pending` or `failed`, this is the previous bucket. `null` when the region applies no bucket.

          - `failed_checks: array of BetaGoogleManagedProjectStorageFailedCheck`

            The checks that the last reported verification attempt failed.

            - `check: "bucket_settings" or "deletion_policy" or "encryption" or 8 more`

              Which check failed, such as `label_mismatch` or `grant_mismatch`. Anthropic may add values.

            - `message: string`

              What failed and, where you can fix it, what to change.

            - `role: "ingest" or "maintenance" or "media_erasure" or 2 more or null`

              On a check about one of the accounts that Anthropic uses to reach the bucket, that account's kind of access, such as `ingest`. `null` on any other check. Anthropic may add values.

        - `BetaGoogleManagedProjectStorageRegionSuspended object`

          Anthropic has withdrawn or paused its approval of customer-owned storage for this project, so the region does not apply the control.

          - `type: "suspended"`

            default: suspended

          - `effective_bucket: BetaGoogleManagedProjectEffectiveBucket or null`

            The bucket that the region applies now. While a replacement bucket is `pending` or `failed`, this is the previous bucket. `null` when the region applies no bucket.

  - `updated_at: string`

    When an update last changed a control, or a region's status last changed, in RFC 3339 format. A region that starts or stops reading `suspended`, a change to `last_checked_at` alone, and the removal of a retired entry do not count.

    format: date-time

#### Example

```bash
curl https://api.anthropic.com/v1/organizations/providers/google/projects/$PROJECT_NUMBER/data_controls \
    -H 'anthropic-version: 2026-10-21' \
    -H 'anthropic-beta: google-managed-data-controls-2026-09-01' \
    -H "Authorization: Bearer $ANTHROPIC_API_KEY"
```

##### Response (200)

```json
{
  "cmek": {
    "retired_keys": [
      {
        "expires_at": "2019-12-27T18:11:19.117Z",
        "external_key_id": "ekey_01SDCCSbTxrXDpWc1phhtcfK",
        "region": "us"
      }
    ],
    "type": "disabled"
  },
  "project_number": "123456789012",
  "storage": {
    "retired_buckets": [
      {
        "bucket_name": "bucket_name",
        "expires_at": "2019-12-27T18:11:19.117Z",
        "project_number": "project_number",
        "region": "us"
      }
    ],
    "type": "disabled"
  },
  "type": "google_managed_project_data_controls",
  "updated_at": "2019-12-27T18:11:19.117Z"
}
```

### Update Google-Managed Project Data Controls

**POST** `/v1/organizations/providers/google/projects/{project_number}/data_controls`

Turn a control on or off, or change the key or bucket set for a region. Controls and regions that you leave out stay as they are.

Your organization must have proved that it owns the project. Only one organization at a time can have controls turned on for a project.

**Requires a credential that identifies a user or a service account**: an OAuth access token with the `org:admin` scope, or an organization-scoped API key that belongs to a user or service account whose organization role can update these controls. The `admin`, `owner` and `primary_owner` roles can. An Admin API key gets a `403` error.

#### Path parameters

- `project_number: string`

  The Google Cloud project's number, such as `123456789012`, not its project ID.

#### Headers

- `"anthropic-version": optional string`

  The version of the Claude API you want to use.

  Read more about versioning and our version history [here](https://platform.claude.com/docs/en/api/versioning?sdk=http).

- `"anthropic-beta": array of AnthropicBeta`

  This endpoint is in beta: requests must send `google-managed-data-controls-2026-09-01` in this header.

  - `string`

  - `"computer-use-2024-10-22"`

  - `"computer-use-2025-01-24"`

  - `"output-128k-2025-02-19"`

  - `"mcp-client-2025-04-04"`

  - `"mcp-client-2025-11-20"`

  - `"dev-full-thinking-2025-05-14"`

  - `"interleaved-thinking-2025-05-14"`

  - `"code-execution-2025-05-22"`

  - `"context-1m-2025-08-07"`

  - `"context-management-2025-06-27"`

  - `"model-context-window-exceeded-2025-08-26"`

  - `"fast-mode-2026-02-01"`

  - `"output-300k-2026-03-24"`

  - `"user-profiles-2026-03-24"`

  - `"user-profiles-2026-08-18"`

  - `"user-profiles-2026-09-04"`

  - `"advisor-tool-2026-03-01"`

  - `"managed-agents-2026-04-01"`

  - `"dreaming-2026-04-21"`

  - `"thinking-token-count-2026-05-13"`

  - `"server-side-fallback-2026-06-01"`

  - `"server-side-fallback-2026-07-01"`

  - `"fallback-credit-2026-06-01"`

  - `"fallback-credit-2026-07-01"`

  - `"agent-memory-2026-07-22"`

  - `"mid-conversation-tool-changes-2026-07-01"`

  - `"compact-2026-01-12"`

  - `"computer-use-2025-11-24"`

  - `"mcp-tunnels-2026-06-22"`

  - `"structured-outputs-2025-11-13"`

  - `"task-budgets-2026-03-13"`

  - `"thinking-display-updates-2026-08-18"`

  - `"mid-conversation-output-config-2026-07-01"`

  - `"thinking-binding-controls-2026-08-01"`

  - `"mid-conversation-system-clear-at-2026-08-21"`

  - `"compact-2026-09-04"`

  - `"inline-tools-2026-09-15"`

  - `"mcp-client-2026-09-15"`

  - `"ce-plugins-2026-09-01"`

  - `"spend-limit-reads-2026-09-26"`

  - `"telemetry-destinations-2026-08-11"`

  - `"webhooks-2026-10-07"`

  - `"admin-user-sign-out-2026-10-08"`

  - `"message-threads-2026-08-12"`

  - `"analytics-usage-cost-2026-08-24"`

  - `"experimental-claude-tag-2026-10-21"`

  - `"admin-ip-allowlist-2026-10-22"`

  - `"ce-claude-code-managed-settings-2026-10-06"`

  - `"ce-connectors-2026-09-16"`

  - `"ce-project-tags-2026-10-09"`

  - `"efs-2026-10-01"`

  - `"google-managed-data-controls-2026-09-01"`

  - `"mcp-client-2026-11-21"`

  - `"platform-efs-attestation-2026-11-05"`

  - `"resumption-2026-10-08"`

  - `"thinking-display-titles-2026-12-01"`

  - `"user-profiles-billing-2026-10-01"`

#### Body parameters

- `cmek: optional BetaGoogleManagedProjectCMEKControlParams`

  The customer-managed encryption key control. Leave it out to keep the control as it is. Send `cmek`, `storage`, or both.

  - `BetaGoogleManagedProjectCMEKDisabledParams object`

    Turns the control off and removes every region's key.

    - `type: "disabled"`

  - `BetaGoogleManagedProjectCMEKEnabledParams object`

    Turns the control on, or changes its keys while it is on.

    - `type: "enabled"`

    - `external_key_ids: optional map[string]`

      The External Key to use in each region, keyed by region code, such as `us` or `eu`. An External Key ID (`ekey_...`) sets that region's key, `null` removes it, and a region you leave out keeps its key. While the control is on, at least one region must have a key.

- `storage: optional BetaGoogleManagedProjectStorageControlParams`

  The customer-owned storage control. Leave it out to keep the control as it is. Send `cmek`, `storage`, or both.

  - `BetaGoogleManagedProjectStorageDisabledParams object`

    Turns the control off and removes every region's bucket.

    - `type: "disabled"`

  - `BetaGoogleManagedProjectStorageEnabledParams object`

    Turns the control on, or changes its buckets while it is on.

    - `type: "enabled"`

    - `buckets: optional map[BetaGoogleManagedProjectBucketReference]`

      The bucket to use in each region, keyed by region code, such as `us` or `eu`. An object with `project_number` and `bucket_name` sets that region's bucket, `null` removes it, and a region you leave out keeps its bucket. A bucket can serve only one region. While the control is on, at least one region must have a bucket.

      - `bucket_name: string`

        The bucket's Cloud Storage name.

      - `project_number: string`

        The number of the Google Cloud project that holds the bucket, in decimal.

#### Returns

- `BetaGoogleManagedProjectDataControls object`

  A Google Cloud project's encryption key and storage bucket settings for Claude on Google Cloud's Agent Platform. Your organization has one of these objects for each Google Cloud project that it has proved it owns. You can read and update it, but not create or delete it. Keys and buckets are set for each region. A request's region depends on the Google endpoint it is sent to: `us` is the US multi-region endpoint and the regional endpoint of every location whose name starts with `us-`, `eu` is the EU multi-region endpoint and the regional endpoint of every location whose name starts with `europe-`, `sg` is the `asia-southeast1` regional endpoint, and `global` is the global endpoint, wherever Google serves the request. Anthropic may add regions.

  - `type: "google_managed_project_data_controls"`

    Object type. Always `google_managed_project_data_controls`.

    default: google_managed_project_data_controls

  - `cmek: BetaGoogleManagedProjectCMEKControl`

    The customer-managed encryption key control: the key in your Google Cloud KMS that is set for each region. It covers the project's requests that name no user profile, or a user profile that has no key of its own for the project.

    - `BetaGoogleManagedProjectCMEKDisabled object`

      The control is off and has no keys.

      - `type: "disabled"`

        default: disabled

      - `retired_keys: array of BetaGoogleManagedProjectRetiredKey`

        Keys that a region has retired, earliest `expires_at` first.

        - `expires_at: string`

          When this entry is removed, in RFC 3339 format.

          format: date-time

        - `external_key_id: string`

          The ID of the retired External Key (`ekey_...`).

        - `region: string`

          The code of the region that retired the key.

    - `BetaGoogleManagedProjectCMEKEnabled object`

      The control is on and has a key for at least one region.

      - `type: "enabled"`

        default: enabled

      - `external_key_ids: map[string]`

        The ID of the External Key configured for each region (`ekey_...`), keyed by region code. A region with no key is left out.

      - `retired_keys: array of BetaGoogleManagedProjectRetiredKey`

        Keys that a region has retired, earliest `expires_at` first.

        - `expires_at: string`

          When this entry is removed, in RFC 3339 format.

          format: date-time

        - `external_key_id: string`

          The ID of the retired External Key (`ekey_...`).

        - `region: string`

          The code of the region that retired the key.

      - `status: map[BetaGoogleManagedProjectCMEKRegionStatus]`

        Each region's status for the control, keyed by region code. A region that your organization is not offered may have no entry, and Anthropic may add regions.

        - `BetaGoogleManagedProjectCMEKRegionNotConfigured object`

          No key is set for this region.

          - `type: "not_configured"`

            default: not_configured

          - `effective_external_key_id: string or null`

            The ID of the External Key that the region applies now (`ekey_...`). While a replacement key is `pending` or `failed`, this is the previous key. `null` when the region applies no key.

        - `BetaGoogleManagedProjectCMEKRegionPending object`

          The region is validating the configured key, or the key has passed validation and the region has not started to apply it.

          - `type: "pending"`

            default: pending

          - `effective_external_key_id: string or null`

            The ID of the External Key that the region applies now (`ekey_...`). While a replacement key is `pending` or `failed`, this is the previous key. `null` when the region applies no key.

          - `error: string or null`

            Why the latest validation attempt failed. `null` when no attempt has failed.

        - `BetaGoogleManagedProjectCMEKRegionActive object`

          The configured key passed validation, and the region applies it.

          - `type: "active"`

            default: active

          - `effective_external_key_id: string or null`

            The ID of the External Key that the region applies now (`ekey_...`). While a replacement key is `pending` or `failed`, this is the previous key. `null` when the region applies no key.

          - `error: string or null`

            Why Google Cloud KMS refused the region's latest use of the key. `null` when the region has no refusal to report. A `null` does not mean that the key works.

          - `last_checked_at: string or null`

            When the region last got a successful answer from Google Cloud KMS for the key, in RFC 3339 format. `null` when it has none to report.

            format: date-time

          - `validated_at: string`

            When the status last became `active`, in RFC 3339 format.

            format: date-time

        - `BetaGoogleManagedProjectCMEKRegionFailed object`

          The region stopped retrying validation before the configured key passed. To restart validation, send the region a key again. It can be the same key.

          - `type: "failed"`

            default: failed

          - `effective_external_key_id: string or null`

            The ID of the External Key that the region applies now (`ekey_...`). While a replacement key is `pending` or `failed`, this is the previous key. `null` when the region applies no key.

          - `error: string`

            Why the region cannot use the configured key.

        - `BetaGoogleManagedProjectCMEKRegionSuspended object`

          Anthropic has withdrawn or paused its approval of customer-managed keys for this project, so the region does not apply the control.

          - `type: "suspended"`

            default: suspended

          - `effective_external_key_id: string or null`

            The ID of the External Key that the region applies now (`ekey_...`). While a replacement key is `pending` or `failed`, this is the previous key. `null` when the region applies no key.

  - `project_number: string`

    The number of the Google Cloud project that these controls belong to, in decimal.

  - `storage: BetaGoogleManagedProjectStorageControl`

    The customer-owned storage control: your Cloud Storage bucket that is set for each region. It covers the project's requests that name no user profile, or a user profile that has no bucket of its own for the project.

    - `BetaGoogleManagedProjectStorageDisabled object`

      The control is off and has no buckets.

      - `type: "disabled"`

        default: disabled

      - `retired_buckets: array of BetaGoogleManagedProjectRetiredBucket`

        Buckets that a region has retired, earliest `expires_at` first.

        - `bucket_name: string`

          The bucket's Cloud Storage name.

        - `expires_at: string`

          When this entry is removed, in RFC 3339 format.

          format: date-time

        - `project_number: string`

          The number of the Google Cloud project that holds the bucket, in decimal.

        - `region: string`

          The code of the region that retired the bucket.

    - `BetaGoogleManagedProjectStorageEnabled object`

      The control is on and has a bucket for at least one region.

      - `type: "enabled"`

        default: enabled

      - `buckets: map[BetaGoogleManagedProjectStorageBucket]`

        The bucket configured for each region, keyed by region code. A region with no bucket is left out.

        - `bucket_name: string`

          The bucket's Cloud Storage name.

        - `kms_key_name: string or null`

          The resource name of the Cloud KMS key that the bucket encrypts objects under by default. `null` until the region has confirmed the bucket, and when the bucket has no default key.

        - `location: string or null`

          The bucket's location, as Cloud Storage reports it. `null` until the region has confirmed the bucket.

        - `project_id: string or null`

          The ID of the project that holds the bucket. `null` until the region has confirmed the bucket.

        - `project_number: string`

          The number of the Google Cloud project that holds the bucket, in decimal.

      - `retired_buckets: array of BetaGoogleManagedProjectRetiredBucket`

        Buckets that a region has retired, earliest `expires_at` first.

        - `bucket_name: string`

          The bucket's Cloud Storage name.

        - `expires_at: string`

          When this entry is removed, in RFC 3339 format.

          format: date-time

        - `project_number: string`

          The number of the Google Cloud project that holds the bucket, in decimal.

        - `region: string`

          The code of the region that retired the bucket.

      - `status: map[BetaGoogleManagedProjectStorageRegionStatus]`

        Each region's status for the control, keyed by region code. A region that your organization is not offered may have no entry, and Anthropic may add regions.

        - `BetaGoogleManagedProjectStorageRegionNotConfigured object`

          No bucket is set for this region.

          - `type: "not_configured"`

            default: not_configured

          - `effective_bucket: BetaGoogleManagedProjectEffectiveBucket or null`

            The bucket that the region applies now. While a replacement bucket is `pending` or `failed`, this is the previous bucket. `null` when the region applies no bucket.

            - `bucket_name: string`

              The bucket's Cloud Storage name.

            - `project_number: string`

              The number of the Google Cloud project that holds the bucket, in decimal.

        - `BetaGoogleManagedProjectStorageRegionPending object`

          The region is verifying the configured bucket.

          - `type: "pending"`

            default: pending

          - `effective_bucket: BetaGoogleManagedProjectEffectiveBucket or null`

            The bucket that the region applies now. While a replacement bucket is `pending` or `failed`, this is the previous bucket. `null` when the region applies no bucket.

          - `failed_checks: array of BetaGoogleManagedProjectStorageFailedCheck`

            The checks that the latest reported verification attempt failed. Empty when none has failed.

            - `check: "bucket_settings" or "deletion_policy" or "encryption" or 8 more`

              Which check failed, such as `label_mismatch` or `grant_mismatch`. Anthropic may add values.

              - `"bucket_settings"`

              - `"deletion_policy"`

              - `"encryption"`

              - `"grant_mismatch"`

              - `"kms_key_refused"`

              - `"label_mismatch"`

              - `"lifecycle_rules"`

              - `"location_mismatch"`

              - `"probe_failed"`

              - `"project_not_verified"`

              - `"versioning"`

            - `message: string`

              What failed and, where you can fix it, what to change.

            - `role: "ingest" or "maintenance" or "media_erasure" or 2 more or null`

              On a check about one of the accounts that Anthropic uses to reach the bucket, that account's kind of access, such as `ingest`. `null` on any other check. Anthropic may add values.

              - `"ingest"`

              - `"maintenance"`

              - `"media_erasure"`

              - `"read"`

              - `"verify"`

        - `BetaGoogleManagedProjectStorageRegionActive object`

          The configured bucket passed verification, and the region applies it.

          - `type: "active"`

            default: active

          - `effective_bucket: BetaGoogleManagedProjectEffectiveBucket or null`

            The bucket that the region applies now. While a replacement bucket is `pending` or `failed`, this is the previous bucket. `null` when the region applies no bucket.

          - `failed_checks: array of BetaGoogleManagedProjectStorageFailedCheck`

            The checks that the latest reported daily verification failed. Empty when it passed.

            - `check: "bucket_settings" or "deletion_policy" or "encryption" or 8 more`

              Which check failed, such as `label_mismatch` or `grant_mismatch`. Anthropic may add values.

            - `message: string`

              What failed and, where you can fix it, what to change.

            - `role: "ingest" or "maintenance" or "media_erasure" or 2 more or null`

              On a check about one of the accounts that Anthropic uses to reach the bucket, that account's kind of access, such as `ingest`. `null` on any other check. Anthropic may add values.

          - `validated_at: string`

            When the status last became `active`, in RFC 3339 format.

            format: date-time

        - `BetaGoogleManagedProjectStorageRegionFailed object`

          The region stopped retrying verification before the configured bucket passed. To restart verification, send the region a bucket again. It can be the same bucket.

          - `type: "failed"`

            default: failed

          - `effective_bucket: BetaGoogleManagedProjectEffectiveBucket or null`

            The bucket that the region applies now. While a replacement bucket is `pending` or `failed`, this is the previous bucket. `null` when the region applies no bucket.

          - `failed_checks: array of BetaGoogleManagedProjectStorageFailedCheck`

            The checks that the last reported verification attempt failed.

            - `check: "bucket_settings" or "deletion_policy" or "encryption" or 8 more`

              Which check failed, such as `label_mismatch` or `grant_mismatch`. Anthropic may add values.

            - `message: string`

              What failed and, where you can fix it, what to change.

            - `role: "ingest" or "maintenance" or "media_erasure" or 2 more or null`

              On a check about one of the accounts that Anthropic uses to reach the bucket, that account's kind of access, such as `ingest`. `null` on any other check. Anthropic may add values.

        - `BetaGoogleManagedProjectStorageRegionSuspended object`

          Anthropic has withdrawn or paused its approval of customer-owned storage for this project, so the region does not apply the control.

          - `type: "suspended"`

            default: suspended

          - `effective_bucket: BetaGoogleManagedProjectEffectiveBucket or null`

            The bucket that the region applies now. While a replacement bucket is `pending` or `failed`, this is the previous bucket. `null` when the region applies no bucket.

  - `updated_at: string`

    When an update last changed a control, or a region's status last changed, in RFC 3339 format. A region that starts or stops reading `suspended`, a change to `last_checked_at` alone, and the removal of a retired entry do not count.

    format: date-time

#### Errors

Any method can also return the general [HTTP errors](https://platform.claude.com/docs/en/api/errors?sdk=http).

Each code below is the value of `error.details.error_code` in the response body.

- `cmek_not_approved` (HTTP status 400)

  Anthropic has not approved customer-managed encryption keys for the organization, project or user profile this request applies to, or has paused or withdrawn its approval. If you did not expect this, contact Anthropic.

- `external_key_not_found` (HTTP status 400)

  The organization has no active External Key with this ID. The message names the field.

- `external_key_provider_mismatch` (HTTP status 400)

  The External Key is held by a key management service that this endpoint does not take. The message names the field and the service it takes.

- `gcp_project_not_verified` (HTTP status 400)

  The organization has not proved that it owns the Google Cloud project that holds the key or bucket. The message names the field.

- `key_profile_mismatch` (HTTP status 400)

  After this request, the External Key and the Workspace would not have the same user profile. A key and its Workspace must have the same user profile, or both have none.

- `organization_not_eligible` (HTTP status 400)

  The feature isn't offered to this organization. The error's `message` names the kind of organization or, when it names none, says to contact your Anthropic account team.

- `region_not_supported` (HTTP status 400)

  The request names a region code that the control does not take from this organization. The message names the field.

- `storage_not_approved` (HTTP status 400)

  Anthropic has not approved keeping data in a customer-owned storage bucket for the organization, project or user profile this request applies to, or has paused or withdrawn its approval. If you did not expect this, contact Anthropic.

- `sandbox_egress_restricted` (HTTP status 403)

  The request came from a Claude sandbox with restricted network access, which is not allowed to make this request. Send it from outside the sandbox, or from a sandbox with unrestricted network access.

- `gcp_project_controlled_by_another_organization` (HTTP status 409)

  Another organization has data controls turned on for this Google Cloud project, or turned them off recently. The message says how long to wait.

- `storage_in_use` (HTTP status 409)

  The bucket is already in use, or was in use recently. Name a different bucket.

- `authorization_check_unavailable` (HTTP status 503)

  One of the organization's approvals from Anthropic could not be read right now, so nothing was done. Retry, after the `Retry-After` delay if the response gives one.

#### Example

```bash
curl https://api.anthropic.com/v1/organizations/providers/google/projects/$PROJECT_NUMBER/data_controls \
    -H 'Content-Type: application/json' \
    -H 'anthropic-version: 2026-10-21' \
    -H 'anthropic-beta: google-managed-data-controls-2026-09-01' \
    -H "Authorization: Bearer $ANTHROPIC_API_KEY" \
    -d '{}'
```

##### Response (200)

```json
{
  "cmek": {
    "retired_keys": [
      {
        "expires_at": "2019-12-27T18:11:19.117Z",
        "external_key_id": "ekey_01SDCCSbTxrXDpWc1phhtcfK",
        "region": "us"
      }
    ],
    "type": "disabled"
  },
  "project_number": "123456789012",
  "storage": {
    "retired_buckets": [
      {
        "bucket_name": "bucket_name",
        "expires_at": "2019-12-27T18:11:19.117Z",
        "project_number": "project_number",
        "region": "us"
      }
    ],
    "type": "disabled"
  },
  "type": "google_managed_project_data_controls",
  "updated_at": "2019-12-27T18:11:19.117Z"
}
```