---
title: Projects
url: https://platform.claude.com/docs/en/api/beta/organization/analytics/apps/chat/projects
---

# Projects

## Get Chat Project Usage

**GET** `/v1/organizations/analytics/apps/chat/projects`

Get per-project activity for a given day, with cursor-based pagination.

Returns activity metrics for each project in the organization, sorted by
project ID. Use `group_by[]` to break projects out per member or per RBAC
group, and `filter[]` to scope results; the parameter descriptions list the
supported dimensions. Available to organizations on a Claude Enterprise
plan. Requires an API key with the `read:analytics` scope.

### Query parameters

- `date: optional string`

  UTC date in YYYY-MM-DD format. The day to get project activity for. Data is typically available with a 1-day lag (varies by query; the error for a too-recent date names the latest available day) and may be revised by a few percent over the following days. No earlier than 2026-01-01.

  format: date

- `ending_date: optional string`

  UTC date in YYYY-MM-DD format. End of the date range (exclusive); only valid with `starting_date`. Data is typically available with a 1-day lag (varies by query; the error for a too-recent date names the latest available day), so this can be at most today — which is also the default when omitted, resolved once when the first page is served and reused for the rest of the pagination sequence. At most 366 days after `starting_date`.

  format: date

- `"filter[]": optional array of string`

  Filters as `dimension:value`, e.g. `filter[]=rbac_group_id:{id}`. Repeat the param for OR within a dimension and across dimensions for AND. Supported dimensions on this endpoint: `project_id`, `rbac_group_id`, `user_id`. Value forms: `project_id` takes a tagged project id (`claude_proj_...`); `rbac_group_id` takes the tagged id (`rbac_group_...`, as emitted in responses and by the spend-limits API) or a bare group UUID, and matches users who held the group at any point during each covered UTC day (time-of-usage attribution); `user_id` takes a tagged user id (`user_...`), as emitted in responses. An unsupported dimension returns 400. At most 100 entries.

  maxItems: 100

- `"group_by[]": optional array of BetaAnalyticsProjectGroupBy`

  Dimensions to break results out by (e.g. `group_by[]=user_id`). Supported on this endpoint: `rbac_group_id`, `user_id`. Grouped rows carry the requested dimension values as additional fields and paginate like ungrouped responses via `next_page`; an unsupported dimension returns 400. `rbac_group_id` attributes a user to every group they held at any point during each covered UTC day, so grouped rows are not an exclusive partition and can sum above org-level totals. At most 100 entries.

  maxItems: 100

  - `"rbac_group_id"`

  - `"user_id"`

- `limit: optional number`

  Number of results per page (1-1000, default 100).

  minimum: 1, maximum: 1000

- `order: optional BetaAnalyticsOrder`

  Sort direction: `asc` or `desc`. Defaults to `asc` for the endpoint's sort column and to `desc` when `order_by` names a metric (a top-N ranking). Applies to `order_by`, or to the endpoint's default sort field when `order_by` is omitted.

  - `"asc"`

  - `"desc"`

- `order_by: optional string`

  Sort field. Supported on this endpoint: `project_id`. An unsupported value returns 400. The default is `project_id`. Sending it, or `order` without `order_by`, returns 400 if the request also has `group_by[]` or a filter on `rbac_group_id` or `user_id`.

- `page: optional string`

  Opaque cursor from a previous response's `next_page` field.

- `starting_date: optional string`

  UTC date in YYYY-MM-DD format. Start of a date range (inclusive). Enables rollup mode: one row per entity aggregated over the whole range — addable counters are summed across days, and a distinct count is never summed where summing could double-count (a field's range value is recomputed exactly over the window, approximate with typical error under 2%, null, or — for the creation-event counts, whose per-day values cannot overlap — a per-day sum that is itself exact; each field's own description says which). Use either `date` or `starting_date`, not both. Data is typically available with a 1-day lag (varies by query; the error for a too-recent date names the latest available day) and may be revised by a few percent over the following days. No earlier than 2026-01-01.

  format: date

### Headers

- `"anthropic-version": optional string`

  The version of the Claude API you want to use.

  Read more about versioning and our version history [here](https://platform.claude.com/docs/en/api/versioning?sdk=http).

### Returns

- `data: array of BetaAnalyticsProjectActivity`

  - `created_at: string or null`

    Project creation timestamp in RFC 3339 format. Null if the project was deleted before attribution was recorded.

    format: date-time

  - `created_by: BetaAnalyticsUser or null`

    User who created the project. Null if the project was deleted before attribution was recorded, or if the creator's account no longer exists.

    - `type: "user"`

      Object type. Always `user`.

      default: user

    - `id: string`

      Tagged user identifier (e.g. `user_...`)

    - `email_address: string`

      Email address of the user

  - `distinct_conversation_count: number or null`

    Number of distinct conversations in the project. Null on aggregated rows where a distinct count cannot be computed.

  - `distinct_user_count: number`

    Number of distinct users who used the project on the requested day, or, in date-range mode, over the requested window — recomputed as an exact distinct count over the window, never a sum of per-day values.

  - `message_count: number`

    Number of messages sent in the project on the requested day

  - `project_id: string`

    Tagged project identifier (e.g. `claude_proj_...`)

  - `project_name: string`

    Name of the project

  - `rbac_group_id: optional string or null`

    Tagged RBAC group identifier (`rbac_group_...`), matching the spend-limits API spelling. Present only when the request grouped by `rbac_group_id`.

  - `rbac_group_name: optional string or null`

    Resolved RBAC group display name, alongside `rbac_group_id` when name resolution is available. Null if the group has been deleted or its name could not be resolved; `rbac_group_id` remains the stable key.

  - `user_id: optional string or null`

    Tagged user identifier (e.g. `user_...`). Present only when the request grouped by `user_id`.

- `next_page: string or null`

  Opaque cursor for the next page, or null if no more results

### Example

```bash
curl https://api.anthropic.com/v1/organizations/analytics/apps/chat/projects \
    -H 'anthropic-version: 2026-10-21' \
    -H "Authorization: Bearer $ANTHROPIC_API_KEY"
```

#### Response (200)

```json
{
  "data": [
    {
      "created_at": "2019-12-27T18:11:19.117Z",
      "created_by": {
        "id": "id",
        "email_address": "email_address",
        "type": "user"
      },
      "distinct_conversation_count": 0,
      "distinct_user_count": 0,
      "message_count": 0,
      "project_id": "project_id",
      "project_name": "project_name",
      "rbac_group_id": "rbac_group_id",
      "rbac_group_name": "rbac_group_name",
      "user_id": "user_id"
    }
  ],
  "next_page": "next_page"
}
```