---
title: Projects
url: https://platform.claude.com/docs/en/api/beta/organization/analytics/projects
---

# Projects

## Get Project Usage

**GET** `/v1/organizations/analytics/projects`

Get per-project activity for a given day, with cursor-based pagination.

Returns activity metrics for each project in the new projects experience,
sorted by project ID. Classic projects are reported by
`/apps/chat/projects` instead. Use `group_by[]` to break projects out per
member or per RBAC group, and `filter[]` to scope results; the parameter
descriptions list the supported dimensions. Available to organizations on
a Claude Enterprise plan. Requires an API key with the `read:analytics`
scope.

### Query parameters

- `date: optional string`

  UTC date in YYYY-MM-DD format. The day to get project activity for. Data is typically available with a 1-day lag (varies by query; the error for a too-recent date names the latest available day) and may be revised by a few percent over the following days. No earlier than 2026-01-01.

  format: date

- `ending_date: optional string`

  UTC date in YYYY-MM-DD format. End of the date range (exclusive); only valid with `starting_date`. Data is typically available with a 1-day lag (varies by query; the error for a too-recent date names the latest available day), so this can be at most today — which is also the default when omitted, resolved once when the first page is served and reused for the rest of the pagination sequence. At most 366 days after `starting_date`.

  format: date

- `"filter[]": optional array of string`

  Filters as `dimension:value`, e.g. `filter[]=rbac_group_id:{id}`. Repeat the param for OR within a dimension and across dimensions for AND. Supported dimensions on this endpoint: `project_id`, `rbac_group_id`, `user_id`. Value forms: `project_id` takes a tagged project id (`chan_...`); `rbac_group_id` takes the tagged id (`rbac_group_...`, as emitted in responses and by the spend-limits API) or a bare group UUID, and matches users who held the group at any point during each covered UTC day (time-of-usage attribution); `user_id` takes a tagged user id (`user_...`), as emitted in responses. An unsupported dimension returns 400. At most 100 entries.

  maxItems: 100

- `"group_by[]": optional array of BetaAnalyticsSessionProjectGroupBy`

  Dimensions to break results out by (e.g. `group_by[]=user_id`). Supported on this endpoint: `rbac_group_id`, `user_id`. Grouped rows carry the requested dimension values as additional fields and paginate like ungrouped responses via `next_page`; an unsupported dimension returns 400. `rbac_group_id` attributes a user to every group they held at any point during each covered UTC day, so grouped rows are not an exclusive partition and can sum above org-level totals. At most 100 entries.

  maxItems: 100

  - `"rbac_group_id"`

  - `"user_id"`

- `limit: optional number`

  Number of results per page (1-1000, default 100).

  minimum: 1, maximum: 1000

- `order: optional BetaAnalyticsOrder`

  Sort direction: `asc` or `desc`. Defaults to `asc` for the endpoint's sort column and to `desc` when `order_by` names a metric (a top-N ranking). Applies to `order_by`, or to the endpoint's default sort field when `order_by` is omitted.

  - `"asc"`

  - `"desc"`

- `order_by: optional string`

  Sort field. Supported on this endpoint: `project_id`, `attributed_list_price`, `estimated_overage_spend`. An unsupported value returns 400. The default is `project_id`. Sending it, or `order` without `order_by`, returns 400 if the request also has `group_by[]` or a filter on `rbac_group_id` or `user_id`. `attributed_list_price` and `estimated_overage_spend` can be used only with `starting_date`.

- `page: optional string`

  Opaque cursor from a previous response's `next_page` field.

- `starting_date: optional string`

  UTC date in YYYY-MM-DD format. Start of a date range (inclusive). Enables rollup mode: one row per entity aggregated over the whole range — addable counters are summed across days, and a distinct count is never summed where summing could double-count (a field's range value is recomputed exactly over the window, approximate with typical error under 2%, null, or — for the creation-event counts, whose per-day values cannot overlap — a per-day sum that is itself exact; each field's own description says which). Use either `date` or `starting_date`, not both. Data is typically available with a 1-day lag (varies by query; the error for a too-recent date names the latest available day) and may be revised by a few percent over the following days. No earlier than 2026-01-01.

  format: date

### Headers

- `"anthropic-version": optional string`

  The version of the Claude API you want to use.

  Read more about versioning and our version history [here](https://platform.claude.com/docs/en/api/versioning?sdk=http).

### Returns

- `data: array of BetaAnalyticsSessionProjectActivity`

  - `attributed_list_price: string or null`

    List-price (rate-card) value of the requests sessions made in this project, as a decimal string in the minor unit of `currency`. Undiscounted, and it does not tie to billed spend. Null under the same conditions as `estimated_overage_spend`.

  - `created_at: string or null`

    Project creation timestamp in RFC 3339 format. Null if no creation was recorded.

    format: date-time

  - `created_by: BetaAnalyticsProjectCreatorActor or null`

    User who created the project. Null if no creation was recorded, or if the creator's account no longer exists.

    - `type: "user_actor"`

      Actor type. Always `user_actor`.

      default: user_actor

    - `email_address: string`

      Email address of the user

    - `user_id: string`

      Tagged user identifier (e.g. `user_...`)

  - `currency: string or null`

    Currency for this row's monetary fields (`estimated_overage_spend` and `attributed_list_price`), as an uppercase ISO-4217 code. Always "USD" when either amount is populated; null whenever both amounts are null.

  - `distinct_session_count: number or null`

    Number of sessions (the project chat or a thread) that made at least one request to Claude. A failed or cancelled request counts only if its list price is above zero. Null on aggregated rows where a distinct count cannot be computed.

  - `distinct_user_count: number`

    Number of distinct users with activity in the project on the requested day, or, in date-range mode, over the requested window — recomputed as an exact distinct count over the window, never a sum of per-day values. A user has activity if they sent a message, or if a session or routine they started made a request to Claude. A failed or cancelled request counts only if its list price is above zero.

  - `estimated_overage_spend: string or null`

    Estimated overage spend attributed to this project, as a decimal string in the minor unit of `currency` (cents for USD): an allocation of each member's daily post-discount, pre-credit metered overage spend on each product these sessions billed under, across that member's projects, in proportion to the list price of the requests their sessions made in each. Usage outside a project is not represented. An estimate, not a billing number. Null when spend reporting is not enabled for this organization or spend data is temporarily unavailable. Date-range rollup mode returns the window's sum.

  - `message_count: number`

    Number of messages users sent in the project on the requested day

  - `project_id: string`

    Tagged project identifier (e.g. `chan_...`)

  - `project_name: string or null`

    Name a member gave the project. Null when there is no name to show: the project has no name, is private, is deleted, or cannot be resolved.

  - `project_status: BetaAnalyticsSessionProjectStatus or null`

    State of the project now, not on the requested day. `active` or `archived`, or null when the project is deleted or cannot be resolved. More values may be added.

    - `"active"`

    - `"archived"`

  - `product: optional string or null`

    Product the project's usage bills under for its whole life, set when the project is created: `claude_code` or `chat_cowork_unified` (Chat and Cowork unified). Omitted when the product is not known. More values may be added. Not a `group_by[]` or `filter[]` dimension here.

  - `rbac_group_id: optional string or null`

    Tagged RBAC group identifier (`rbac_group_...`), matching the spend-limits API spelling. Present only when the request grouped by `rbac_group_id`.

  - `rbac_group_name: optional string or null`

    Resolved RBAC group display name, alongside `rbac_group_id` when name resolution is available. Null if the group has been deleted or its name could not be resolved; `rbac_group_id` remains the stable key.

  - `user_id: optional string or null`

    Tagged user identifier (e.g. `user_...`). Present only when the request grouped by `user_id`.

- `next_page: string or null`

  Opaque cursor for the next page, or null if no more results

### Example

```bash
curl https://api.anthropic.com/v1/organizations/analytics/projects \
    -H 'anthropic-version: 2026-10-21' \
    -H "Authorization: Bearer $ANTHROPIC_API_KEY"
```

#### Response (200)

```json
{
  "data": [
    {
      "attributed_list_price": "attributed_list_price",
      "created_at": "2019-12-27T18:11:19.117Z",
      "created_by": {
        "email_address": "email_address",
        "type": "user_actor",
        "user_id": "user_id"
      },
      "currency": "currency",
      "distinct_session_count": 0,
      "distinct_user_count": 0,
      "estimated_overage_spend": "estimated_overage_spend",
      "message_count": 0,
      "project_id": "project_id",
      "project_name": "project_name",
      "project_status": "active",
      "product": "product",
      "rbac_group_id": "rbac_group_id",
      "rbac_group_name": "rbac_group_name",
      "user_id": "user_id"
    }
  ],
  "next_page": "next_page"
}
```