---
title: Projects
url: https://platform.claude.com/docs/en/api/beta/organization/apps/projects
---

# Projects

## Projects › Tags

### Get Project Tags

**GET** `/v1/organizations/apps/projects/{claude_project_id}/tags`

Retrieve a project's tags.

Not every project can have tags. See [Which projects can have tags](https://platform.claude.com/docs/en/manage-claude/project-tags?sdk=http#which-projects-can-have-tags).

**Accepted credentials:** an organization-level Admin API key with the `read:project_tags` scope.

Every request must include the beta header `anthropic-beta: ce-project-tags-2026-10-09`. The SDKs and the `ant` CLI send it for you. A request without it, or from an organization that doesn't have access to project tags, returns `404`. The Admin API for project tags is in beta for eligible Claude Enterprise organizations. See [Before you begin](https://platform.claude.com/docs/en/manage-claude/project-tags?sdk=http#before-you-begin).

#### Path parameters

- `claude_project_id: string`

  ID of the project. Treat it as an opaque string. These endpoints don't list projects. To get the ID, see [Find a project's ID](https://platform.claude.com/docs/en/manage-claude/project-tags?sdk=http#find-a-projects-id).

#### Headers

- `"anthropic-version": optional string`

  The version of the Claude API you want to use.

  Read more about versioning and our version history [here](https://platform.claude.com/docs/en/api/versioning?sdk=http).

- `"anthropic-beta": array of AnthropicBeta`

  This endpoint is in beta: requests must send `ce-project-tags-2026-10-09` in this header.

  - `string`

  - `"computer-use-2024-10-22"`

  - `"computer-use-2025-01-24"`

  - `"output-128k-2025-02-19"`

  - `"mcp-client-2025-04-04"`

  - `"mcp-client-2025-11-20"`

  - `"dev-full-thinking-2025-05-14"`

  - `"interleaved-thinking-2025-05-14"`

  - `"code-execution-2025-05-22"`

  - `"context-1m-2025-08-07"`

  - `"context-management-2025-06-27"`

  - `"model-context-window-exceeded-2025-08-26"`

  - `"fast-mode-2026-02-01"`

  - `"output-300k-2026-03-24"`

  - `"user-profiles-2026-03-24"`

  - `"user-profiles-2026-08-18"`

  - `"user-profiles-2026-09-04"`

  - `"advisor-tool-2026-03-01"`

  - `"managed-agents-2026-04-01"`

  - `"dreaming-2026-04-21"`

  - `"thinking-token-count-2026-05-13"`

  - `"server-side-fallback-2026-06-01"`

  - `"server-side-fallback-2026-07-01"`

  - `"fallback-credit-2026-06-01"`

  - `"fallback-credit-2026-07-01"`

  - `"agent-memory-2026-07-22"`

  - `"mid-conversation-tool-changes-2026-07-01"`

  - `"compact-2026-01-12"`

  - `"computer-use-2025-11-24"`

  - `"mcp-tunnels-2026-06-22"`

  - `"structured-outputs-2025-11-13"`

  - `"task-budgets-2026-03-13"`

  - `"thinking-display-updates-2026-08-18"`

  - `"mid-conversation-output-config-2026-07-01"`

  - `"thinking-binding-controls-2026-08-01"`

  - `"mid-conversation-system-clear-at-2026-08-21"`

  - `"compact-2026-09-04"`

  - `"inline-tools-2026-09-15"`

  - `"mcp-client-2026-09-15"`

  - `"ce-plugins-2026-09-01"`

  - `"spend-limit-reads-2026-09-26"`

  - `"telemetry-destinations-2026-08-11"`

  - `"webhooks-2026-10-07"`

  - `"admin-user-sign-out-2026-10-08"`

  - `"message-threads-2026-08-12"`

  - `"analytics-usage-cost-2026-08-24"`

  - `"experimental-claude-tag-2026-10-21"`

  - `"admin-ip-allowlist-2026-10-22"`

  - `"ce-claude-code-managed-settings-2026-10-06"`

  - `"ce-connectors-2026-09-16"`

  - `"ce-project-tags-2026-10-09"`

  - `"efs-2026-10-01"`

  - `"google-managed-data-controls-2026-09-01"`

  - `"mcp-client-2026-11-21"`

  - `"platform-efs-attestation-2026-11-05"`

  - `"resumption-2026-10-08"`

  - `"thinking-display-titles-2026-12-01"`

  - `"user-profiles-billing-2026-10-01"`

#### Returns

- `BetaProjectTags object`

  A project's tags.

  - `type: "project_tags"`

    Object type. Always `project_tags`.

    default: project_tags

  - `claude_project_id: string`

    The project's ID. Treat it as an opaque string.

  - `tags: map[string]`

    The project's tags. Each name is a tag key's `key`, and each value is the project's value for that key. Archived keys are included. A key with no value is absent, and the object is empty when the project has no tags.

#### Errors

Any method can also return the general [HTTP errors](https://platform.claude.com/docs/en/api/errors?sdk=http).

Each code below is the value of `error.details.error_code` in the response body.

- `cmek_key_disabled` (HTTP status 400)

  The workspace's customer-managed encryption key is disabled or revoked. Re-enable the key, then retry.

- `sandbox_egress_restricted` (HTTP status 403)

  The request came from a Claude sandbox with restricted network access, which is not allowed to make this request. Send it from outside the sandbox, or from a sandbox with unrestricted network access.

#### Example

```bash
curl https://api.anthropic.com/v1/organizations/apps/projects/$CLAUDE_PROJECT_ID/tags \
    -H 'anthropic-version: 2026-10-21' \
    -H 'anthropic-beta: ce-project-tags-2026-10-09' \
    -H "Authorization: Bearer $ANTHROPIC_API_KEY"
```

##### Response (200)

```json
{
  "claude_project_id": "claude_project_id",
  "tags": {
    "foo": "string"
  },
  "type": "project_tags"
}
```

### Update Project Tags

**POST** `/v1/organizations/apps/projects/{claude_project_id}/tags`

Set or remove a project's tags, merging the changes into the tags it has. Values for keys you don't name are kept.

Not every project can have tags. See [Which projects can have tags](https://platform.claude.com/docs/en/manage-claude/project-tags?sdk=http#which-projects-can-have-tags).

A tag set with an upgraded project's classic ID stays on the classic project and doesn't reach the upgraded project.

On the project that the request names, all of the changes apply, or none do. A project can have values for at most 16 tag keys, archived keys included. The limit applies to the result, so one request can remove a tag and add another.

**Accepted credentials:** an organization-level Admin API key with the `write:project_tags` scope.

Every request must include the beta header `anthropic-beta: ce-project-tags-2026-10-09`. The SDKs and the `ant` CLI send it for you. A request without it, or from an organization that doesn't have access to project tags, returns `404`. The Admin API for project tags is in beta for eligible Claude Enterprise organizations. See [Before you begin](https://platform.claude.com/docs/en/manage-claude/project-tags?sdk=http#before-you-begin).

A write that returns `503` may have applied. Retrying it is safe.

#### Path parameters

- `claude_project_id: string`

  ID of the project. Treat it as an opaque string. These endpoints don't list projects. To get the ID, see [Find a project's ID](https://platform.claude.com/docs/en/manage-claude/project-tags?sdk=http#find-a-projects-id).

#### Headers

- `"anthropic-version": optional string`

  The version of the Claude API you want to use.

  Read more about versioning and our version history [here](https://platform.claude.com/docs/en/api/versioning?sdk=http).

- `"anthropic-beta": array of AnthropicBeta`

  This endpoint is in beta: requests must send `ce-project-tags-2026-10-09` in this header.

  - `string`

  - `"computer-use-2024-10-22"`

  - `"computer-use-2025-01-24"`

  - `"output-128k-2025-02-19"`

  - `"mcp-client-2025-04-04"`

  - `"mcp-client-2025-11-20"`

  - `"dev-full-thinking-2025-05-14"`

  - `"interleaved-thinking-2025-05-14"`

  - `"code-execution-2025-05-22"`

  - `"context-1m-2025-08-07"`

  - `"context-management-2025-06-27"`

  - `"model-context-window-exceeded-2025-08-26"`

  - `"fast-mode-2026-02-01"`

  - `"output-300k-2026-03-24"`

  - `"user-profiles-2026-03-24"`

  - `"user-profiles-2026-08-18"`

  - `"user-profiles-2026-09-04"`

  - `"advisor-tool-2026-03-01"`

  - `"managed-agents-2026-04-01"`

  - `"dreaming-2026-04-21"`

  - `"thinking-token-count-2026-05-13"`

  - `"server-side-fallback-2026-06-01"`

  - `"server-side-fallback-2026-07-01"`

  - `"fallback-credit-2026-06-01"`

  - `"fallback-credit-2026-07-01"`

  - `"agent-memory-2026-07-22"`

  - `"mid-conversation-tool-changes-2026-07-01"`

  - `"compact-2026-01-12"`

  - `"computer-use-2025-11-24"`

  - `"mcp-tunnels-2026-06-22"`

  - `"structured-outputs-2025-11-13"`

  - `"task-budgets-2026-03-13"`

  - `"thinking-display-updates-2026-08-18"`

  - `"mid-conversation-output-config-2026-07-01"`

  - `"thinking-binding-controls-2026-08-01"`

  - `"mid-conversation-system-clear-at-2026-08-21"`

  - `"compact-2026-09-04"`

  - `"inline-tools-2026-09-15"`

  - `"mcp-client-2026-09-15"`

  - `"ce-plugins-2026-09-01"`

  - `"spend-limit-reads-2026-09-26"`

  - `"telemetry-destinations-2026-08-11"`

  - `"webhooks-2026-10-07"`

  - `"admin-user-sign-out-2026-10-08"`

  - `"message-threads-2026-08-12"`

  - `"analytics-usage-cost-2026-08-24"`

  - `"experimental-claude-tag-2026-10-21"`

  - `"admin-ip-allowlist-2026-10-22"`

  - `"ce-claude-code-managed-settings-2026-10-06"`

  - `"ce-connectors-2026-09-16"`

  - `"ce-project-tags-2026-10-09"`

  - `"efs-2026-10-01"`

  - `"google-managed-data-controls-2026-09-01"`

  - `"mcp-client-2026-11-21"`

  - `"platform-efs-attestation-2026-11-05"`

  - `"resumption-2026-10-08"`

  - `"thinking-display-titles-2026-12-01"`

  - `"user-profiles-billing-2026-10-01"`

#### Body parameters

- `tags: map[string]`

  Changes to merge into the project's tags, at most 64 tag keys. Each name must match a tag key's `key` exactly, including letter case. A string of 1 to 256 characters sets or replaces the tag key's value, and `null` removes it. Tag keys that you don't name keep their values, and `{}` changes nothing.

#### Returns

- `BetaProjectTags object`

  A project's tags.

  - `type: "project_tags"`

    Object type. Always `project_tags`.

    default: project_tags

  - `claude_project_id: string`

    The project's ID. Treat it as an opaque string.

  - `tags: map[string]`

    The project's tags. Each name is a tag key's `key`, and each value is the project's value for that key. Archived keys are included. A key with no value is absent, and the object is empty when the project has no tags.

#### Errors

Any method can also return the general [HTTP errors](https://platform.claude.com/docs/en/api/errors?sdk=http).

Each code below is the value of `error.details.error_code` in the response body.

- `cmek_key_disabled` (HTTP status 400)

  The workspace's customer-managed encryption key is disabled or revoked. Re-enable the key, then retry.

- `invalid_tag_value` (HTTP status 400)

  A tag value is not a string of 1 to 256 characters with no leading or trailing whitespace, no `anthropic:` prefix in any letter case, and no control, line-break, invisible or blank-looking characters. A project's tags also take `null`, which removes a key's value.

- `tag_key_archived` (HTTP status 400)

  The tag key is archived. Values cannot be added to it, and a project's value for it can only be removed or sent back unchanged.

- `tag_value_archived` (HTTP status 400)

  The tag key accepts any value except the archived values on its list, and this is one of them, so only a project that already has it can keep it. Use another value.

- `tag_value_not_on_list` (HTTP status 400)

  The tag key accepts only its active listed values, or the value the project already has. Add the value to the list first; an archived value must be made active again in claude.ai's settings.

- `too_many_unlisted_tag_values` (HTTP status 400)

  The tag key accepts any value and has reached its limit of different values that are not on its list. Use a value it has had before, use another tag key, or have an owner switch it to a list in claude.ai's settings and add the value to the list.

- `unknown_tag_key` (HTTP status 400)

  A key in `tags` does not exactly match the name of one of the organization's tag keys (case-sensitive).

- `sandbox_egress_restricted` (HTTP status 403)

  The request came from a Claude sandbox with restricted network access, which is not allowed to make this request. Send it from outside the sandbox, or from a sandbox with unrestricted network access.

#### Example

```bash
curl https://api.anthropic.com/v1/organizations/apps/projects/$CLAUDE_PROJECT_ID/tags \
    -H 'Content-Type: application/json' \
    -H 'anthropic-version: 2026-10-21' \
    -H 'anthropic-beta: ce-project-tags-2026-10-09' \
    -H "Authorization: Bearer $ANTHROPIC_API_KEY" \
    -d '{
          "tags": {
            "foo": "x"
          }
        }'
```

##### Response (200)

```json
{
  "claude_project_id": "claude_project_id",
  "tags": {
    "foo": "string"
  },
  "type": "project_tags"
}
```