---
title: Providers
url: https://platform.claude.com/docs/en/api/beta/user_profiles/providers
---

# Providers

## Providers › Google › Data Controls

### Get Google-Managed Data Controls

**GET** `/v1/user_profiles/{user_profile_id}/providers/google/data_controls`

Get the profile's encryption keys and storage buckets for Claude on Google Cloud's Agent Platform, with each region's status.

#### Path parameters

- `user_profile_id: string`

  The ID of the user profile whose Google-managed data controls to retrieve (`uprof_...`).

#### Headers

- `"anthropic-version": optional string`

  The version of the Claude API you want to use.

  Read more about versioning and our version history [here](https://platform.claude.com/docs/en/api/versioning?sdk=http).

- `"anthropic-beta": optional array of AnthropicBeta`

  This endpoint is in beta: requests must send `google-managed-data-controls-2026-09-01` in this header.

  - `string`

  - `"computer-use-2024-10-22"`

  - `"computer-use-2025-01-24"`

  - `"output-128k-2025-02-19"`

  - `"mcp-client-2025-04-04"`

  - `"mcp-client-2025-11-20"`

  - `"dev-full-thinking-2025-05-14"`

  - `"interleaved-thinking-2025-05-14"`

  - `"code-execution-2025-05-22"`

  - `"context-1m-2025-08-07"`

  - `"context-management-2025-06-27"`

  - `"model-context-window-exceeded-2025-08-26"`

  - `"fast-mode-2026-02-01"`

  - `"output-300k-2026-03-24"`

  - `"user-profiles-2026-03-24"`

  - `"user-profiles-2026-08-18"`

  - `"user-profiles-2026-09-04"`

  - `"advisor-tool-2026-03-01"`

  - `"managed-agents-2026-04-01"`

  - `"dreaming-2026-04-21"`

  - `"thinking-token-count-2026-05-13"`

  - `"server-side-fallback-2026-06-01"`

  - `"server-side-fallback-2026-07-01"`

  - `"fallback-credit-2026-06-01"`

  - `"fallback-credit-2026-07-01"`

  - `"agent-memory-2026-07-22"`

  - `"mid-conversation-tool-changes-2026-07-01"`

  - `"compact-2026-01-12"`

  - `"computer-use-2025-11-24"`

  - `"mcp-tunnels-2026-06-22"`

  - `"structured-outputs-2025-11-13"`

  - `"task-budgets-2026-03-13"`

  - `"thinking-display-updates-2026-08-18"`

  - `"mid-conversation-output-config-2026-07-01"`

  - `"thinking-binding-controls-2026-08-01"`

  - `"mid-conversation-system-clear-at-2026-08-21"`

  - `"compact-2026-09-04"`

  - `"inline-tools-2026-09-15"`

  - `"mcp-client-2026-09-15"`

  - `"ce-plugins-2026-09-01"`

  - `"spend-limit-reads-2026-09-26"`

  - `"telemetry-destinations-2026-08-11"`

  - `"webhooks-2026-10-07"`

  - `"admin-user-sign-out-2026-10-08"`

  - `"message-threads-2026-08-12"`

  - `"analytics-usage-cost-2026-08-24"`

  - `"experimental-claude-tag-2026-10-21"`

  - `"admin-ip-allowlist-2026-10-22"`

  - `"ce-claude-code-managed-settings-2026-10-06"`

  - `"ce-connectors-2026-09-16"`

  - `"ce-project-tags-2026-10-09"`

  - `"efs-2026-10-01"`

  - `"google-managed-data-controls-2026-09-01"`

  - `"mcp-client-2026-11-21"`

  - `"platform-efs-attestation-2026-11-05"`

  - `"resumption-2026-10-08"`

  - `"thinking-display-titles-2026-12-01"`

  - `"user-profiles-billing-2026-10-01"`

- `"anthropic-workspace-id": optional string`

  Optional header to select the Workspace for this request. The value is a Workspace ID (for example, `wrkspc_011CZkZaBF1tNoB5wlCeusgy`).

  Only needed for credentials that can act on more than one Workspace. A credential that belongs to a specific Workspace may omit it; if sent, it must match that Workspace.

#### Returns

- `BetaGoogleManagedDataControls object`

  A user profile's encryption key and storage bucket settings for Claude on Google Cloud's Agent Platform. Every user profile has one of these objects. You can read and update it, but not create or delete it. Keys and buckets are set for each region. A request's region depends on the Google endpoint it is sent to: `us` is the US multi-region endpoint and the regional endpoint of every location whose name starts with `us-`, `eu` is the EU multi-region endpoint and the regional endpoint of every location whose name starts with `europe-`, `sg` is the `asia-southeast1` regional endpoint, and `global` is the global endpoint, wherever Google serves the request. Anthropic may add regions.

  - `type: "google_managed_data_controls"`

    Object type. Always `google_managed_data_controls`.

  - `bucket_label_value: string`

    The label value that every bucket set up for this profile must have. It never changes.

  - `cmek: BetaGoogleManagedCMEKControl`

    The customer-managed encryption key control: the key in the end customer's Google Cloud KMS that is set for each region.

    - `BetaGoogleManagedCMEKDisabled object`

      The control is off and has no keys.

      - `type: "disabled"`

      - `retired_keys: array of BetaGoogleManagedRetiredKey`

        Keys that a region has retired, earliest `expires_at` first.

        - `expires_at: string`

          When this entry is removed, in RFC 3339 format.

          format: date-time

        - `external_key_id: string`

          The ID of the retired External Key (`ekey_...`).

        - `region: string`

          The code of the region that retired the key.

    - `BetaGoogleManagedCMEKEnabled object`

      The control is on and has a key for at least one region.

      - `type: "enabled"`

      - `external_key_ids: map[string]`

        The ID of the External Key configured for each region (`ekey_...`), keyed by region code. A region with no key is left out.

      - `retired_keys: array of BetaGoogleManagedRetiredKey`

        Keys that a region has retired, earliest `expires_at` first.

        - `expires_at: string`

          When this entry is removed, in RFC 3339 format.

          format: date-time

        - `external_key_id: string`

          The ID of the retired External Key (`ekey_...`).

        - `region: string`

          The code of the region that retired the key.

      - `status: map[BetaGoogleManagedCMEKRegionStatus]`

        Each region's status for the control, keyed by region code. A region that your organization is not offered may have no entry, and Anthropic may add regions.

        - `BetaGoogleManagedCMEKRegionNotConfigured object`

          No key is set for this region.

          - `type: "not_configured"`

          - `effective_external_key_id: string or null`

            The ID of the External Key that the region applies now (`ekey_...`). While a replacement key is `pending` or `failed`, this is the previous key. `null` when the region applies no key.

        - `BetaGoogleManagedCMEKRegionPending object`

          The region is validating the configured key, or the key has passed validation and the region has not started to apply it.

          - `type: "pending"`

          - `effective_external_key_id: string or null`

            The ID of the External Key that the region applies now (`ekey_...`). While a replacement key is `pending` or `failed`, this is the previous key. `null` when the region applies no key.

          - `error: string or null`

            Why the latest validation attempt failed. `null` when no attempt has failed.

        - `BetaGoogleManagedCMEKRegionActive object`

          The configured key passed validation, and the region applies it.

          - `type: "active"`

          - `effective_external_key_id: string or null`

            The ID of the External Key that the region applies now (`ekey_...`). While a replacement key is `pending` or `failed`, this is the previous key. `null` when the region applies no key.

          - `error: string or null`

            Why Google Cloud KMS refused the region's latest use of the key. `null` when the region has no refusal to report. A `null` does not mean that the key works.

          - `last_checked_at: string or null`

            When the region last got a successful answer from Google Cloud KMS for the key, in RFC 3339 format. `null` when it has none to report.

            format: date-time

          - `validated_at: string`

            When the status last became `active`, in RFC 3339 format.

            format: date-time

        - `BetaGoogleManagedCMEKRegionFailed object`

          The region stopped retrying validation before the configured key passed. To restart validation, send the region a key again. It can be the same key.

          - `type: "failed"`

          - `effective_external_key_id: string or null`

            The ID of the External Key that the region applies now (`ekey_...`). While a replacement key is `pending` or `failed`, this is the previous key. `null` when the region applies no key.

          - `error: string`

            Why the region cannot use the configured key.

        - `BetaGoogleManagedCMEKRegionSuspended object`

          Anthropic has withdrawn or paused its approval of customer-managed keys for this profile, so the region does not apply the control.

          - `type: "suspended"`

          - `effective_external_key_id: string or null`

            The ID of the External Key that the region applies now (`ekey_...`). While a replacement key is `pending` or `failed`, this is the previous key. `null` when the region applies no key.

  - `storage: BetaGoogleManagedStorageControl`

    The customer-owned storage control: the end customer's Cloud Storage bucket that is set for each region.

    - `BetaGoogleManagedStorageDisabled object`

      The control is off and has no buckets.

      - `type: "disabled"`

      - `retired_buckets: array of BetaGoogleManagedRetiredBucket`

        Buckets that a region has retired, earliest `expires_at` first.

        - `bucket_name: string`

          The bucket's Cloud Storage name.

        - `expires_at: string`

          When this entry is removed, in RFC 3339 format.

          format: date-time

        - `project_number: string`

          The number of the Google Cloud project that holds the bucket, in decimal.

        - `region: string`

          The code of the region that retired the bucket.

    - `BetaGoogleManagedStorageEnabled object`

      The control is on and has a bucket for at least one region.

      - `type: "enabled"`

      - `buckets: map[BetaGoogleManagedStorageBucket]`

        The bucket configured for each region, keyed by region code. A region with no bucket is left out.

        - `bucket_name: string`

          The bucket's Cloud Storage name.

        - `kms_key_name: string or null`

          The resource name of the Cloud KMS key that the bucket encrypts objects under by default. `null` until the region has confirmed the bucket, and when the bucket has no default key.

        - `location: string or null`

          The bucket's location, as Cloud Storage reports it. `null` until the region has confirmed the bucket.

        - `project_id: string or null`

          The ID of the project that holds the bucket. `null` until the region has confirmed the bucket.

        - `project_number: string`

          The number of the Google Cloud project that holds the bucket, in decimal.

      - `retired_buckets: array of BetaGoogleManagedRetiredBucket`

        Buckets that a region has retired, earliest `expires_at` first.

        - `bucket_name: string`

          The bucket's Cloud Storage name.

        - `expires_at: string`

          When this entry is removed, in RFC 3339 format.

          format: date-time

        - `project_number: string`

          The number of the Google Cloud project that holds the bucket, in decimal.

        - `region: string`

          The code of the region that retired the bucket.

      - `status: map[BetaGoogleManagedStorageRegionStatus]`

        Each region's status for the control, keyed by region code. A region that your organization is not offered may have no entry, and Anthropic may add regions.

        - `BetaGoogleManagedStorageRegionNotConfigured object`

          No bucket is set for this region.

          - `type: "not_configured"`

          - `effective_bucket: BetaGoogleManagedBucketReference or null`

            The bucket that the region applies now. While a replacement bucket is `pending` or `failed`, this is the previous bucket. `null` when the region applies no bucket.

            - `bucket_name: string`

              The bucket's Cloud Storage name.

            - `project_number: string`

              The number of the Google Cloud project that holds the bucket, in decimal.

        - `BetaGoogleManagedStorageRegionPending object`

          The region is verifying the configured bucket.

          - `type: "pending"`

          - `effective_bucket: BetaGoogleManagedBucketReference or null`

            The bucket that the region applies now. While a replacement bucket is `pending` or `failed`, this is the previous bucket. `null` when the region applies no bucket.

          - `failed_checks: array of BetaGoogleManagedStorageFailedCheck`

            The checks that the latest reported verification attempt failed. Empty when none has failed.

            - `check: "label_mismatch" or "location_mismatch" or "encryption" or 8 more`

              Which check failed, such as `label_mismatch` or `grant_mismatch`. Anthropic may add values.

              - `"label_mismatch"`

              - `"location_mismatch"`

              - `"encryption"`

              - `"versioning"`

              - `"bucket_settings"`

              - `"lifecycle_rules"`

              - `"deletion_policy"`

              - `"grant_mismatch"`

              - `"kms_key_refused"`

              - `"probe_failed"`

              - `"project_not_verified"`

            - `message: string`

              What failed and, where the end customer can fix it, what to change.

            - `role: "ingest" or "read" or "maintenance" or 2 more or null`

              On a check about one of the accounts that Anthropic uses to reach the bucket, that account's kind of access, such as `ingest`. `null` on any other check. Anthropic may add values.

              - `"ingest"`

              - `"read"`

              - `"maintenance"`

              - `"media_erasure"`

              - `"verify"`

        - `BetaGoogleManagedStorageRegionActive object`

          The configured bucket passed verification, and the region applies it.

          - `type: "active"`

          - `effective_bucket: BetaGoogleManagedBucketReference or null`

            The bucket that the region applies now. While a replacement bucket is `pending` or `failed`, this is the previous bucket. `null` when the region applies no bucket.

          - `failed_checks: array of BetaGoogleManagedStorageFailedCheck`

            The checks that the latest reported daily verification failed. Empty when it passed.

            - `check: "label_mismatch" or "location_mismatch" or "encryption" or 8 more`

              Which check failed, such as `label_mismatch` or `grant_mismatch`. Anthropic may add values.

            - `message: string`

              What failed and, where the end customer can fix it, what to change.

            - `role: "ingest" or "read" or "maintenance" or 2 more or null`

              On a check about one of the accounts that Anthropic uses to reach the bucket, that account's kind of access, such as `ingest`. `null` on any other check. Anthropic may add values.

          - `validated_at: string`

            When the status last became `active`, in RFC 3339 format.

            format: date-time

        - `BetaGoogleManagedStorageRegionFailed object`

          The region stopped retrying verification before the configured bucket passed. To restart verification, send the region a bucket again. It can be the same bucket.

          - `type: "failed"`

          - `effective_bucket: BetaGoogleManagedBucketReference or null`

            The bucket that the region applies now. While a replacement bucket is `pending` or `failed`, this is the previous bucket. `null` when the region applies no bucket.

          - `failed_checks: array of BetaGoogleManagedStorageFailedCheck`

            The checks that the last reported verification attempt failed.

            - `check: "label_mismatch" or "location_mismatch" or "encryption" or 8 more`

              Which check failed, such as `label_mismatch` or `grant_mismatch`. Anthropic may add values.

            - `message: string`

              What failed and, where the end customer can fix it, what to change.

            - `role: "ingest" or "read" or "maintenance" or 2 more or null`

              On a check about one of the accounts that Anthropic uses to reach the bucket, that account's kind of access, such as `ingest`. `null` on any other check. Anthropic may add values.

        - `BetaGoogleManagedStorageRegionSuspended object`

          Anthropic has withdrawn or paused its approval of customer-owned storage for this profile, so the region does not apply the control.

          - `type: "suspended"`

          - `effective_bucket: BetaGoogleManagedBucketReference or null`

            The bucket that the region applies now. While a replacement bucket is `pending` or `failed`, this is the previous bucket. `null` when the region applies no bucket.

  - `updated_at: string`

    When an update last changed a control, or a region's status last changed, in RFC 3339 format. A region that starts or stops reading `suspended`, a change to `last_checked_at` alone, and the removal of a retired entry do not count.

    format: date-time

  - `user_profile_id: string`

    The ID of the user profile that these controls belong to (`uprof_...`).

#### Example

```bash
curl https://api.anthropic.com/v1/user_profiles/$USER_PROFILE_ID/providers/google/data_controls \
    -H 'anthropic-version: 2026-10-21' \
    -H 'anthropic-beta: user-profiles-2026-09-04,google-managed-data-controls-2026-09-01' \
    -H "Authorization: Bearer $ANTHROPIC_API_KEY"
```

##### Response (200)

```json
{
  "bucket_label_value": "2f6d8c3a-91b4-4e57-8a0c-d5e1f7b3a924",
  "cmek": {
    "retired_keys": [
      {
        "expires_at": "2026-09-29T09:14:03Z",
        "external_key_id": "ekey_01SDCCSbTxrXDpWc1phhtcfK",
        "region": "us"
      }
    ],
    "type": "disabled"
  },
  "storage": {
    "retired_buckets": [],
    "type": "disabled"
  },
  "type": "google_managed_data_controls",
  "updated_at": "2026-08-30T09:14:03Z",
  "user_profile_id": "uprof_011CZkZCu8hGbp5mYRQgUmz9"
}
```

### Update Google-Managed Data Controls

**POST** `/v1/user_profiles/{user_profile_id}/providers/google/data_controls`

Turn a control on or off, or change the key or bucket set for a region. Controls and regions that you leave out stay as they are.

#### Path parameters

- `user_profile_id: string`

  The ID of the user profile whose Google-managed data controls to update (`uprof_...`).

#### Headers

- `"anthropic-version": optional string`

  The version of the Claude API you want to use.

  Read more about versioning and our version history [here](https://platform.claude.com/docs/en/api/versioning?sdk=http).

- `"anthropic-beta": optional array of AnthropicBeta`

  This endpoint is in beta: requests must send `google-managed-data-controls-2026-09-01` in this header.

  - `string`

  - `"computer-use-2024-10-22"`

  - `"computer-use-2025-01-24"`

  - `"output-128k-2025-02-19"`

  - `"mcp-client-2025-04-04"`

  - `"mcp-client-2025-11-20"`

  - `"dev-full-thinking-2025-05-14"`

  - `"interleaved-thinking-2025-05-14"`

  - `"code-execution-2025-05-22"`

  - `"context-1m-2025-08-07"`

  - `"context-management-2025-06-27"`

  - `"model-context-window-exceeded-2025-08-26"`

  - `"fast-mode-2026-02-01"`

  - `"output-300k-2026-03-24"`

  - `"user-profiles-2026-03-24"`

  - `"user-profiles-2026-08-18"`

  - `"user-profiles-2026-09-04"`

  - `"advisor-tool-2026-03-01"`

  - `"managed-agents-2026-04-01"`

  - `"dreaming-2026-04-21"`

  - `"thinking-token-count-2026-05-13"`

  - `"server-side-fallback-2026-06-01"`

  - `"server-side-fallback-2026-07-01"`

  - `"fallback-credit-2026-06-01"`

  - `"fallback-credit-2026-07-01"`

  - `"agent-memory-2026-07-22"`

  - `"mid-conversation-tool-changes-2026-07-01"`

  - `"compact-2026-01-12"`

  - `"computer-use-2025-11-24"`

  - `"mcp-tunnels-2026-06-22"`

  - `"structured-outputs-2025-11-13"`

  - `"task-budgets-2026-03-13"`

  - `"thinking-display-updates-2026-08-18"`

  - `"mid-conversation-output-config-2026-07-01"`

  - `"thinking-binding-controls-2026-08-01"`

  - `"mid-conversation-system-clear-at-2026-08-21"`

  - `"compact-2026-09-04"`

  - `"inline-tools-2026-09-15"`

  - `"mcp-client-2026-09-15"`

  - `"ce-plugins-2026-09-01"`

  - `"spend-limit-reads-2026-09-26"`

  - `"telemetry-destinations-2026-08-11"`

  - `"webhooks-2026-10-07"`

  - `"admin-user-sign-out-2026-10-08"`

  - `"message-threads-2026-08-12"`

  - `"analytics-usage-cost-2026-08-24"`

  - `"experimental-claude-tag-2026-10-21"`

  - `"admin-ip-allowlist-2026-10-22"`

  - `"ce-claude-code-managed-settings-2026-10-06"`

  - `"ce-connectors-2026-09-16"`

  - `"ce-project-tags-2026-10-09"`

  - `"efs-2026-10-01"`

  - `"google-managed-data-controls-2026-09-01"`

  - `"mcp-client-2026-11-21"`

  - `"platform-efs-attestation-2026-11-05"`

  - `"resumption-2026-10-08"`

  - `"thinking-display-titles-2026-12-01"`

  - `"user-profiles-billing-2026-10-01"`

- `"anthropic-workspace-id": optional string`

  Optional header to select the Workspace for this request. The value is a Workspace ID (for example, `wrkspc_011CZkZaBF1tNoB5wlCeusgy`).

  Only needed for credentials that can act on more than one Workspace. A credential that belongs to a specific Workspace may omit it; if sent, it must match that Workspace.

#### Body parameters

- `cmek: optional BetaGoogleManagedCMEKControlParams`

  The customer-managed encryption key control. Leave it out to keep the control as it is. Send `cmek`, `storage`, or both.

  - `BetaGoogleManagedCMEKDisabledParams object`

    Turns the control off and removes every region's key.

    - `type: "disabled"`

  - `BetaGoogleManagedCMEKEnabledParams object`

    Turns the control on, or changes its keys while it is on.

    - `type: "enabled"`

    - `external_key_ids: optional map[string] or null`

      The External Key to use in each region, keyed by region code, such as `us` or `eu`. An External Key ID (`ekey_...`) sets that region's key, `null` removes it, and a region you leave out keeps its key. While the control is on, at least one region must have a key.

- `storage: optional BetaGoogleManagedStorageControlParams`

  The customer-owned storage control. Leave it out to keep the control as it is. Send `cmek`, `storage`, or both.

  - `BetaGoogleManagedStorageDisabledParams object`

    Turns the control off and removes every region's bucket.

    - `type: "disabled"`

  - `BetaGoogleManagedStorageEnabledParams object`

    Turns the control on, or changes its buckets while it is on.

    - `type: "enabled"`

    - `buckets: optional map[BetaGoogleManagedBucketReference]`

      The bucket to use in each region, keyed by region code, such as `us` or `eu`. An object with `project_number` and `bucket_name` sets that region's bucket, `null` removes it, and a region you leave out keeps its bucket. A bucket can serve only one region. While the control is on, at least one region must have a bucket.

      - `bucket_name: string`

        The bucket's Cloud Storage name.

      - `project_number: string`

        The number of the Google Cloud project that holds the bucket, in decimal.

#### Returns

- `BetaGoogleManagedDataControls object`

  A user profile's encryption key and storage bucket settings for Claude on Google Cloud's Agent Platform. Every user profile has one of these objects. You can read and update it, but not create or delete it. Keys and buckets are set for each region. A request's region depends on the Google endpoint it is sent to: `us` is the US multi-region endpoint and the regional endpoint of every location whose name starts with `us-`, `eu` is the EU multi-region endpoint and the regional endpoint of every location whose name starts with `europe-`, `sg` is the `asia-southeast1` regional endpoint, and `global` is the global endpoint, wherever Google serves the request. Anthropic may add regions.

  - `type: "google_managed_data_controls"`

    Object type. Always `google_managed_data_controls`.

  - `bucket_label_value: string`

    The label value that every bucket set up for this profile must have. It never changes.

  - `cmek: BetaGoogleManagedCMEKControl`

    The customer-managed encryption key control: the key in the end customer's Google Cloud KMS that is set for each region.

    - `BetaGoogleManagedCMEKDisabled object`

      The control is off and has no keys.

      - `type: "disabled"`

      - `retired_keys: array of BetaGoogleManagedRetiredKey`

        Keys that a region has retired, earliest `expires_at` first.

        - `expires_at: string`

          When this entry is removed, in RFC 3339 format.

          format: date-time

        - `external_key_id: string`

          The ID of the retired External Key (`ekey_...`).

        - `region: string`

          The code of the region that retired the key.

    - `BetaGoogleManagedCMEKEnabled object`

      The control is on and has a key for at least one region.

      - `type: "enabled"`

      - `external_key_ids: map[string]`

        The ID of the External Key configured for each region (`ekey_...`), keyed by region code. A region with no key is left out.

      - `retired_keys: array of BetaGoogleManagedRetiredKey`

        Keys that a region has retired, earliest `expires_at` first.

        - `expires_at: string`

          When this entry is removed, in RFC 3339 format.

          format: date-time

        - `external_key_id: string`

          The ID of the retired External Key (`ekey_...`).

        - `region: string`

          The code of the region that retired the key.

      - `status: map[BetaGoogleManagedCMEKRegionStatus]`

        Each region's status for the control, keyed by region code. A region that your organization is not offered may have no entry, and Anthropic may add regions.

        - `BetaGoogleManagedCMEKRegionNotConfigured object`

          No key is set for this region.

          - `type: "not_configured"`

          - `effective_external_key_id: string or null`

            The ID of the External Key that the region applies now (`ekey_...`). While a replacement key is `pending` or `failed`, this is the previous key. `null` when the region applies no key.

        - `BetaGoogleManagedCMEKRegionPending object`

          The region is validating the configured key, or the key has passed validation and the region has not started to apply it.

          - `type: "pending"`

          - `effective_external_key_id: string or null`

            The ID of the External Key that the region applies now (`ekey_...`). While a replacement key is `pending` or `failed`, this is the previous key. `null` when the region applies no key.

          - `error: string or null`

            Why the latest validation attempt failed. `null` when no attempt has failed.

        - `BetaGoogleManagedCMEKRegionActive object`

          The configured key passed validation, and the region applies it.

          - `type: "active"`

          - `effective_external_key_id: string or null`

            The ID of the External Key that the region applies now (`ekey_...`). While a replacement key is `pending` or `failed`, this is the previous key. `null` when the region applies no key.

          - `error: string or null`

            Why Google Cloud KMS refused the region's latest use of the key. `null` when the region has no refusal to report. A `null` does not mean that the key works.

          - `last_checked_at: string or null`

            When the region last got a successful answer from Google Cloud KMS for the key, in RFC 3339 format. `null` when it has none to report.

            format: date-time

          - `validated_at: string`

            When the status last became `active`, in RFC 3339 format.

            format: date-time

        - `BetaGoogleManagedCMEKRegionFailed object`

          The region stopped retrying validation before the configured key passed. To restart validation, send the region a key again. It can be the same key.

          - `type: "failed"`

          - `effective_external_key_id: string or null`

            The ID of the External Key that the region applies now (`ekey_...`). While a replacement key is `pending` or `failed`, this is the previous key. `null` when the region applies no key.

          - `error: string`

            Why the region cannot use the configured key.

        - `BetaGoogleManagedCMEKRegionSuspended object`

          Anthropic has withdrawn or paused its approval of customer-managed keys for this profile, so the region does not apply the control.

          - `type: "suspended"`

          - `effective_external_key_id: string or null`

            The ID of the External Key that the region applies now (`ekey_...`). While a replacement key is `pending` or `failed`, this is the previous key. `null` when the region applies no key.

  - `storage: BetaGoogleManagedStorageControl`

    The customer-owned storage control: the end customer's Cloud Storage bucket that is set for each region.

    - `BetaGoogleManagedStorageDisabled object`

      The control is off and has no buckets.

      - `type: "disabled"`

      - `retired_buckets: array of BetaGoogleManagedRetiredBucket`

        Buckets that a region has retired, earliest `expires_at` first.

        - `bucket_name: string`

          The bucket's Cloud Storage name.

        - `expires_at: string`

          When this entry is removed, in RFC 3339 format.

          format: date-time

        - `project_number: string`

          The number of the Google Cloud project that holds the bucket, in decimal.

        - `region: string`

          The code of the region that retired the bucket.

    - `BetaGoogleManagedStorageEnabled object`

      The control is on and has a bucket for at least one region.

      - `type: "enabled"`

      - `buckets: map[BetaGoogleManagedStorageBucket]`

        The bucket configured for each region, keyed by region code. A region with no bucket is left out.

        - `bucket_name: string`

          The bucket's Cloud Storage name.

        - `kms_key_name: string or null`

          The resource name of the Cloud KMS key that the bucket encrypts objects under by default. `null` until the region has confirmed the bucket, and when the bucket has no default key.

        - `location: string or null`

          The bucket's location, as Cloud Storage reports it. `null` until the region has confirmed the bucket.

        - `project_id: string or null`

          The ID of the project that holds the bucket. `null` until the region has confirmed the bucket.

        - `project_number: string`

          The number of the Google Cloud project that holds the bucket, in decimal.

      - `retired_buckets: array of BetaGoogleManagedRetiredBucket`

        Buckets that a region has retired, earliest `expires_at` first.

        - `bucket_name: string`

          The bucket's Cloud Storage name.

        - `expires_at: string`

          When this entry is removed, in RFC 3339 format.

          format: date-time

        - `project_number: string`

          The number of the Google Cloud project that holds the bucket, in decimal.

        - `region: string`

          The code of the region that retired the bucket.

      - `status: map[BetaGoogleManagedStorageRegionStatus]`

        Each region's status for the control, keyed by region code. A region that your organization is not offered may have no entry, and Anthropic may add regions.

        - `BetaGoogleManagedStorageRegionNotConfigured object`

          No bucket is set for this region.

          - `type: "not_configured"`

          - `effective_bucket: BetaGoogleManagedBucketReference or null`

            The bucket that the region applies now. While a replacement bucket is `pending` or `failed`, this is the previous bucket. `null` when the region applies no bucket.

            - `bucket_name: string`

              The bucket's Cloud Storage name.

            - `project_number: string`

              The number of the Google Cloud project that holds the bucket, in decimal.

        - `BetaGoogleManagedStorageRegionPending object`

          The region is verifying the configured bucket.

          - `type: "pending"`

          - `effective_bucket: BetaGoogleManagedBucketReference or null`

            The bucket that the region applies now. While a replacement bucket is `pending` or `failed`, this is the previous bucket. `null` when the region applies no bucket.

          - `failed_checks: array of BetaGoogleManagedStorageFailedCheck`

            The checks that the latest reported verification attempt failed. Empty when none has failed.

            - `check: "label_mismatch" or "location_mismatch" or "encryption" or 8 more`

              Which check failed, such as `label_mismatch` or `grant_mismatch`. Anthropic may add values.

              - `"label_mismatch"`

              - `"location_mismatch"`

              - `"encryption"`

              - `"versioning"`

              - `"bucket_settings"`

              - `"lifecycle_rules"`

              - `"deletion_policy"`

              - `"grant_mismatch"`

              - `"kms_key_refused"`

              - `"probe_failed"`

              - `"project_not_verified"`

            - `message: string`

              What failed and, where the end customer can fix it, what to change.

            - `role: "ingest" or "read" or "maintenance" or 2 more or null`

              On a check about one of the accounts that Anthropic uses to reach the bucket, that account's kind of access, such as `ingest`. `null` on any other check. Anthropic may add values.

              - `"ingest"`

              - `"read"`

              - `"maintenance"`

              - `"media_erasure"`

              - `"verify"`

        - `BetaGoogleManagedStorageRegionActive object`

          The configured bucket passed verification, and the region applies it.

          - `type: "active"`

          - `effective_bucket: BetaGoogleManagedBucketReference or null`

            The bucket that the region applies now. While a replacement bucket is `pending` or `failed`, this is the previous bucket. `null` when the region applies no bucket.

          - `failed_checks: array of BetaGoogleManagedStorageFailedCheck`

            The checks that the latest reported daily verification failed. Empty when it passed.

            - `check: "label_mismatch" or "location_mismatch" or "encryption" or 8 more`

              Which check failed, such as `label_mismatch` or `grant_mismatch`. Anthropic may add values.

            - `message: string`

              What failed and, where the end customer can fix it, what to change.

            - `role: "ingest" or "read" or "maintenance" or 2 more or null`

              On a check about one of the accounts that Anthropic uses to reach the bucket, that account's kind of access, such as `ingest`. `null` on any other check. Anthropic may add values.

          - `validated_at: string`

            When the status last became `active`, in RFC 3339 format.

            format: date-time

        - `BetaGoogleManagedStorageRegionFailed object`

          The region stopped retrying verification before the configured bucket passed. To restart verification, send the region a bucket again. It can be the same bucket.

          - `type: "failed"`

          - `effective_bucket: BetaGoogleManagedBucketReference or null`

            The bucket that the region applies now. While a replacement bucket is `pending` or `failed`, this is the previous bucket. `null` when the region applies no bucket.

          - `failed_checks: array of BetaGoogleManagedStorageFailedCheck`

            The checks that the last reported verification attempt failed.

            - `check: "label_mismatch" or "location_mismatch" or "encryption" or 8 more`

              Which check failed, such as `label_mismatch` or `grant_mismatch`. Anthropic may add values.

            - `message: string`

              What failed and, where the end customer can fix it, what to change.

            - `role: "ingest" or "read" or "maintenance" or 2 more or null`

              On a check about one of the accounts that Anthropic uses to reach the bucket, that account's kind of access, such as `ingest`. `null` on any other check. Anthropic may add values.

        - `BetaGoogleManagedStorageRegionSuspended object`

          Anthropic has withdrawn or paused its approval of customer-owned storage for this profile, so the region does not apply the control.

          - `type: "suspended"`

          - `effective_bucket: BetaGoogleManagedBucketReference or null`

            The bucket that the region applies now. While a replacement bucket is `pending` or `failed`, this is the previous bucket. `null` when the region applies no bucket.

  - `updated_at: string`

    When an update last changed a control, or a region's status last changed, in RFC 3339 format. A region that starts or stops reading `suspended`, a change to `last_checked_at` alone, and the removal of a retired entry do not count.

    format: date-time

  - `user_profile_id: string`

    The ID of the user profile that these controls belong to (`uprof_...`).

#### Example

```bash
curl https://api.anthropic.com/v1/user_profiles/$USER_PROFILE_ID/providers/google/data_controls \
    -H 'Content-Type: application/json' \
    -H 'anthropic-version: 2026-10-21' \
    -H 'anthropic-beta: user-profiles-2026-09-04,google-managed-data-controls-2026-09-01' \
    -H "Authorization: Bearer $ANTHROPIC_API_KEY" \
    -d '{
          "cmek": {
            "type": "enabled",
            "external_key_ids": {
              "us": "ekey_01SDCCSbTxrXDpWc1phhtcfK"
            }
          }
        }'
```

##### Response (200)

```json
{
  "bucket_label_value": "2f6d8c3a-91b4-4e57-8a0c-d5e1f7b3a924",
  "cmek": {
    "retired_keys": [
      {
        "expires_at": "2026-09-29T09:14:03Z",
        "external_key_id": "ekey_01SDCCSbTxrXDpWc1phhtcfK",
        "region": "us"
      }
    ],
    "type": "disabled"
  },
  "storage": {
    "retired_buckets": [],
    "type": "disabled"
  },
  "type": "google_managed_data_controls",
  "updated_at": "2026-08-30T09:14:03Z",
  "user_profile_id": "uprof_011CZkZCu8hGbp5mYRQgUmz9"
}
```