---
title: Providers
url: https://platform.claude.com/docs/en/api/beta/organization/providers
---

# Providers

## Providers › Google › Projects › Data Controls

### Get Google-Managed Project Data Controls

**GET** `/v1/organizations/providers/google/projects/{project_number}/data_controls`

Get a Google Cloud project's encryption keys and storage buckets for Claude on Google Cloud's Agent Platform, with each region's status.

Your organization must have proved that it owns the project.

#### Path parameters

- `project_number: string`

  The Google Cloud project's number, such as `123456789012`, not its project ID.

#### Headers

- `"anthropic-version": optional string`

  The version of the Claude API you want to use.

  Read more about versioning and our version history [here](https://platform.claude.com/docs/en/api/versioning?sdk=http).

- `"anthropic-beta": array of AnthropicBeta`

  This endpoint is in beta: requests must send `google-managed-data-controls-2026-09-01` in this header.

  - `string`

  - `"computer-use-2024-10-22"`

  - `"computer-use-2025-01-24"`

  - `"output-128k-2025-02-19"`

  - `"mcp-client-2025-04-04"`

  - `"mcp-client-2025-11-20"`

  - `"dev-full-thinking-2025-05-14"`

  - `"interleaved-thinking-2025-05-14"`

  - `"code-execution-2025-05-22"`

  - `"context-1m-2025-08-07"`

  - `"context-management-2025-06-27"`

  - `"model-context-window-exceeded-2025-08-26"`

  - `"fast-mode-2026-02-01"`

  - `"output-300k-2026-03-24"`

  - `"user-profiles-2026-03-24"`

  - `"user-profiles-2026-08-18"`

  - `"user-profiles-2026-09-04"`

  - `"advisor-tool-2026-03-01"`

  - `"managed-agents-2026-04-01"`

  - `"dreaming-2026-04-21"`

  - `"thinking-token-count-2026-05-13"`

  - `"server-side-fallback-2026-06-01"`

  - `"server-side-fallback-2026-07-01"`

  - `"fallback-credit-2026-06-01"`

  - `"fallback-credit-2026-07-01"`

  - `"agent-memory-2026-07-22"`

  - `"mid-conversation-tool-changes-2026-07-01"`

  - `"compact-2026-01-12"`

  - `"computer-use-2025-11-24"`

  - `"mcp-tunnels-2026-06-22"`

  - `"structured-outputs-2025-11-13"`

  - `"task-budgets-2026-03-13"`

  - `"thinking-display-updates-2026-08-18"`

  - `"mid-conversation-output-config-2026-07-01"`

  - `"thinking-binding-controls-2026-08-01"`

  - `"mid-conversation-system-clear-at-2026-08-21"`

  - `"compact-2026-09-04"`

  - `"inline-tools-2026-09-15"`

  - `"mcp-client-2026-09-15"`

  - `"ce-plugins-2026-09-01"`

  - `"spend-limit-reads-2026-09-26"`

  - `"telemetry-destinations-2026-08-11"`

  - `"webhooks-2026-10-07"`

  - `"admin-user-sign-out-2026-10-08"`

  - `"message-threads-2026-08-12"`

  - `"analytics-usage-cost-2026-08-24"`

  - `"experimental-claude-tag-2026-10-21"`

  - `"admin-ip-allowlist-2026-10-22"`

  - `"ce-claude-code-managed-settings-2026-10-06"`

  - `"ce-connectors-2026-09-16"`

  - `"ce-project-tags-2026-10-09"`

  - `"efs-2026-10-01"`

  - `"google-managed-data-controls-2026-09-01"`

  - `"mcp-client-2026-11-21"`

  - `"platform-efs-attestation-2026-11-05"`

  - `"resumption-2026-10-08"`

  - `"thinking-display-titles-2026-12-01"`

  - `"user-profiles-billing-2026-10-01"`

#### Returns

- `BetaGoogleManagedProjectDataControls object`

  A Google Cloud project's encryption key and storage bucket settings for Claude on Google Cloud's Agent Platform. Your organization has one of these objects for each Google Cloud project that it has proved it owns. You can read and update it, but not create or delete it. Keys and buckets are set for each region. A request's region depends on the Google endpoint it is sent to: `us` is the US multi-region endpoint and the regional endpoint of every location whose name starts with `us-`, `eu` is the EU multi-region endpoint and the regional endpoint of every location whose name starts with `europe-`, `sg` is the `asia-southeast1` regional endpoint, and `global` is the global endpoint, wherever Google serves the request. Anthropic may add regions.

  - `type: "google_managed_project_data_controls"`

    Object type. Always `google_managed_project_data_controls`.

    default: google_managed_project_data_controls

  - `cmek: BetaGoogleManagedProjectCMEKControl`

    The customer-managed encryption key control: the key in your Google Cloud KMS that is set for each region. It covers the project's requests that name no user profile, or a user profile that has no key of its own for the project.

    - `BetaGoogleManagedProjectCMEKDisabled object`

      The control is off and has no keys.

      - `type: "disabled"`

        default: disabled

      - `retired_keys: array of BetaGoogleManagedProjectRetiredKey`

        Keys that a region has retired, earliest `expires_at` first.

        - `expires_at: string`

          When this entry is removed, in RFC 3339 format.

          format: date-time

        - `external_key_id: string`

          The ID of the retired External Key (`ekey_...`).

        - `region: string`

          The code of the region that retired the key.

    - `BetaGoogleManagedProjectCMEKEnabled object`

      The control is on and has a key for at least one region.

      - `type: "enabled"`

        default: enabled

      - `external_key_ids: map[string]`

        The ID of the External Key configured for each region (`ekey_...`), keyed by region code. A region with no key is left out.

      - `retired_keys: array of BetaGoogleManagedProjectRetiredKey`

        Keys that a region has retired, earliest `expires_at` first.

        - `expires_at: string`

          When this entry is removed, in RFC 3339 format.

          format: date-time

        - `external_key_id: string`

          The ID of the retired External Key (`ekey_...`).

        - `region: string`

          The code of the region that retired the key.

      - `status: map[BetaGoogleManagedProjectCMEKRegionStatus]`

        Each region's status for the control, keyed by region code. A region that your organization is not offered may have no entry, and Anthropic may add regions.

        - `BetaGoogleManagedProjectCMEKRegionNotConfigured object`

          No key is set for this region.

          - `type: "not_configured"`

            default: not_configured

          - `effective_external_key_id: string or null`

            The ID of the External Key that the region applies now (`ekey_...`). While a replacement key is `pending` or `failed`, this is the previous key. `null` when the region applies no key.

        - `BetaGoogleManagedProjectCMEKRegionPending object`

          The region is validating the configured key, or the key has passed validation and the region has not started to apply it.

          - `type: "pending"`

            default: pending

          - `effective_external_key_id: string or null`

            The ID of the External Key that the region applies now (`ekey_...`). While a replacement key is `pending` or `failed`, this is the previous key. `null` when the region applies no key.

          - `error: string or null`

            Why the latest validation attempt failed. `null` when no attempt has failed.

        - `BetaGoogleManagedProjectCMEKRegionActive object`

          The configured key passed validation, and the region applies it.

          - `type: "active"`

            default: active

          - `effective_external_key_id: string or null`

            The ID of the External Key that the region applies now (`ekey_...`). While a replacement key is `pending` or `failed`, this is the previous key. `null` when the region applies no key.

          - `error: string or null`

            Why Google Cloud KMS refused the region's latest use of the key. `null` when the region has no refusal to report. A `null` does not mean that the key works.

          - `last_checked_at: string or null`

            When the region last got a successful answer from Google Cloud KMS for the key, in RFC 3339 format. `null` when it has none to report.

            format: date-time

          - `validated_at: string`

            When the status last became `active`, in RFC 3339 format.

            format: date-time

        - `BetaGoogleManagedProjectCMEKRegionFailed object`

          The region stopped retrying validation before the configured key passed. To restart validation, send the region a key again. It can be the same key.

          - `type: "failed"`

            default: failed

          - `effective_external_key_id: string or null`

            The ID of the External Key that the region applies now (`ekey_...`). While a replacement key is `pending` or `failed`, this is the previous key. `null` when the region applies no key.

          - `error: string`

            Why the region cannot use the configured key.

        - `BetaGoogleManagedProjectCMEKRegionSuspended object`

          Anthropic has withdrawn or paused its approval of customer-managed keys for this project, so the region does not apply the control.

          - `type: "suspended"`

            default: suspended

          - `effective_external_key_id: string or null`

            The ID of the External Key that the region applies now (`ekey_...`). While a replacement key is `pending` or `failed`, this is the previous key. `null` when the region applies no key.

  - `project_number: string`

    The number of the Google Cloud project that these controls belong to, in decimal.

  - `storage: BetaGoogleManagedProjectStorageControl`

    The customer-owned storage control: your Cloud Storage bucket that is set for each region. It covers the project's requests that name no user profile, or a user profile that has no bucket of its own for the project.

    - `BetaGoogleManagedProjectStorageDisabled object`

      The control is off and has no buckets.

      - `type: "disabled"`

        default: disabled

      - `retired_buckets: array of BetaGoogleManagedProjectRetiredBucket`

        Buckets that a region has retired, earliest `expires_at` first.

        - `bucket_name: string`

          The bucket's Cloud Storage name.

        - `expires_at: string`

          When this entry is removed, in RFC 3339 format.

          format: date-time

        - `project_number: string`

          The number of the Google Cloud project that holds the bucket, in decimal.

        - `region: string`

          The code of the region that retired the bucket.

    - `BetaGoogleManagedProjectStorageEnabled object`

      The control is on and has a bucket for at least one region.

      - `type: "enabled"`

        default: enabled

      - `buckets: map[BetaGoogleManagedProjectStorageBucket]`

        The bucket configured for each region, keyed by region code. A region with no bucket is left out.

        - `bucket_name: string`

          The bucket's Cloud Storage name.

        - `kms_key_name: string or null`

          The resource name of the Cloud KMS key that the bucket encrypts objects under by default. `null` until the region has confirmed the bucket, and when the bucket has no default key.

        - `location: string or null`

          The bucket's location, as Cloud Storage reports it. `null` until the region has confirmed the bucket.

        - `project_id: string or null`

          The ID of the project that holds the bucket. `null` until the region has confirmed the bucket.

        - `project_number: string`

          The number of the Google Cloud project that holds the bucket, in decimal.

      - `retired_buckets: array of BetaGoogleManagedProjectRetiredBucket`

        Buckets that a region has retired, earliest `expires_at` first.

        - `bucket_name: string`

          The bucket's Cloud Storage name.

        - `expires_at: string`

          When this entry is removed, in RFC 3339 format.

          format: date-time

        - `project_number: string`

          The number of the Google Cloud project that holds the bucket, in decimal.

        - `region: string`

          The code of the region that retired the bucket.

      - `status: map[BetaGoogleManagedProjectStorageRegionStatus]`

        Each region's status for the control, keyed by region code. A region that your organization is not offered may have no entry, and Anthropic may add regions.

        - `BetaGoogleManagedProjectStorageRegionNotConfigured object`

          No bucket is set for this region.

          - `type: "not_configured"`

            default: not_configured

          - `effective_bucket: BetaGoogleManagedProjectEffectiveBucket or null`

            The bucket that the region applies now. While a replacement bucket is `pending` or `failed`, this is the previous bucket. `null` when the region applies no bucket.

            - `bucket_name: string`

              The bucket's Cloud Storage name.

            - `project_number: string`

              The number of the Google Cloud project that holds the bucket, in decimal.

        - `BetaGoogleManagedProjectStorageRegionPending object`

          The region is verifying the configured bucket.

          - `type: "pending"`

            default: pending

          - `effective_bucket: BetaGoogleManagedProjectEffectiveBucket or null`

            The bucket that the region applies now. While a replacement bucket is `pending` or `failed`, this is the previous bucket. `null` when the region applies no bucket.

          - `failed_checks: array of BetaGoogleManagedProjectStorageFailedCheck`

            The checks that the latest reported verification attempt failed. Empty when none has failed.

            - `check: "bucket_settings" or "deletion_policy" or "encryption" or 8 more`

              Which check failed, such as `label_mismatch` or `grant_mismatch`. Anthropic may add values.

              - `"bucket_settings"`

              - `"deletion_policy"`

              - `"encryption"`

              - `"grant_mismatch"`

              - `"kms_key_refused"`

              - `"label_mismatch"`

              - `"lifecycle_rules"`

              - `"location_mismatch"`

              - `"probe_failed"`

              - `"project_not_verified"`

              - `"versioning"`

            - `message: string`

              What failed and, where you can fix it, what to change.

            - `role: "ingest" or "maintenance" or "media_erasure" or 2 more or null`

              On a check about one of the accounts that Anthropic uses to reach the bucket, that account's kind of access, such as `ingest`. `null` on any other check. Anthropic may add values.

              - `"ingest"`

              - `"maintenance"`

              - `"media_erasure"`

              - `"read"`

              - `"verify"`

        - `BetaGoogleManagedProjectStorageRegionActive object`

          The configured bucket passed verification, and the region applies it.

          - `type: "active"`

            default: active

          - `effective_bucket: BetaGoogleManagedProjectEffectiveBucket or null`

            The bucket that the region applies now. While a replacement bucket is `pending` or `failed`, this is the previous bucket. `null` when the region applies no bucket.

          - `failed_checks: array of BetaGoogleManagedProjectStorageFailedCheck`

            The checks that the latest reported daily verification failed. Empty when it passed.

            - `check: "bucket_settings" or "deletion_policy" or "encryption" or 8 more`

              Which check failed, such as `label_mismatch` or `grant_mismatch`. Anthropic may add values.

            - `message: string`

              What failed and, where you can fix it, what to change.

            - `role: "ingest" or "maintenance" or "media_erasure" or 2 more or null`

              On a check about one of the accounts that Anthropic uses to reach the bucket, that account's kind of access, such as `ingest`. `null` on any other check. Anthropic may add values.

          - `validated_at: string`

            When the status last became `active`, in RFC 3339 format.

            format: date-time

        - `BetaGoogleManagedProjectStorageRegionFailed object`

          The region stopped retrying verification before the configured bucket passed. To restart verification, send the region a bucket again. It can be the same bucket.

          - `type: "failed"`

            default: failed

          - `effective_bucket: BetaGoogleManagedProjectEffectiveBucket or null`

            The bucket that the region applies now. While a replacement bucket is `pending` or `failed`, this is the previous bucket. `null` when the region applies no bucket.

          - `failed_checks: array of BetaGoogleManagedProjectStorageFailedCheck`

            The checks that the last reported verification attempt failed.

            - `check: "bucket_settings" or "deletion_policy" or "encryption" or 8 more`

              Which check failed, such as `label_mismatch` or `grant_mismatch`. Anthropic may add values.

            - `message: string`

              What failed and, where you can fix it, what to change.

            - `role: "ingest" or "maintenance" or "media_erasure" or 2 more or null`

              On a check about one of the accounts that Anthropic uses to reach the bucket, that account's kind of access, such as `ingest`. `null` on any other check. Anthropic may add values.

        - `BetaGoogleManagedProjectStorageRegionSuspended object`

          Anthropic has withdrawn or paused its approval of customer-owned storage for this project, so the region does not apply the control.

          - `type: "suspended"`

            default: suspended

          - `effective_bucket: BetaGoogleManagedProjectEffectiveBucket or null`

            The bucket that the region applies now. While a replacement bucket is `pending` or `failed`, this is the previous bucket. `null` when the region applies no bucket.

  - `updated_at: string`

    When an update last changed a control, or a region's status last changed, in RFC 3339 format. A region that starts or stops reading `suspended`, a change to `last_checked_at` alone, and the removal of a retired entry do not count.

    format: date-time

#### Example

```bash
curl https://api.anthropic.com/v1/organizations/providers/google/projects/$PROJECT_NUMBER/data_controls \
    -H 'anthropic-version: 2026-10-21' \
    -H 'anthropic-beta: google-managed-data-controls-2026-09-01' \
    -H "Authorization: Bearer $ANTHROPIC_API_KEY"
```

##### Response (200)

```json
{
  "cmek": {
    "retired_keys": [
      {
        "expires_at": "2019-12-27T18:11:19.117Z",
        "external_key_id": "ekey_01SDCCSbTxrXDpWc1phhtcfK",
        "region": "us"
      }
    ],
    "type": "disabled"
  },
  "project_number": "123456789012",
  "storage": {
    "retired_buckets": [
      {
        "bucket_name": "bucket_name",
        "expires_at": "2019-12-27T18:11:19.117Z",
        "project_number": "project_number",
        "region": "us"
      }
    ],
    "type": "disabled"
  },
  "type": "google_managed_project_data_controls",
  "updated_at": "2019-12-27T18:11:19.117Z"
}
```

### Update Google-Managed Project Data Controls

**POST** `/v1/organizations/providers/google/projects/{project_number}/data_controls`

Turn a control on or off, or change the key or bucket set for a region. Controls and regions that you leave out stay as they are.

Your organization must have proved that it owns the project. Only one organization at a time can have controls turned on for a project.

**Requires a credential that identifies a user or a service account**: an OAuth access token with the `org:admin` scope, or an organization-scoped API key that belongs to a user or service account whose organization role can update these controls. The `admin`, `owner` and `primary_owner` roles can. An Admin API key gets a `403` error.

#### Path parameters

- `project_number: string`

  The Google Cloud project's number, such as `123456789012`, not its project ID.

#### Headers

- `"anthropic-version": optional string`

  The version of the Claude API you want to use.

  Read more about versioning and our version history [here](https://platform.claude.com/docs/en/api/versioning?sdk=http).

- `"anthropic-beta": array of AnthropicBeta`

  This endpoint is in beta: requests must send `google-managed-data-controls-2026-09-01` in this header.

  - `string`

  - `"computer-use-2024-10-22"`

  - `"computer-use-2025-01-24"`

  - `"output-128k-2025-02-19"`

  - `"mcp-client-2025-04-04"`

  - `"mcp-client-2025-11-20"`

  - `"dev-full-thinking-2025-05-14"`

  - `"interleaved-thinking-2025-05-14"`

  - `"code-execution-2025-05-22"`

  - `"context-1m-2025-08-07"`

  - `"context-management-2025-06-27"`

  - `"model-context-window-exceeded-2025-08-26"`

  - `"fast-mode-2026-02-01"`

  - `"output-300k-2026-03-24"`

  - `"user-profiles-2026-03-24"`

  - `"user-profiles-2026-08-18"`

  - `"user-profiles-2026-09-04"`

  - `"advisor-tool-2026-03-01"`

  - `"managed-agents-2026-04-01"`

  - `"dreaming-2026-04-21"`

  - `"thinking-token-count-2026-05-13"`

  - `"server-side-fallback-2026-06-01"`

  - `"server-side-fallback-2026-07-01"`

  - `"fallback-credit-2026-06-01"`

  - `"fallback-credit-2026-07-01"`

  - `"agent-memory-2026-07-22"`

  - `"mid-conversation-tool-changes-2026-07-01"`

  - `"compact-2026-01-12"`

  - `"computer-use-2025-11-24"`

  - `"mcp-tunnels-2026-06-22"`

  - `"structured-outputs-2025-11-13"`

  - `"task-budgets-2026-03-13"`

  - `"thinking-display-updates-2026-08-18"`

  - `"mid-conversation-output-config-2026-07-01"`

  - `"thinking-binding-controls-2026-08-01"`

  - `"mid-conversation-system-clear-at-2026-08-21"`

  - `"compact-2026-09-04"`

  - `"inline-tools-2026-09-15"`

  - `"mcp-client-2026-09-15"`

  - `"ce-plugins-2026-09-01"`

  - `"spend-limit-reads-2026-09-26"`

  - `"telemetry-destinations-2026-08-11"`

  - `"webhooks-2026-10-07"`

  - `"admin-user-sign-out-2026-10-08"`

  - `"message-threads-2026-08-12"`

  - `"analytics-usage-cost-2026-08-24"`

  - `"experimental-claude-tag-2026-10-21"`

  - `"admin-ip-allowlist-2026-10-22"`

  - `"ce-claude-code-managed-settings-2026-10-06"`

  - `"ce-connectors-2026-09-16"`

  - `"ce-project-tags-2026-10-09"`

  - `"efs-2026-10-01"`

  - `"google-managed-data-controls-2026-09-01"`

  - `"mcp-client-2026-11-21"`

  - `"platform-efs-attestation-2026-11-05"`

  - `"resumption-2026-10-08"`

  - `"thinking-display-titles-2026-12-01"`

  - `"user-profiles-billing-2026-10-01"`

#### Body parameters

- `cmek: optional BetaGoogleManagedProjectCMEKControlParams`

  The customer-managed encryption key control. Leave it out to keep the control as it is. Send `cmek`, `storage`, or both.

  - `BetaGoogleManagedProjectCMEKDisabledParams object`

    Turns the control off and removes every region's key.

    - `type: "disabled"`

  - `BetaGoogleManagedProjectCMEKEnabledParams object`

    Turns the control on, or changes its keys while it is on.

    - `type: "enabled"`

    - `external_key_ids: optional map[string]`

      The External Key to use in each region, keyed by region code, such as `us` or `eu`. An External Key ID (`ekey_...`) sets that region's key, `null` removes it, and a region you leave out keeps its key. While the control is on, at least one region must have a key.

- `storage: optional BetaGoogleManagedProjectStorageControlParams`

  The customer-owned storage control. Leave it out to keep the control as it is. Send `cmek`, `storage`, or both.

  - `BetaGoogleManagedProjectStorageDisabledParams object`

    Turns the control off and removes every region's bucket.

    - `type: "disabled"`

  - `BetaGoogleManagedProjectStorageEnabledParams object`

    Turns the control on, or changes its buckets while it is on.

    - `type: "enabled"`

    - `buckets: optional map[BetaGoogleManagedProjectBucketReference]`

      The bucket to use in each region, keyed by region code, such as `us` or `eu`. An object with `project_number` and `bucket_name` sets that region's bucket, `null` removes it, and a region you leave out keeps its bucket. A bucket can serve only one region. While the control is on, at least one region must have a bucket.

      - `bucket_name: string`

        The bucket's Cloud Storage name.

      - `project_number: string`

        The number of the Google Cloud project that holds the bucket, in decimal.

#### Returns

- `BetaGoogleManagedProjectDataControls object`

  A Google Cloud project's encryption key and storage bucket settings for Claude on Google Cloud's Agent Platform. Your organization has one of these objects for each Google Cloud project that it has proved it owns. You can read and update it, but not create or delete it. Keys and buckets are set for each region. A request's region depends on the Google endpoint it is sent to: `us` is the US multi-region endpoint and the regional endpoint of every location whose name starts with `us-`, `eu` is the EU multi-region endpoint and the regional endpoint of every location whose name starts with `europe-`, `sg` is the `asia-southeast1` regional endpoint, and `global` is the global endpoint, wherever Google serves the request. Anthropic may add regions.

  - `type: "google_managed_project_data_controls"`

    Object type. Always `google_managed_project_data_controls`.

    default: google_managed_project_data_controls

  - `cmek: BetaGoogleManagedProjectCMEKControl`

    The customer-managed encryption key control: the key in your Google Cloud KMS that is set for each region. It covers the project's requests that name no user profile, or a user profile that has no key of its own for the project.

    - `BetaGoogleManagedProjectCMEKDisabled object`

      The control is off and has no keys.

      - `type: "disabled"`

        default: disabled

      - `retired_keys: array of BetaGoogleManagedProjectRetiredKey`

        Keys that a region has retired, earliest `expires_at` first.

        - `expires_at: string`

          When this entry is removed, in RFC 3339 format.

          format: date-time

        - `external_key_id: string`

          The ID of the retired External Key (`ekey_...`).

        - `region: string`

          The code of the region that retired the key.

    - `BetaGoogleManagedProjectCMEKEnabled object`

      The control is on and has a key for at least one region.

      - `type: "enabled"`

        default: enabled

      - `external_key_ids: map[string]`

        The ID of the External Key configured for each region (`ekey_...`), keyed by region code. A region with no key is left out.

      - `retired_keys: array of BetaGoogleManagedProjectRetiredKey`

        Keys that a region has retired, earliest `expires_at` first.

        - `expires_at: string`

          When this entry is removed, in RFC 3339 format.

          format: date-time

        - `external_key_id: string`

          The ID of the retired External Key (`ekey_...`).

        - `region: string`

          The code of the region that retired the key.

      - `status: map[BetaGoogleManagedProjectCMEKRegionStatus]`

        Each region's status for the control, keyed by region code. A region that your organization is not offered may have no entry, and Anthropic may add regions.

        - `BetaGoogleManagedProjectCMEKRegionNotConfigured object`

          No key is set for this region.

          - `type: "not_configured"`

            default: not_configured

          - `effective_external_key_id: string or null`

            The ID of the External Key that the region applies now (`ekey_...`). While a replacement key is `pending` or `failed`, this is the previous key. `null` when the region applies no key.

        - `BetaGoogleManagedProjectCMEKRegionPending object`

          The region is validating the configured key, or the key has passed validation and the region has not started to apply it.

          - `type: "pending"`

            default: pending

          - `effective_external_key_id: string or null`

            The ID of the External Key that the region applies now (`ekey_...`). While a replacement key is `pending` or `failed`, this is the previous key. `null` when the region applies no key.

          - `error: string or null`

            Why the latest validation attempt failed. `null` when no attempt has failed.

        - `BetaGoogleManagedProjectCMEKRegionActive object`

          The configured key passed validation, and the region applies it.

          - `type: "active"`

            default: active

          - `effective_external_key_id: string or null`

            The ID of the External Key that the region applies now (`ekey_...`). While a replacement key is `pending` or `failed`, this is the previous key. `null` when the region applies no key.

          - `error: string or null`

            Why Google Cloud KMS refused the region's latest use of the key. `null` when the region has no refusal to report. A `null` does not mean that the key works.

          - `last_checked_at: string or null`

            When the region last got a successful answer from Google Cloud KMS for the key, in RFC 3339 format. `null` when it has none to report.

            format: date-time

          - `validated_at: string`

            When the status last became `active`, in RFC 3339 format.

            format: date-time

        - `BetaGoogleManagedProjectCMEKRegionFailed object`

          The region stopped retrying validation before the configured key passed. To restart validation, send the region a key again. It can be the same key.

          - `type: "failed"`

            default: failed

          - `effective_external_key_id: string or null`

            The ID of the External Key that the region applies now (`ekey_...`). While a replacement key is `pending` or `failed`, this is the previous key. `null` when the region applies no key.

          - `error: string`

            Why the region cannot use the configured key.

        - `BetaGoogleManagedProjectCMEKRegionSuspended object`

          Anthropic has withdrawn or paused its approval of customer-managed keys for this project, so the region does not apply the control.

          - `type: "suspended"`

            default: suspended

          - `effective_external_key_id: string or null`

            The ID of the External Key that the region applies now (`ekey_...`). While a replacement key is `pending` or `failed`, this is the previous key. `null` when the region applies no key.

  - `project_number: string`

    The number of the Google Cloud project that these controls belong to, in decimal.

  - `storage: BetaGoogleManagedProjectStorageControl`

    The customer-owned storage control: your Cloud Storage bucket that is set for each region. It covers the project's requests that name no user profile, or a user profile that has no bucket of its own for the project.

    - `BetaGoogleManagedProjectStorageDisabled object`

      The control is off and has no buckets.

      - `type: "disabled"`

        default: disabled

      - `retired_buckets: array of BetaGoogleManagedProjectRetiredBucket`

        Buckets that a region has retired, earliest `expires_at` first.

        - `bucket_name: string`

          The bucket's Cloud Storage name.

        - `expires_at: string`

          When this entry is removed, in RFC 3339 format.

          format: date-time

        - `project_number: string`

          The number of the Google Cloud project that holds the bucket, in decimal.

        - `region: string`

          The code of the region that retired the bucket.

    - `BetaGoogleManagedProjectStorageEnabled object`

      The control is on and has a bucket for at least one region.

      - `type: "enabled"`

        default: enabled

      - `buckets: map[BetaGoogleManagedProjectStorageBucket]`

        The bucket configured for each region, keyed by region code. A region with no bucket is left out.

        - `bucket_name: string`

          The bucket's Cloud Storage name.

        - `kms_key_name: string or null`

          The resource name of the Cloud KMS key that the bucket encrypts objects under by default. `null` until the region has confirmed the bucket, and when the bucket has no default key.

        - `location: string or null`

          The bucket's location, as Cloud Storage reports it. `null` until the region has confirmed the bucket.

        - `project_id: string or null`

          The ID of the project that holds the bucket. `null` until the region has confirmed the bucket.

        - `project_number: string`

          The number of the Google Cloud project that holds the bucket, in decimal.

      - `retired_buckets: array of BetaGoogleManagedProjectRetiredBucket`

        Buckets that a region has retired, earliest `expires_at` first.

        - `bucket_name: string`

          The bucket's Cloud Storage name.

        - `expires_at: string`

          When this entry is removed, in RFC 3339 format.

          format: date-time

        - `project_number: string`

          The number of the Google Cloud project that holds the bucket, in decimal.

        - `region: string`

          The code of the region that retired the bucket.

      - `status: map[BetaGoogleManagedProjectStorageRegionStatus]`

        Each region's status for the control, keyed by region code. A region that your organization is not offered may have no entry, and Anthropic may add regions.

        - `BetaGoogleManagedProjectStorageRegionNotConfigured object`

          No bucket is set for this region.

          - `type: "not_configured"`

            default: not_configured

          - `effective_bucket: BetaGoogleManagedProjectEffectiveBucket or null`

            The bucket that the region applies now. While a replacement bucket is `pending` or `failed`, this is the previous bucket. `null` when the region applies no bucket.

            - `bucket_name: string`

              The bucket's Cloud Storage name.

            - `project_number: string`

              The number of the Google Cloud project that holds the bucket, in decimal.

        - `BetaGoogleManagedProjectStorageRegionPending object`

          The region is verifying the configured bucket.

          - `type: "pending"`

            default: pending

          - `effective_bucket: BetaGoogleManagedProjectEffectiveBucket or null`

            The bucket that the region applies now. While a replacement bucket is `pending` or `failed`, this is the previous bucket. `null` when the region applies no bucket.

          - `failed_checks: array of BetaGoogleManagedProjectStorageFailedCheck`

            The checks that the latest reported verification attempt failed. Empty when none has failed.

            - `check: "bucket_settings" or "deletion_policy" or "encryption" or 8 more`

              Which check failed, such as `label_mismatch` or `grant_mismatch`. Anthropic may add values.

              - `"bucket_settings"`

              - `"deletion_policy"`

              - `"encryption"`

              - `"grant_mismatch"`

              - `"kms_key_refused"`

              - `"label_mismatch"`

              - `"lifecycle_rules"`

              - `"location_mismatch"`

              - `"probe_failed"`

              - `"project_not_verified"`

              - `"versioning"`

            - `message: string`

              What failed and, where you can fix it, what to change.

            - `role: "ingest" or "maintenance" or "media_erasure" or 2 more or null`

              On a check about one of the accounts that Anthropic uses to reach the bucket, that account's kind of access, such as `ingest`. `null` on any other check. Anthropic may add values.

              - `"ingest"`

              - `"maintenance"`

              - `"media_erasure"`

              - `"read"`

              - `"verify"`

        - `BetaGoogleManagedProjectStorageRegionActive object`

          The configured bucket passed verification, and the region applies it.

          - `type: "active"`

            default: active

          - `effective_bucket: BetaGoogleManagedProjectEffectiveBucket or null`

            The bucket that the region applies now. While a replacement bucket is `pending` or `failed`, this is the previous bucket. `null` when the region applies no bucket.

          - `failed_checks: array of BetaGoogleManagedProjectStorageFailedCheck`

            The checks that the latest reported daily verification failed. Empty when it passed.

            - `check: "bucket_settings" or "deletion_policy" or "encryption" or 8 more`

              Which check failed, such as `label_mismatch` or `grant_mismatch`. Anthropic may add values.

            - `message: string`

              What failed and, where you can fix it, what to change.

            - `role: "ingest" or "maintenance" or "media_erasure" or 2 more or null`

              On a check about one of the accounts that Anthropic uses to reach the bucket, that account's kind of access, such as `ingest`. `null` on any other check. Anthropic may add values.

          - `validated_at: string`

            When the status last became `active`, in RFC 3339 format.

            format: date-time

        - `BetaGoogleManagedProjectStorageRegionFailed object`

          The region stopped retrying verification before the configured bucket passed. To restart verification, send the region a bucket again. It can be the same bucket.

          - `type: "failed"`

            default: failed

          - `effective_bucket: BetaGoogleManagedProjectEffectiveBucket or null`

            The bucket that the region applies now. While a replacement bucket is `pending` or `failed`, this is the previous bucket. `null` when the region applies no bucket.

          - `failed_checks: array of BetaGoogleManagedProjectStorageFailedCheck`

            The checks that the last reported verification attempt failed.

            - `check: "bucket_settings" or "deletion_policy" or "encryption" or 8 more`

              Which check failed, such as `label_mismatch` or `grant_mismatch`. Anthropic may add values.

            - `message: string`

              What failed and, where you can fix it, what to change.

            - `role: "ingest" or "maintenance" or "media_erasure" or 2 more or null`

              On a check about one of the accounts that Anthropic uses to reach the bucket, that account's kind of access, such as `ingest`. `null` on any other check. Anthropic may add values.

        - `BetaGoogleManagedProjectStorageRegionSuspended object`

          Anthropic has withdrawn or paused its approval of customer-owned storage for this project, so the region does not apply the control.

          - `type: "suspended"`

            default: suspended

          - `effective_bucket: BetaGoogleManagedProjectEffectiveBucket or null`

            The bucket that the region applies now. While a replacement bucket is `pending` or `failed`, this is the previous bucket. `null` when the region applies no bucket.

  - `updated_at: string`

    When an update last changed a control, or a region's status last changed, in RFC 3339 format. A region that starts or stops reading `suspended`, a change to `last_checked_at` alone, and the removal of a retired entry do not count.

    format: date-time

#### Errors

Any method can also return the general [HTTP errors](https://platform.claude.com/docs/en/api/errors?sdk=http).

Each code below is the value of `error.details.error_code` in the response body.

- `cmek_not_approved` (HTTP status 400)

  Anthropic has not approved customer-managed encryption keys for the organization, project or user profile this request applies to, or has paused or withdrawn its approval. If you did not expect this, contact Anthropic.

- `external_key_not_found` (HTTP status 400)

  The organization has no active External Key with this ID. The message names the field.

- `external_key_provider_mismatch` (HTTP status 400)

  The External Key is held by a key management service that this endpoint does not take. The message names the field and the service it takes.

- `gcp_project_not_verified` (HTTP status 400)

  The organization has not proved that it owns the Google Cloud project that holds the key or bucket. The message names the field.

- `key_profile_mismatch` (HTTP status 400)

  After this request, the External Key and the Workspace would not have the same user profile. A key and its Workspace must have the same user profile, or both have none.

- `organization_not_eligible` (HTTP status 400)

  The feature isn't offered to this organization. The error's `message` names the kind of organization or, when it names none, says to contact your Anthropic account team.

- `region_not_supported` (HTTP status 400)

  The request names a region code that the control does not take from this organization. The message names the field.

- `storage_not_approved` (HTTP status 400)

  Anthropic has not approved keeping data in a customer-owned storage bucket for the organization, project or user profile this request applies to, or has paused or withdrawn its approval. If you did not expect this, contact Anthropic.

- `sandbox_egress_restricted` (HTTP status 403)

  The request came from a Claude sandbox with restricted network access, which is not allowed to make this request. Send it from outside the sandbox, or from a sandbox with unrestricted network access.

- `gcp_project_controlled_by_another_organization` (HTTP status 409)

  Another organization has data controls turned on for this Google Cloud project, or turned them off recently. The message says how long to wait.

- `storage_in_use` (HTTP status 409)

  The bucket is already in use, or was in use recently. Name a different bucket.

- `authorization_check_unavailable` (HTTP status 503)

  One of the organization's approvals from Anthropic could not be read right now, so nothing was done. Retry, after the `Retry-After` delay if the response gives one.

#### Example

```bash
curl https://api.anthropic.com/v1/organizations/providers/google/projects/$PROJECT_NUMBER/data_controls \
    -H 'Content-Type: application/json' \
    -H 'anthropic-version: 2026-10-21' \
    -H 'anthropic-beta: google-managed-data-controls-2026-09-01' \
    -H "Authorization: Bearer $ANTHROPIC_API_KEY" \
    -d '{}'
```

##### Response (200)

```json
{
  "cmek": {
    "retired_keys": [
      {
        "expires_at": "2019-12-27T18:11:19.117Z",
        "external_key_id": "ekey_01SDCCSbTxrXDpWc1phhtcfK",
        "region": "us"
      }
    ],
    "type": "disabled"
  },
  "project_number": "123456789012",
  "storage": {
    "retired_buckets": [
      {
        "bucket_name": "bucket_name",
        "expires_at": "2019-12-27T18:11:19.117Z",
        "project_number": "project_number",
        "region": "us"
      }
    ],
    "type": "disabled"
  },
  "type": "google_managed_project_data_controls",
  "updated_at": "2019-12-27T18:11:19.117Z"
}
```