---
title: Rate Limits
url: https://platform.claude.com/docs/en/api/beta/organization/workspaces/rate_limits
---

# Rate Limits

## List Workspace Rate Limits

**GET** `/v1/organizations/workspaces/{workspace_id}/rate_limits`

List a workspace's rate limits.

By default, returns only the groups and limiter types that have a
workspace-level override. With `include_inherited=true`, returns every
group with organization-level limits the workspace can see, listing for
each the values it inherits from the organization as well as its own
overrides. Each value's `source` says which it is.

When `limit` is omitted, every matching entry is returned in a single
page; when `limit` truncates the result, follow `next_page` to fetch
the remaining entries.

### Path parameters

- `workspace_id: string`

  The ID of the workspace.

### Query parameters

- `group_type: optional "batch" or "files" or "model_group" or 3 more`

  Filter by group type.

  - `"batch"`

  - `"files"`

  - `"model_group"`

  - `"skills"`

  - `"token_count"`

  - `"web_search"`

- `include_inherited: optional boolean`

  Also list the limiter values the workspace inherits from the organization, including groups with no workspace-level override.

  default: false

- `limit: optional number`

  Maximum number of items to return per page. Ranges from `1` to `1000`.

  When omitted, every remaining entry is returned in a single page and `next_page` is `null`.

  minimum: 1, maximum: 1000

- `page: optional string`

  Opaque cursor from a previous response's `next_page`.

### Headers

- `"anthropic-version": optional string`

  The version of the Claude API you want to use.

  Read more about versioning and our version history [here](https://platform.claude.com/docs/en/api/versioning?sdk=http).

### Returns

- `data: array of BetaWorkspaceRateLimit`

  Rate-limit entries for the workspace: one per group with at least one override, or, with `include_inherited` set to `true`, one per group the workspace can see that has organization-level limits.

  - `type: "workspace_rate_limit"`

    Object type. Always `workspace_rate_limit` for workspace rate-limit entries.

    default: workspace_rate_limit

  - `group: BetaOrganizationRateLimitModelGroup or BetaOrganizationRateLimitBatchGroup or BetaOrganizationRateLimitTokenCountGroup or 3 more`

    The rate-limit group this entry's limits apply to.

    - `BetaOrganizationRateLimitModelGroup object`

      - `type: "model_group"`

        Always `model_group`: a family of models.

        default: model_group

      - `id: string`

        Opaque identifier of the rate-limit group (for example, `rlg_01VPTCmyiu5ZLsWkcxYG2pY8`). It is the same in every organization and never changes, unlike the entry's own identifier, which differs per organization.

      - `display_name: string`

        Human-readable name of the model group (for example, `Claude Sonnet 4.x`). For display only; it may change.

    - `BetaOrganizationRateLimitBatchGroup object`

      - `type: "batch"`

        Always `batch`: the Message Batches API.

        default: batch

      - `id: string`

        Opaque identifier of the rate-limit group (for example, `rlg_01VPTCmyiu5ZLsWkcxYG2pY8`). It is the same in every organization and never changes, unlike the entry's own identifier, which differs per organization.

    - `BetaOrganizationRateLimitTokenCountGroup object`

      - `type: "token_count"`

        Always `token_count`: the Token Count API.

        default: token_count

      - `id: string`

        Opaque identifier of the rate-limit group (for example, `rlg_01VPTCmyiu5ZLsWkcxYG2pY8`). It is the same in every organization and never changes, unlike the entry's own identifier, which differs per organization.

    - `BetaOrganizationRateLimitFilesGroup object`

      - `type: "files"`

        Always `files`: the Files API.

        default: files

      - `id: string`

        Opaque identifier of the rate-limit group (for example, `rlg_01VPTCmyiu5ZLsWkcxYG2pY8`). It is the same in every organization and never changes, unlike the entry's own identifier, which differs per organization.

    - `BetaOrganizationRateLimitSkillsGroup object`

      - `type: "skills"`

        Always `skills`: the Skills API.

        default: skills

      - `id: string`

        Opaque identifier of the rate-limit group (for example, `rlg_01VPTCmyiu5ZLsWkcxYG2pY8`). It is the same in every organization and never changes, unlike the entry's own identifier, which differs per organization.

    - `BetaOrganizationRateLimitWebSearchGroup object`

      - `type: "web_search"`

        Always `web_search`: the Messages API web search tool.

        default: web_search

      - `id: string`

        Opaque identifier of the rate-limit group (for example, `rlg_01VPTCmyiu5ZLsWkcxYG2pY8`). It is the same in every organization and never changes, unlike the entry's own identifier, which differs per organization.

  - `limits: array of BetaWorkspaceRateLimitValue`

    The workspace's limiter values for this group. By default only the limiter types with a workspace-level override are listed. With `include_inherited` set to `true`, the limiter types the workspace inherits from the organization are listed too, each marked by `source`.

    - `type: string`

      The limiter type (for example, `requests_per_minute` or `input_tokens_per_minute_cache_aware`).

    - `org_limit: number or null`

      The organization-level value for the same limiter type, for reference. `null` when the organization has no limit configured for this limiter type.

    - `source: BetaWorkspaceRateLimitWorkspaceSource or BetaWorkspaceRateLimitOrganizationSource`

      Where `value` comes from. `organization` values are listed only when `include_inherited` is `true`, and then `value` equals `org_limit`.

      - `BetaWorkspaceRateLimitWorkspaceSource object`

        - `type: "workspace"`

          Always `workspace`: a workspace-level override is stored.

          default: workspace

      - `BetaWorkspaceRateLimitOrganizationSource object`

        - `type: "organization"`

          Always `organization`: no workspace-level override is stored, so the organization's value applies.

          default: organization

    - `value: number`

      The workspace's value for this limiter type: the workspace-level override when `source.type` is `workspace`, otherwise the organization's value.

  - `models: array of string or null`

    Model names this entry's limits apply to, including aliases. `null` when `group.type` is not `"model_group"`. The list covers the models this workspace has access to, so it can differ between workspaces.

  - `rate_limit_id: string`

    The `id` of the organization's RateLimit entry this entry applies to.

  - `workspace_id: string`

    ID of the Workspace this entry applies to.

- `next_page: string or null`

  Opaque cursor for the next page of results, or `null` when no entries remain beyond this response.

### Example

```bash
curl https://api.anthropic.com/v1/organizations/workspaces/$WORKSPACE_ID/rate_limits \
    -H 'anthropic-version: 2026-10-21' \
    -H "Authorization: Bearer $ANTHROPIC_API_KEY"
```

#### Response (200)

```json
{
  "data": [
    {
      "group": {
        "id": "id",
        "display_name": "display_name",
        "type": "model_group"
      },
      "limits": [
        {
          "org_limit": 0,
          "source": {
            "type": "workspace"
          },
          "type": "type",
          "value": 0
        }
      ],
      "models": [
        "string"
      ],
      "rate_limit_id": "rate_limit_id",
      "type": "workspace_rate_limit",
      "workspace_id": "workspace_id"
    }
  ],
  "next_page": "next_page"
}
```

### Example (Claude Platform on AWS)

```bash
curl https://aws-external-anthropic.$AWS_REGION.api.aws/v1/organizations/workspaces/$WORKSPACE_ID/rate_limits \
    -H 'anthropic-version: 2026-10-21' \
    --aws-sigv4 "aws:amz:$AWS_REGION:aws-external-anthropic" \
    --user "$AWS_ACCESS_KEY_ID:$AWS_SECRET_ACCESS_KEY" \
    -H "x-amz-security-token: $AWS_SESSION_TOKEN" \
    -H "anthropic-workspace-id: $ANTHROPIC_AWS_WORKSPACE_ID"
```

### Example (Google Cloud, Anthropic managed)

```bash
curl https://claude.googleapis.com/v1/projects/$ANTHROPIC_GOOGLE_CLOUD_PROJECT/locations/global/claudeOrganization/invoke/v1/organizations/workspaces/$WORKSPACE_ID/rate_limits \
    -H 'anthropic-version: 2026-10-21' \
    -H "Authorization: Bearer $(gcloud auth application-default print-access-token)"
```

## Set Workspace Rate Limits

**POST** `/v1/organizations/workspaces/{workspace_id}/rate_limits/{rate_limit_id}`

Set or clear rate-limit overrides for one rate-limit group in a workspace.

Only the limiter types named in `limits` change: an integer `value` sets
that type's override and `null` clears it. Types not named keep their
current value. A value above the organization's own limit is stored, but
the organization limit still applies, so the lower of the two is
enforced.

Returns the targeted group's entry with this request applied, in the shape
`GET /v1/organizations/workspaces/{workspace_id}/rate_limits` returns.
Changes take effect within about an hour.

### Path parameters

- `workspace_id: string`

  The ID of the workspace.

- `rate_limit_id: string`

  The `id` of the organization's rate-limit entry to set overrides for.

### Headers

- `"anthropic-version": optional string`

  The version of the Claude API you want to use.

  Read more about versioning and our version history [here](https://platform.claude.com/docs/en/api/versioning?sdk=http).

### Body parameters

- `limits: array of BetaWorkspaceRateLimitUpdateValue`

  Limits to set or clear. Unspecified limit types are unchanged.

  minItems: 1, maxItems: 16

  - `type: BetaWorkspaceRateLimitType`

    Rate limiter type. `input_tokens_per_minute` counts every input token, cache reads included. `input_tokens_per_minute_cache_aware` does not count cache reads, and on current models the organization's input-token limit usually has this type. A workspace limit of either type applies alongside the organization's limit, not in place of it. Because cache reads count toward an `input_tokens_per_minute` limit, it can reject requests that read mostly from the cache while the organization's limit still has room.

    - `"fast_itpmca"`

    - `"fast_otpm"`

    - `"input_tokens_per_minute"`

    - `"input_tokens_per_minute_cache_aware"`

    - `"output_tokens_per_minute"`

    - `"requests_per_minute"`

    - `"tokens_per_day"`

    - `"tokens_per_minute"`

    - `"tool_uses_per_second"`

  - `value: number or null`

    New limit value. Set to null to clear the workspace override and fall back to the organization limit.

    minimum: 0, maximum: 9007199254740991

### Returns

- `BetaWorkspaceRateLimit object`

  - `type: "workspace_rate_limit"`

    Object type. Always `workspace_rate_limit` for workspace rate-limit entries.

    default: workspace_rate_limit

  - `group: BetaOrganizationRateLimitModelGroup or BetaOrganizationRateLimitBatchGroup or BetaOrganizationRateLimitTokenCountGroup or 3 more`

    The rate-limit group this entry's limits apply to.

    - `BetaOrganizationRateLimitModelGroup object`

      - `type: "model_group"`

        Always `model_group`: a family of models.

        default: model_group

      - `id: string`

        Opaque identifier of the rate-limit group (for example, `rlg_01VPTCmyiu5ZLsWkcxYG2pY8`). It is the same in every organization and never changes, unlike the entry's own identifier, which differs per organization.

      - `display_name: string`

        Human-readable name of the model group (for example, `Claude Sonnet 4.x`). For display only; it may change.

    - `BetaOrganizationRateLimitBatchGroup object`

      - `type: "batch"`

        Always `batch`: the Message Batches API.

        default: batch

      - `id: string`

        Opaque identifier of the rate-limit group (for example, `rlg_01VPTCmyiu5ZLsWkcxYG2pY8`). It is the same in every organization and never changes, unlike the entry's own identifier, which differs per organization.

    - `BetaOrganizationRateLimitTokenCountGroup object`

      - `type: "token_count"`

        Always `token_count`: the Token Count API.

        default: token_count

      - `id: string`

        Opaque identifier of the rate-limit group (for example, `rlg_01VPTCmyiu5ZLsWkcxYG2pY8`). It is the same in every organization and never changes, unlike the entry's own identifier, which differs per organization.

    - `BetaOrganizationRateLimitFilesGroup object`

      - `type: "files"`

        Always `files`: the Files API.

        default: files

      - `id: string`

        Opaque identifier of the rate-limit group (for example, `rlg_01VPTCmyiu5ZLsWkcxYG2pY8`). It is the same in every organization and never changes, unlike the entry's own identifier, which differs per organization.

    - `BetaOrganizationRateLimitSkillsGroup object`

      - `type: "skills"`

        Always `skills`: the Skills API.

        default: skills

      - `id: string`

        Opaque identifier of the rate-limit group (for example, `rlg_01VPTCmyiu5ZLsWkcxYG2pY8`). It is the same in every organization and never changes, unlike the entry's own identifier, which differs per organization.

    - `BetaOrganizationRateLimitWebSearchGroup object`

      - `type: "web_search"`

        Always `web_search`: the Messages API web search tool.

        default: web_search

      - `id: string`

        Opaque identifier of the rate-limit group (for example, `rlg_01VPTCmyiu5ZLsWkcxYG2pY8`). It is the same in every organization and never changes, unlike the entry's own identifier, which differs per organization.

  - `limits: array of BetaWorkspaceRateLimitValue`

    The workspace's limiter values for this group. By default only the limiter types with a workspace-level override are listed. With `include_inherited` set to `true`, the limiter types the workspace inherits from the organization are listed too, each marked by `source`.

    - `type: string`

      The limiter type (for example, `requests_per_minute` or `input_tokens_per_minute_cache_aware`).

    - `org_limit: number or null`

      The organization-level value for the same limiter type, for reference. `null` when the organization has no limit configured for this limiter type.

    - `source: BetaWorkspaceRateLimitWorkspaceSource or BetaWorkspaceRateLimitOrganizationSource`

      Where `value` comes from. `organization` values are listed only when `include_inherited` is `true`, and then `value` equals `org_limit`.

      - `BetaWorkspaceRateLimitWorkspaceSource object`

        - `type: "workspace"`

          Always `workspace`: a workspace-level override is stored.

          default: workspace

      - `BetaWorkspaceRateLimitOrganizationSource object`

        - `type: "organization"`

          Always `organization`: no workspace-level override is stored, so the organization's value applies.

          default: organization

    - `value: number`

      The workspace's value for this limiter type: the workspace-level override when `source.type` is `workspace`, otherwise the organization's value.

  - `models: array of string or null`

    Model names this entry's limits apply to, including aliases. `null` when `group.type` is not `"model_group"`. The list covers the models this workspace has access to, so it can differ between workspaces.

  - `rate_limit_id: string`

    The `id` of the organization's RateLimit entry this entry applies to.

  - `workspace_id: string`

    ID of the Workspace this entry applies to.

### Errors

Any method can also return the general [HTTP errors](https://platform.claude.com/docs/en/api/errors?sdk=http).

Each code below is the value of `error.details.error_code` in the response body.

- `sandbox_egress_restricted` (HTTP status 403)

  The request came from a Claude sandbox with restricted network access, which is not allowed to make this request. Send it from outside the sandbox, or from a sandbox with unrestricted network access.

### Example

```bash
curl https://api.anthropic.com/v1/organizations/workspaces/$WORKSPACE_ID/rate_limits/$RATE_LIMIT_ID \
    -H 'Content-Type: application/json' \
    -H 'anthropic-version: 2026-10-21' \
    -H "Authorization: Bearer $ANTHROPIC_API_KEY" \
    -d '{
          "limits": [
            {
              "type": "fast_itpmca",
              "value": 0
            }
          ]
        }'
```

#### Response (200)

```json
{
  "group": {
    "id": "id",
    "display_name": "display_name",
    "type": "model_group"
  },
  "limits": [
    {
      "org_limit": 0,
      "source": {
        "type": "workspace"
      },
      "type": "type",
      "value": 0
    }
  ],
  "models": [
    "string"
  ],
  "rate_limit_id": "rate_limit_id",
  "type": "workspace_rate_limit",
  "workspace_id": "workspace_id"
}
```

### Example (Claude Platform on AWS)

```bash
curl https://aws-external-anthropic.$AWS_REGION.api.aws/v1/organizations/workspaces/$WORKSPACE_ID/rate_limits/$RATE_LIMIT_ID \
    -H 'Content-Type: application/json' \
    -H 'anthropic-version: 2026-10-21' \
    --aws-sigv4 "aws:amz:$AWS_REGION:aws-external-anthropic" \
    --user "$AWS_ACCESS_KEY_ID:$AWS_SECRET_ACCESS_KEY" \
    -H "x-amz-security-token: $AWS_SESSION_TOKEN" \
    -H "anthropic-workspace-id: $ANTHROPIC_AWS_WORKSPACE_ID" \
    -d '{
          "limits": [
            {
              "type": "fast_itpmca",
              "value": 0
            }
          ]
        }'
```

## Domain types

### Beta Workspace Rate Limit

- `BetaWorkspaceRateLimit object`

  - `type: "workspace_rate_limit"`

    Object type. Always `workspace_rate_limit` for workspace rate-limit entries.

    default: workspace_rate_limit

  - `group: BetaOrganizationRateLimitModelGroup or BetaOrganizationRateLimitBatchGroup or BetaOrganizationRateLimitTokenCountGroup or 3 more`

    The rate-limit group this entry's limits apply to.

    - `BetaOrganizationRateLimitModelGroup object`

      - `type: "model_group"`

        Always `model_group`: a family of models.

        default: model_group

      - `id: string`

        Opaque identifier of the rate-limit group (for example, `rlg_01VPTCmyiu5ZLsWkcxYG2pY8`). It is the same in every organization and never changes, unlike the entry's own identifier, which differs per organization.

      - `display_name: string`

        Human-readable name of the model group (for example, `Claude Sonnet 4.x`). For display only; it may change.

    - `BetaOrganizationRateLimitBatchGroup object`

      - `type: "batch"`

        Always `batch`: the Message Batches API.

        default: batch

      - `id: string`

        Opaque identifier of the rate-limit group (for example, `rlg_01VPTCmyiu5ZLsWkcxYG2pY8`). It is the same in every organization and never changes, unlike the entry's own identifier, which differs per organization.

    - `BetaOrganizationRateLimitTokenCountGroup object`

      - `type: "token_count"`

        Always `token_count`: the Token Count API.

        default: token_count

      - `id: string`

        Opaque identifier of the rate-limit group (for example, `rlg_01VPTCmyiu5ZLsWkcxYG2pY8`). It is the same in every organization and never changes, unlike the entry's own identifier, which differs per organization.

    - `BetaOrganizationRateLimitFilesGroup object`

      - `type: "files"`

        Always `files`: the Files API.

        default: files

      - `id: string`

        Opaque identifier of the rate-limit group (for example, `rlg_01VPTCmyiu5ZLsWkcxYG2pY8`). It is the same in every organization and never changes, unlike the entry's own identifier, which differs per organization.

    - `BetaOrganizationRateLimitSkillsGroup object`

      - `type: "skills"`

        Always `skills`: the Skills API.

        default: skills

      - `id: string`

        Opaque identifier of the rate-limit group (for example, `rlg_01VPTCmyiu5ZLsWkcxYG2pY8`). It is the same in every organization and never changes, unlike the entry's own identifier, which differs per organization.

    - `BetaOrganizationRateLimitWebSearchGroup object`

      - `type: "web_search"`

        Always `web_search`: the Messages API web search tool.

        default: web_search

      - `id: string`

        Opaque identifier of the rate-limit group (for example, `rlg_01VPTCmyiu5ZLsWkcxYG2pY8`). It is the same in every organization and never changes, unlike the entry's own identifier, which differs per organization.

  - `limits: array of BetaWorkspaceRateLimitValue`

    The workspace's limiter values for this group. By default only the limiter types with a workspace-level override are listed. With `include_inherited` set to `true`, the limiter types the workspace inherits from the organization are listed too, each marked by `source`.

    - `type: string`

      The limiter type (for example, `requests_per_minute` or `input_tokens_per_minute_cache_aware`).

    - `org_limit: number or null`

      The organization-level value for the same limiter type, for reference. `null` when the organization has no limit configured for this limiter type.

    - `source: BetaWorkspaceRateLimitWorkspaceSource or BetaWorkspaceRateLimitOrganizationSource`

      Where `value` comes from. `organization` values are listed only when `include_inherited` is `true`, and then `value` equals `org_limit`.

      - `BetaWorkspaceRateLimitWorkspaceSource object`

        - `type: "workspace"`

          Always `workspace`: a workspace-level override is stored.

          default: workspace

      - `BetaWorkspaceRateLimitOrganizationSource object`

        - `type: "organization"`

          Always `organization`: no workspace-level override is stored, so the organization's value applies.

          default: organization

    - `value: number`

      The workspace's value for this limiter type: the workspace-level override when `source.type` is `workspace`, otherwise the organization's value.

  - `models: array of string or null`

    Model names this entry's limits apply to, including aliases. `null` when `group.type` is not `"model_group"`. The list covers the models this workspace has access to, so it can differ between workspaces.

  - `rate_limit_id: string`

    The `id` of the organization's RateLimit entry this entry applies to.

  - `workspace_id: string`

    ID of the Workspace this entry applies to.

### Beta Workspace Rate Limit Organization Source

- `BetaWorkspaceRateLimitOrganizationSource object`

  - `type: "organization"`

    Always `organization`: no workspace-level override is stored, so the organization's value applies.

    default: organization

### Beta Workspace Rate Limit Type

- `BetaWorkspaceRateLimitType = "fast_itpmca" or "fast_otpm" or "input_tokens_per_minute" or 6 more`

  Rate limiter type. `input_tokens_per_minute` counts every input token, cache reads included. `input_tokens_per_minute_cache_aware` does not count cache reads, and on current models the organization's input-token limit usually has this type. A workspace limit of either type applies alongside the organization's limit, not in place of it. Because cache reads count toward an `input_tokens_per_minute` limit, it can reject requests that read mostly from the cache while the organization's limit still has room.

  - `"fast_itpmca"`

  - `"fast_otpm"`

  - `"input_tokens_per_minute"`

  - `"input_tokens_per_minute_cache_aware"`

  - `"output_tokens_per_minute"`

  - `"requests_per_minute"`

  - `"tokens_per_day"`

  - `"tokens_per_minute"`

  - `"tool_uses_per_second"`

### Beta Workspace Rate Limit Update Value

- `BetaWorkspaceRateLimitUpdateValue object`

  - `type: BetaWorkspaceRateLimitType`

    Rate limiter type. `input_tokens_per_minute` counts every input token, cache reads included. `input_tokens_per_minute_cache_aware` does not count cache reads, and on current models the organization's input-token limit usually has this type. A workspace limit of either type applies alongside the organization's limit, not in place of it. Because cache reads count toward an `input_tokens_per_minute` limit, it can reject requests that read mostly from the cache while the organization's limit still has room.

    - `"fast_itpmca"`

    - `"fast_otpm"`

    - `"input_tokens_per_minute"`

    - `"input_tokens_per_minute_cache_aware"`

    - `"output_tokens_per_minute"`

    - `"requests_per_minute"`

    - `"tokens_per_day"`

    - `"tokens_per_minute"`

    - `"tool_uses_per_second"`

  - `value: number or null`

    New limit value. Set to null to clear the workspace override and fall back to the organization limit.

    minimum: 0, maximum: 9007199254740991

### Beta Workspace Rate Limit Value

- `BetaWorkspaceRateLimitValue object`

  - `type: string`

    The limiter type (for example, `requests_per_minute` or `input_tokens_per_minute_cache_aware`).

  - `org_limit: number or null`

    The organization-level value for the same limiter type, for reference. `null` when the organization has no limit configured for this limiter type.

  - `source: BetaWorkspaceRateLimitWorkspaceSource or BetaWorkspaceRateLimitOrganizationSource`

    Where `value` comes from. `organization` values are listed only when `include_inherited` is `true`, and then `value` equals `org_limit`.

    - `BetaWorkspaceRateLimitWorkspaceSource object`

      - `type: "workspace"`

        Always `workspace`: a workspace-level override is stored.

        default: workspace

    - `BetaWorkspaceRateLimitOrganizationSource object`

      - `type: "organization"`

        Always `organization`: no workspace-level override is stored, so the organization's value applies.

        default: organization

  - `value: number`

    The workspace's value for this limiter type: the workspace-level override when `source.type` is `workspace`, otherwise the organization's value.

### Beta Workspace Rate Limit Workspace Source

- `BetaWorkspaceRateLimitWorkspaceSource object`

  - `type: "workspace"`

    Always `workspace`: a workspace-level override is stored.

    default: workspace