---
title: Rate Limits
url: https://platform.claude.com/docs/en/api/beta/organization/rate_limits
---

# Rate Limits

## List Organization Rate Limits

**GET** `/v1/organizations/rate_limits`

List Messages API rate limits for your organization.

Each entry corresponds to one rate-limit group (either a model family
or an API-surface category such as the Message Batches API or the web
search tool) and contains the set of limiter values that apply to it.

When `limit` is omitted, every matching entry is returned in a single
page; when `limit` truncates the result, follow `next_page` to fetch
the remaining entries.

### Query parameters

- `group_type: optional "batch" or "files" or "model_group" or 3 more`

  Filter by group type.

  - `"batch"`

  - `"files"`

  - `"model_group"`

  - `"skills"`

  - `"token_count"`

  - `"web_search"`

- `limit: optional number`

  Maximum number of items to return per page. Ranges from `1` to `1000`.

  When omitted, every remaining entry is returned in a single page and `next_page` is `null`.

  minimum: 1, maximum: 1000

- `model: optional string`

  Filter to the single entry containing this model. Accepts full model names and aliases. Returns 404 if the model is not found or has no rate limits for this organization.

- `page: optional string`

  Opaque cursor from a previous response's `next_page`.

### Headers

- `"anthropic-version": optional string`

  The version of the Claude API you want to use.

  Read more about versioning and our version history [here](https://platform.claude.com/docs/en/api/versioning?sdk=http).

### Returns

- `data: array of BetaOrganizationRateLimit`

  Rate-limit entries for the organization, one per group.

  - `type: "rate_limit"`

    Object type. Always `rate_limit` for organization rate-limit entries.

    default: rate_limit

  - `id: string`

    Identifier of this rate-limit entry. It is stable within the organization and differs between organizations; the group's own identifier is `group.id`. Pass it as `rate_limit_id` to set a workspace's overrides for this group.

  - `group: BetaOrganizationRateLimitModelGroup or BetaOrganizationRateLimitBatchGroup or BetaOrganizationRateLimitTokenCountGroup or 3 more`

    The rate-limit group this entry's limits apply to.

    - `BetaOrganizationRateLimitModelGroup object`

      - `type: "model_group"`

        Always `model_group`: a family of models.

        default: model_group

      - `id: string`

        Opaque identifier of the rate-limit group (for example, `rlg_01VPTCmyiu5ZLsWkcxYG2pY8`). It is the same in every organization and never changes, unlike the entry's own identifier, which differs per organization.

      - `display_name: string`

        Human-readable name of the model group (for example, `Claude Sonnet 4.x`). For display only; it may change.

    - `BetaOrganizationRateLimitBatchGroup object`

      - `type: "batch"`

        Always `batch`: the Message Batches API.

        default: batch

      - `id: string`

        Opaque identifier of the rate-limit group (for example, `rlg_01VPTCmyiu5ZLsWkcxYG2pY8`). It is the same in every organization and never changes, unlike the entry's own identifier, which differs per organization.

    - `BetaOrganizationRateLimitTokenCountGroup object`

      - `type: "token_count"`

        Always `token_count`: the Token Count API.

        default: token_count

      - `id: string`

        Opaque identifier of the rate-limit group (for example, `rlg_01VPTCmyiu5ZLsWkcxYG2pY8`). It is the same in every organization and never changes, unlike the entry's own identifier, which differs per organization.

    - `BetaOrganizationRateLimitFilesGroup object`

      - `type: "files"`

        Always `files`: the Files API.

        default: files

      - `id: string`

        Opaque identifier of the rate-limit group (for example, `rlg_01VPTCmyiu5ZLsWkcxYG2pY8`). It is the same in every organization and never changes, unlike the entry's own identifier, which differs per organization.

    - `BetaOrganizationRateLimitSkillsGroup object`

      - `type: "skills"`

        Always `skills`: the Skills API.

        default: skills

      - `id: string`

        Opaque identifier of the rate-limit group (for example, `rlg_01VPTCmyiu5ZLsWkcxYG2pY8`). It is the same in every organization and never changes, unlike the entry's own identifier, which differs per organization.

    - `BetaOrganizationRateLimitWebSearchGroup object`

      - `type: "web_search"`

        Always `web_search`: the Messages API web search tool.

        default: web_search

      - `id: string`

        Opaque identifier of the rate-limit group (for example, `rlg_01VPTCmyiu5ZLsWkcxYG2pY8`). It is the same in every organization and never changes, unlike the entry's own identifier, which differs per organization.

  - `limits: array of BetaOrganizationRateLimitValue`

    The limiter values that apply to this group.

    - `type: string`

      The limiter type (for example, `requests_per_minute` or `input_tokens_per_minute_cache_aware`).

    - `value: number`

      The configured limit value for this limiter type.

  - `models: array of string or null`

    Model names this entry's limits apply to, including aliases. `null` when `group.type` is not `"model_group"`. The list covers the models your organization has access to, so it can differ between organizations.

- `next_page: string or null`

  Opaque cursor for the next page of results, or `null` when no entries remain beyond this response.

### Example

```bash
curl https://api.anthropic.com/v1/organizations/rate_limits \
    -H 'anthropic-version: 2026-10-21' \
    -H "Authorization: Bearer $ANTHROPIC_API_KEY"
```

#### Response (200)

```json
{
  "data": [
    {
      "id": "id",
      "group": {
        "id": "id",
        "display_name": "display_name",
        "type": "model_group"
      },
      "limits": [
        {
          "type": "type",
          "value": 0
        }
      ],
      "models": [
        "string"
      ],
      "type": "rate_limit"
    }
  ],
  "next_page": "next_page"
}
```

### Example (Claude Platform on AWS)

```bash
curl https://aws-external-anthropic.$AWS_REGION.api.aws/v1/organizations/rate_limits \
    -H 'anthropic-version: 2026-10-21' \
    --aws-sigv4 "aws:amz:$AWS_REGION:aws-external-anthropic" \
    --user "$AWS_ACCESS_KEY_ID:$AWS_SECRET_ACCESS_KEY" \
    -H "x-amz-security-token: $AWS_SESSION_TOKEN" \
    -H "anthropic-workspace-id: $ANTHROPIC_AWS_WORKSPACE_ID"
```

### Example (Google Cloud, Anthropic managed)

```bash
curl https://claude.googleapis.com/v1/projects/$ANTHROPIC_GOOGLE_CLOUD_PROJECT/locations/global/claudeOrganization/invoke/v1/organizations/rate_limits \
    -H 'anthropic-version: 2026-10-21' \
    -H "Authorization: Bearer $(gcloud auth application-default print-access-token)"
```

## Domain types

### Beta Organization Rate Limit

- `BetaOrganizationRateLimit object`

  - `type: "rate_limit"`

    Object type. Always `rate_limit` for organization rate-limit entries.

    default: rate_limit

  - `id: string`

    Identifier of this rate-limit entry. It is stable within the organization and differs between organizations; the group's own identifier is `group.id`. Pass it as `rate_limit_id` to set a workspace's overrides for this group.

  - `group: BetaOrganizationRateLimitModelGroup or BetaOrganizationRateLimitBatchGroup or BetaOrganizationRateLimitTokenCountGroup or 3 more`

    The rate-limit group this entry's limits apply to.

    - `BetaOrganizationRateLimitModelGroup object`

      - `type: "model_group"`

        Always `model_group`: a family of models.

        default: model_group

      - `id: string`

        Opaque identifier of the rate-limit group (for example, `rlg_01VPTCmyiu5ZLsWkcxYG2pY8`). It is the same in every organization and never changes, unlike the entry's own identifier, which differs per organization.

      - `display_name: string`

        Human-readable name of the model group (for example, `Claude Sonnet 4.x`). For display only; it may change.

    - `BetaOrganizationRateLimitBatchGroup object`

      - `type: "batch"`

        Always `batch`: the Message Batches API.

        default: batch

      - `id: string`

        Opaque identifier of the rate-limit group (for example, `rlg_01VPTCmyiu5ZLsWkcxYG2pY8`). It is the same in every organization and never changes, unlike the entry's own identifier, which differs per organization.

    - `BetaOrganizationRateLimitTokenCountGroup object`

      - `type: "token_count"`

        Always `token_count`: the Token Count API.

        default: token_count

      - `id: string`

        Opaque identifier of the rate-limit group (for example, `rlg_01VPTCmyiu5ZLsWkcxYG2pY8`). It is the same in every organization and never changes, unlike the entry's own identifier, which differs per organization.

    - `BetaOrganizationRateLimitFilesGroup object`

      - `type: "files"`

        Always `files`: the Files API.

        default: files

      - `id: string`

        Opaque identifier of the rate-limit group (for example, `rlg_01VPTCmyiu5ZLsWkcxYG2pY8`). It is the same in every organization and never changes, unlike the entry's own identifier, which differs per organization.

    - `BetaOrganizationRateLimitSkillsGroup object`

      - `type: "skills"`

        Always `skills`: the Skills API.

        default: skills

      - `id: string`

        Opaque identifier of the rate-limit group (for example, `rlg_01VPTCmyiu5ZLsWkcxYG2pY8`). It is the same in every organization and never changes, unlike the entry's own identifier, which differs per organization.

    - `BetaOrganizationRateLimitWebSearchGroup object`

      - `type: "web_search"`

        Always `web_search`: the Messages API web search tool.

        default: web_search

      - `id: string`

        Opaque identifier of the rate-limit group (for example, `rlg_01VPTCmyiu5ZLsWkcxYG2pY8`). It is the same in every organization and never changes, unlike the entry's own identifier, which differs per organization.

  - `limits: array of BetaOrganizationRateLimitValue`

    The limiter values that apply to this group.

    - `type: string`

      The limiter type (for example, `requests_per_minute` or `input_tokens_per_minute_cache_aware`).

    - `value: number`

      The configured limit value for this limiter type.

  - `models: array of string or null`

    Model names this entry's limits apply to, including aliases. `null` when `group.type` is not `"model_group"`. The list covers the models your organization has access to, so it can differ between organizations.

### Beta Organization Rate Limit Batch Group

- `BetaOrganizationRateLimitBatchGroup object`

  - `type: "batch"`

    Always `batch`: the Message Batches API.

    default: batch

  - `id: string`

    Opaque identifier of the rate-limit group (for example, `rlg_01VPTCmyiu5ZLsWkcxYG2pY8`). It is the same in every organization and never changes, unlike the entry's own identifier, which differs per organization.

### Beta Organization Rate Limit Files Group

- `BetaOrganizationRateLimitFilesGroup object`

  - `type: "files"`

    Always `files`: the Files API.

    default: files

  - `id: string`

    Opaque identifier of the rate-limit group (for example, `rlg_01VPTCmyiu5ZLsWkcxYG2pY8`). It is the same in every organization and never changes, unlike the entry's own identifier, which differs per organization.

### Beta Organization Rate Limit Model Group

- `BetaOrganizationRateLimitModelGroup object`

  - `type: "model_group"`

    Always `model_group`: a family of models.

    default: model_group

  - `id: string`

    Opaque identifier of the rate-limit group (for example, `rlg_01VPTCmyiu5ZLsWkcxYG2pY8`). It is the same in every organization and never changes, unlike the entry's own identifier, which differs per organization.

  - `display_name: string`

    Human-readable name of the model group (for example, `Claude Sonnet 4.x`). For display only; it may change.

### Beta Organization Rate Limit Skills Group

- `BetaOrganizationRateLimitSkillsGroup object`

  - `type: "skills"`

    Always `skills`: the Skills API.

    default: skills

  - `id: string`

    Opaque identifier of the rate-limit group (for example, `rlg_01VPTCmyiu5ZLsWkcxYG2pY8`). It is the same in every organization and never changes, unlike the entry's own identifier, which differs per organization.

### Beta Organization Rate Limit Token Count Group

- `BetaOrganizationRateLimitTokenCountGroup object`

  - `type: "token_count"`

    Always `token_count`: the Token Count API.

    default: token_count

  - `id: string`

    Opaque identifier of the rate-limit group (for example, `rlg_01VPTCmyiu5ZLsWkcxYG2pY8`). It is the same in every organization and never changes, unlike the entry's own identifier, which differs per organization.

### Beta Organization Rate Limit Value

- `BetaOrganizationRateLimitValue object`

  - `type: string`

    The limiter type (for example, `requests_per_minute` or `input_tokens_per_minute_cache_aware`).

  - `value: number`

    The configured limit value for this limiter type.

### Beta Organization Rate Limit Web Search Group

- `BetaOrganizationRateLimitWebSearchGroup object`

  - `type: "web_search"`

    Always `web_search`: the Messages API web search tool.

    default: web_search

  - `id: string`

    Opaque identifier of the rate-limit group (for example, `rlg_01VPTCmyiu5ZLsWkcxYG2pY8`). It is the same in every organization and never changes, unlike the entry's own identifier, which differs per organization.