---
title: RBAC Group Default
url: https://platform.claude.com/docs/en/api/beta/organization/claude_code/managed_settings/rbac_group_default
---

# RBAC Group Default

## Get RBAC Group Default Claude Code Managed Settings

**GET** `/v1/organizations/claude_code/managed_settings/rbac_group_default`

Retrieve the default Claude Code managed settings, which members who belong to no RBAC Group in `rbac_group_order` receive in `rbac_groups` mode.

**Accepted credentials:** an organization-level Admin API key with the `read:claude_code_managed_settings` scope.

Every request must include the beta header `anthropic-beta: ce-claude-code-managed-settings-2026-10-06`. A request without it, or from an organization not enabled for this beta, returns `404`. The Claude Code Managed Settings API is in beta and is available to Claude Enterprise organizations only.

### Headers

- `"anthropic-version": optional string`

  The version of the Claude API you want to use.

  Read more about versioning and our version history [here](https://platform.claude.com/docs/en/api/versioning?sdk=http).

- `"anthropic-beta": array of AnthropicBeta`

  This endpoint is in beta: requests must send `ce-claude-code-managed-settings-2026-10-06` in this header.

  - `string`

  - `"computer-use-2024-10-22"`

  - `"computer-use-2025-01-24"`

  - `"output-128k-2025-02-19"`

  - `"mcp-client-2025-04-04"`

  - `"mcp-client-2025-11-20"`

  - `"dev-full-thinking-2025-05-14"`

  - `"interleaved-thinking-2025-05-14"`

  - `"code-execution-2025-05-22"`

  - `"context-1m-2025-08-07"`

  - `"context-management-2025-06-27"`

  - `"model-context-window-exceeded-2025-08-26"`

  - `"fast-mode-2026-02-01"`

  - `"output-300k-2026-03-24"`

  - `"user-profiles-2026-03-24"`

  - `"user-profiles-2026-08-18"`

  - `"user-profiles-2026-09-04"`

  - `"advisor-tool-2026-03-01"`

  - `"managed-agents-2026-04-01"`

  - `"dreaming-2026-04-21"`

  - `"thinking-token-count-2026-05-13"`

  - `"server-side-fallback-2026-06-01"`

  - `"server-side-fallback-2026-07-01"`

  - `"fallback-credit-2026-06-01"`

  - `"fallback-credit-2026-07-01"`

  - `"agent-memory-2026-07-22"`

  - `"mid-conversation-tool-changes-2026-07-01"`

  - `"compact-2026-01-12"`

  - `"computer-use-2025-11-24"`

  - `"mcp-tunnels-2026-06-22"`

  - `"structured-outputs-2025-11-13"`

  - `"task-budgets-2026-03-13"`

  - `"thinking-display-updates-2026-08-18"`

  - `"mid-conversation-output-config-2026-07-01"`

  - `"thinking-binding-controls-2026-08-01"`

  - `"mid-conversation-system-clear-at-2026-08-21"`

  - `"compact-2026-09-04"`

  - `"inline-tools-2026-09-15"`

  - `"mcp-client-2026-09-15"`

  - `"ce-plugins-2026-09-01"`

  - `"spend-limit-reads-2026-09-26"`

  - `"telemetry-destinations-2026-08-11"`

  - `"webhooks-2026-10-07"`

  - `"admin-user-sign-out-2026-10-08"`

  - `"message-threads-2026-08-12"`

  - `"analytics-usage-cost-2026-08-24"`

  - `"experimental-claude-tag-2026-10-21"`

  - `"admin-ip-allowlist-2026-10-22"`

  - `"ce-claude-code-managed-settings-2026-10-06"`

  - `"ce-connectors-2026-09-16"`

  - `"ce-project-tags-2026-10-09"`

  - `"efs-2026-10-01"`

  - `"google-managed-data-controls-2026-09-01"`

  - `"mcp-client-2026-11-21"`

  - `"platform-efs-attestation-2026-11-05"`

  - `"resumption-2026-10-08"`

  - `"thinking-display-titles-2026-12-01"`

  - `"user-profiles-billing-2026-10-01"`

### Returns

- `BetaClaudeCodeRBACGroupDefaultManagedSettings object`

  - `type: "claude_code_rbac_group_default_managed_settings"`

    Always `claude_code_rbac_group_default_managed_settings`.

    default: claude_code_rbac_group_default_managed_settings

  - `settings: map[unknown] or null`

    The default settings document, or `null` if none are set or the document can no longer be read. To tell these apart, `updated_at` is `null` only when none are set. An unreadable document stays `null` until it is replaced.

  - `updated_at: string or null`

    When the default settings last changed, in RFC 3339 format, or `null` if none are set.

    format: date-time

### Errors

Any method can also return the general [HTTP errors](https://platform.claude.com/docs/en/api/errors?sdk=http).

Each code below is the value of `error.details.error_code` in the response body.

- `cmek_feature_unsupported` (HTTP status 400)

  This stored settings document currently cannot be read or replaced. Contact support, or, if you no longer need these settings, delete the group's settings or clear the default.

- `cmek_key_disabled` (HTTP status 400)

  The workspace's customer-managed encryption key is disabled or revoked. Re-enable the key, then retry.

### Example

```bash
curl https://api.anthropic.com/v1/organizations/claude_code/managed_settings/rbac_group_default \
    -H 'anthropic-version: 2026-10-21' \
    -H 'anthropic-beta: ce-claude-code-managed-settings-2026-10-06' \
    -H "Authorization: Bearer $ANTHROPIC_API_KEY"
```

#### Response (200)

```json
{
  "settings": {
    "foo": "bar"
  },
  "type": "claude_code_rbac_group_default_managed_settings",
  "updated_at": "2019-12-27T18:11:19.117Z"
}
```

## Update RBAC Group Default Claude Code Managed Settings

**POST** `/v1/organizations/claude_code/managed_settings/rbac_group_default`

Set or replace the default Claude Code managed settings, or clear them with `null`.

**Accepted credentials:** an organization-level Admin API key with the `write:claude_code_managed_settings` scope.

Every request must include the beta header `anthropic-beta: ce-claude-code-managed-settings-2026-10-06`. A request without it, or from an organization not enabled for this beta, returns `404`. The Claude Code Managed Settings API is in beta and is available to Claude Enterprise organizations only.

A write that returns `503` may have applied. Retrying it is safe.

### Headers

- `"anthropic-version": optional string`

  The version of the Claude API you want to use.

  Read more about versioning and our version history [here](https://platform.claude.com/docs/en/api/versioning?sdk=http).

- `"anthropic-beta": array of AnthropicBeta`

  This endpoint is in beta: requests must send `ce-claude-code-managed-settings-2026-10-06` in this header.

  - `string`

  - `"computer-use-2024-10-22"`

  - `"computer-use-2025-01-24"`

  - `"output-128k-2025-02-19"`

  - `"mcp-client-2025-04-04"`

  - `"mcp-client-2025-11-20"`

  - `"dev-full-thinking-2025-05-14"`

  - `"interleaved-thinking-2025-05-14"`

  - `"code-execution-2025-05-22"`

  - `"context-1m-2025-08-07"`

  - `"context-management-2025-06-27"`

  - `"model-context-window-exceeded-2025-08-26"`

  - `"fast-mode-2026-02-01"`

  - `"output-300k-2026-03-24"`

  - `"user-profiles-2026-03-24"`

  - `"user-profiles-2026-08-18"`

  - `"user-profiles-2026-09-04"`

  - `"advisor-tool-2026-03-01"`

  - `"managed-agents-2026-04-01"`

  - `"dreaming-2026-04-21"`

  - `"thinking-token-count-2026-05-13"`

  - `"server-side-fallback-2026-06-01"`

  - `"server-side-fallback-2026-07-01"`

  - `"fallback-credit-2026-06-01"`

  - `"fallback-credit-2026-07-01"`

  - `"agent-memory-2026-07-22"`

  - `"mid-conversation-tool-changes-2026-07-01"`

  - `"compact-2026-01-12"`

  - `"computer-use-2025-11-24"`

  - `"mcp-tunnels-2026-06-22"`

  - `"structured-outputs-2025-11-13"`

  - `"task-budgets-2026-03-13"`

  - `"thinking-display-updates-2026-08-18"`

  - `"mid-conversation-output-config-2026-07-01"`

  - `"thinking-binding-controls-2026-08-01"`

  - `"mid-conversation-system-clear-at-2026-08-21"`

  - `"compact-2026-09-04"`

  - `"inline-tools-2026-09-15"`

  - `"mcp-client-2026-09-15"`

  - `"ce-plugins-2026-09-01"`

  - `"spend-limit-reads-2026-09-26"`

  - `"telemetry-destinations-2026-08-11"`

  - `"webhooks-2026-10-07"`

  - `"admin-user-sign-out-2026-10-08"`

  - `"message-threads-2026-08-12"`

  - `"analytics-usage-cost-2026-08-24"`

  - `"experimental-claude-tag-2026-10-21"`

  - `"admin-ip-allowlist-2026-10-22"`

  - `"ce-claude-code-managed-settings-2026-10-06"`

  - `"ce-connectors-2026-09-16"`

  - `"ce-project-tags-2026-10-09"`

  - `"efs-2026-10-01"`

  - `"google-managed-data-controls-2026-09-01"`

  - `"mcp-client-2026-11-21"`

  - `"platform-efs-attestation-2026-11-05"`

  - `"resumption-2026-10-08"`

  - `"thinking-display-titles-2026-12-01"`

  - `"user-profiles-billing-2026-10-01"`

### Body parameters

- `settings: map[unknown] or null`

  The whole settings document, a JSON object of Claude Code managed settings. It replaces any stored document, or `null` clears the default settings. At most 1 MiB, measured as compact JSON with non-ASCII characters written as Unicode escapes.

### Returns

- `BetaClaudeCodeRBACGroupDefaultManagedSettings object`

  - `type: "claude_code_rbac_group_default_managed_settings"`

    Always `claude_code_rbac_group_default_managed_settings`.

    default: claude_code_rbac_group_default_managed_settings

  - `settings: map[unknown] or null`

    The default settings document, or `null` if none are set or the document can no longer be read. To tell these apart, `updated_at` is `null` only when none are set. An unreadable document stays `null` until it is replaced.

  - `updated_at: string or null`

    When the default settings last changed, in RFC 3339 format, or `null` if none are set.

    format: date-time

### Errors

Any method can also return the general [HTTP errors](https://platform.claude.com/docs/en/api/errors?sdk=http).

Each code below is the value of `error.details.error_code` in the response body.

- `cmek_feature_unsupported` (HTTP status 400)

  This stored settings document currently cannot be read or replaced. Contact support, or, if you no longer need these settings, delete the group's settings or clear the default.

- `cmek_key_disabled` (HTTP status 400)

  The workspace's customer-managed encryption key is disabled or revoked. Re-enable the key, then retry.

- `request_body_timeout` (HTTP status 400)

  The request body did not finish arriving in time, so nothing was done. Send a smaller body, or send it over a faster connection.

- `settings_document_limit_exceeded` (HTTP status 400)

  The organization has reached its limit of settings documents, counting unused ones. An owner can remove unused documents in claude.ai. Deleting a group's settings or clearing the default settings also frees a document, if nothing else uses it. None of these works once the organization has also reached its settings history limit.

- `settings_history_limit_exceeded` (HTTP status 400)

  The organization has reached its settings history limit, a cap on stored versions of its settings documents. Nothing in the API or claude.ai lowers the count, so contact support. Creating or deleting group settings, creating or clearing the default settings, and reordering are refused. Changing the mode still works, unless it would copy the organization settings into a new default.

- `sandbox_egress_restricted` (HTTP status 403)

  The request came from a Claude sandbox with restricted network access, which is not allowed to make this request. Send it from outside the sandbox, or from a sandbox with unrestricted network access.

### Example

```bash
curl https://api.anthropic.com/v1/organizations/claude_code/managed_settings/rbac_group_default \
    -H 'Content-Type: application/json' \
    -H 'anthropic-version: 2026-10-21' \
    -H 'anthropic-beta: ce-claude-code-managed-settings-2026-10-06' \
    -H "Authorization: Bearer $ANTHROPIC_API_KEY" \
    -d '{
          "settings": {
            "permissions": {
              "deny": [
                "Read(./.env)"
              ]
            }
          }
        }'
```

#### Response (200)

```json
{
  "settings": {
    "foo": "bar"
  },
  "type": "claude_code_rbac_group_default_managed_settings",
  "updated_at": "2019-12-27T18:11:19.117Z"
}
```

## Domain types

### Beta Claude Code RBAC Group Default Managed Settings

- `BetaClaudeCodeRBACGroupDefaultManagedSettings object`

  - `type: "claude_code_rbac_group_default_managed_settings"`

    Always `claude_code_rbac_group_default_managed_settings`.

    default: claude_code_rbac_group_default_managed_settings

  - `settings: map[unknown] or null`

    The default settings document, or `null` if none are set or the document can no longer be read. To tell these apart, `updated_at` is `null` only when none are set. An unreadable document stays `null` until it is replaced.

  - `updated_at: string or null`

    When the default settings last changed, in RFC 3339 format, or `null` if none are set.

    format: date-time