---
title: RBAC Groups
url: https://platform.claude.com/docs/en/api/beta/organization/rbac_groups
---

# RBAC Groups

## Create RBAC Group

**POST** `/v1/organizations/rbac_groups`

Create an RBAC Group in the Claude Enterprise tenant. Groups created via the API have source type `"direct"`.

The RBAC Groups API is available to Claude Enterprise organizations only.

### Headers

- `"anthropic-version": optional string`

  The version of the Claude API you want to use.

  Read more about versioning and our version history [here](https://platform.claude.com/docs/en/api/versioning?sdk=http).

### Body parameters

- `name: string`

  Name of the RBAC Group. Not uniqueness-enforced.

  minLength: 1, maxLength: 255

### Returns

- `BetaRBACGroup object`

  - `type: "rbac_group"`

    Object type.

    For RBAC Groups, this is always `"rbac_group"`.

    default: rbac_group

  - `id: string`

    ID of the RBAC Group.

  - `created_at: string`

    RFC 3339 timestamp of when the RBAC Group was created.

    format: date-time

  - `name: string`

    Name of the RBAC Group. Not uniqueness-enforced.

  - `role_ids: array of string or null`

    RBAC Role IDs attached to this RBAC Group. Role attachment is managed in the admin settings and is read-only on this API. `null` means role data was temporarily unavailable — retry to distinguish from an empty list.

  - `source_type: "direct" or "scim"`

    How the RBAC Group was created: `"direct"` for groups created directly (for example, in the organization's admin settings), `"scim"` for groups provisioned by the identity provider.

    - `"direct"`

    - `"scim"`

  - `updated_at: string`

    RFC 3339 timestamp of when the RBAC Group was last updated.

    format: date-time

### Errors

Any method can also return the general [HTTP errors](https://platform.claude.com/docs/en/api/errors?sdk=http).

Each code below is the value of `error.details.error_code` in the response body.

- `sandbox_egress_restricted` (HTTP status 403)

  The request came from a Claude sandbox with restricted network access, which is not allowed to make this request. Send it from outside the sandbox, or from a sandbox with unrestricted network access.

### Example

```bash
curl https://api.anthropic.com/v1/organizations/rbac_groups \
    -H 'Content-Type: application/json' \
    -H 'anthropic-version: 2026-10-21' \
    -H "Authorization: Bearer $ANTHROPIC_API_KEY" \
    -d '{
          "name": "Engineering"
        }'
```

#### Response (200)

```json
{
  "id": "rbac_group_012rppKaSVsmTo6NqRDXQXNF",
  "created_at": "2024-10-30T23:58:27.427722Z",
  "name": "Engineering",
  "role_ids": [
    "rbac_role_016J8xVtKpDq3Wy9ZmN2hR4s"
  ],
  "source_type": "direct",
  "type": "rbac_group",
  "updated_at": "2024-10-30T23:58:27.427722Z"
}
```

## List RBAC Groups

**GET** `/v1/organizations/rbac_groups`

List RBAC Groups in the Claude Enterprise tenant.

The RBAC Groups API is available to Claude Enterprise organizations only.

### Query parameters

- `limit: optional number`

  Number of items to return per page.

  Defaults to `20`. Ranges from `1` to `1000`.

  default: 20, minimum: 1, maximum: 1000

- `page: optional string`

  Optionally set to the `next_page` token from the previous response.

### Headers

- `"anthropic-version": optional string`

  The version of the Claude API you want to use.

  Read more about versioning and our version history [here](https://platform.claude.com/docs/en/api/versioning?sdk=http).

### Returns

- `data: array of BetaRBACGroup`

  - `type: "rbac_group"`

    Object type.

    For RBAC Groups, this is always `"rbac_group"`.

    default: rbac_group

  - `id: string`

    ID of the RBAC Group.

  - `created_at: string`

    RFC 3339 timestamp of when the RBAC Group was created.

    format: date-time

  - `name: string`

    Name of the RBAC Group. Not uniqueness-enforced.

  - `role_ids: array of string or null`

    RBAC Role IDs attached to this RBAC Group. Role attachment is managed in the admin settings and is read-only on this API. `null` means role data was temporarily unavailable — retry to distinguish from an empty list.

  - `source_type: "direct" or "scim"`

    How the RBAC Group was created: `"direct"` for groups created directly (for example, in the organization's admin settings), `"scim"` for groups provisioned by the identity provider.

    - `"direct"`

    - `"scim"`

  - `updated_at: string`

    RFC 3339 timestamp of when the RBAC Group was last updated.

    format: date-time

- `has_more: boolean`

  Indicates if there are more results in the requested page direction.

- `next_page: string or null`

  Token to provide in as `page` in the subsequent request to retrieve the next page of data.

### Example

```bash
curl https://api.anthropic.com/v1/organizations/rbac_groups \
    -H 'anthropic-version: 2026-10-21' \
    -H "Authorization: Bearer $ANTHROPIC_API_KEY"
```

#### Response (200)

```json
{
  "data": [
    {
      "id": "rbac_group_012rppKaSVsmTo6NqRDXQXNF",
      "created_at": "2024-10-30T23:58:27.427722Z",
      "name": "Engineering",
      "role_ids": [
        "rbac_role_016J8xVtKpDq3Wy9ZmN2hR4s"
      ],
      "source_type": "direct",
      "type": "rbac_group",
      "updated_at": "2024-10-30T23:58:27.427722Z"
    }
  ],
  "has_more": false,
  "next_page": "eyJjdXJzb3IiOiAicmJhY19ncm91cF8wMSJ9"
}
```

## Get RBAC Group

**GET** `/v1/organizations/rbac_groups/{rbac_group_id}`

Retrieve an RBAC Group by ID.

The RBAC Groups API is available to Claude Enterprise organizations only.

### Path parameters

- `rbac_group_id: string`

  ID of the RBAC Group.

### Headers

- `"anthropic-version": optional string`

  The version of the Claude API you want to use.

  Read more about versioning and our version history [here](https://platform.claude.com/docs/en/api/versioning?sdk=http).

### Returns

- `BetaRBACGroup object`

  - `type: "rbac_group"`

    Object type.

    For RBAC Groups, this is always `"rbac_group"`.

    default: rbac_group

  - `id: string`

    ID of the RBAC Group.

  - `created_at: string`

    RFC 3339 timestamp of when the RBAC Group was created.

    format: date-time

  - `name: string`

    Name of the RBAC Group. Not uniqueness-enforced.

  - `role_ids: array of string or null`

    RBAC Role IDs attached to this RBAC Group. Role attachment is managed in the admin settings and is read-only on this API. `null` means role data was temporarily unavailable — retry to distinguish from an empty list.

  - `source_type: "direct" or "scim"`

    How the RBAC Group was created: `"direct"` for groups created directly (for example, in the organization's admin settings), `"scim"` for groups provisioned by the identity provider.

    - `"direct"`

    - `"scim"`

  - `updated_at: string`

    RFC 3339 timestamp of when the RBAC Group was last updated.

    format: date-time

### Example

```bash
curl https://api.anthropic.com/v1/organizations/rbac_groups/$RBAC_GROUP_ID \
    -H 'anthropic-version: 2026-10-21' \
    -H "Authorization: Bearer $ANTHROPIC_API_KEY"
```

#### Response (200)

```json
{
  "id": "rbac_group_012rppKaSVsmTo6NqRDXQXNF",
  "created_at": "2024-10-30T23:58:27.427722Z",
  "name": "Engineering",
  "role_ids": [
    "rbac_role_016J8xVtKpDq3Wy9ZmN2hR4s"
  ],
  "source_type": "direct",
  "type": "rbac_group",
  "updated_at": "2024-10-30T23:58:27.427722Z"
}
```

## Update RBAC Group

**POST** `/v1/organizations/rbac_groups/{rbac_group_id}`

Update an RBAC Group's name. Groups provisioned by an identity provider (source type `"scim"`) cannot be modified via the API.

The RBAC Groups API is available to Claude Enterprise organizations only.

### Path parameters

- `rbac_group_id: string`

  ID of the RBAC Group.

### Headers

- `"anthropic-version": optional string`

  The version of the Claude API you want to use.

  Read more about versioning and our version history [here](https://platform.claude.com/docs/en/api/versioning?sdk=http).

### Body parameters

- `name: optional string or null`

  Name of the RBAC Group. Not uniqueness-enforced.

  minLength: 1, maxLength: 255

### Returns

- `BetaRBACGroup object`

  - `type: "rbac_group"`

    Object type.

    For RBAC Groups, this is always `"rbac_group"`.

    default: rbac_group

  - `id: string`

    ID of the RBAC Group.

  - `created_at: string`

    RFC 3339 timestamp of when the RBAC Group was created.

    format: date-time

  - `name: string`

    Name of the RBAC Group. Not uniqueness-enforced.

  - `role_ids: array of string or null`

    RBAC Role IDs attached to this RBAC Group. Role attachment is managed in the admin settings and is read-only on this API. `null` means role data was temporarily unavailable — retry to distinguish from an empty list.

  - `source_type: "direct" or "scim"`

    How the RBAC Group was created: `"direct"` for groups created directly (for example, in the organization's admin settings), `"scim"` for groups provisioned by the identity provider.

    - `"direct"`

    - `"scim"`

  - `updated_at: string`

    RFC 3339 timestamp of when the RBAC Group was last updated.

    format: date-time

### Errors

Any method can also return the general [HTTP errors](https://platform.claude.com/docs/en/api/errors?sdk=http).

Each code below is the value of `error.details.error_code` in the response body.

- `sandbox_egress_restricted` (HTTP status 403)

  The request came from a Claude sandbox with restricted network access, which is not allowed to make this request. Send it from outside the sandbox, or from a sandbox with unrestricted network access.

### Example

```bash
curl https://api.anthropic.com/v1/organizations/rbac_groups/$RBAC_GROUP_ID \
    -H 'Content-Type: application/json' \
    -H 'anthropic-version: 2026-10-21' \
    -H "Authorization: Bearer $ANTHROPIC_API_KEY" \
    -d '{
          "name": "Engineering"
        }'
```

#### Response (200)

```json
{
  "id": "rbac_group_012rppKaSVsmTo6NqRDXQXNF",
  "created_at": "2024-10-30T23:58:27.427722Z",
  "name": "Engineering",
  "role_ids": [
    "rbac_role_016J8xVtKpDq3Wy9ZmN2hR4s"
  ],
  "source_type": "direct",
  "type": "rbac_group",
  "updated_at": "2024-10-30T23:58:27.427722Z"
}
```

## Delete RBAC Group

**DELETE** `/v1/organizations/rbac_groups/{rbac_group_id}`

Delete an RBAC Group. Groups provisioned by an identity provider (source type `"scim"`) cannot be deleted via the API while a directory is connected.

The RBAC Groups API is available to Claude Enterprise organizations only.

### Path parameters

- `rbac_group_id: string`

  ID of the RBAC Group.

### Headers

- `"anthropic-version": optional string`

  The version of the Claude API you want to use.

  Read more about versioning and our version history [here](https://platform.claude.com/docs/en/api/versioning?sdk=http).

### Returns

- `BetaDeletedRBACGroup object`

  - `type: "rbac_group_deleted"`

    Deleted object type.

    For RBAC Groups, this is always `"rbac_group_deleted"`.

    default: rbac_group_deleted

  - `rbac_group_id: string`

    ID of the RBAC Group.

  - `id: string`

    **Deprecated**: Use `rbac_group_id` instead; `id` always has the same value.

    ID of the RBAC Group.

### Errors

Any method can also return the general [HTTP errors](https://platform.claude.com/docs/en/api/errors?sdk=http).

Each code below is the value of `error.details.error_code` in the response body.

- `rbac_group_grants_owner_access` (HTTP status 400)

  A role attached to an RBAC Group in the request grants owner access, so this API does not add members to that group (directly or through an invite), remove its members, or delete it. Make the change in the organization's admin settings in Claude.

- `rbac_group_owner_access_unconfirmed` (HTTP status 400)

  The API could not finish checking whether an RBAC Group in the request grants owner access, so it made no change. Retrying the same request will not help. Make the change in the organization's admin settings in Claude.

- `sandbox_egress_restricted` (HTTP status 403)

  The request came from a Claude sandbox with restricted network access, which is not allowed to make this request. Send it from outside the sandbox, or from a sandbox with unrestricted network access.

### Example

```bash
curl https://api.anthropic.com/v1/organizations/rbac_groups/$RBAC_GROUP_ID \
    -X DELETE \
    -H 'anthropic-version: 2026-10-21' \
    -H "Authorization: Bearer $ANTHROPIC_API_KEY"
```

#### Response (200)

```json
{
  "id": "rbac_group_012rppKaSVsmTo6NqRDXQXNF",
  "rbac_group_id": "rbac_group_012rppKaSVsmTo6NqRDXQXNF",
  "type": "rbac_group_deleted"
}
```

## Domain types

### Beta Deleted RBAC Group

- `BetaDeletedRBACGroup object`

  - `type: "rbac_group_deleted"`

    Deleted object type.

    For RBAC Groups, this is always `"rbac_group_deleted"`.

    default: rbac_group_deleted

  - `rbac_group_id: string`

    ID of the RBAC Group.

  - `id: string`

    **Deprecated**: Use `rbac_group_id` instead; `id` always has the same value.

    ID of the RBAC Group.

### Beta RBAC Group

- `BetaRBACGroup object`

  - `type: "rbac_group"`

    Object type.

    For RBAC Groups, this is always `"rbac_group"`.

    default: rbac_group

  - `id: string`

    ID of the RBAC Group.

  - `created_at: string`

    RFC 3339 timestamp of when the RBAC Group was created.

    format: date-time

  - `name: string`

    Name of the RBAC Group. Not uniqueness-enforced.

  - `role_ids: array of string or null`

    RBAC Role IDs attached to this RBAC Group. Role attachment is managed in the admin settings and is read-only on this API. `null` means role data was temporarily unavailable — retry to distinguish from an empty list.

  - `source_type: "direct" or "scim"`

    How the RBAC Group was created: `"direct"` for groups created directly (for example, in the organization's admin settings), `"scim"` for groups provisioned by the identity provider.

    - `"direct"`

    - `"scim"`

  - `updated_at: string`

    RFC 3339 timestamp of when the RBAC Group was last updated.

    format: date-time

### Beta RBAC Group Not Found Error Details

- `BetaRBACGroupNotFoundErrorDetails object`

  - `error_code: "rbac_group_not_found"`

## Errors

### rbac_group_not_found

HTTP status 404

- `error_code: "rbac_group_not_found"`

  The RBAC Group is not one of the organization's groups.

  - `details: BetaRBACGroupNotFoundErrorDetails`

    - `error_code: "rbac_group_not_found"`

## RBAC Groups › Members

### List RBAC Group Members

**GET** `/v1/organizations/rbac_groups/{rbac_group_id}/members`

List members of an RBAC Group.

The RBAC Groups API is available to Claude Enterprise organizations only.

#### Path parameters

- `rbac_group_id: string`

  ID of the RBAC Group.

#### Query parameters

- `limit: optional number`

  Number of items to return per page.

  Defaults to `20`. Ranges from `1` to `1000`.

  default: 20, minimum: 1, maximum: 1000

- `page: optional string`

  Optionally set to the `next_page` token from the previous response.

#### Headers

- `"anthropic-version": optional string`

  The version of the Claude API you want to use.

  Read more about versioning and our version history [here](https://platform.claude.com/docs/en/api/versioning?sdk=http).

#### Returns

- `data: array of BetaRBACGroupMember`

  - `type: "rbac_group_member"`

    Object type.

    For RBAC Group Members, this is always `"rbac_group_member"`.

    default: rbac_group_member

  - `created_at: string`

    RFC 3339 timestamp of when the User was added to the RBAC Group.

    format: date-time

  - `email: string`

    Email of the User.

  - `rbac_group_id: string`

    ID of the RBAC Group.

  - `user_id: string`

    ID of the User.

- `has_more: boolean`

  Indicates if there are more results in the requested page direction.

- `next_page: string or null`

  Token to provide in as `page` in the subsequent request to retrieve the next page of data.

#### Example

```bash
curl https://api.anthropic.com/v1/organizations/rbac_groups/$RBAC_GROUP_ID/members \
    -H 'anthropic-version: 2026-10-21' \
    -H "Authorization: Bearer $ANTHROPIC_API_KEY"
```

##### Response (200)

```json
{
  "data": [
    {
      "created_at": "2024-10-30T23:58:27.427722Z",
      "email": "user@example.com",
      "rbac_group_id": "rbac_group_012rppKaSVsmTo6NqRDXQXNF",
      "type": "rbac_group_member",
      "user_id": "user_01WxYzAbCdEfGhJkMnPqRsTu"
    }
  ],
  "has_more": false,
  "next_page": "eyJjdXJzb3IiOiAicmJhY19ncm91cF8wMSJ9"
}
```

### Add RBAC Group Member

**POST** `/v1/organizations/rbac_groups/{rbac_group_id}/members`

Add a User to an RBAC Group. Membership of groups provisioned by an identity provider (source type `"scim"`) cannot be modified via the API.

The RBAC Groups API is available to Claude Enterprise organizations only.

#### Path parameters

- `rbac_group_id: string`

  ID of the RBAC Group.

#### Headers

- `"anthropic-version": optional string`

  The version of the Claude API you want to use.

  Read more about versioning and our version history [here](https://platform.claude.com/docs/en/api/versioning?sdk=http).

#### Body parameters

- `user_id: string`

  ID of the User.

#### Returns

- `BetaRBACGroupMember object`

  - `type: "rbac_group_member"`

    Object type.

    For RBAC Group Members, this is always `"rbac_group_member"`.

    default: rbac_group_member

  - `created_at: string`

    RFC 3339 timestamp of when the User was added to the RBAC Group.

    format: date-time

  - `email: string`

    Email of the User.

  - `rbac_group_id: string`

    ID of the RBAC Group.

  - `user_id: string`

    ID of the User.

#### Errors

Any method can also return the general [HTTP errors](https://platform.claude.com/docs/en/api/errors?sdk=http).

Each code below is the value of `error.details.error_code` in the response body.

- `rbac_group_grants_owner_access` (HTTP status 400)

  A role attached to an RBAC Group in the request grants owner access, so this API does not add members to that group (directly or through an invite), remove its members, or delete it. Make the change in the organization's admin settings in Claude.

- `rbac_group_owner_access_unconfirmed` (HTTP status 400)

  The API could not finish checking whether an RBAC Group in the request grants owner access, so it made no change. Retrying the same request will not help. Make the change in the organization's admin settings in Claude.

- `sandbox_egress_restricted` (HTTP status 403)

  The request came from a Claude sandbox with restricted network access, which is not allowed to make this request. Send it from outside the sandbox, or from a sandbox with unrestricted network access.

#### Example

```bash
curl https://api.anthropic.com/v1/organizations/rbac_groups/$RBAC_GROUP_ID/members \
    -H 'Content-Type: application/json' \
    -H 'anthropic-version: 2026-10-21' \
    -H "Authorization: Bearer $ANTHROPIC_API_KEY" \
    -d '{
          "user_id": "user_01WxYzAbCdEfGhJkMnPqRsTu"
        }'
```

##### Response (200)

```json
{
  "created_at": "2024-10-30T23:58:27.427722Z",
  "email": "user@example.com",
  "rbac_group_id": "rbac_group_012rppKaSVsmTo6NqRDXQXNF",
  "type": "rbac_group_member",
  "user_id": "user_01WxYzAbCdEfGhJkMnPqRsTu"
}
```

### Remove RBAC Group Member

**DELETE** `/v1/organizations/rbac_groups/{rbac_group_id}/members/{user_id}`

Remove a User from an RBAC Group. Membership of groups provisioned by an identity provider (source type `"scim"`) cannot be modified via the API.

The RBAC Groups API is available to Claude Enterprise organizations only.

#### Path parameters

- `rbac_group_id: string`

  ID of the RBAC Group.

- `user_id: string`

  ID of the User.

#### Headers

- `"anthropic-version": optional string`

  The version of the Claude API you want to use.

  Read more about versioning and our version history [here](https://platform.claude.com/docs/en/api/versioning?sdk=http).

#### Returns

- `BetaDeletedRBACGroupMember object`

  - `type: "rbac_group_member_deleted"`

    Deleted object type. For RBAC Group Members, this is always `"rbac_group_member_deleted"`.

    default: rbac_group_member_deleted

  - `rbac_group_id: string`

    ID of the RBAC Group.

  - `user_id: string`

    ID of the User.

#### Errors

Any method can also return the general [HTTP errors](https://platform.claude.com/docs/en/api/errors?sdk=http).

Each code below is the value of `error.details.error_code` in the response body.

- `rbac_group_grants_owner_access` (HTTP status 400)

  A role attached to an RBAC Group in the request grants owner access, so this API does not add members to that group (directly or through an invite), remove its members, or delete it. Make the change in the organization's admin settings in Claude.

- `rbac_group_owner_access_unconfirmed` (HTTP status 400)

  The API could not finish checking whether an RBAC Group in the request grants owner access, so it made no change. Retrying the same request will not help. Make the change in the organization's admin settings in Claude.

- `sandbox_egress_restricted` (HTTP status 403)

  The request came from a Claude sandbox with restricted network access, which is not allowed to make this request. Send it from outside the sandbox, or from a sandbox with unrestricted network access.

#### Example

```bash
curl https://api.anthropic.com/v1/organizations/rbac_groups/$RBAC_GROUP_ID/members/$USER_ID \
    -X DELETE \
    -H 'anthropic-version: 2026-10-21' \
    -H "Authorization: Bearer $ANTHROPIC_API_KEY"
```

##### Response (200)

```json
{
  "rbac_group_id": "rbac_group_012rppKaSVsmTo6NqRDXQXNF",
  "type": "rbac_group_member_deleted",
  "user_id": "user_01WxYzAbCdEfGhJkMnPqRsTu"
}
```