---
title: RBAC Groups
url: https://platform.claude.com/docs/en/api/beta/organization/claude_code/managed_settings/rbac_groups
---

# RBAC Groups

## List RBAC Group Claude Code Managed Settings

**GET** `/v1/organizations/claude_code/managed_settings/rbac_groups`

List the RBAC Groups that have Claude Code managed settings, highest precedence first.

Each entry gives the group's status and timestamps, not its settings. The list includes deleted groups that still have settings, and leaves out the default settings. If the order changes between pages, the request returns `409`: list again from the first page.

**Accepted credentials:** an organization-level Admin API key with the `read:claude_code_managed_settings` scope.

Every request must include the beta header `anthropic-beta: ce-claude-code-managed-settings-2026-10-06`. A request without it, or from an organization not enabled for this beta, returns `404`. The Claude Code Managed Settings API is in beta and is available to Claude Enterprise organizations only.

### Query parameters

- `limit: optional number`

  Number of items to return per page.

  Defaults to `20`. Ranges from `1` to `100`.

  minimum: 1, maximum: 100

- `page: optional string`

  Optionally set to the `next_page` token from the previous response.

### Headers

- `"anthropic-version": optional string`

  The version of the Claude API you want to use.

  Read more about versioning and our version history [here](https://platform.claude.com/docs/en/api/versioning?sdk=http).

- `"anthropic-beta": array of AnthropicBeta`

  This endpoint is in beta: requests must send `ce-claude-code-managed-settings-2026-10-06` in this header.

  - `string`

  - `"computer-use-2024-10-22"`

  - `"computer-use-2025-01-24"`

  - `"output-128k-2025-02-19"`

  - `"mcp-client-2025-04-04"`

  - `"mcp-client-2025-11-20"`

  - `"dev-full-thinking-2025-05-14"`

  - `"interleaved-thinking-2025-05-14"`

  - `"code-execution-2025-05-22"`

  - `"context-1m-2025-08-07"`

  - `"context-management-2025-06-27"`

  - `"model-context-window-exceeded-2025-08-26"`

  - `"fast-mode-2026-02-01"`

  - `"output-300k-2026-03-24"`

  - `"user-profiles-2026-03-24"`

  - `"user-profiles-2026-08-18"`

  - `"user-profiles-2026-09-04"`

  - `"advisor-tool-2026-03-01"`

  - `"managed-agents-2026-04-01"`

  - `"dreaming-2026-04-21"`

  - `"thinking-token-count-2026-05-13"`

  - `"server-side-fallback-2026-06-01"`

  - `"server-side-fallback-2026-07-01"`

  - `"fallback-credit-2026-06-01"`

  - `"fallback-credit-2026-07-01"`

  - `"agent-memory-2026-07-22"`

  - `"mid-conversation-tool-changes-2026-07-01"`

  - `"compact-2026-01-12"`

  - `"computer-use-2025-11-24"`

  - `"mcp-tunnels-2026-06-22"`

  - `"structured-outputs-2025-11-13"`

  - `"task-budgets-2026-03-13"`

  - `"thinking-display-updates-2026-08-18"`

  - `"mid-conversation-output-config-2026-07-01"`

  - `"thinking-binding-controls-2026-08-01"`

  - `"mid-conversation-system-clear-at-2026-08-21"`

  - `"compact-2026-09-04"`

  - `"inline-tools-2026-09-15"`

  - `"mcp-client-2026-09-15"`

  - `"ce-plugins-2026-09-01"`

  - `"spend-limit-reads-2026-09-26"`

  - `"telemetry-destinations-2026-08-11"`

  - `"webhooks-2026-10-07"`

  - `"admin-user-sign-out-2026-10-08"`

  - `"message-threads-2026-08-12"`

  - `"analytics-usage-cost-2026-08-24"`

  - `"experimental-claude-tag-2026-10-21"`

  - `"admin-ip-allowlist-2026-10-22"`

  - `"ce-claude-code-managed-settings-2026-10-06"`

  - `"ce-connectors-2026-09-16"`

  - `"ce-project-tags-2026-10-09"`

  - `"efs-2026-10-01"`

  - `"google-managed-data-controls-2026-09-01"`

  - `"mcp-client-2026-11-21"`

  - `"platform-efs-attestation-2026-11-05"`

  - `"resumption-2026-10-08"`

  - `"thinking-display-titles-2026-12-01"`

  - `"user-profiles-billing-2026-10-01"`

### Returns

- `data: array of BetaClaudeCodeRBACGroupManagedSettingsSummary`

  The RBAC Groups with settings on this page, highest precedence first.

  - `type: "claude_code_rbac_group_managed_settings_summary"`

    Always `claude_code_rbac_group_managed_settings_summary`.

    default: claude_code_rbac_group_managed_settings_summary

  - `created_at: string`

    When the settings document this group uses was first stored, in RFC 3339 format. This can be earlier than when the group got its settings, and it changes if the group gets a different document.

    format: date-time

  - `rbac_group_id: string`

    The RBAC Group's ID, prefixed `rbac_group_`.

  - `rbac_group_status: BetaClaudeCodeRBACGroupStatus`

    Whether the group is still one of the organization's RBAC Groups. Its `type` is `active` if it is, `deleted` if it is not, and `unknown` if that cannot be checked right now. A deleted group's settings stay in `rbac_group_order` but match no member.

    - `BetaClaudeCodeRBACGroupStatusActive object`

      - `type: "active"`

        Always `active`.

        default: active

    - `BetaClaudeCodeRBACGroupStatusDeleted object`

      - `type: "deleted"`

        Always `deleted`.

        default: deleted

    - `BetaClaudeCodeRBACGroupStatusUnknown object`

      - `type: "unknown"`

        Always `unknown`.

        default: unknown

  - `updated_at: string`

    When this group's settings or its position in the order last changed, in RFC 3339 format. Its position changes whenever the number of groups ahead of it changes.

    format: date-time

- `next_page: string or null`

  Token to provide in as `page` in the subsequent request to retrieve the next page of data.

### Example

```bash
curl https://api.anthropic.com/v1/organizations/claude_code/managed_settings/rbac_groups \
    -H 'anthropic-version: 2026-10-21' \
    -H 'anthropic-beta: ce-claude-code-managed-settings-2026-10-06' \
    -H "Authorization: Bearer $ANTHROPIC_API_KEY"
```

#### Response (200)

```json
{
  "data": [
    {
      "created_at": "2019-12-27T18:11:19.117Z",
      "rbac_group_id": "rbac_group_012rppKaSVsmTo6NqRDXQXNF",
      "rbac_group_status": {
        "type": "active"
      },
      "type": "claude_code_rbac_group_managed_settings_summary",
      "updated_at": "2019-12-27T18:11:19.117Z"
    }
  ],
  "next_page": "next_page"
}
```

## Get RBAC Group Claude Code Managed Settings

**GET** `/v1/organizations/claude_code/managed_settings/rbac_groups/{rbac_group_id}`

Retrieve an RBAC Group's Claude Code managed settings.

**Accepted credentials:** an organization-level Admin API key with the `read:claude_code_managed_settings` scope.

Every request must include the beta header `anthropic-beta: ce-claude-code-managed-settings-2026-10-06`. A request without it, or from an organization not enabled for this beta, returns `404`. The Claude Code Managed Settings API is in beta and is available to Claude Enterprise organizations only.

### Path parameters

- `rbac_group_id: string`

  The RBAC Group's ID, prefixed `rbac_group_`.

### Headers

- `"anthropic-version": optional string`

  The version of the Claude API you want to use.

  Read more about versioning and our version history [here](https://platform.claude.com/docs/en/api/versioning?sdk=http).

- `"anthropic-beta": array of AnthropicBeta`

  This endpoint is in beta: requests must send `ce-claude-code-managed-settings-2026-10-06` in this header.

  - `string`

  - `"computer-use-2024-10-22"`

  - `"computer-use-2025-01-24"`

  - `"output-128k-2025-02-19"`

  - `"mcp-client-2025-04-04"`

  - `"mcp-client-2025-11-20"`

  - `"dev-full-thinking-2025-05-14"`

  - `"interleaved-thinking-2025-05-14"`

  - `"code-execution-2025-05-22"`

  - `"context-1m-2025-08-07"`

  - `"context-management-2025-06-27"`

  - `"model-context-window-exceeded-2025-08-26"`

  - `"fast-mode-2026-02-01"`

  - `"output-300k-2026-03-24"`

  - `"user-profiles-2026-03-24"`

  - `"user-profiles-2026-08-18"`

  - `"user-profiles-2026-09-04"`

  - `"advisor-tool-2026-03-01"`

  - `"managed-agents-2026-04-01"`

  - `"dreaming-2026-04-21"`

  - `"thinking-token-count-2026-05-13"`

  - `"server-side-fallback-2026-06-01"`

  - `"server-side-fallback-2026-07-01"`

  - `"fallback-credit-2026-06-01"`

  - `"fallback-credit-2026-07-01"`

  - `"agent-memory-2026-07-22"`

  - `"mid-conversation-tool-changes-2026-07-01"`

  - `"compact-2026-01-12"`

  - `"computer-use-2025-11-24"`

  - `"mcp-tunnels-2026-06-22"`

  - `"structured-outputs-2025-11-13"`

  - `"task-budgets-2026-03-13"`

  - `"thinking-display-updates-2026-08-18"`

  - `"mid-conversation-output-config-2026-07-01"`

  - `"thinking-binding-controls-2026-08-01"`

  - `"mid-conversation-system-clear-at-2026-08-21"`

  - `"compact-2026-09-04"`

  - `"inline-tools-2026-09-15"`

  - `"mcp-client-2026-09-15"`

  - `"ce-plugins-2026-09-01"`

  - `"spend-limit-reads-2026-09-26"`

  - `"telemetry-destinations-2026-08-11"`

  - `"webhooks-2026-10-07"`

  - `"admin-user-sign-out-2026-10-08"`

  - `"message-threads-2026-08-12"`

  - `"analytics-usage-cost-2026-08-24"`

  - `"experimental-claude-tag-2026-10-21"`

  - `"admin-ip-allowlist-2026-10-22"`

  - `"ce-claude-code-managed-settings-2026-10-06"`

  - `"ce-connectors-2026-09-16"`

  - `"ce-project-tags-2026-10-09"`

  - `"efs-2026-10-01"`

  - `"google-managed-data-controls-2026-09-01"`

  - `"mcp-client-2026-11-21"`

  - `"platform-efs-attestation-2026-11-05"`

  - `"resumption-2026-10-08"`

  - `"thinking-display-titles-2026-12-01"`

  - `"user-profiles-billing-2026-10-01"`

### Returns

- `BetaClaudeCodeRBACGroupManagedSettings object`

  - `type: "claude_code_rbac_group_managed_settings"`

    Always `claude_code_rbac_group_managed_settings`.

    default: claude_code_rbac_group_managed_settings

  - `created_at: string`

    When the settings document this group uses was first stored, in RFC 3339 format. This can be earlier than when the group got its settings, and it changes if the group gets a different document.

    format: date-time

  - `rbac_group_id: string`

    The RBAC Group's ID, prefixed `rbac_group_`.

  - `rbac_group_status: BetaClaudeCodeRBACGroupStatus`

    Whether the group is still one of the organization's RBAC Groups. Its `type` is `active` if it is, `deleted` if it is not, and `unknown` if that cannot be checked right now. A deleted group's settings stay in `rbac_group_order` but match no member.

    - `BetaClaudeCodeRBACGroupStatusActive object`

      - `type: "active"`

        Always `active`.

        default: active

    - `BetaClaudeCodeRBACGroupStatusDeleted object`

      - `type: "deleted"`

        Always `deleted`.

        default: deleted

    - `BetaClaudeCodeRBACGroupStatusUnknown object`

      - `type: "unknown"`

        Always `unknown`.

        default: unknown

  - `settings: map[unknown] or null`

    The group's settings document, or `null` if it can no longer be read. Replacing it fixes this.

  - `updated_at: string`

    When this group's settings or its position in the order last changed, in RFC 3339 format. Its position changes whenever the number of groups ahead of it changes.

    format: date-time

### Errors

Any method can also return the general [HTTP errors](https://platform.claude.com/docs/en/api/errors?sdk=http).

Each code below is the value of `error.details.error_code` in the response body.

- `cmek_feature_unsupported` (HTTP status 400)

  This stored settings document currently cannot be read or replaced. Contact support, or, if you no longer need these settings, delete the group's settings or clear the default.

- `cmek_key_disabled` (HTTP status 400)

  The workspace's customer-managed encryption key is disabled or revoked. Re-enable the key, then retry.

- `rbac_group_managed_settings_not_found` (HTTP status 404)

  This RBAC Group has no Claude Code managed settings.

### Example

```bash
curl https://api.anthropic.com/v1/organizations/claude_code/managed_settings/rbac_groups/$RBAC_GROUP_ID \
    -H 'anthropic-version: 2026-10-21' \
    -H 'anthropic-beta: ce-claude-code-managed-settings-2026-10-06' \
    -H "Authorization: Bearer $ANTHROPIC_API_KEY"
```

#### Response (200)

```json
{
  "created_at": "2019-12-27T18:11:19.117Z",
  "rbac_group_id": "rbac_group_012rppKaSVsmTo6NqRDXQXNF",
  "rbac_group_status": {
    "type": "active"
  },
  "settings": {
    "foo": "bar"
  },
  "type": "claude_code_rbac_group_managed_settings",
  "updated_at": "2019-12-27T18:11:19.117Z"
}
```

## Set RBAC Group Claude Code Managed Settings

**POST** `/v1/organizations/claude_code/managed_settings/rbac_groups/{rbac_group_id}`

Create or replace an RBAC Group's Claude Code managed settings.

New settings join the end of `rbac_group_order`, and existing settings keep their place. Until the group is moved up, its members who also belong to an earlier group keep that group's settings. In `organization` mode a write changes no member's settings until the organization switches to `rbac_groups` mode. Once a group has settings, that switch no longer copies the organization settings into default settings, so members in no RBAC Group in `rbac_group_order` receive no settings unless you set the default settings before the switch.

Get the group's ID from the RBAC Groups API. One key can hold `read:rbac_groups` and `write:claude_code_managed_settings`.

**Accepted credentials:** an organization-level Admin API key with the `write:claude_code_managed_settings` scope.

Every request must include the beta header `anthropic-beta: ce-claude-code-managed-settings-2026-10-06`. A request without it, or from an organization not enabled for this beta, returns `404`. The Claude Code Managed Settings API is in beta and is available to Claude Enterprise organizations only.

A write that returns `503` may have applied. Retrying it is safe.

### Path parameters

- `rbac_group_id: string`

  The RBAC Group's ID, prefixed `rbac_group_`.

### Headers

- `"anthropic-version": optional string`

  The version of the Claude API you want to use.

  Read more about versioning and our version history [here](https://platform.claude.com/docs/en/api/versioning?sdk=http).

- `"anthropic-beta": array of AnthropicBeta`

  This endpoint is in beta: requests must send `ce-claude-code-managed-settings-2026-10-06` in this header.

  - `string`

  - `"computer-use-2024-10-22"`

  - `"computer-use-2025-01-24"`

  - `"output-128k-2025-02-19"`

  - `"mcp-client-2025-04-04"`

  - `"mcp-client-2025-11-20"`

  - `"dev-full-thinking-2025-05-14"`

  - `"interleaved-thinking-2025-05-14"`

  - `"code-execution-2025-05-22"`

  - `"context-1m-2025-08-07"`

  - `"context-management-2025-06-27"`

  - `"model-context-window-exceeded-2025-08-26"`

  - `"fast-mode-2026-02-01"`

  - `"output-300k-2026-03-24"`

  - `"user-profiles-2026-03-24"`

  - `"user-profiles-2026-08-18"`

  - `"user-profiles-2026-09-04"`

  - `"advisor-tool-2026-03-01"`

  - `"managed-agents-2026-04-01"`

  - `"dreaming-2026-04-21"`

  - `"thinking-token-count-2026-05-13"`

  - `"server-side-fallback-2026-06-01"`

  - `"server-side-fallback-2026-07-01"`

  - `"fallback-credit-2026-06-01"`

  - `"fallback-credit-2026-07-01"`

  - `"agent-memory-2026-07-22"`

  - `"mid-conversation-tool-changes-2026-07-01"`

  - `"compact-2026-01-12"`

  - `"computer-use-2025-11-24"`

  - `"mcp-tunnels-2026-06-22"`

  - `"structured-outputs-2025-11-13"`

  - `"task-budgets-2026-03-13"`

  - `"thinking-display-updates-2026-08-18"`

  - `"mid-conversation-output-config-2026-07-01"`

  - `"thinking-binding-controls-2026-08-01"`

  - `"mid-conversation-system-clear-at-2026-08-21"`

  - `"compact-2026-09-04"`

  - `"inline-tools-2026-09-15"`

  - `"mcp-client-2026-09-15"`

  - `"ce-plugins-2026-09-01"`

  - `"spend-limit-reads-2026-09-26"`

  - `"telemetry-destinations-2026-08-11"`

  - `"webhooks-2026-10-07"`

  - `"admin-user-sign-out-2026-10-08"`

  - `"message-threads-2026-08-12"`

  - `"analytics-usage-cost-2026-08-24"`

  - `"experimental-claude-tag-2026-10-21"`

  - `"admin-ip-allowlist-2026-10-22"`

  - `"ce-claude-code-managed-settings-2026-10-06"`

  - `"ce-connectors-2026-09-16"`

  - `"ce-project-tags-2026-10-09"`

  - `"efs-2026-10-01"`

  - `"google-managed-data-controls-2026-09-01"`

  - `"mcp-client-2026-11-21"`

  - `"platform-efs-attestation-2026-11-05"`

  - `"resumption-2026-10-08"`

  - `"thinking-display-titles-2026-12-01"`

  - `"user-profiles-billing-2026-10-01"`

### Body parameters

- `settings: map[unknown]`

  The whole settings document, a JSON object of Claude Code managed settings. It replaces any stored document. At most 1 MiB, measured as compact JSON with non-ASCII characters written as Unicode escapes.

### Returns

- `BetaClaudeCodeRBACGroupManagedSettings object`

  - `type: "claude_code_rbac_group_managed_settings"`

    Always `claude_code_rbac_group_managed_settings`.

    default: claude_code_rbac_group_managed_settings

  - `created_at: string`

    When the settings document this group uses was first stored, in RFC 3339 format. This can be earlier than when the group got its settings, and it changes if the group gets a different document.

    format: date-time

  - `rbac_group_id: string`

    The RBAC Group's ID, prefixed `rbac_group_`.

  - `rbac_group_status: BetaClaudeCodeRBACGroupStatus`

    Whether the group is still one of the organization's RBAC Groups. Its `type` is `active` if it is, `deleted` if it is not, and `unknown` if that cannot be checked right now. A deleted group's settings stay in `rbac_group_order` but match no member.

    - `BetaClaudeCodeRBACGroupStatusActive object`

      - `type: "active"`

        Always `active`.

        default: active

    - `BetaClaudeCodeRBACGroupStatusDeleted object`

      - `type: "deleted"`

        Always `deleted`.

        default: deleted

    - `BetaClaudeCodeRBACGroupStatusUnknown object`

      - `type: "unknown"`

        Always `unknown`.

        default: unknown

  - `settings: map[unknown] or null`

    The group's settings document, or `null` if it can no longer be read. Replacing it fixes this.

  - `updated_at: string`

    When this group's settings or its position in the order last changed, in RFC 3339 format. Its position changes whenever the number of groups ahead of it changes.

    format: date-time

### Errors

Any method can also return the general [HTTP errors](https://platform.claude.com/docs/en/api/errors?sdk=http).

Each code below is the value of `error.details.error_code` in the response body.

- `cmek_feature_unsupported` (HTTP status 400)

  This stored settings document currently cannot be read or replaced. Contact support, or, if you no longer need these settings, delete the group's settings or clear the default.

- `cmek_key_disabled` (HTTP status 400)

  The workspace's customer-managed encryption key is disabled or revoked. Re-enable the key, then retry.

- `rbac_group_order_limit_exceeded` (HTTP status 400)

  The RBAC Group order already has the most groups allowed. Delete another group's settings first.

- `request_body_timeout` (HTTP status 400)

  The request body did not finish arriving in time, so nothing was done. Send a smaller body, or send it over a faster connection.

- `settings_document_limit_exceeded` (HTTP status 400)

  The organization has reached its limit of settings documents, counting unused ones. An owner can remove unused documents in claude.ai. Deleting a group's settings or clearing the default settings also frees a document, if nothing else uses it. None of these works once the organization has also reached its settings history limit.

- `settings_history_limit_exceeded` (HTTP status 400)

  The organization has reached its settings history limit, a cap on stored versions of its settings documents. Nothing in the API or claude.ai lowers the count, so contact support. Creating or deleting group settings, creating or clearing the default settings, and reordering are refused. Changing the mode still works, unless it would copy the organization settings into a new default.

- `sandbox_egress_restricted` (HTTP status 403)

  The request came from a Claude sandbox with restricted network access, which is not allowed to make this request. Send it from outside the sandbox, or from a sandbox with unrestricted network access.

- `rbac_group_not_found` (HTTP status 404)

  The RBAC Group is not one of the organization's groups.

### Example

```bash
curl https://api.anthropic.com/v1/organizations/claude_code/managed_settings/rbac_groups/$RBAC_GROUP_ID \
    -H 'Content-Type: application/json' \
    -H 'anthropic-version: 2026-10-21' \
    -H 'anthropic-beta: ce-claude-code-managed-settings-2026-10-06' \
    -H "Authorization: Bearer $ANTHROPIC_API_KEY" \
    -d '{
          "settings": {
            "permissions": {
              "deny": [
                "Read(./.env)"
              ]
            }
          }
        }'
```

#### Response (200)

```json
{
  "created_at": "2019-12-27T18:11:19.117Z",
  "rbac_group_id": "rbac_group_012rppKaSVsmTo6NqRDXQXNF",
  "rbac_group_status": {
    "type": "active"
  },
  "settings": {
    "foo": "bar"
  },
  "type": "claude_code_rbac_group_managed_settings",
  "updated_at": "2019-12-27T18:11:19.117Z"
}
```

## Delete RBAC Group Claude Code Managed Settings

**DELETE** `/v1/organizations/claude_code/managed_settings/rbac_groups/{rbac_group_id}`

Delete an RBAC Group's Claude Code managed settings and remove the group from `rbac_group_order`.

A group with no settings returns `404` with the error code `rbac_group_managed_settings_not_found`. That code on a retry of a delete that returned `503` means the settings are gone.

**Accepted credentials:** an organization-level Admin API key with the `write:claude_code_managed_settings` scope.

Every request must include the beta header `anthropic-beta: ce-claude-code-managed-settings-2026-10-06`. A request without it, or from an organization not enabled for this beta, returns `404`. The Claude Code Managed Settings API is in beta and is available to Claude Enterprise organizations only.

A write that returns `503` may have applied. Retrying it is safe.

### Path parameters

- `rbac_group_id: string`

  The RBAC Group's ID, prefixed `rbac_group_`.

### Headers

- `"anthropic-version": optional string`

  The version of the Claude API you want to use.

  Read more about versioning and our version history [here](https://platform.claude.com/docs/en/api/versioning?sdk=http).

- `"anthropic-beta": array of AnthropicBeta`

  This endpoint is in beta: requests must send `ce-claude-code-managed-settings-2026-10-06` in this header.

  - `string`

  - `"computer-use-2024-10-22"`

  - `"computer-use-2025-01-24"`

  - `"output-128k-2025-02-19"`

  - `"mcp-client-2025-04-04"`

  - `"mcp-client-2025-11-20"`

  - `"dev-full-thinking-2025-05-14"`

  - `"interleaved-thinking-2025-05-14"`

  - `"code-execution-2025-05-22"`

  - `"context-1m-2025-08-07"`

  - `"context-management-2025-06-27"`

  - `"model-context-window-exceeded-2025-08-26"`

  - `"fast-mode-2026-02-01"`

  - `"output-300k-2026-03-24"`

  - `"user-profiles-2026-03-24"`

  - `"user-profiles-2026-08-18"`

  - `"user-profiles-2026-09-04"`

  - `"advisor-tool-2026-03-01"`

  - `"managed-agents-2026-04-01"`

  - `"dreaming-2026-04-21"`

  - `"thinking-token-count-2026-05-13"`

  - `"server-side-fallback-2026-06-01"`

  - `"server-side-fallback-2026-07-01"`

  - `"fallback-credit-2026-06-01"`

  - `"fallback-credit-2026-07-01"`

  - `"agent-memory-2026-07-22"`

  - `"mid-conversation-tool-changes-2026-07-01"`

  - `"compact-2026-01-12"`

  - `"computer-use-2025-11-24"`

  - `"mcp-tunnels-2026-06-22"`

  - `"structured-outputs-2025-11-13"`

  - `"task-budgets-2026-03-13"`

  - `"thinking-display-updates-2026-08-18"`

  - `"mid-conversation-output-config-2026-07-01"`

  - `"thinking-binding-controls-2026-08-01"`

  - `"mid-conversation-system-clear-at-2026-08-21"`

  - `"compact-2026-09-04"`

  - `"inline-tools-2026-09-15"`

  - `"mcp-client-2026-09-15"`

  - `"ce-plugins-2026-09-01"`

  - `"spend-limit-reads-2026-09-26"`

  - `"telemetry-destinations-2026-08-11"`

  - `"webhooks-2026-10-07"`

  - `"admin-user-sign-out-2026-10-08"`

  - `"message-threads-2026-08-12"`

  - `"analytics-usage-cost-2026-08-24"`

  - `"experimental-claude-tag-2026-10-21"`

  - `"admin-ip-allowlist-2026-10-22"`

  - `"ce-claude-code-managed-settings-2026-10-06"`

  - `"ce-connectors-2026-09-16"`

  - `"ce-project-tags-2026-10-09"`

  - `"efs-2026-10-01"`

  - `"google-managed-data-controls-2026-09-01"`

  - `"mcp-client-2026-11-21"`

  - `"platform-efs-attestation-2026-11-05"`

  - `"resumption-2026-10-08"`

  - `"thinking-display-titles-2026-12-01"`

  - `"user-profiles-billing-2026-10-01"`

### Returns

- `BetaDeletedClaudeCodeRBACGroupManagedSettings object`

  - `type: "claude_code_rbac_group_managed_settings_deleted"`

    Always `claude_code_rbac_group_managed_settings_deleted`.

    default: claude_code_rbac_group_managed_settings_deleted

  - `rbac_group_id: string`

    The RBAC Group's ID, prefixed `rbac_group_`.

### Errors

Any method can also return the general [HTTP errors](https://platform.claude.com/docs/en/api/errors?sdk=http).

Each code below is the value of `error.details.error_code` in the response body.

- `cmek_key_disabled` (HTTP status 400)

  The workspace's customer-managed encryption key is disabled or revoked. Re-enable the key, then retry.

- `settings_history_limit_exceeded` (HTTP status 400)

  The organization has reached its settings history limit, a cap on stored versions of its settings documents. Nothing in the API or claude.ai lowers the count, so contact support. Creating or deleting group settings, creating or clearing the default settings, and reordering are refused. Changing the mode still works, unless it would copy the organization settings into a new default.

- `sandbox_egress_restricted` (HTTP status 403)

  The request came from a Claude sandbox with restricted network access, which is not allowed to make this request. Send it from outside the sandbox, or from a sandbox with unrestricted network access.

- `rbac_group_managed_settings_not_found` (HTTP status 404)

  This RBAC Group has no Claude Code managed settings.

### Example

```bash
curl https://api.anthropic.com/v1/organizations/claude_code/managed_settings/rbac_groups/$RBAC_GROUP_ID \
    -X DELETE \
    -H 'anthropic-version: 2026-10-21' \
    -H 'anthropic-beta: ce-claude-code-managed-settings-2026-10-06' \
    -H "Authorization: Bearer $ANTHROPIC_API_KEY"
```

#### Response (200)

```json
{
  "rbac_group_id": "rbac_group_012rppKaSVsmTo6NqRDXQXNF",
  "type": "claude_code_rbac_group_managed_settings_deleted"
}
```

## Domain types

### Beta Claude Code RBAC Group Managed Settings

- `BetaClaudeCodeRBACGroupManagedSettings object`

  - `type: "claude_code_rbac_group_managed_settings"`

    Always `claude_code_rbac_group_managed_settings`.

    default: claude_code_rbac_group_managed_settings

  - `created_at: string`

    When the settings document this group uses was first stored, in RFC 3339 format. This can be earlier than when the group got its settings, and it changes if the group gets a different document.

    format: date-time

  - `rbac_group_id: string`

    The RBAC Group's ID, prefixed `rbac_group_`.

  - `rbac_group_status: BetaClaudeCodeRBACGroupStatus`

    Whether the group is still one of the organization's RBAC Groups. Its `type` is `active` if it is, `deleted` if it is not, and `unknown` if that cannot be checked right now. A deleted group's settings stay in `rbac_group_order` but match no member.

    - `BetaClaudeCodeRBACGroupStatusActive object`

      - `type: "active"`

        Always `active`.

        default: active

    - `BetaClaudeCodeRBACGroupStatusDeleted object`

      - `type: "deleted"`

        Always `deleted`.

        default: deleted

    - `BetaClaudeCodeRBACGroupStatusUnknown object`

      - `type: "unknown"`

        Always `unknown`.

        default: unknown

  - `settings: map[unknown] or null`

    The group's settings document, or `null` if it can no longer be read. Replacing it fixes this.

  - `updated_at: string`

    When this group's settings or its position in the order last changed, in RFC 3339 format. Its position changes whenever the number of groups ahead of it changes.

    format: date-time

### Beta Claude Code RBAC Group Managed Settings Summary

- `BetaClaudeCodeRBACGroupManagedSettingsSummary object`

  - `type: "claude_code_rbac_group_managed_settings_summary"`

    Always `claude_code_rbac_group_managed_settings_summary`.

    default: claude_code_rbac_group_managed_settings_summary

  - `created_at: string`

    When the settings document this group uses was first stored, in RFC 3339 format. This can be earlier than when the group got its settings, and it changes if the group gets a different document.

    format: date-time

  - `rbac_group_id: string`

    The RBAC Group's ID, prefixed `rbac_group_`.

  - `rbac_group_status: BetaClaudeCodeRBACGroupStatus`

    Whether the group is still one of the organization's RBAC Groups. Its `type` is `active` if it is, `deleted` if it is not, and `unknown` if that cannot be checked right now. A deleted group's settings stay in `rbac_group_order` but match no member.

    - `BetaClaudeCodeRBACGroupStatusActive object`

      - `type: "active"`

        Always `active`.

        default: active

    - `BetaClaudeCodeRBACGroupStatusDeleted object`

      - `type: "deleted"`

        Always `deleted`.

        default: deleted

    - `BetaClaudeCodeRBACGroupStatusUnknown object`

      - `type: "unknown"`

        Always `unknown`.

        default: unknown

  - `updated_at: string`

    When this group's settings or its position in the order last changed, in RFC 3339 format. Its position changes whenever the number of groups ahead of it changes.

    format: date-time

### Beta Claude Code RBAC Group Status

- `BetaClaudeCodeRBACGroupStatus = BetaClaudeCodeRBACGroupStatusActive or BetaClaudeCodeRBACGroupStatusDeleted or BetaClaudeCodeRBACGroupStatusUnknown`

  - `BetaClaudeCodeRBACGroupStatusActive object`

    - `type: "active"`

      Always `active`.

      default: active

  - `BetaClaudeCodeRBACGroupStatusDeleted object`

    - `type: "deleted"`

      Always `deleted`.

      default: deleted

  - `BetaClaudeCodeRBACGroupStatusUnknown object`

    - `type: "unknown"`

      Always `unknown`.

      default: unknown

### Beta Claude Code RBAC Group Status Active

- `BetaClaudeCodeRBACGroupStatusActive object`

  - `type: "active"`

    Always `active`.

    default: active

### Beta Claude Code RBAC Group Status Deleted

- `BetaClaudeCodeRBACGroupStatusDeleted object`

  - `type: "deleted"`

    Always `deleted`.

    default: deleted

### Beta Claude Code RBAC Group Status Unknown

- `BetaClaudeCodeRBACGroupStatusUnknown object`

  - `type: "unknown"`

    Always `unknown`.

    default: unknown

### Beta Deleted Claude Code RBAC Group Managed Settings

- `BetaDeletedClaudeCodeRBACGroupManagedSettings object`

  - `type: "claude_code_rbac_group_managed_settings_deleted"`

    Always `claude_code_rbac_group_managed_settings_deleted`.

    default: claude_code_rbac_group_managed_settings_deleted

  - `rbac_group_id: string`

    The RBAC Group's ID, prefixed `rbac_group_`.