---
title: RBAC Roles
url: https://platform.claude.com/docs/en/api/beta/organization/rbac_roles
---

# RBAC Roles

## List RBAC Roles

**GET** `/v1/organizations/rbac_roles`

List RBAC Roles in the organization.

The RBAC Roles API is available to Claude Enterprise organizations only.

### Query parameters

- `limit: optional number`

  Number of items to return per page.

  Defaults to `20`. Ranges from `1` to `1000`.

  default: 20, minimum: 1, maximum: 1000

- `page: optional string`

  Optionally set to the `next_page` token from the previous response.

### Headers

- `"anthropic-version": optional string`

  The version of the Claude API you want to use.

  Read more about versioning and our version history [here](https://platform.claude.com/docs/en/api/versioning?sdk=http).

### Returns

- `data: array of BetaRBACRole`

  - `type: "rbac_role"`

    Object type.

    For RBAC Roles, this is always `"rbac_role"`.

    default: rbac_role

  - `id: string`

    ID of the RBAC Role.

  - `created_at: string`

    RFC 3339 datetime string indicating when the RBAC Role was created.

    format: date-time

  - `display_name: string`

    Name of the RBAC Role. For a built-in role, this is Anthropic's name for the access that the role grants. Anthropic may change this name, so to keep a lasting reference to a role, store its `id`.

  - `source: BetaRBACRoleSource`

    Whether the RBAC Role is built-in or custom. More values of `type` may be added, so do not treat every role that is not `built_in` as `custom`.

    - `BetaRBACRoleSourceBuiltIn object`

      - `type: "built_in"`

        Anthropic provisions the RBAC Role, and the organization's administrators cannot change or delete it.

        default: built_in

    - `BetaRBACRoleSourceCustom object`

      - `type: "custom"`

        The organization's administrators can change and delete the RBAC Role.

        default: custom

  - `updated_at: string`

    RFC 3339 datetime string indicating when the RBAC Role was last updated.

    format: date-time

- `has_more: boolean`

  Indicates whether there are more results beyond this page.

- `next_page: string or null`

  Opaque cursor for the next page. Pass as the `page` parameter on the next
  request.

### Errors

Any method can also return the general [HTTP errors](https://platform.claude.com/docs/en/api/errors?sdk=http).

Each code below is the value of `error.details.error_code` in the response body.

- `organization_type_not_supported` (HTTP status 400)

  The endpoint does not support the organization's type. Each endpoint's description says which organization types it supports.

- `parent_organization_required` (HTTP status 400)

  The endpoint serves only organizations that belong to a parent organization, and this organization belongs to none.

### Example

```bash
curl https://api.anthropic.com/v1/organizations/rbac_roles \
    -H 'anthropic-version: 2026-10-21' \
    -H "Authorization: Bearer $ANTHROPIC_API_KEY"
```

#### Response (200)

```json
{
  "data": [
    {
      "id": "rbac_role_016J8xVtKpDq3Wy9ZmN2hR4s",
      "created_at": "2024-10-30T23:58:27.427722Z",
      "display_name": "Project Editor",
      "source": {
        "type": "built_in"
      },
      "type": "rbac_role",
      "updated_at": "2024-10-30T23:58:27.427722Z"
    }
  ],
  "has_more": true,
  "next_page": "eyJjdXJzb3IiOiAicmJhY19yb2xlXzAxIn0"
}
```

## Get RBAC Role

**GET** `/v1/organizations/rbac_roles/{rbac_role_id}`

Retrieve an RBAC Role by ID.

The RBAC Roles API is available to Claude Enterprise organizations only.

### Path parameters

- `rbac_role_id: string`

  ID of the RBAC Role.

### Headers

- `"anthropic-version": optional string`

  The version of the Claude API you want to use.

  Read more about versioning and our version history [here](https://platform.claude.com/docs/en/api/versioning?sdk=http).

### Returns

- `BetaRBACRole object`

  - `type: "rbac_role"`

    Object type.

    For RBAC Roles, this is always `"rbac_role"`.

    default: rbac_role

  - `id: string`

    ID of the RBAC Role.

  - `created_at: string`

    RFC 3339 datetime string indicating when the RBAC Role was created.

    format: date-time

  - `display_name: string`

    Name of the RBAC Role. For a built-in role, this is Anthropic's name for the access that the role grants. Anthropic may change this name, so to keep a lasting reference to a role, store its `id`.

  - `source: BetaRBACRoleSource`

    Whether the RBAC Role is built-in or custom. More values of `type` may be added, so do not treat every role that is not `built_in` as `custom`.

    - `BetaRBACRoleSourceBuiltIn object`

      - `type: "built_in"`

        Anthropic provisions the RBAC Role, and the organization's administrators cannot change or delete it.

        default: built_in

    - `BetaRBACRoleSourceCustom object`

      - `type: "custom"`

        The organization's administrators can change and delete the RBAC Role.

        default: custom

  - `updated_at: string`

    RFC 3339 datetime string indicating when the RBAC Role was last updated.

    format: date-time

### Errors

Any method can also return the general [HTTP errors](https://platform.claude.com/docs/en/api/errors?sdk=http).

Each code below is the value of `error.details.error_code` in the response body.

- `organization_type_not_supported` (HTTP status 400)

  The endpoint does not support the organization's type. Each endpoint's description says which organization types it supports.

- `parent_organization_required` (HTTP status 400)

  The endpoint serves only organizations that belong to a parent organization, and this organization belongs to none.

- `rbac_role_not_found` (HTTP status 404)

  No RBAC Role with this ID was found.

### Example

```bash
curl https://api.anthropic.com/v1/organizations/rbac_roles/$RBAC_ROLE_ID \
    -H 'anthropic-version: 2026-10-21' \
    -H "Authorization: Bearer $ANTHROPIC_API_KEY"
```

#### Response (200)

```json
{
  "id": "rbac_role_016J8xVtKpDq3Wy9ZmN2hR4s",
  "created_at": "2024-10-30T23:58:27.427722Z",
  "display_name": "Project Editor",
  "source": {
    "type": "built_in"
  },
  "type": "rbac_role",
  "updated_at": "2024-10-30T23:58:27.427722Z"
}
```

## Domain types

### Beta RBAC Role

- `BetaRBACRole object`

  - `type: "rbac_role"`

    Object type.

    For RBAC Roles, this is always `"rbac_role"`.

    default: rbac_role

  - `id: string`

    ID of the RBAC Role.

  - `created_at: string`

    RFC 3339 datetime string indicating when the RBAC Role was created.

    format: date-time

  - `display_name: string`

    Name of the RBAC Role. For a built-in role, this is Anthropic's name for the access that the role grants. Anthropic may change this name, so to keep a lasting reference to a role, store its `id`.

  - `source: BetaRBACRoleSource`

    Whether the RBAC Role is built-in or custom. More values of `type` may be added, so do not treat every role that is not `built_in` as `custom`.

    - `BetaRBACRoleSourceBuiltIn object`

      - `type: "built_in"`

        Anthropic provisions the RBAC Role, and the organization's administrators cannot change or delete it.

        default: built_in

    - `BetaRBACRoleSourceCustom object`

      - `type: "custom"`

        The organization's administrators can change and delete the RBAC Role.

        default: custom

  - `updated_at: string`

    RFC 3339 datetime string indicating when the RBAC Role was last updated.

    format: date-time

### Beta RBAC Role Source

- `BetaRBACRoleSource = BetaRBACRoleSourceBuiltIn or BetaRBACRoleSourceCustom`

  - `BetaRBACRoleSourceBuiltIn object`

    - `type: "built_in"`

      Anthropic provisions the RBAC Role, and the organization's administrators cannot change or delete it.

      default: built_in

  - `BetaRBACRoleSourceCustom object`

    - `type: "custom"`

      The organization's administrators can change and delete the RBAC Role.

      default: custom

### Beta RBAC Role Source Built In

- `BetaRBACRoleSourceBuiltIn object`

  - `type: "built_in"`

    Anthropic provisions the RBAC Role, and the organization's administrators cannot change or delete it.

    default: built_in

### Beta RBAC Role Source Custom

- `BetaRBACRoleSourceCustom object`

  - `type: "custom"`

    The organization's administrators can change and delete the RBAC Role.

    default: custom

## RBAC Roles › Permissions

### List RBAC Role Permissions

**GET** `/v1/organizations/rbac_roles/{rbac_role_id}/permissions`

List the permissions an RBAC Role grants.

The RBAC Roles API is available to Claude Enterprise organizations only.

#### Path parameters

- `rbac_role_id: string`

  ID of the RBAC Role.

#### Query parameters

- `limit: optional number`

  Number of items to return per page.

  Defaults to `20`. Ranges from `1` to `1000`.

  default: 20, minimum: 1, maximum: 1000

- `page: optional string`

  Optionally set to the `next_page` token from the previous response.

#### Headers

- `"anthropic-version": optional string`

  The version of the Claude API you want to use.

  Read more about versioning and our version history [here](https://platform.claude.com/docs/en/api/versioning?sdk=http).

#### Returns

- `data: array of BetaRBACRolePermission`

  - `type: "rbac_role_permission"`

    Object type.

    For RBAC Role Permissions, this is always `"rbac_role_permission"`.

    default: rbac_role_permission

  - `action: string`

    Action the permission grants on the resource.

    The vocabulary follows the resource: an `organization` grant carries a
    product-feature entitlement (for example `chat`), an admin-panel
    permission entitlement (`permission_*`), or a blanket capability-access
    mode — `capability_access_all` grants every product-feature entitlement
    except `inference_hooks_inspection`, which a role holds only through its
    own row, and `capability_access_all_ga` grants the subset of those for
    stable features as it stands at permission-check time; neither mode grants
    model-access entitlements. A consumer enumerating a role's per-feature grants should
    treat a blanket row as granting every product-feature entitlement it
    covers, or it will under-report the role's effective access. A `connector_tool` grant carries
    a tool-access action (`use` or `always_allow`); a `connector_scope` grant
    carries the scope action `grant` (the role may receive the named OAuth
    scope when tokens are minted for the connector); `connector` and
    `all_connectors` grants carry a tool-access action, the scope action, or
    an authentication-method action (`interactive` or `managed`).

  - `resource: BetaRBACOrganizationPermissionResource or BetaRBACConnectorToolPermissionResource or BetaRBACConnectorScopePermissionResource or 2 more`

    What the permission applies to.

    A tagged union: `type` names the kind of resource and determines which
    identifier fields are present.

    - `BetaRBACOrganizationPermissionResource object`

      - `type: "organization"`

        Kind of resource the permission applies to.

        default: organization

      - `organization_id: string`

        UUID of the organization the permission applies to.

    - `BetaRBACConnectorToolPermissionResource object`

      - `type: "connector_tool"`

        Kind of resource the permission applies to.

        default: connector_tool

      - `connector_id: string`

        ID of the connector the permission applies to.

      - `tool_name: string`

        Published name of the connector tool the permission applies to.

        When the published name contains characters outside `[a-zA-Z0-9_-]` (or
        collides with a reserved form), it is server-encoded into a stable
        `{prefix}_{32-hex}` form — a shortened readable prefix of the name plus
        a hash — from which the published name is not recoverable.

    - `BetaRBACConnectorScopePermissionResource object`

      - `type: "connector_scope"`

        Kind of resource the permission applies to.

        default: connector_scope

      - `connector_id: string`

        ID of the connector the permission applies to.

      - `scope: string`

        OAuth scope the permission names — the role may receive this scope when
        tokens are minted for the connector.

        Subject to the same encoding rule as `tool_name`: a scope containing
        characters outside `[a-zA-Z0-9_-]` (or colliding with a reserved form)
        appears server-encoded in a stable `{prefix}_{32-hex}` form. OAuth
        scopes routinely contain `:` and `/`, so most appear encoded.

    - `BetaRBACConnectorPermissionResource object`

      - `type: "connector"`

        Kind of resource the permission applies to.

        default: connector

      - `connector_id: string`

        ID of the connector the permission applies to.

    - `BetaRBACAllConnectorsPermissionResource object`

      - `type: "all_connectors"`

        Kind of resource the permission applies to.

        default: all_connectors

- `has_more: boolean`

  Indicates whether there are more results beyond this page.

- `next_page: string or null`

  Opaque cursor for the next page. Pass as the `page` parameter on the next
  request.

#### Errors

Any method can also return the general [HTTP errors](https://platform.claude.com/docs/en/api/errors?sdk=http).

Each code below is the value of `error.details.error_code` in the response body.

- `organization_type_not_supported` (HTTP status 400)

  The endpoint does not support the organization's type. Each endpoint's description says which organization types it supports.

- `parent_organization_required` (HTTP status 400)

  The endpoint serves only organizations that belong to a parent organization, and this organization belongs to none.

- `rbac_role_not_found` (HTTP status 404)

  No RBAC Role with this ID was found.

#### Example

```bash
curl https://api.anthropic.com/v1/organizations/rbac_roles/$RBAC_ROLE_ID/permissions \
    -H 'anthropic-version: 2026-10-21' \
    -H "Authorization: Bearer $ANTHROPIC_API_KEY"
```

##### Response (200)

```json
{
  "data": [
    {
      "action": "use",
      "resource": {
        "organization_id": "3c4f5e6d-7a8b-49c0-9d1e-2f3a4b5c6d7e",
        "type": "organization"
      },
      "type": "rbac_role_permission"
    }
  ],
  "has_more": true,
  "next_page": "eyJjdXJzb3IiOiAicmJhY19yb2xlXzAxIn0"
}
```