---
title: RBAC Roles
url: https://platform.claude.com/docs/en/api/beta/organization/connectors/rbac_roles
---

# RBAC Roles

## List Connector RBAC Roles

**GET** `/v1/organizations/connectors/{connector_id}/rbac_roles`

List what each of the organization's RBAC Roles grants for one Connector.

There is one entry per RBAC Role the organization has, whether or not the role grants
the connector, in the order the List RBAC Roles endpoint returns the roles. RBAC Roles
limit only members whose organization role is `managed`. Such a member may use the
connector when any RBAC Role they hold grants it, and the Connector's `enabled` switch
and `tool_policies` still apply. An organization with no RBAC Roles gets an empty
list. Read a role's `display_name` with the Get RBAC Role endpoint, which needs its
own scopes.

An entry's `permission` is `unknown` when this endpoint did not determine that role's
access, because the role holds more permissions than this endpoint reads or was no
longer found when its permissions were read. Do not read `unknown` as `blocked`. Read
the page again, and if the value persists, list that role's permissions with the List
RBAC Role Permissions endpoint, which needs one of its own scopes, such as
`read:org_audit`.

**Accepted credentials:** an Admin API key with the `read:connectors` or `read:org_audit` scope, or a Compliance Access Key with the `read:compliance_org_data` scope. That scope is accepted only while the Compliance API is enabled.

Every request must include the beta header `anthropic-beta: ce-connectors-2026-09-16`. A request without it returns `404`, exactly as if the endpoint did not exist. The Connectors API is in beta and is available to Claude Enterprise organizations only. It is not available to Claude Platform (Claude Console) organizations, or to organizations with HIPAA readiness enabled.

### Path parameters

- `connector_id: string`

  ID of the Connector (prefixed `mcpsrv_`).

### Query parameters

- `limit: optional number`

  Page size; default 20, max 100.

  default: 20, minimum: 1, maximum: 100

- `organization_id: optional string`

  For a `read:compliance_org_data` or `read:org_audit` key created for all of a parent organization's linked organizations: a child organization of that parent to read instead of the organization the key was created in, given as the organization's UUID or its `org_`-prefixed ID. A value that is neither returns a 400; an organization that is not a child of the key's parent, or where the Connectors API is not available, returns a 404. Any other key may pass only its own organization's ID here; another organization returns a 404. A key with no organization of its own must always pass `organization_id`.

- `page: optional string`

  Opaque cursor from a previous response's `next_page`.

### Headers

- `"anthropic-beta": array of AnthropicBeta`

  This endpoint is in beta: requests must send `ce-connectors-2026-09-16` in this header.

  - `string`

  - `"computer-use-2024-10-22"`

  - `"computer-use-2025-01-24"`

  - `"output-128k-2025-02-19"`

  - `"mcp-client-2025-04-04"`

  - `"mcp-client-2025-11-20"`

  - `"dev-full-thinking-2025-05-14"`

  - `"interleaved-thinking-2025-05-14"`

  - `"code-execution-2025-05-22"`

  - `"context-1m-2025-08-07"`

  - `"context-management-2025-06-27"`

  - `"model-context-window-exceeded-2025-08-26"`

  - `"fast-mode-2026-02-01"`

  - `"output-300k-2026-03-24"`

  - `"user-profiles-2026-03-24"`

  - `"user-profiles-2026-08-18"`

  - `"user-profiles-2026-09-04"`

  - `"advisor-tool-2026-03-01"`

  - `"managed-agents-2026-04-01"`

  - `"dreaming-2026-04-21"`

  - `"thinking-token-count-2026-05-13"`

  - `"server-side-fallback-2026-06-01"`

  - `"server-side-fallback-2026-07-01"`

  - `"fallback-credit-2026-06-01"`

  - `"fallback-credit-2026-07-01"`

  - `"agent-memory-2026-07-22"`

  - `"mid-conversation-tool-changes-2026-07-01"`

  - `"compact-2026-01-12"`

  - `"computer-use-2025-11-24"`

  - `"mcp-tunnels-2026-06-22"`

  - `"structured-outputs-2025-11-13"`

  - `"task-budgets-2026-03-13"`

  - `"thinking-display-updates-2026-08-18"`

  - `"mid-conversation-output-config-2026-07-01"`

  - `"thinking-binding-controls-2026-08-01"`

  - `"mid-conversation-system-clear-at-2026-08-21"`

  - `"compact-2026-09-04"`

  - `"inline-tools-2026-09-15"`

  - `"mcp-client-2026-09-15"`

  - `"ce-plugins-2026-09-01"`

  - `"spend-limit-reads-2026-09-26"`

  - `"telemetry-destinations-2026-08-11"`

  - `"webhooks-2026-10-07"`

  - `"admin-user-sign-out-2026-10-08"`

  - `"message-threads-2026-08-12"`

  - `"analytics-usage-cost-2026-08-24"`

  - `"experimental-claude-tag-2026-10-21"`

  - `"admin-ip-allowlist-2026-10-22"`

  - `"ce-claude-code-managed-settings-2026-10-06"`

  - `"ce-connectors-2026-09-16"`

  - `"ce-project-tags-2026-10-09"`

  - `"efs-2026-10-01"`

  - `"google-managed-data-controls-2026-09-01"`

  - `"mcp-client-2026-11-21"`

  - `"platform-efs-attestation-2026-11-05"`

  - `"resumption-2026-10-08"`

  - `"thinking-display-titles-2026-12-01"`

  - `"user-profiles-billing-2026-10-01"`

### Returns

- `data: array of BetaConnectorRBACRole`

  - `type: "connector_rbac_role"`

    Object type. Always `connector_rbac_role`.

    default: connector_rbac_role

  - `connector_id: string`

    Tagged ID of the connector (`mcpsrv_` prefix).

  - `granted_via: "all_connectors" or "connector" or null`

    null when `permission` is `blocked` or `unknown`; otherwise `connector` when a tool-access grant of the role is on this connector or one of its tools, and `all_connectors` when only the role's grant on all connectors grants it. It says where a grant exists, not which grant set the level.

    - `"all_connectors"`

    - `"connector"`

  - `permission: "allow" or "ask" or "blocked" or 2 more`

    `allow` (members need not approve each tool call), `ask` (members approve tool calls), `blocked` (the role does not grant the connector), `custom` (the role grants some of the connector's tools individually) or `unknown` (this endpoint did not read the role's grants, because the role holds more permissions than this endpoint reads or was no longer found when its grants were read; list them with the List RBAC Role Permissions endpoint).

    - `"allow"`

    - `"ask"`

    - `"blocked"`

    - `"custom"`

    - `"unknown"`

  - `rbac_role_id: string`

    Tagged ID of the RBAC Role (`rbac_role_` prefix), as the RBAC Roles endpoints list it.

- `next_page: string or null`

  Token to provide in as `page` in the subsequent request to retrieve the next page of data.

### Example

```bash
curl https://api.anthropic.com/v1/organizations/connectors/$CONNECTOR_ID/rbac_roles \
    -H 'anthropic-version: 2026-10-21' \
    -H 'anthropic-beta: ce-connectors-2026-09-16' \
    -H "Authorization: Bearer $ANTHROPIC_API_KEY"
```

#### Response (200)

```json
{
  "data": [
    {
      "connector_id": "connector_id",
      "granted_via": "all_connectors",
      "permission": "allow",
      "rbac_role_id": "rbac_role_id",
      "type": "connector_rbac_role"
    }
  ],
  "next_page": "next_page"
}
```

## Domain types

### Beta Connector RBAC Role

- `BetaConnectorRBACRole object`

  One of the organization's RBAC Roles paired with what it grants for the connector.
  RBAC Roles limit only members whose organization role is `managed`, who can use the
  connector when any RBAC Role they hold grants it, and the connector's `enabled`
  switch and `tool_policies` still apply.

  - `type: "connector_rbac_role"`

    Object type. Always `connector_rbac_role`.

    default: connector_rbac_role

  - `connector_id: string`

    Tagged ID of the connector (`mcpsrv_` prefix).

  - `granted_via: "all_connectors" or "connector" or null`

    null when `permission` is `blocked` or `unknown`; otherwise `connector` when a tool-access grant of the role is on this connector or one of its tools, and `all_connectors` when only the role's grant on all connectors grants it. It says where a grant exists, not which grant set the level.

    - `"all_connectors"`

    - `"connector"`

  - `permission: "allow" or "ask" or "blocked" or 2 more`

    `allow` (members need not approve each tool call), `ask` (members approve tool calls), `blocked` (the role does not grant the connector), `custom` (the role grants some of the connector's tools individually) or `unknown` (this endpoint did not read the role's grants, because the role holds more permissions than this endpoint reads or was no longer found when its grants were read; list them with the List RBAC Role Permissions endpoint).

    - `"allow"`

    - `"ask"`

    - `"blocked"`

    - `"custom"`

    - `"unknown"`

  - `rbac_role_id: string`

    Tagged ID of the RBAC Role (`rbac_role_` prefix), as the RBAC Roles endpoints list it.