---
title: Record Heartbeat
url: https://platform.claude.com/docs/en/api/beta/environments/work/heartbeat
---

# Record Heartbeat

**POST** `/v1/environments/{environment_id}/work/{work_id}/heartbeat`

Note: these endpoints are called automatically by the pre-built environment worker provided in the SDKs and CLI, for orchestrating sessions with self-hosted sandbox environments. They are included here as a reference; you do not need to invoke them directly.

Record a heartbeat for a work item to maintain the lease.

## Path parameters

- `environment_id: string`

- `work_id: string`

## Query parameters

- `desired_ttl_seconds: optional number`

  Desired TTL in seconds

- `expected_last_heartbeat: optional string`

  Expected last_heartbeat for conditional update (optimistic concurrency). Use literal 'NO_HEARTBEAT' to claim an unclaimed lease (first heartbeat). For subsequent heartbeats, echo the server's previous last_heartbeat value exactly. Returns 412 Precondition Failed if the actual value doesn't match. The server does not compare the value when the work item is 'stopping' or 'stopped'.

## Headers

- `"anthropic-version": optional string`

  The version of the Claude API you want to use.

  Read more about versioning and our version history [here](https://platform.claude.com/docs/en/api/versioning?sdk=http).

- `"anthropic-beta": optional array of AnthropicBeta`

  Optional header to specify the beta version(s) you want to use.

  - `string`

  - `"computer-use-2024-10-22"`

  - `"computer-use-2025-01-24"`

  - `"output-128k-2025-02-19"`

  - `"mcp-client-2025-04-04"`

  - `"mcp-client-2025-11-20"`

  - `"dev-full-thinking-2025-05-14"`

  - `"interleaved-thinking-2025-05-14"`

  - `"code-execution-2025-05-22"`

  - `"context-1m-2025-08-07"`

  - `"context-management-2025-06-27"`

  - `"model-context-window-exceeded-2025-08-26"`

  - `"fast-mode-2026-02-01"`

  - `"output-300k-2026-03-24"`

  - `"user-profiles-2026-03-24"`

  - `"user-profiles-2026-08-18"`

  - `"user-profiles-2026-09-04"`

  - `"advisor-tool-2026-03-01"`

  - `"managed-agents-2026-04-01"`

  - `"dreaming-2026-04-21"`

  - `"thinking-token-count-2026-05-13"`

  - `"server-side-fallback-2026-06-01"`

  - `"server-side-fallback-2026-07-01"`

  - `"fallback-credit-2026-06-01"`

  - `"fallback-credit-2026-07-01"`

  - `"agent-memory-2026-07-22"`

  - `"mid-conversation-tool-changes-2026-07-01"`

  - `"compact-2026-01-12"`

  - `"computer-use-2025-11-24"`

  - `"mcp-tunnels-2026-06-22"`

  - `"structured-outputs-2025-11-13"`

  - `"task-budgets-2026-03-13"`

  - `"thinking-display-updates-2026-08-18"`

  - `"mid-conversation-output-config-2026-07-01"`

  - `"thinking-binding-controls-2026-08-01"`

  - `"mid-conversation-system-clear-at-2026-08-21"`

  - `"compact-2026-09-04"`

  - `"inline-tools-2026-09-15"`

  - `"mcp-client-2026-09-15"`

  - `"ce-plugins-2026-09-01"`

  - `"spend-limit-reads-2026-09-26"`

  - `"telemetry-destinations-2026-08-11"`

  - `"webhooks-2026-10-07"`

  - `"admin-user-sign-out-2026-10-08"`

  - `"message-threads-2026-08-12"`

  - `"analytics-usage-cost-2026-08-24"`

  - `"experimental-claude-tag-2026-10-21"`

  - `"admin-ip-allowlist-2026-10-22"`

  - `"ce-claude-code-managed-settings-2026-10-06"`

  - `"ce-connectors-2026-09-16"`

  - `"ce-project-tags-2026-10-09"`

  - `"efs-2026-10-01"`

  - `"google-managed-data-controls-2026-09-01"`

  - `"mcp-client-2026-11-21"`

  - `"platform-efs-attestation-2026-11-05"`

  - `"resumption-2026-10-08"`

  - `"thinking-display-titles-2026-12-01"`

  - `"user-profiles-billing-2026-10-01"`

## Returns

- `BetaSelfHostedWorkHeartbeatResponse object`

  Response after recording a heartbeat for a work item.

  - `type: "work_heartbeat"`

    The type of response

    default: work_heartbeat

  - `last_heartbeat: string`

    RFC 3339 timestamp of the most recent heartbeat recorded for this work item, or an empty string if none has been recorded

  - `lease_extended: boolean`

    Whether the heartbeat succeeded in extending the lease

  - `state: "queued" or "starting" or "active" or 2 more`

    Current state of the work item (active/stopping/stopped)

    - `"queued"`

    - `"starting"`

    - `"active"`

    - `"stopping"`

    - `"stopped"`

  - `ttl_seconds: number`

    Effective TTL applied to the lease

## Errors

Any method can also return the general [HTTP errors](https://platform.claude.com/docs/en/api/errors?sdk=http).

Each code below is the value of `error.details.error_code` in the response body.

- `heartbeat_precondition_failed` (HTTP status 412)

  `expected_last_heartbeat` does not match the stored heartbeat, so another worker may hold the lease.

## Example

```bash
curl https://api.anthropic.com/v1/environments/$ENVIRONMENT_ID/work/$WORK_ID/heartbeat \
    -X POST \
    -H 'Content-Length: 0' \
    -H 'anthropic-version: 2026-10-21' \
    -H 'anthropic-beta: managed-agents-2026-04-01' \
    -H "Authorization: Bearer $ANTHROPIC_API_KEY"
```

### Response (200)

```json
{
  "last_heartbeat": "last_heartbeat",
  "lease_extended": true,
  "state": "queued",
  "ttl_seconds": 0,
  "type": "work_heartbeat"
}
```

## Example (Claude Platform on AWS)

```bash
curl https://aws-external-anthropic.$AWS_REGION.api.aws/v1/environments/$ENVIRONMENT_ID/work/$WORK_ID/heartbeat \
    -X POST \
    -H 'anthropic-version: 2026-10-21' \
    -H 'anthropic-beta: managed-agents-2026-04-01' \
    --aws-sigv4 "aws:amz:$AWS_REGION:aws-external-anthropic" \
    --user "$AWS_ACCESS_KEY_ID:$AWS_SECRET_ACCESS_KEY" \
    -H "x-amz-security-token: $AWS_SESSION_TOKEN" \
    -H "anthropic-workspace-id: $ANTHROPIC_AWS_WORKSPACE_ID"
```

## Example (Google Cloud, Anthropic managed)

```bash
curl https://claude.googleapis.com/v1/projects/$ANTHROPIC_GOOGLE_CLOUD_PROJECT/locations/global/workspaces/$ANTHROPIC_GOOGLE_CLOUD_WORKSPACE_ID/invoke/v1/environments/$ENVIRONMENT_ID/work/$WORK_ID/heartbeat \
    -X POST \
    -H 'Content-Length: 0' \
    -H 'anthropic-version: 2026-10-21' \
    -H 'anthropic-beta: managed-agents-2026-04-01' \
    -H "Authorization: Bearer $(gcloud auth application-default print-access-token)"
```