---
title: Redact a Memory Version (Amazon Bedrock)
url: https://platform.claude.com/docs/en/api/beta/bedrock/memory_stores/memory_versions/redact
---

# Redact a Memory Version (Amazon Bedrock)

**POST** `/anthropic/v1/memory_stores/{memory_store_id}/memory_versions/{memory_version_id}/redact`

Redact a Memory Version

## Path parameters

- `memory_store_id: string`

  The ID of the memory store that holds the version (`memstore_...`).

- `memory_version_id: string`

  The ID of the memory version to redact (`memver_...`).

## Headers

- `"anthropic-version": optional string`

  The version of the Claude API you want to use.

  Read more about versioning and our version history [here](https://platform.claude.com/docs/en/api/versioning?sdk=http).

- `"anthropic-beta": optional array of AnthropicBeta`

  This endpoint is in beta: requests must send `managed-agents-2026-04-01` in this header.

  - `string`

  - `"computer-use-2024-10-22"`

  - `"computer-use-2025-01-24"`

  - `"output-128k-2025-02-19"`

  - `"mcp-client-2025-04-04"`

  - `"mcp-client-2025-11-20"`

  - `"dev-full-thinking-2025-05-14"`

  - `"interleaved-thinking-2025-05-14"`

  - `"code-execution-2025-05-22"`

  - `"context-1m-2025-08-07"`

  - `"context-management-2025-06-27"`

  - `"model-context-window-exceeded-2025-08-26"`

  - `"fast-mode-2026-02-01"`

  - `"output-300k-2026-03-24"`

  - `"user-profiles-2026-03-24"`

  - `"user-profiles-2026-08-18"`

  - `"user-profiles-2026-09-04"`

  - `"advisor-tool-2026-03-01"`

  - `"managed-agents-2026-04-01"`

  - `"dreaming-2026-04-21"`

  - `"thinking-token-count-2026-05-13"`

  - `"server-side-fallback-2026-06-01"`

  - `"server-side-fallback-2026-07-01"`

  - `"fallback-credit-2026-06-01"`

  - `"fallback-credit-2026-07-01"`

  - `"agent-memory-2026-07-22"`

  - `"mid-conversation-tool-changes-2026-07-01"`

  - `"compact-2026-01-12"`

  - `"computer-use-2025-11-24"`

  - `"mcp-tunnels-2026-06-22"`

  - `"structured-outputs-2025-11-13"`

  - `"task-budgets-2026-03-13"`

  - `"thinking-display-updates-2026-08-18"`

  - `"mid-conversation-output-config-2026-07-01"`

  - `"thinking-binding-controls-2026-08-01"`

  - `"mid-conversation-system-clear-at-2026-08-21"`

  - `"compact-2026-09-04"`

  - `"inline-tools-2026-09-15"`

  - `"mcp-client-2026-09-15"`

  - `"ce-plugins-2026-09-01"`

  - `"spend-limit-reads-2026-09-26"`

  - `"telemetry-destinations-2026-08-11"`

  - `"webhooks-2026-10-07"`

  - `"admin-user-sign-out-2026-10-08"`

  - `"message-threads-2026-08-12"`

  - `"analytics-usage-cost-2026-08-24"`

  - `"experimental-claude-tag-2026-10-21"`

  - `"admin-ip-allowlist-2026-10-22"`

  - `"ce-claude-code-managed-settings-2026-10-06"`

  - `"ce-connectors-2026-09-16"`

  - `"ce-project-tags-2026-10-09"`

  - `"efs-2026-10-01"`

  - `"google-managed-data-controls-2026-09-01"`

  - `"mcp-client-2026-11-21"`

  - `"platform-efs-attestation-2026-11-05"`

  - `"resumption-2026-10-08"`

  - `"thinking-display-titles-2026-12-01"`

  - `"user-profiles-billing-2026-10-01"`

## Returns

- `BetaManagedAgentsBedrockMemoryVersion object`

  One entry in a memory's history on Amazon Bedrock, recording a single change and who made it.

  Every change to a memory adds one version, whether it came through the API or through a memory tool. Retrieving a redacted version succeeds, with `content`, `path`, `content_size_bytes`, and `content_sha256` set to `null`. Check `redacted_at` to find out whether a version was redacted.

  - `type: "memory_version"`

  - `id: string`

    Unique identifier for this version (a `memver_...` value).

    pattern: ^memver_(local_)?[0-9A-Za-z]{24}$

  - `content: string or null`

    The memory's UTF-8 text content as of this version. `null` when `view=basic`, when `operation` is `deleted`, or when redacted.

  - `content_sha256: string or null`

    Lowercase hex SHA-256 digest of `content` as of this version (64 characters). `null` when `operation` is `deleted` or when redacted.

  - `content_size_bytes: number or null`

    Size of `content` in bytes as of this version. `null` when `operation` is `deleted` or when redacted.

    format: int32

  - `created_at: string`

    When this version was written.

    format: date-time

  - `created_by: BetaManagedAgentsBedrockMemoryActor`

    Who made this change to the memory. Redacting the version doesn't change this field.

    - `BetaManagedAgentsBedrockSessionActor object`

      A write that an agent made through a memory tool.

      - `type: "session_actor"`

      - `session_id: string`

        ID of the session (`sesn_...`).

      - `session_thread_id: string`

        ID of the thread whose agent made the call (`sthr_...`).

        pattern: ^sthr_(local_)?01[1-9A-HJ-NP-Za-km-z]{22}$

      - `tool_use_id: string`

        The `id` of the call's `agent.tool_use` event (`sevt_...`).

        pattern: ^sevt_(local_)?01[1-9A-HJ-NP-Za-km-z]{22}$

    - `BetaManagedAgentsPersonActor object`

      A person who signed in through an identity provider.

      - `type: "person_actor"`

      - `issuer: string`

        The person's identity provider.

        maxLength: 512

      - `subject: string`

        The person's subject at that identity provider.

        maxLength: 1024

    - `BetaManagedAgentsRoleActor object`

      An IAM role.

      - `type: "role_actor"`

      - `arn: string`

        The IAM role's ARN.

        maxLength: 768

      - `role_id: string`

        The IAM role's unique ID.

        maxLength: 128

    - `BetaManagedAgentsIAMUserActor object`

      An IAM user.

      - `type: "iam_user_actor"`

      - `arn: string`

        The IAM user's ARN at the time of the request. Renaming the user changes its ARN and not its ID.

        maxLength: 768

      - `iam_user_id: string`

        The IAM user's unique ID.

        maxLength: 128

    - `BetaManagedAgentsRootUserActor object`

      The root user of an AWS account.

      - `type: "root_user_actor"`

      - `arn: string`

        The root user's ARN.

        maxLength: 768

  - `memory_id: string`

    The ID of the memory that this version belongs to (`mem_...`). It stays valid as a filter after the memory is deleted.

    pattern: ^mem_(local_)?[0-9A-Za-z]{24}$

  - `memory_store_id: string`

    ID of the memory store this version belongs to (a `memstore_...` value).

    pattern: ^memstore_(local_)?[0-9A-Za-z]{24}$

  - `operation: BetaManagedAgentsMemoryVersionOperation`

    The kind of change this version records: `created`, `modified`, or `deleted`.

    - `"created"`

      The memory was created. The first version in any memory's lineage.

    - `"modified"`

      The memory's `content`, `path`, or both were changed via update. Writes the agent makes through the filesystem mount also appear as `modified`.

    - `"deleted"`

      The memory was deleted. The `content`, `content_size_bytes`, and `content_sha256` fields are `null` on this version. The preceding version, while it is retained, records the deleted content's size and hash.

  - `path: string or null`

    The memory's path at the time of this write. `null` when redacted.

  - `redacted_at: string or null`

    When the version was redacted, or `null` if it hasn't been.

    format: date-time

  - `redacted_by: BetaManagedAgentsCallerIdentity or null`

    The caller that redacted this version, or `null` if it has not been redacted. Never a session: no memory tool redacts.

    - `BetaManagedAgentsPersonActor object`

      A person who signed in through an identity provider.

    - `BetaManagedAgentsRoleActor object`

      An IAM role.

    - `BetaManagedAgentsIAMUserActor object`

      An IAM user.

    - `BetaManagedAgentsRootUserActor object`

      The root user of an AWS account.

## Example

```bash
curl https://bedrock.$AWS_REGION.amazonaws.com/anthropic/v1/memory_stores/$MEMORY_STORE_ID/memory_versions/$MEMORY_VERSION_ID/redact \
    -X POST \
    -H 'anthropic-version: 2026-10-21' \
    -H 'anthropic-beta: managed-agents-2026-04-01' \
    --aws-sigv4 "aws:amz:$AWS_REGION:bedrock" \
    --user "$AWS_ACCESS_KEY_ID:$AWS_SECRET_ACCESS_KEY" \
    -H "x-amz-security-token: $AWS_SESSION_TOKEN"
```

### Response (200)

```json
{
  "id": "memver_011CZkZBJq5dWxk9fVLNcPht",
  "content": null,
  "content_sha256": "ba7936d94c84d948a2232088f78228f175df6a8353b2d5bc9228eee5794a0024",
  "content_size_bytes": 28,
  "created_at": "2026-03-15T10:00:00Z",
  "created_by": {
    "session_id": "sesn_011CZkZAtmR3yMPDzynEDxu7",
    "session_thread_id": "sthr_011CZkZVWa6oJjw1rgXZpnBt",
    "tool_use_id": "sevt_011CZkZHLu7fYzm1hXNPeRjv",
    "type": "session_actor"
  },
  "memory_id": "mem_011CZkZ9X2dpNyB6YbtxvB6e",
  "memory_store_id": "memstore_01Wf3kQ8tZxB2mVr7HcJ4aNd",
  "operation": "created",
  "path": "/preferences/formatting.md",
  "redacted_at": null,
  "redacted_by": null,
  "type": "memory_version"
}
```