---
title: Redact a Memory Version
url: https://platform.claude.com/docs/en/api/beta/memory_stores/memory_versions/redact
---

# Redact a Memory Version

See the [Amazon Bedrock version](/docs/en/api/http/beta/bedrock/memory_stores/memory_versions/redact.md) of this page.

**POST** `/v1/memory_stores/{memory_store_id}/memory_versions/{memory_version_id}/redact`

Redact a Memory Version

## Path parameters

- `memory_store_id: string`

  The ID of the memory store that holds the version (`memstore_...`).

- `memory_version_id: string`

  The ID of the memory version to redact (`memver_...`).

## Headers

- `"anthropic-version": optional string`

  The version of the Claude API you want to use.

  Read more about versioning and our version history [here](https://platform.claude.com/docs/en/api/versioning?sdk=http).

- `"anthropic-beta": optional array of AnthropicBeta`

  This endpoint is in beta: requests must send `agent-memory-2026-07-22` or `managed-agents-2026-04-01` in this header.

  - `string`

  - `"computer-use-2024-10-22"`

  - `"computer-use-2025-01-24"`

  - `"output-128k-2025-02-19"`

  - `"mcp-client-2025-04-04"`

  - `"mcp-client-2025-11-20"`

  - `"dev-full-thinking-2025-05-14"`

  - `"interleaved-thinking-2025-05-14"`

  - `"code-execution-2025-05-22"`

  - `"context-1m-2025-08-07"`

  - `"context-management-2025-06-27"`

  - `"model-context-window-exceeded-2025-08-26"`

  - `"fast-mode-2026-02-01"`

  - `"output-300k-2026-03-24"`

  - `"user-profiles-2026-03-24"`

  - `"user-profiles-2026-08-18"`

  - `"user-profiles-2026-09-04"`

  - `"advisor-tool-2026-03-01"`

  - `"managed-agents-2026-04-01"`

  - `"dreaming-2026-04-21"`

  - `"thinking-token-count-2026-05-13"`

  - `"server-side-fallback-2026-06-01"`

  - `"server-side-fallback-2026-07-01"`

  - `"fallback-credit-2026-06-01"`

  - `"fallback-credit-2026-07-01"`

  - `"agent-memory-2026-07-22"`

  - `"mid-conversation-tool-changes-2026-07-01"`

  - `"compact-2026-01-12"`

  - `"computer-use-2025-11-24"`

  - `"mcp-tunnels-2026-06-22"`

  - `"structured-outputs-2025-11-13"`

  - `"task-budgets-2026-03-13"`

  - `"thinking-display-updates-2026-08-18"`

  - `"mid-conversation-output-config-2026-07-01"`

  - `"thinking-binding-controls-2026-08-01"`

  - `"mid-conversation-system-clear-at-2026-08-21"`

  - `"compact-2026-09-04"`

  - `"inline-tools-2026-09-15"`

  - `"mcp-client-2026-09-15"`

  - `"ce-plugins-2026-09-01"`

  - `"spend-limit-reads-2026-09-26"`

  - `"telemetry-destinations-2026-08-11"`

  - `"webhooks-2026-10-07"`

  - `"admin-user-sign-out-2026-10-08"`

  - `"message-threads-2026-08-12"`

  - `"analytics-usage-cost-2026-08-24"`

  - `"experimental-claude-tag-2026-10-21"`

  - `"admin-ip-allowlist-2026-10-22"`

  - `"ce-claude-code-managed-settings-2026-10-06"`

  - `"ce-connectors-2026-09-16"`

  - `"ce-project-tags-2026-10-09"`

  - `"efs-2026-10-01"`

  - `"google-managed-data-controls-2026-09-01"`

  - `"mcp-client-2026-11-21"`

  - `"platform-efs-attestation-2026-11-05"`

  - `"resumption-2026-10-08"`

  - `"thinking-display-titles-2026-12-01"`

  - `"user-profiles-billing-2026-10-01"`

- `"anthropic-workspace-id": optional string`

  Optional header to select the Workspace for this request. The value is a Workspace ID (for example, `wrkspc_011CZkZaBF1tNoB5wlCeusgy`).

  Only needed for credentials that can act on more than one Workspace. A credential that belongs to a specific Workspace may omit it; if sent, it must match that Workspace.

## Returns

- `BetaManagedAgentsMemoryVersion object`

  One entry in a memory's history, recording a single change and who made it.

  Every change to a memory adds one version. Only redaction can change a version after that. Versions belong to the memory store and stay after the memory is deleted. Each version is retained for at least the version retention period after it was written, unless the store itself is deleted.

  Retrieving a redacted version succeeds, with `content`, `path`, `content_size_bytes`, and `content_sha256` set to `null`. Check `redacted_at` to find out whether a version was redacted.

  See the [memory guide](https://platform.claude.com/docs/en/managed-agents/memory?sdk=http#audit-memory-changes) to learn more about memory versions.

  - `type: "memory_version"`

  - `id: string`

    Unique identifier for this version (a `memver_...` value).

  - `created_at: string`

    When this version was written, in RFC 3339 format.

    format: date-time

  - `memory_id: string`

    The ID of the memory that this version belongs to (`mem_...`).

    The ID stays valid after the memory is deleted. Pass it as `memory_id` to [List Memory Versions](https://platform.claude.com/docs/en/api/beta/memory_stores/memory_versions/list?sdk=http) to get the memory's retained versions, including its `deleted` version while the lineage is retained.

  - `memory_store_id: string`

    ID of the memory store this version belongs to (a `memstore_...` value).

  - `operation: BetaManagedAgentsMemoryVersionOperation`

    The kind of mutation this version records: `created`, `modified`, or `deleted`.

    - `"created"`

      The memory was created. The first version in any memory's lineage.

    - `"modified"`

      The memory's `content`, `path`, or both were changed via update. Writes the agent makes through the filesystem mount also appear as `modified`.

    - `"deleted"`

      The memory was deleted. The `content`, `content_size_bytes`, and `content_sha256` fields are `null` on this version. The preceding version, while it is retained, records the deleted content's size and hash.

  - `content: optional string or null`

    The memory's UTF-8 text content as of this version. `null` when `view=basic`, when `operation` is `deleted`, or when `redacted_at` is set.

  - `content_sha256: optional string or null`

    Lowercase hex SHA-256 digest of `content` as of this version (64 characters). `null` when `redacted_at` is set or `operation` is `deleted`. Populated regardless of `view` otherwise.

  - `content_size_bytes: optional number or null`

    Size of `content` in bytes as of this version. `null` when `redacted_at` is set or `operation` is `deleted`. Populated regardless of `view` otherwise.

    format: int32

  - `created_by: optional BetaManagedAgentsActor`

    Who made this change to the memory, or `null` if the author wasn't recorded.

    Redacting the version doesn't change this field. A `session_actor` here is an agent that wrote through the store's mounted filesystem at `/mnt/memory/`. The version doesn't record the API key that created that session. So the author in `created_by` is who made the change, not who is ultimately responsible for it.

    You can [retrieve the session](https://platform.claude.com/docs/en/api/beta/sessions/retrieve?sdk=http) to learn more about where the change came from.

    - `BetaManagedAgentsSessionActor object`

      An agent acting during a session, for example through the session's mounted filesystem. It names the session itself, not the user or API key that started the session.

      - `type: "session_actor"`

      - `session_id: string`

        ID of the session (a `sesn_...` value). Look up the session via [Retrieve a session](https://platform.claude.com/docs/en/api/beta/sessions/retrieve?sdk=http) for further provenance.

        minLength: 1

    - `BetaManagedAgentsAPIActor object`

      A direct caller of the public API, identified by the API key that authenticated the request.

      - `type: "api_actor"`

      - `api_key_id: string`

        ID of the API key (an `apikey_...` value). This identifies the key, not the secret.

        minLength: 1

    - `BetaManagedAgentsUserActor object`

      A human user, for example acting through the Anthropic Console.

      - `type: "user_actor"`

      - `user_id: string`

        ID of the user (a `user_...` value).

        minLength: 1

    - `BetaManagedAgentsServiceAccountActor object`

      A workload authenticated as a service account, for example via Workload Identity Federation.

      - `type: "service_account_actor"`

      - `service_account_id: string`

        ID of the service account (a `svac_...` value).

        minLength: 1

  - `path: optional string or null`

    The memory's path at the time of this write. `null` if and only if `redacted_at` is set.

  - `redacted_at: optional string or null`

    When the version was redacted, in RFC 3339, or `null` if it hasn't been.

    When set, `content`, `path`, `content_size_bytes`, and `content_sha256` are `null`.

    See the [memory guide](https://platform.claude.com/docs/en/managed-agents/memory?sdk=http#redact-a-version) to learn more about redaction.

    format: date-time

  - `redacted_by: optional BetaManagedAgentsActor`

    Who redacted this version, or `null` if it has not been redacted. In practice always an `api_actor`, `user_actor`, or `service_account_actor` (agents do not have a redact capability).

## Example

```bash
curl https://api.anthropic.com/v1/memory_stores/$MEMORY_STORE_ID/memory_versions/$MEMORY_VERSION_ID/redact \
    -X POST \
    -H 'Content-Length: 0' \
    -H 'anthropic-version: 2026-10-21' \
    -H 'anthropic-beta: agent-memory-2026-07-22' \
    -H "Authorization: Bearer $ANTHROPIC_API_KEY"
```

### Response (200)

```json
{
  "id": "id",
  "created_at": "2019-12-27T18:11:19.117Z",
  "memory_id": "memory_id",
  "memory_store_id": "memory_store_id",
  "operation": "created",
  "type": "memory_version",
  "content": "content",
  "content_sha256": "content_sha256",
  "content_size_bytes": 0,
  "created_by": {
    "session_id": "x",
    "type": "session_actor"
  },
  "path": "path",
  "redacted_at": "2019-12-27T18:11:19.117Z",
  "redacted_by": {
    "session_id": "x",
    "type": "session_actor"
  }
}
```

## Example (Claude Platform on AWS)

```bash
curl https://aws-external-anthropic.$AWS_REGION.api.aws/v1/memory_stores/$MEMORY_STORE_ID/memory_versions/$MEMORY_VERSION_ID/redact \
    -X POST \
    -H 'anthropic-version: 2026-10-21' \
    -H 'anthropic-beta: agent-memory-2026-07-22' \
    --aws-sigv4 "aws:amz:$AWS_REGION:aws-external-anthropic" \
    --user "$AWS_ACCESS_KEY_ID:$AWS_SECRET_ACCESS_KEY" \
    -H "x-amz-security-token: $AWS_SESSION_TOKEN" \
    -H "anthropic-workspace-id: $ANTHROPIC_AWS_WORKSPACE_ID"
```

## Example (Google Cloud, Anthropic managed)

```bash
curl https://claude.googleapis.com/v1/projects/$ANTHROPIC_GOOGLE_CLOUD_PROJECT/locations/global/workspaces/$ANTHROPIC_GOOGLE_CLOUD_WORKSPACE_ID/invoke/v1/memory_stores/$MEMORY_STORE_ID/memory_versions/$MEMORY_VERSION_ID/redact \
    -X POST \
    -H 'Content-Length: 0' \
    -H 'anthropic-version: 2026-10-21' \
    -H 'anthropic-beta: agent-memory-2026-07-22' \
    -H "Authorization: Bearer $(gcloud auth application-default print-access-token)"
```