---
title: Regenerate Organization Webhook Endpoint Signing Secret
url: https://platform.claude.com/docs/en/api/beta/organization/webhooks/regenerate_signing_secret
---

# Regenerate Organization Webhook Endpoint Signing Secret

**POST** `/v1/organizations/webhooks/{webhook_endpoint_id}/regenerate_signing_secret`

Replace an organization webhook endpoint's signing secret. The old secret stops
working immediately. The new secret is returned only in this response.

Every request must include the beta header `anthropic-beta: webhooks-2026-10-07`. A request without it returns `404`, exactly as if this API did not exist. Anthropic turns organization webhook endpoints on for each organization; until yours is on, requests also return `404`. Organization webhook endpoints are in beta and are not available to organizations with HIPAA readiness enabled.

## Path parameters

- `webhook_endpoint_id: string`

  ID of the webhook endpoint.

  maxLength: 2048

## Headers

- `"anthropic-version": optional string`

  The version of the Claude API you want to use.

  Read more about versioning and our version history [here](https://platform.claude.com/docs/en/api/versioning?sdk=http).

- `"anthropic-beta": array of AnthropicBeta`

  This endpoint is in beta: requests must send `webhooks-2026-10-07` in this header.

  - `string`

  - `"computer-use-2024-10-22"`

  - `"computer-use-2025-01-24"`

  - `"output-128k-2025-02-19"`

  - `"mcp-client-2025-04-04"`

  - `"mcp-client-2025-11-20"`

  - `"dev-full-thinking-2025-05-14"`

  - `"interleaved-thinking-2025-05-14"`

  - `"code-execution-2025-05-22"`

  - `"context-1m-2025-08-07"`

  - `"context-management-2025-06-27"`

  - `"model-context-window-exceeded-2025-08-26"`

  - `"fast-mode-2026-02-01"`

  - `"output-300k-2026-03-24"`

  - `"user-profiles-2026-03-24"`

  - `"user-profiles-2026-08-18"`

  - `"user-profiles-2026-09-04"`

  - `"advisor-tool-2026-03-01"`

  - `"managed-agents-2026-04-01"`

  - `"dreaming-2026-04-21"`

  - `"thinking-token-count-2026-05-13"`

  - `"server-side-fallback-2026-06-01"`

  - `"server-side-fallback-2026-07-01"`

  - `"fallback-credit-2026-06-01"`

  - `"fallback-credit-2026-07-01"`

  - `"agent-memory-2026-07-22"`

  - `"mid-conversation-tool-changes-2026-07-01"`

  - `"compact-2026-01-12"`

  - `"computer-use-2025-11-24"`

  - `"mcp-tunnels-2026-06-22"`

  - `"structured-outputs-2025-11-13"`

  - `"task-budgets-2026-03-13"`

  - `"thinking-display-updates-2026-08-18"`

  - `"mid-conversation-output-config-2026-07-01"`

  - `"thinking-binding-controls-2026-08-01"`

  - `"mid-conversation-system-clear-at-2026-08-21"`

  - `"compact-2026-09-04"`

  - `"inline-tools-2026-09-15"`

  - `"mcp-client-2026-09-15"`

  - `"ce-plugins-2026-09-01"`

  - `"spend-limit-reads-2026-09-26"`

  - `"telemetry-destinations-2026-08-11"`

  - `"webhooks-2026-10-07"`

  - `"admin-user-sign-out-2026-10-08"`

  - `"message-threads-2026-08-12"`

  - `"analytics-usage-cost-2026-08-24"`

  - `"experimental-claude-tag-2026-10-21"`

  - `"admin-ip-allowlist-2026-10-22"`

  - `"ce-claude-code-managed-settings-2026-10-06"`

  - `"ce-connectors-2026-09-16"`

  - `"ce-project-tags-2026-10-09"`

  - `"efs-2026-10-01"`

  - `"google-managed-data-controls-2026-09-01"`

  - `"mcp-client-2026-11-21"`

  - `"platform-efs-attestation-2026-11-05"`

  - `"resumption-2026-10-08"`

  - `"thinking-display-titles-2026-12-01"`

  - `"user-profiles-billing-2026-10-01"`

## Returns

- `BetaOrganizationWebhookEndpointSigningSecret object`

  An organization webhook endpoint's new signing secret.

  - `signing_secret: string`

    The new signing secret. Deliveries are signed with it from now on, and no other response returns it.

## Errors

Any method can also return the general [HTTP errors](https://platform.claude.com/docs/en/api/errors?sdk=http).

Each code below is the value of `error.details.error_code` in the response body.

- `sandbox_egress_restricted` (HTTP status 403)

  The request came from a Claude sandbox with restricted network access, which is not allowed to make this request. Send it from outside the sandbox, or from a sandbox with unrestricted network access.

## Example

```bash
curl https://api.anthropic.com/v1/organizations/webhooks/$WEBHOOK_ENDPOINT_ID/regenerate_signing_secret \
    -X POST \
    -H 'Content-Length: 0' \
    -H 'anthropic-version: 2026-10-21' \
    -H 'anthropic-beta: webhooks-2026-10-07' \
    -H "Authorization: Bearer $ANTHROPIC_API_KEY"
```

### Response (200)

```json
{
  "signing_secret": "signing_secret"
}
```