---
title: Remove a Telemetry Destination Workspace
url: https://platform.claude.com/docs/en/api/beta/organization/telemetry_destinations/workspaces/remove
---

# Remove a Telemetry Destination Workspace

**DELETE** `/v1/organizations/telemetry_destinations/{destination_id}/workspaces/{workspace_id}`

Remove one workspace from a destination's workspace list.

Under `include` the workspace's spans stop going to the destination. Under `exclude` they start. An archived workspace can be removed too.

The API returns 404 when the workspace isn't on the list. A destination whose `workspaces.type` is `all` doesn't have a list, so the API returns 400.

See the [OpenTelemetry export guide](https://platform.claude.com/docs/en/manage-claude/opentelemetry/api?sdk=http#choose-workspaces-for-a-destination) to learn more about choosing the workspaces of a destination.

## Path parameters

- `destination_id: string`

  ID of the destination (`tdst_...`).

- `workspace_id: string`

  ID of the workspace to remove (`wrkspc_...`).

## Headers

- `"anthropic-version": optional string`

  The version of the Claude API you want to use.

  Read more about versioning and our version history [here](https://platform.claude.com/docs/en/api/versioning?sdk=http).

- `"anthropic-beta": optional array of AnthropicBeta`

  Optional header to specify the beta version(s) you want to use.

  - `string`

  - `"computer-use-2024-10-22"`

  - `"computer-use-2025-01-24"`

  - `"output-128k-2025-02-19"`

  - `"mcp-client-2025-04-04"`

  - `"mcp-client-2025-11-20"`

  - `"dev-full-thinking-2025-05-14"`

  - `"interleaved-thinking-2025-05-14"`

  - `"code-execution-2025-05-22"`

  - `"context-1m-2025-08-07"`

  - `"context-management-2025-06-27"`

  - `"model-context-window-exceeded-2025-08-26"`

  - `"fast-mode-2026-02-01"`

  - `"output-300k-2026-03-24"`

  - `"user-profiles-2026-03-24"`

  - `"user-profiles-2026-08-18"`

  - `"user-profiles-2026-09-04"`

  - `"advisor-tool-2026-03-01"`

  - `"managed-agents-2026-04-01"`

  - `"dreaming-2026-04-21"`

  - `"thinking-token-count-2026-05-13"`

  - `"server-side-fallback-2026-06-01"`

  - `"server-side-fallback-2026-07-01"`

  - `"fallback-credit-2026-06-01"`

  - `"fallback-credit-2026-07-01"`

  - `"agent-memory-2026-07-22"`

  - `"mid-conversation-tool-changes-2026-07-01"`

  - `"compact-2026-01-12"`

  - `"computer-use-2025-11-24"`

  - `"mcp-tunnels-2026-06-22"`

  - `"structured-outputs-2025-11-13"`

  - `"task-budgets-2026-03-13"`

  - `"thinking-display-updates-2026-08-18"`

  - `"mid-conversation-output-config-2026-07-01"`

  - `"thinking-binding-controls-2026-08-01"`

  - `"mid-conversation-system-clear-at-2026-08-21"`

  - `"compact-2026-09-04"`

  - `"inline-tools-2026-09-15"`

  - `"mcp-client-2026-09-15"`

  - `"ce-plugins-2026-09-01"`

  - `"spend-limit-reads-2026-09-26"`

  - `"telemetry-destinations-2026-08-11"`

  - `"webhooks-2026-10-07"`

  - `"admin-user-sign-out-2026-10-08"`

  - `"message-threads-2026-08-12"`

  - `"analytics-usage-cost-2026-08-24"`

  - `"experimental-claude-tag-2026-10-21"`

  - `"admin-ip-allowlist-2026-10-22"`

  - `"ce-claude-code-managed-settings-2026-10-06"`

  - `"ce-connectors-2026-09-16"`

  - `"ce-project-tags-2026-10-09"`

  - `"efs-2026-10-01"`

  - `"google-managed-data-controls-2026-09-01"`

  - `"mcp-client-2026-11-21"`

  - `"platform-efs-attestation-2026-11-05"`

  - `"resumption-2026-10-08"`

  - `"thinking-display-titles-2026-12-01"`

  - `"user-profiles-billing-2026-10-01"`

## Returns

- `BetaDeletedTelemetryDestinationWorkspace object`

  Confirmation that a workspace was removed from a destination's list.

  - `type: "telemetry_destination_workspace_deleted"`

  - `telemetry_destination_id: string`

    ID of the telemetry destination (`tdst_...`).

  - `workspace_id: string`

    ID of the workspace that was removed (`wrkspc_...`).

## Example

```bash
curl https://api.anthropic.com/v1/organizations/telemetry_destinations/$DESTINATION_ID/workspaces/$WORKSPACE_ID \
    -X DELETE \
    -H 'anthropic-version: 2026-10-21' \
    -H "Authorization: Bearer $ANTHROPIC_API_KEY"
```

### Response (200)

```json
{
  "telemetry_destination_id": "telemetry_destination_id",
  "type": "telemetry_destination_workspace_deleted",
  "workspace_id": "workspace_id"
}
```

## Example (Claude Platform on AWS)

```bash
curl https://aws-external-anthropic.$AWS_REGION.api.aws/v1/organizations/telemetry_destinations/$DESTINATION_ID/workspaces/$WORKSPACE_ID \
    -X DELETE \
    -H 'anthropic-version: 2026-10-21' \
    --aws-sigv4 "aws:amz:$AWS_REGION:aws-external-anthropic" \
    --user "$AWS_ACCESS_KEY_ID:$AWS_SECRET_ACCESS_KEY" \
    -H "x-amz-security-token: $AWS_SESSION_TOKEN" \
    -H "anthropic-workspace-id: $ANTHROPIC_AWS_WORKSPACE_ID"
```

## Example (Google Cloud, Anthropic managed)

```bash
curl https://claude.googleapis.com/v1/projects/$ANTHROPIC_GOOGLE_CLOUD_PROJECT/locations/global/claudeOrganization/invoke/v1/organizations/telemetry_destinations/$DESTINATION_ID/workspaces/$WORKSPACE_ID \
    -X DELETE \
    -H 'anthropic-version: 2026-10-21' \
    -H "Authorization: Bearer $(gcloud auth application-default print-access-token)"
```