---
title: Remove Federation Rule Workspace
url: https://platform.claude.com/docs/en/api/beta/organization/federation/rules/workspaces/remove
---

# Remove Federation Rule Workspace

**DELETE** `/v1/organizations/federation_rules/{federation_rule_id}/workspaces/{workspace_id}`

**Requires an OAuth access token with the `org:admin` scope**, from `ant auth login --scope org:admin` or a workload identity federation rule; Admin API keys are not accepted. See [Manage WIF with the Admin API](https://platform.claude.com/docs/en/manage-claude/wif-admin-api?sdk=http).

Disable a federation rule for a workspace.

Idempotent; succeeds even if the enablement was already removed. With an
OAuth token, you can manage rules whose `oauth_scope` is
`workspace:developer` or `workspace:inference`. For other scopes, you may
need a Console session. See [Permissions and
constraints](https://platform.claude.com/docs/en/manage-claude/wif-admin-api?sdk=http#permissions-and-constraints).

## Path parameters

- `federation_rule_id: string`

  ID of the federation rule.

- `workspace_id: string`

  ID of the workspace to disable for.

## Headers

- `"anthropic-version": optional string`

  The version of the Claude API you want to use.

  Read more about versioning and our version history [here](https://platform.claude.com/docs/en/api/versioning?sdk=http).

- `"anthropic-beta": optional array of AnthropicBeta`

  Optional header to specify the beta version(s) you want to use.

  - `string`

  - `"computer-use-2024-10-22"`

  - `"computer-use-2025-01-24"`

  - `"output-128k-2025-02-19"`

  - `"mcp-client-2025-04-04"`

  - `"mcp-client-2025-11-20"`

  - `"dev-full-thinking-2025-05-14"`

  - `"interleaved-thinking-2025-05-14"`

  - `"code-execution-2025-05-22"`

  - `"context-1m-2025-08-07"`

  - `"context-management-2025-06-27"`

  - `"model-context-window-exceeded-2025-08-26"`

  - `"fast-mode-2026-02-01"`

  - `"output-300k-2026-03-24"`

  - `"user-profiles-2026-03-24"`

  - `"user-profiles-2026-08-18"`

  - `"user-profiles-2026-09-04"`

  - `"advisor-tool-2026-03-01"`

  - `"managed-agents-2026-04-01"`

  - `"dreaming-2026-04-21"`

  - `"thinking-token-count-2026-05-13"`

  - `"server-side-fallback-2026-06-01"`

  - `"server-side-fallback-2026-07-01"`

  - `"fallback-credit-2026-06-01"`

  - `"fallback-credit-2026-07-01"`

  - `"agent-memory-2026-07-22"`

  - `"mid-conversation-tool-changes-2026-07-01"`

  - `"compact-2026-01-12"`

  - `"computer-use-2025-11-24"`

  - `"mcp-tunnels-2026-06-22"`

  - `"structured-outputs-2025-11-13"`

  - `"task-budgets-2026-03-13"`

  - `"thinking-display-updates-2026-08-18"`

  - `"mid-conversation-output-config-2026-07-01"`

  - `"thinking-binding-controls-2026-08-01"`

  - `"mid-conversation-system-clear-at-2026-08-21"`

  - `"compact-2026-09-04"`

  - `"inline-tools-2026-09-15"`

  - `"mcp-client-2026-09-15"`

  - `"ce-plugins-2026-09-01"`

  - `"spend-limit-reads-2026-09-26"`

  - `"telemetry-destinations-2026-08-11"`

  - `"webhooks-2026-10-07"`

  - `"admin-user-sign-out-2026-10-08"`

  - `"message-threads-2026-08-12"`

  - `"analytics-usage-cost-2026-08-24"`

  - `"experimental-claude-tag-2026-10-21"`

  - `"admin-ip-allowlist-2026-10-22"`

  - `"ce-claude-code-managed-settings-2026-10-06"`

  - `"ce-connectors-2026-09-16"`

  - `"ce-project-tags-2026-10-09"`

  - `"efs-2026-10-01"`

  - `"google-managed-data-controls-2026-09-01"`

  - `"mcp-client-2026-11-21"`

  - `"platform-efs-attestation-2026-11-05"`

  - `"resumption-2026-10-08"`

  - `"thinking-display-titles-2026-12-01"`

  - `"user-profiles-billing-2026-10-01"`

## Returns

- `type: "federation_rule_workspace_deleted"`

  default: federation_rule_workspace_deleted

- `federation_rule_id: string`

  Tagged ID of the federation rule.

- `workspace_id: string`

  Tagged ID of the workspace named in the delete request. Removal is idempotent.

## Errors

Any method can also return the general [HTTP errors](https://platform.claude.com/docs/en/api/errors?sdk=http).

Each code below is the value of `error.details.error_code` in the response body.

- `sandbox_egress_restricted` (HTTP status 403)

  The request came from a Claude sandbox with restricted network access, which is not allowed to make this request. Send it from outside the sandbox, or from a sandbox with unrestricted network access.

## Example

```bash
curl https://api.anthropic.com/v1/organizations/federation_rules/$FEDERATION_RULE_ID/workspaces/$WORKSPACE_ID \
    -X DELETE \
    -H 'anthropic-version: 2026-10-21' \
    -H "Authorization: Bearer $ANTHROPIC_API_KEY"
```

### Response (200)

```json
{
  "federation_rule_id": "federation_rule_id",
  "type": "federation_rule_workspace_deleted",
  "workspace_id": "workspace_id"
}
```