---
title: Remove Plugin Installation Setting
url: https://platform.claude.com/docs/en/api/beta/organization/plugins/installation_settings/remove
---

# Remove Plugin Installation Setting

**DELETE** `/v1/organizations/plugins/{plugin_id}/installation_settings/{target}`

Remove an organization-owned Plugin's own installation setting for the whole
organization or for one RBAC Group.

Removing the `organization` target returns the Plugin to its marketplace's default
installation setting and leaves the groups' settings in place. Removing a group's
setting makes the group's members fall back to the Plugin's organization-wide setting
or to the settings of their other groups.

A target that holds no setting of its own returns 404 (a Plugin that already inherits
its marketplace's default holds no `organization` setting), and so does a member-owned
Plugin.

A removal counts as one of the Plugin's installation-setting writes: send all of those
writes one at a time. If several arrive for the same Plugin at the same time, the server
handles them one after another and can answer some of them with `503` and
`x-should-retry: true` instead of applying them; wait a second or two and send the
removal again. A `404` on the repeat means the setting is already gone.

**Accepted credentials:** an Admin API key with the `write:plugins` scope.

**Rate limit:** 60 requests per minute per organization, shared by all Plugins API requests that create, change, or delete something.

The `anthropic-beta: ce-plugins-2026-09-01` header is accepted but not required. A request without it must send `anthropic-version`. The Plugins API is available to Claude Enterprise organizations only. It is not available to Claude Platform (Claude Console) organizations, or to organizations with HIPAA readiness enabled.

## Path parameters

- `plugin_id: string`

  ID of the Plugin (prefixed `plugin_`).

- `target: string`

  The target whose own setting is removed: the literal `organization` for the Plugin's organization-wide setting, or an RBAC Group's ID (prefixed `rbac_group_`) for that group's own setting. Removing the `organization` setting returns the Plugin to its marketplace's default.

## Headers

- `"anthropic-version": optional string`

  The version of the Claude API you want to use.

  Read more about versioning and our version history [here](https://platform.claude.com/docs/en/api/versioning?sdk=http).

- `"anthropic-beta": optional array of AnthropicBeta`

  Optional header to specify the beta version(s) you want to use.

  - `string`

  - `"computer-use-2024-10-22"`

  - `"computer-use-2025-01-24"`

  - `"output-128k-2025-02-19"`

  - `"mcp-client-2025-04-04"`

  - `"mcp-client-2025-11-20"`

  - `"dev-full-thinking-2025-05-14"`

  - `"interleaved-thinking-2025-05-14"`

  - `"code-execution-2025-05-22"`

  - `"context-1m-2025-08-07"`

  - `"context-management-2025-06-27"`

  - `"model-context-window-exceeded-2025-08-26"`

  - `"fast-mode-2026-02-01"`

  - `"output-300k-2026-03-24"`

  - `"user-profiles-2026-03-24"`

  - `"user-profiles-2026-08-18"`

  - `"user-profiles-2026-09-04"`

  - `"advisor-tool-2026-03-01"`

  - `"managed-agents-2026-04-01"`

  - `"dreaming-2026-04-21"`

  - `"thinking-token-count-2026-05-13"`

  - `"server-side-fallback-2026-06-01"`

  - `"server-side-fallback-2026-07-01"`

  - `"fallback-credit-2026-06-01"`

  - `"fallback-credit-2026-07-01"`

  - `"agent-memory-2026-07-22"`

  - `"mid-conversation-tool-changes-2026-07-01"`

  - `"compact-2026-01-12"`

  - `"computer-use-2025-11-24"`

  - `"mcp-tunnels-2026-06-22"`

  - `"structured-outputs-2025-11-13"`

  - `"task-budgets-2026-03-13"`

  - `"thinking-display-updates-2026-08-18"`

  - `"mid-conversation-output-config-2026-07-01"`

  - `"thinking-binding-controls-2026-08-01"`

  - `"mid-conversation-system-clear-at-2026-08-21"`

  - `"compact-2026-09-04"`

  - `"inline-tools-2026-09-15"`

  - `"mcp-client-2026-09-15"`

  - `"ce-plugins-2026-09-01"`

  - `"spend-limit-reads-2026-09-26"`

  - `"telemetry-destinations-2026-08-11"`

  - `"webhooks-2026-10-07"`

  - `"admin-user-sign-out-2026-10-08"`

  - `"message-threads-2026-08-12"`

  - `"analytics-usage-cost-2026-08-24"`

  - `"experimental-claude-tag-2026-10-21"`

  - `"admin-ip-allowlist-2026-10-22"`

  - `"ce-claude-code-managed-settings-2026-10-06"`

  - `"ce-connectors-2026-09-16"`

  - `"ce-project-tags-2026-10-09"`

  - `"efs-2026-10-01"`

  - `"google-managed-data-controls-2026-09-01"`

  - `"mcp-client-2026-11-21"`

  - `"platform-efs-attestation-2026-11-05"`

  - `"resumption-2026-10-08"`

  - `"thinking-display-titles-2026-12-01"`

  - `"user-profiles-billing-2026-10-01"`

## Returns

- `BetaDeletedPluginInstallationSetting object`

  Confirmation that one target's installation setting was removed, naming
  the Plugin and the target in place of an ID.

  - `type: "plugin_installation_setting_deleted"`

    Always `plugin_installation_setting_deleted`.

    default: plugin_installation_setting_deleted

  - `plugin_id: string`

    The Plugin's ID.

  - `target: BetaPluginInstallationTarget`

    Whose setting was removed.

    - `BetaPluginTargetOrganization object`

      - `type: "organization"`

        Every member of the organization.

        default: organization

    - `BetaPluginTargetRBACGroup object`

      - `type: "rbac_group"`

        An RBAC Group.

        default: rbac_group

      - `rbac_group_id: string`

        The RBAC Group's ID.

## Errors

Any method can also return the general [HTTP errors](https://platform.claude.com/docs/en/api/errors?sdk=http).

Each code below is the value of `error.details.error_code` in the response body.

- `sandbox_egress_restricted` (HTTP status 403)

  The request came from a Claude sandbox with restricted network access, which is not allowed to make this request. Send it from outside the sandbox, or from a sandbox with unrestricted network access.

## Example

```bash
curl https://api.anthropic.com/v1/organizations/plugins/$PLUGIN_ID/installation_settings/$TARGET \
    -X DELETE \
    -H 'anthropic-version: 2026-10-21' \
    -H "Authorization: Bearer $ANTHROPIC_API_KEY"
```

### Response (200)

```json
{
  "plugin_id": "plugin_01JyHfbRkZvD1gW7oTqXc3Ne",
  "target": {
    "type": "organization"
  },
  "type": "plugin_installation_setting_deleted"
}
```