---
title: Remove RBAC Group Member
url: https://platform.claude.com/docs/en/api/beta/organization/rbac_groups/members/remove
---

# Remove RBAC Group Member

**DELETE** `/v1/organizations/rbac_groups/{rbac_group_id}/members/{user_id}`

Remove a User from an RBAC Group. Membership of groups provisioned by an identity provider (source type `"scim"`) cannot be modified via the API.

The RBAC Groups API is available to Claude Enterprise organizations only.

## Path parameters

- `rbac_group_id: string`

  ID of the RBAC Group.

- `user_id: string`

  ID of the User.

## Headers

- `"anthropic-version": optional string`

  The version of the Claude API you want to use.

  Read more about versioning and our version history [here](https://platform.claude.com/docs/en/api/versioning?sdk=http).

## Returns

- `BetaDeletedRBACGroupMember object`

  - `type: "rbac_group_member_deleted"`

    Deleted object type. For RBAC Group Members, this is always `"rbac_group_member_deleted"`.

    default: rbac_group_member_deleted

  - `rbac_group_id: string`

    ID of the RBAC Group.

  - `user_id: string`

    ID of the User.

## Errors

Any method can also return the general [HTTP errors](https://platform.claude.com/docs/en/api/errors?sdk=http).

Each code below is the value of `error.details.error_code` in the response body.

- `rbac_group_grants_owner_access` (HTTP status 400)

  A role attached to an RBAC Group in the request grants owner access, so this API does not add members to that group (directly or through an invite), remove its members, or delete it. Make the change in the organization's admin settings in Claude.

- `rbac_group_owner_access_unconfirmed` (HTTP status 400)

  The API could not finish checking whether an RBAC Group in the request grants owner access, so it made no change. Retrying the same request will not help. Make the change in the organization's admin settings in Claude.

- `sandbox_egress_restricted` (HTTP status 403)

  The request came from a Claude sandbox with restricted network access, which is not allowed to make this request. Send it from outside the sandbox, or from a sandbox with unrestricted network access.

## Example

```bash
curl https://api.anthropic.com/v1/organizations/rbac_groups/$RBAC_GROUP_ID/members/$USER_ID \
    -X DELETE \
    -H 'anthropic-version: 2026-10-21' \
    -H "Authorization: Bearer $ANTHROPIC_API_KEY"
```

### Response (200)

```json
{
  "rbac_group_id": "rbac_group_012rppKaSVsmTo6NqRDXQXNF",
  "type": "rbac_group_member_deleted",
  "user_id": "user_01WxYzAbCdEfGhJkMnPqRsTu"
}
```