---
title: Remove Slack Channel
url: https://platform.claude.com/docs/en/api/beta/organization/claude_tag/slack_channels/delete
---

# Remove Slack Channel

**DELETE** `/v1/organizations/claude_tag/slack_channels/{id}`

Remove a Slack channel from Claude Tag. This deletes the channel's stored settings and its Bundle Targets at once, and then, in the background, the channel's sessions and their transcripts, its memory, its routines and the artifacts published from it. None of it can be restored. The channel in Slack and its messages are unchanged. The request is refused with 400 and `error.details.error_code` `slack_channel_enabled` while `enabled` resolves to `true` for the channel, as a read with `include_inherited=true` returns it: set `enabled` to `false` on the channel first. This guards against removing a channel in use by mistake; it is not a way to keep Claude out, because the removal deletes the channel's own `enabled: false` with its other settings, after which the channel inherits again and Claude's next use of it can set it up anew with a new identifier. The identifier returns 404 as soon as the request returns, so a repeated removal returns 404. A group direct message returns 400, and so does a channel that holds configuration this API does not manage.

## Path parameters

- `id: string`

  The channel's identifier, starting with `slch_`.

## Headers

- `"anthropic-version": optional string`

  The version of the Claude API you want to use.

  Read more about versioning and our version history [here](https://platform.claude.com/docs/en/api/versioning?sdk=http).

- `"anthropic-beta": optional array of AnthropicBeta`

  This endpoint is in beta: requests must send `experimental-claude-tag-2026-10-21` in this header.

  - `string`

  - `"computer-use-2024-10-22"`

  - `"computer-use-2025-01-24"`

  - `"output-128k-2025-02-19"`

  - `"mcp-client-2025-04-04"`

  - `"mcp-client-2025-11-20"`

  - `"dev-full-thinking-2025-05-14"`

  - `"interleaved-thinking-2025-05-14"`

  - `"code-execution-2025-05-22"`

  - `"context-1m-2025-08-07"`

  - `"context-management-2025-06-27"`

  - `"model-context-window-exceeded-2025-08-26"`

  - `"fast-mode-2026-02-01"`

  - `"output-300k-2026-03-24"`

  - `"user-profiles-2026-03-24"`

  - `"user-profiles-2026-08-18"`

  - `"user-profiles-2026-09-04"`

  - `"advisor-tool-2026-03-01"`

  - `"managed-agents-2026-04-01"`

  - `"dreaming-2026-04-21"`

  - `"thinking-token-count-2026-05-13"`

  - `"server-side-fallback-2026-06-01"`

  - `"server-side-fallback-2026-07-01"`

  - `"fallback-credit-2026-06-01"`

  - `"fallback-credit-2026-07-01"`

  - `"agent-memory-2026-07-22"`

  - `"mid-conversation-tool-changes-2026-07-01"`

  - `"compact-2026-01-12"`

  - `"computer-use-2025-11-24"`

  - `"mcp-tunnels-2026-06-22"`

  - `"structured-outputs-2025-11-13"`

  - `"task-budgets-2026-03-13"`

  - `"thinking-display-updates-2026-08-18"`

  - `"mid-conversation-output-config-2026-07-01"`

  - `"thinking-binding-controls-2026-08-01"`

  - `"mid-conversation-system-clear-at-2026-08-21"`

  - `"compact-2026-09-04"`

  - `"inline-tools-2026-09-15"`

  - `"mcp-client-2026-09-15"`

  - `"ce-plugins-2026-09-01"`

  - `"spend-limit-reads-2026-09-26"`

  - `"telemetry-destinations-2026-08-11"`

  - `"webhooks-2026-10-07"`

  - `"admin-user-sign-out-2026-10-08"`

  - `"message-threads-2026-08-12"`

  - `"analytics-usage-cost-2026-08-24"`

  - `"experimental-claude-tag-2026-10-21"`

  - `"admin-ip-allowlist-2026-10-22"`

  - `"ce-claude-code-managed-settings-2026-10-06"`

  - `"ce-connectors-2026-09-16"`

  - `"ce-project-tags-2026-10-09"`

  - `"efs-2026-10-01"`

  - `"google-managed-data-controls-2026-09-01"`

  - `"mcp-client-2026-11-21"`

  - `"platform-efs-attestation-2026-11-05"`

  - `"resumption-2026-10-08"`

  - `"thinking-display-titles-2026-12-01"`

  - `"user-profiles-billing-2026-10-01"`

## Returns

- `BetaClaudeTagDeletedSlackChannel object`

  Confirms that a Slack channel was removed from Claude Tag.

  - `type: "slack_channel_deleted"`

  - `slack_channel_id: string`

    The removed channel's identifier, starting with `slch_`.

  - `id: string`

    **Deprecated**: Use `slack_channel_id` instead. It always has the same value as `id`.

    The removed channel's identifier.

## Errors

Any method can also return the general [HTTP errors](https://platform.claude.com/docs/en/api/errors?sdk=http).

Each code below is the value of `error.details.error_code` in the response body.

- `api_key_scope_missing` (HTTP status 403)

  The API key lacks the scope the request needs: `read:claude_tag` for a read, `write:claude_tag` for a change.

- `claude_tag_writes_not_enabled` (HTTP status 403)

  Changes through the Claude Tag API are not enabled for the organization.

- `compliance_configuration_restricted` (HTTP status 403)

  The organization's compliance configuration does not let Claude Tag store anything new.

- `organization_level_scoped_api_key_required` (HTTP status 403)

  The credential is not a scoped API key that is bound at the organization level.

- `slack_channel_set_up_settings_conflict` (HTTP status 409)

  The request set the channel up, and something else then changed the channel or removed it. Nothing of `settings` was stored.

## Example

```bash
curl https://api.anthropic.com/v1/organizations/claude_tag/slack_channels/$ID \
    -X DELETE \
    -H 'anthropic-version: 2026-10-21' \
    -H 'anthropic-beta: experimental-claude-tag-2026-10-21' \
    -H "Authorization: Bearer $ANTHROPIC_API_KEY"
```

### Response (200)

```json
{
  "id": "id",
  "slack_channel_id": "slack_channel_id",
  "type": "slack_channel_deleted"
}
```