---
title: Remove User
url: https://platform.claude.com/docs/en/api/beta/organization/users/remove
---

# Remove User

**DELETE** `/v1/organizations/users/{user_id}`

Remove a member from the organization.

## Path parameters

- `user_id: string`

  ID of the User.

## Headers

- `"anthropic-version": optional string`

  The version of the Claude API you want to use.

  Read more about versioning and our version history [here](https://platform.claude.com/docs/en/api/versioning?sdk=http).

## Returns

- `type: "user_deleted"`

  Deleted object type.

  For Users, this is always `"user_deleted"`.

  default: user_deleted

- `user_id: string`

  ID of the User.

- `id: string`

  **Deprecated**: Use `user_id` instead; `id` always has the same value.

  ID of the User.

## Errors

Any method can also return the general [HTTP errors](https://platform.claude.com/docs/en/api/errors?sdk=http).

Each code below is the value of `error.details.error_code` in the response body.

- `cannot_remove_last_member` (HTTP status 400)

  The user is the organization's only member. Add another member before removing this one.

- `api_key_requester_unconfirmed` (HTTP status 403)

  The API could not confirm that this request came from your organization, so it refused a change to an API key. If you were updating an API key, the key did not change. If you were archiving a service account, it is archived, but some of its API keys are not. If you were removing a user, they are still a member, but they may be signed out and some of their API keys may be turned off. It is safe to send the same request again. If the error continues, contact Anthropic support and give them the `request_id` from this response.

- `sandbox_egress_restricted` (HTTP status 403)

  The request came from a Claude sandbox with restricted network access, which is not allowed to make this request. Send it from outside the sandbox, or from a sandbox with unrestricted network access.

- `concurrent_membership_change` (HTTP status 409)

  Another change to the organization's members is in progress. Retry the request once it completes.

## Example

```bash
curl https://api.anthropic.com/v1/organizations/users/$USER_ID \
    -X DELETE \
    -H 'anthropic-version: 2026-10-21' \
    -H "Authorization: Bearer $ANTHROPIC_API_KEY"
```

### Response (200)

```json
{
  "id": "user_01WxYzAbCdEfGhJkMnPqRsTu",
  "type": "user_deleted",
  "user_id": "user_01WxYzAbCdEfGhJkMnPqRsTu"
}
```