---
title: Remove Workspace From Service Account
url: https://platform.claude.com/docs/en/api/beta/organization/service_accounts/workspaces/remove
---

# Remove Workspace From Service Account

**DELETE** `/v1/organizations/service_accounts/{service_account_id}/workspaces/{workspace_id}`

**Requires an OAuth access token with the `org:admin` scope**, from `ant auth login --scope org:admin` or a workload identity federation rule; Admin API keys are not accepted. See [Manage WIF with the Admin API](https://platform.claude.com/docs/en/manage-claude/wif-admin-api?sdk=http).

Remove a service account from a workspace.

Mirror of `DELETE /workspaces/{workspace_id}/service_accounts/{service_account_id}`,
addressed from the service-account side. Removal is idempotent (returns
200 even if the membership was already removed). A DELETE against the
implicit default-workspace membership returns 200 but is a no-op and the
membership persists; deleting an explicit default-workspace row reverts
to the implicit `workspace_user` membership. Archived workspaces return
400.

## Path parameters

- `service_account_id: string`

  ID of the service account.

- `workspace_id: string`

  ID of the workspace.

## Headers

- `"anthropic-version": optional string`

  The version of the Claude API you want to use.

  Read more about versioning and our version history [here](https://platform.claude.com/docs/en/api/versioning?sdk=http).

- `"anthropic-beta": optional array of AnthropicBeta`

  Optional header to specify the beta version(s) you want to use.

  - `string`

  - `"computer-use-2024-10-22"`

  - `"computer-use-2025-01-24"`

  - `"output-128k-2025-02-19"`

  - `"mcp-client-2025-04-04"`

  - `"mcp-client-2025-11-20"`

  - `"dev-full-thinking-2025-05-14"`

  - `"interleaved-thinking-2025-05-14"`

  - `"code-execution-2025-05-22"`

  - `"context-1m-2025-08-07"`

  - `"context-management-2025-06-27"`

  - `"model-context-window-exceeded-2025-08-26"`

  - `"fast-mode-2026-02-01"`

  - `"output-300k-2026-03-24"`

  - `"user-profiles-2026-03-24"`

  - `"user-profiles-2026-08-18"`

  - `"user-profiles-2026-09-04"`

  - `"advisor-tool-2026-03-01"`

  - `"managed-agents-2026-04-01"`

  - `"dreaming-2026-04-21"`

  - `"thinking-token-count-2026-05-13"`

  - `"server-side-fallback-2026-06-01"`

  - `"server-side-fallback-2026-07-01"`

  - `"fallback-credit-2026-06-01"`

  - `"fallback-credit-2026-07-01"`

  - `"agent-memory-2026-07-22"`

  - `"mid-conversation-tool-changes-2026-07-01"`

  - `"compact-2026-01-12"`

  - `"computer-use-2025-11-24"`

  - `"mcp-tunnels-2026-06-22"`

  - `"structured-outputs-2025-11-13"`

  - `"task-budgets-2026-03-13"`

  - `"thinking-display-updates-2026-08-18"`

  - `"mid-conversation-output-config-2026-07-01"`

  - `"thinking-binding-controls-2026-08-01"`

  - `"mid-conversation-system-clear-at-2026-08-21"`

  - `"compact-2026-09-04"`

  - `"inline-tools-2026-09-15"`

  - `"mcp-client-2026-09-15"`

  - `"ce-plugins-2026-09-01"`

  - `"spend-limit-reads-2026-09-26"`

  - `"telemetry-destinations-2026-08-11"`

  - `"webhooks-2026-10-07"`

  - `"admin-user-sign-out-2026-10-08"`

  - `"message-threads-2026-08-12"`

  - `"analytics-usage-cost-2026-08-24"`

  - `"experimental-claude-tag-2026-10-21"`

  - `"admin-ip-allowlist-2026-10-22"`

  - `"ce-claude-code-managed-settings-2026-10-06"`

  - `"ce-connectors-2026-09-16"`

  - `"ce-project-tags-2026-10-09"`

  - `"efs-2026-10-01"`

  - `"google-managed-data-controls-2026-09-01"`

  - `"mcp-client-2026-11-21"`

  - `"platform-efs-attestation-2026-11-05"`

  - `"resumption-2026-10-08"`

  - `"thinking-display-titles-2026-12-01"`

  - `"user-profiles-billing-2026-10-01"`

## Returns

- `type: "service_account_workspace_member_deleted"`

  default: service_account_workspace_member_deleted

- `service_account_id: string`

  Tagged service account ID (`svac_...`) named in the delete request. Removal is idempotent; see the endpoint description for the implicit-membership no-op.

- `workspace_id: string`

  Tagged workspace ID (`wrkspc_...`) named in the delete request.

## Errors

Any method can also return the general [HTTP errors](https://platform.claude.com/docs/en/api/errors?sdk=http).

Each code below is the value of `error.details.error_code` in the response body.

- `sandbox_egress_restricted` (HTTP status 403)

  The request came from a Claude sandbox with restricted network access, which is not allowed to make this request. Send it from outside the sandbox, or from a sandbox with unrestricted network access.

## Example

```bash
curl https://api.anthropic.com/v1/organizations/service_accounts/$SERVICE_ACCOUNT_ID/workspaces/$WORKSPACE_ID \
    -X DELETE \
    -H 'anthropic-version: 2026-10-21' \
    -H "Authorization: Bearer $ANTHROPIC_API_KEY"
```

### Response (200)

```json
{
  "service_account_id": "service_account_id",
  "type": "service_account_workspace_member_deleted",
  "workspace_id": "workspace_id"
}
```