---
title: Replace IP Allowlist
url: https://platform.claude.com/docs/en/api/beta/organization/ip_allowlist/update
---

# Replace IP Allowlist

**POST** `/v1/organizations/ip_allowlist`

Replace the organization's IP allowlist with a new list, in one atomic write. Ranges the request leaves out are removed. This does not turn enforcement on or off.

Send the `ip_ranges_version` from the read the change is based on. If the list has changed since then and the request would change it, the request returns `409` with the error code `ip_allowlist_version_mismatch`: read the list again, reapply your change to it, and send the new version.

While the list is enforced, it cannot be empty and must include the address the request comes from. Only that address is checked, so a replace can shut out your other systems. A change normally applies within about 15 minutes and can take longer. Until then, a removed range can still be accepted and an added one refused, so wait before you move traffic to a new range.

A request cannot grow the list past 1,000 ranges, and a new range can be no broader than `/8` in IPv4 or `/32` in IPv6. One request can add and remove up to 450 ranges in total, so make a larger change over several requests.

An SDK can retry a request by itself, so an error can follow an attempt that applied. Wait a few seconds and read the list before you retry.

**Accepted credentials:** in a Claude Enterprise organization, an organization-level Admin API key with the `write:ip_allowlist` scope. In a Claude Console organization, an Admin API key, an OAuth access token with the `org:admin` scope, or a personal key or service account key that isn't scoped to a workspace and whose linked account has the admin role.

While the list is enforced and holds a range, a request from an address outside it returns `403`.

Every request must include the beta header `anthropic-beta: admin-ip-allowlist-2026-10-22`. A request without it, or from an organization not enabled for this beta, returns `404`. The IP Allowlist API is in beta and is available to Claude Enterprise and Claude Console organizations. It is not available to organizations managed through a cloud provider.

## Headers

- `"anthropic-version": optional string`

  The version of the Claude API you want to use.

  Read more about versioning and our version history [here](https://platform.claude.com/docs/en/api/versioning?sdk=http).

- `"anthropic-beta": array of AnthropicBeta`

  This endpoint is in beta: requests must send `admin-ip-allowlist-2026-10-22` in this header.

  - `string`

  - `"computer-use-2024-10-22"`

  - `"computer-use-2025-01-24"`

  - `"output-128k-2025-02-19"`

  - `"mcp-client-2025-04-04"`

  - `"mcp-client-2025-11-20"`

  - `"dev-full-thinking-2025-05-14"`

  - `"interleaved-thinking-2025-05-14"`

  - `"code-execution-2025-05-22"`

  - `"context-1m-2025-08-07"`

  - `"context-management-2025-06-27"`

  - `"model-context-window-exceeded-2025-08-26"`

  - `"fast-mode-2026-02-01"`

  - `"output-300k-2026-03-24"`

  - `"user-profiles-2026-03-24"`

  - `"user-profiles-2026-08-18"`

  - `"user-profiles-2026-09-04"`

  - `"advisor-tool-2026-03-01"`

  - `"managed-agents-2026-04-01"`

  - `"dreaming-2026-04-21"`

  - `"thinking-token-count-2026-05-13"`

  - `"server-side-fallback-2026-06-01"`

  - `"server-side-fallback-2026-07-01"`

  - `"fallback-credit-2026-06-01"`

  - `"fallback-credit-2026-07-01"`

  - `"agent-memory-2026-07-22"`

  - `"mid-conversation-tool-changes-2026-07-01"`

  - `"compact-2026-01-12"`

  - `"computer-use-2025-11-24"`

  - `"mcp-tunnels-2026-06-22"`

  - `"structured-outputs-2025-11-13"`

  - `"task-budgets-2026-03-13"`

  - `"thinking-display-updates-2026-08-18"`

  - `"mid-conversation-output-config-2026-07-01"`

  - `"thinking-binding-controls-2026-08-01"`

  - `"mid-conversation-system-clear-at-2026-08-21"`

  - `"compact-2026-09-04"`

  - `"inline-tools-2026-09-15"`

  - `"mcp-client-2026-09-15"`

  - `"ce-plugins-2026-09-01"`

  - `"spend-limit-reads-2026-09-26"`

  - `"telemetry-destinations-2026-08-11"`

  - `"webhooks-2026-10-07"`

  - `"admin-user-sign-out-2026-10-08"`

  - `"message-threads-2026-08-12"`

  - `"analytics-usage-cost-2026-08-24"`

  - `"experimental-claude-tag-2026-10-21"`

  - `"admin-ip-allowlist-2026-10-22"`

  - `"ce-claude-code-managed-settings-2026-10-06"`

  - `"ce-connectors-2026-09-16"`

  - `"ce-project-tags-2026-10-09"`

  - `"efs-2026-10-01"`

  - `"google-managed-data-controls-2026-09-01"`

  - `"mcp-client-2026-11-21"`

  - `"platform-efs-attestation-2026-11-05"`

  - `"resumption-2026-10-08"`

  - `"thinking-display-titles-2026-12-01"`

  - `"user-profiles-billing-2026-10-01"`

## Body parameters

- `ip_ranges: array of string`

  Every range the list should hold, each an IPv4 or IPv6 range in CIDR notation or a single address. The response returns each range in a normalized form, so `10.0.0.5/24` becomes `10.0.0.0/24`.

  maxItems: 5000

- `ip_ranges_version: string`

  The `ip_ranges_version` from the read or replace this change is based on.

## Returns

- `BetaIPAllowlist object`

  The organization's IP allowlist.

  - `type: "ip_allowlist"`

    default: ip_allowlist

  - `enforcement: BetaIPAllowlistEnforcement`

    Whether the list is enforced. Read-only: turn enforcement on or off in the organization's settings.

    - `BetaIPAllowlistEnforcementEnabled object`

      The organization's allowlist is enforced.

      - `type: "enabled"`

        default: enabled

      - `admin_access: BetaIPAllowlistAdminAccess`

        Whether people who manage the list may open its settings page from an address outside it, where that page is available. This does not exempt API keys.

        - `BetaIPAllowlistAdminAccessAnyAddress object`

          People who manage the list may open its settings page from any address.

          - `type: "any_address"`

            default: any_address

        - `BetaIPAllowlistAdminAccessListedAddressesOnly object`

          People who manage the list must open its settings page from a listed address.

          - `type: "listed_addresses_only"`

            default: listed_addresses_only

    - `BetaIPAllowlistEnforcementDisabled object`

      The organization's allowlist is not enforced.

      - `type: "disabled"`

        default: disabled

  - `ip_ranges: array of string`

    The allowed ranges in CIDR notation, sorted by their text.

  - `ip_ranges_version: string`

    An opaque version of `ip_ranges`. Send it with a replace, so that the replace cannot overwrite a change made since this read.

## Errors

Any method can also return the general [HTTP errors](https://platform.claude.com/docs/en/api/errors?sdk=http).

Each code below is the value of `error.details.error_code` in the response body.

- `ip_allowlist_cannot_remove_last_range` (HTTP status 400)

  The list cannot be empty while it is enforced. Add a range, or turn enforcement off first.

- `ip_allowlist_duplicate_range` (HTTP status 400)

  Two elements of `ip_ranges` are the same network.

- `ip_allowlist_range_too_broad` (HTTP status 400)

  A range the request adds is broader than the API accepts.

- `ip_allowlist_too_many_changes` (HTTP status 400)

  The request adds and removes more ranges than one request can. Make the change over several requests.

- `ip_allowlist_too_many_ranges` (HTTP status 400)

  The list would grow past the most ranges it can hold.

- `ip_allowlist_would_lock_out` (HTTP status 400)

  The list is enforced, and the new list leaves out the address the request came from.

- `organization_type_not_supported` (HTTP status 400)

  The endpoint does not support the organization's type. Each endpoint's description says which organization types it supports.

- `ip_allowlist_changes_disabled` (HTTP status 403)

  Anthropic sets this organization's IP allowlist, so only Anthropic support can change it.

- `ip_not_in_allowed_range` (HTTP status 403)

  The organization's IP allowlist is enforced, and the request came from an address outside it or from an unknown address.

- `sandbox_egress_restricted` (HTTP status 403)

  The request came from a Claude sandbox with restricted network access, which is not allowed to make this request. Send it from outside the sandbox, or from a sandbox with unrestricted network access.

- `ip_allowlist_busy` (HTTP status 409)

  Other changes to the organization were in progress, so nothing was saved. Repeat the request.

- `ip_allowlist_version_mismatch` (HTTP status 409)

  The list has changed since `ip_ranges_version` was read, so nothing was saved. Read the list again.

## Example

```bash
curl https://api.anthropic.com/v1/organizations/ip_allowlist \
    -H 'Content-Type: application/json' \
    -H 'anthropic-version: 2026-10-21' \
    -H 'anthropic-beta: admin-ip-allowlist-2026-10-22' \
    -H "Authorization: Bearer $ANTHROPIC_API_KEY" \
    -d '{
          "ip_ranges": [
            "192.0.2.0/24",
            "2001:db8::/48"
          ],
          "ip_ranges_version": "308c1d686d21b8f5ba8ad995ce27a5c68ffb2278b0979e6446406b4fdb02a5ae"
        }'
```

### Response (200)

```json
{
  "enforcement": {
    "admin_access": {
      "type": "any_address"
    },
    "type": "enabled"
  },
  "ip_ranges": [
    "192.0.2.0/24",
    "2001:db8::/48"
  ],
  "ip_ranges_version": "308c1d686d21b8f5ba8ad995ce27a5c68ffb2278b0979e6446406b4fdb02a5ae",
  "type": "ip_allowlist"
}
```