---
title: Repositories
url: https://platform.claude.com/docs/en/api/beta/organization/claude_tag/bundles/repositories
---

# Repositories

## Get Bundle Repositories

**GET** `/v1/organizations/claude_tag/bundles/{bundle_id}/repositories`

Get the GitHub repositories a Bundle grants Claude write access or read-only access to, by their current names. Access to a personal account's repositories and access that Claude's GitHub App cannot use now are not returned.

### Path parameters

- `bundle_id: string`

  The Bundle's identifier, starting with `capp_`.

### Headers

- `"anthropic-version": optional string`

  The version of the Claude API you want to use.

  Read more about versioning and our version history [here](https://platform.claude.com/docs/en/api/versioning?sdk=http).

- `"anthropic-beta": optional array of AnthropicBeta`

  This endpoint is in beta: requests must send `experimental-claude-tag-2026-10-21` in this header.

  - `string`

  - `"computer-use-2024-10-22"`

  - `"computer-use-2025-01-24"`

  - `"output-128k-2025-02-19"`

  - `"mcp-client-2025-04-04"`

  - `"mcp-client-2025-11-20"`

  - `"dev-full-thinking-2025-05-14"`

  - `"interleaved-thinking-2025-05-14"`

  - `"code-execution-2025-05-22"`

  - `"context-1m-2025-08-07"`

  - `"context-management-2025-06-27"`

  - `"model-context-window-exceeded-2025-08-26"`

  - `"fast-mode-2026-02-01"`

  - `"output-300k-2026-03-24"`

  - `"user-profiles-2026-03-24"`

  - `"user-profiles-2026-08-18"`

  - `"user-profiles-2026-09-04"`

  - `"advisor-tool-2026-03-01"`

  - `"managed-agents-2026-04-01"`

  - `"dreaming-2026-04-21"`

  - `"thinking-token-count-2026-05-13"`

  - `"server-side-fallback-2026-06-01"`

  - `"server-side-fallback-2026-07-01"`

  - `"fallback-credit-2026-06-01"`

  - `"fallback-credit-2026-07-01"`

  - `"agent-memory-2026-07-22"`

  - `"mid-conversation-tool-changes-2026-07-01"`

  - `"compact-2026-01-12"`

  - `"computer-use-2025-11-24"`

  - `"mcp-tunnels-2026-06-22"`

  - `"structured-outputs-2025-11-13"`

  - `"task-budgets-2026-03-13"`

  - `"thinking-display-updates-2026-08-18"`

  - `"mid-conversation-output-config-2026-07-01"`

  - `"thinking-binding-controls-2026-08-01"`

  - `"mid-conversation-system-clear-at-2026-08-21"`

  - `"compact-2026-09-04"`

  - `"inline-tools-2026-09-15"`

  - `"mcp-client-2026-09-15"`

  - `"ce-plugins-2026-09-01"`

  - `"spend-limit-reads-2026-09-26"`

  - `"telemetry-destinations-2026-08-11"`

  - `"webhooks-2026-10-07"`

  - `"admin-user-sign-out-2026-10-08"`

  - `"message-threads-2026-08-12"`

  - `"analytics-usage-cost-2026-08-24"`

  - `"experimental-claude-tag-2026-10-21"`

  - `"admin-ip-allowlist-2026-10-22"`

  - `"ce-claude-code-managed-settings-2026-10-06"`

  - `"ce-connectors-2026-09-16"`

  - `"ce-project-tags-2026-10-09"`

  - `"efs-2026-10-01"`

  - `"google-managed-data-controls-2026-09-01"`

  - `"mcp-client-2026-11-21"`

  - `"platform-efs-attestation-2026-11-05"`

  - `"resumption-2026-10-08"`

  - `"thinking-display-titles-2026-12-01"`

  - `"user-profiles-billing-2026-10-01"`

### Returns

- `BetaClaudeTagBundleRepositories object`

  The GitHub repositories a Bundle grants Claude write access or read-only access to.

  - `type: "bundle_repositories"`

  - `bundle_id: string`

    The Bundle's identifier, starting with `capp_`.

  - `read_only_repositories: array of string`

    The repositories with read-only access, spelled and sorted like `repositories`. A repository with write access is only in `repositories`.

  - `repositories: array of string`

    The repositories with write access. Entries of the form `owner/repo`, or `owner/*` for every repository Claude's GitHub App reaches in that GitHub organization, with `host/` in front on a GitHub Enterprise host. Each is spelled as GitHub spells it now, and the list is sorted by code point after lowercasing.

### Errors

Any method can also return the general [HTTP errors](https://platform.claude.com/docs/en/api/errors?sdk=http).

Each code below is the value of `error.details.error_code` in the response body.

- `api_key_scope_missing` (HTTP status 403)

  The API key lacks the scope the request needs: `read:claude_tag` for a read, `write:claude_tag` for a change.

- `claude_tag_writes_not_enabled` (HTTP status 403)

  Changes through the Claude Tag API are not enabled for the organization.

- `compliance_configuration_restricted` (HTTP status 403)

  The organization's compliance configuration does not let Claude Tag store anything new.

- `organization_level_scoped_api_key_required` (HTTP status 403)

  The credential is not a scoped API key that is bound at the organization level.

### Example

```bash
curl https://api.anthropic.com/v1/organizations/claude_tag/bundles/$BUNDLE_ID/repositories \
    -H 'anthropic-version: 2026-10-21' \
    -H 'anthropic-beta: experimental-claude-tag-2026-10-21' \
    -H "Authorization: Bearer $ANTHROPIC_API_KEY"
```

#### Response (200)

```json
{
  "bundle_id": "capp_011CZkZjLP1cWxj5EtMmdgbq",
  "read_only_repositories": [
    "acme/docs"
  ],
  "repositories": [
    "acme/api",
    "acme-labs/*"
  ],
  "type": "bundle_repositories"
}
```

## Update Bundle Repositories

**POST** `/v1/organizations/claude_tag/bundles/{bundle_id}/repositories`

Replace the GitHub repositories a Bundle grants Claude write access or read-only access to. A list left out is unchanged, and null or an empty list clears it. To move a repository from one list to the other, send both lists. An entry the list does not hold must be available to the organization. Access that a read does not return is left as it is, except that adding `owner/*` removes access to a repository that Claude's GitHub App no longer reaches in that GitHub organization. The later of two updates wins. Some Bundles are managed in claude.ai, and an update of one returns 400.

### Path parameters

- `bundle_id: string`

  The Bundle's identifier, starting with `capp_`.

### Headers

- `"anthropic-version": optional string`

  The version of the Claude API you want to use.

  Read more about versioning and our version history [here](https://platform.claude.com/docs/en/api/versioning?sdk=http).

- `"anthropic-beta": optional array of AnthropicBeta`

  This endpoint is in beta: requests must send `experimental-claude-tag-2026-10-21` in this header.

  - `string`

  - `"computer-use-2024-10-22"`

  - `"computer-use-2025-01-24"`

  - `"output-128k-2025-02-19"`

  - `"mcp-client-2025-04-04"`

  - `"mcp-client-2025-11-20"`

  - `"dev-full-thinking-2025-05-14"`

  - `"interleaved-thinking-2025-05-14"`

  - `"code-execution-2025-05-22"`

  - `"context-1m-2025-08-07"`

  - `"context-management-2025-06-27"`

  - `"model-context-window-exceeded-2025-08-26"`

  - `"fast-mode-2026-02-01"`

  - `"output-300k-2026-03-24"`

  - `"user-profiles-2026-03-24"`

  - `"user-profiles-2026-08-18"`

  - `"user-profiles-2026-09-04"`

  - `"advisor-tool-2026-03-01"`

  - `"managed-agents-2026-04-01"`

  - `"dreaming-2026-04-21"`

  - `"thinking-token-count-2026-05-13"`

  - `"server-side-fallback-2026-06-01"`

  - `"server-side-fallback-2026-07-01"`

  - `"fallback-credit-2026-06-01"`

  - `"fallback-credit-2026-07-01"`

  - `"agent-memory-2026-07-22"`

  - `"mid-conversation-tool-changes-2026-07-01"`

  - `"compact-2026-01-12"`

  - `"computer-use-2025-11-24"`

  - `"mcp-tunnels-2026-06-22"`

  - `"structured-outputs-2025-11-13"`

  - `"task-budgets-2026-03-13"`

  - `"thinking-display-updates-2026-08-18"`

  - `"mid-conversation-output-config-2026-07-01"`

  - `"thinking-binding-controls-2026-08-01"`

  - `"mid-conversation-system-clear-at-2026-08-21"`

  - `"compact-2026-09-04"`

  - `"inline-tools-2026-09-15"`

  - `"mcp-client-2026-09-15"`

  - `"ce-plugins-2026-09-01"`

  - `"spend-limit-reads-2026-09-26"`

  - `"telemetry-destinations-2026-08-11"`

  - `"webhooks-2026-10-07"`

  - `"admin-user-sign-out-2026-10-08"`

  - `"message-threads-2026-08-12"`

  - `"analytics-usage-cost-2026-08-24"`

  - `"experimental-claude-tag-2026-10-21"`

  - `"admin-ip-allowlist-2026-10-22"`

  - `"ce-claude-code-managed-settings-2026-10-06"`

  - `"ce-connectors-2026-09-16"`

  - `"ce-project-tags-2026-10-09"`

  - `"efs-2026-10-01"`

  - `"google-managed-data-controls-2026-09-01"`

  - `"mcp-client-2026-11-21"`

  - `"platform-efs-attestation-2026-11-05"`

  - `"resumption-2026-10-08"`

  - `"thinking-display-titles-2026-12-01"`

  - `"user-profiles-billing-2026-10-01"`

### Body parameters

- `read_only_repositories: optional array of string or null`

  The whole list of repositories with read-only access. Each entry the update adds has the form `owner/repo`. Order and letter case are ignored. At most 1,000 distinct entries when the update adds one. Null or an empty list clears it.

- `repositories: optional array of string or null`

  The whole list, in the forms a read returns. Order and letter case are ignored. At most 1,000 distinct entries when the update adds one. Null or an empty list clears it.

### Returns

- `BetaClaudeTagBundleRepositories object`

  The GitHub repositories a Bundle grants Claude write access or read-only access to.

  - `type: "bundle_repositories"`

  - `bundle_id: string`

    The Bundle's identifier, starting with `capp_`.

  - `read_only_repositories: array of string`

    The repositories with read-only access, spelled and sorted like `repositories`. A repository with write access is only in `repositories`.

  - `repositories: array of string`

    The repositories with write access. Entries of the form `owner/repo`, or `owner/*` for every repository Claude's GitHub App reaches in that GitHub organization, with `host/` in front on a GitHub Enterprise host. Each is spelled as GitHub spells it now, and the list is sorted by code point after lowercasing.

### Errors

Any method can also return the general [HTTP errors](https://platform.claude.com/docs/en/api/errors?sdk=http).

Each code below is the value of `error.details.error_code` in the response body.

- `bundle_attachment_not_supported` (HTTP status 400)

  The Bundle has an attachment this API does not support editing, so the Bundle can be changed only in claude.ai.

- `bundle_on_call` (HTTP status 400)

  This Bundle is managed in claude.ai and can't be changed through the API.

- `cmek_not_ruled_out` (HTTP status 400)

  The request is not supported for an organization that may use customer-managed encryption keys.

- `cmek_operation_unsupported` (HTTP status 400)

  The request is not supported for an organization that uses customer-managed encryption keys.

- `repository_limit_exceeded` (HTTP status 400)

  The update adds an entry, and the request or the Bundle would hold more than the limit.

- `repository_not_available` (HTTP status 400)

  An added entry names nothing available to the organization.

- `repository_read_only` (HTTP status 400)

  An added entry of `repositories` would raise read-only access that the Bundle grants, and the request leaves `read_only_repositories` out.

- `repository_renamed` (HTTP status 400)

  An added entry is a former name of a repository that is available to the organization.

- `repository_writable` (HTTP status 400)

  An added entry of `read_only_repositories` names a repository that the Bundle grants write access to, and the request leaves `repositories` out.

- `api_key_scope_missing` (HTTP status 403)

  The API key lacks the scope the request needs: `read:claude_tag` for a read, `write:claude_tag` for a change.

- `claude_tag_writes_not_enabled` (HTTP status 403)

  Changes through the Claude Tag API are not enabled for the organization.

- `compliance_configuration_restricted` (HTTP status 403)

  The organization's compliance configuration does not let Claude Tag store anything new.

- `organization_level_scoped_api_key_required` (HTTP status 403)

  The credential is not a scoped API key that is bound at the organization level.

- `remote_sessions_not_enabled` (HTTP status 403)

  Remote sessions are not enabled for the organization.

- `slack_channel_set_up_settings_conflict` (HTTP status 409)

  The request set the channel up, and something else then changed the channel or removed it. Nothing of `settings` was stored.

### Example

```bash
curl https://api.anthropic.com/v1/organizations/claude_tag/bundles/$BUNDLE_ID/repositories \
    -H 'Content-Type: application/json' \
    -H 'anthropic-version: 2026-10-21' \
    -H 'anthropic-beta: experimental-claude-tag-2026-10-21' \
    -H "Authorization: Bearer $ANTHROPIC_API_KEY" \
    -d '{
          "read_only_repositories": [
            "acme/docs"
          ],
          "repositories": [
            "acme/api",
            "acme-labs/*"
          ]
        }'
```

#### Response (200)

```json
{
  "bundle_id": "capp_011CZkZjLP1cWxj5EtMmdgbq",
  "read_only_repositories": [
    "acme/docs"
  ],
  "repositories": [
    "acme/api",
    "acme-labs/*"
  ],
  "type": "bundle_repositories"
}
```

## Domain types

### Beta Claude Tag Bundle Repositories

- `BetaClaudeTagBundleRepositories object`

  The GitHub repositories a Bundle grants Claude write access or read-only access to.

  - `type: "bundle_repositories"`

  - `bundle_id: string`

    The Bundle's identifier, starting with `capp_`.

  - `read_only_repositories: array of string`

    The repositories with read-only access, spelled and sorted like `repositories`. A repository with write access is only in `repositories`.

  - `repositories: array of string`

    The repositories with write access. Entries of the form `owner/repo`, or `owner/*` for every repository Claude's GitHub App reaches in that GitHub organization, with `host/` in front on a GitHub Enterprise host. Each is spelled as GitHub spells it now, and the list is sorted by code point after lowercasing.