---
title: Requesters
url: https://platform.claude.com/docs/en/api/beta/organization/connector_requests/requesters
---

# Requesters

## List Connector Request Requesters

**GET** `/v1/organizations/connector_requests/{directory_connector_id}/requesters`

List the members who asked for one directory connector, one entry per request, newest
first.

A member who asked again after a decision has one entry per request, and only current
members' requests are listed. The entries that one decision answered share its
`resolution_id`, so filter by `resolution_ids[]` to list the members one decision
answered. Returns `404` when no current member of the organization has asked for the
connector.

**Accepted credentials:** an Admin API key with the `read:connectors` or `read:org_audit` scope, or a Compliance Access Key with the `read:compliance_org_data` scope. That scope is accepted only while the Compliance API is enabled.

Every request must include the beta header `anthropic-beta: ce-connectors-2026-09-16`. A request without it returns `404`, exactly as if the endpoint did not exist. The Connectors API is in beta and is available to Claude Enterprise organizations only. It is not available to Claude Platform (Claude Console) organizations, or to organizations with HIPAA readiness enabled.

### Path parameters

- `directory_connector_id: string`

  ID of the connector's listing in the connector directory (prefixed `mcpd_`), the same ID as `directory_connector.id` on Connector Requests and Connector Request Blocks.

### Query parameters

- `"actor_ids[]": optional array of string`

  Only these members' requests (user IDs, prefixed `user_`); at most 100.

- `limit: optional number`

  Page size; default 20, max 100.

  default: 20, minimum: 1, maximum: 100

- `organization_id: optional string`

  For a `read:compliance_org_data` or `read:org_audit` key created for all of a parent organization's linked organizations: a child organization of that parent to read instead of the organization the key was created in, given as the organization's UUID or its `org_`-prefixed ID. A value that is neither returns a 400; an organization that is not a child of the key's parent, or where the Connectors API is not available, returns a 404. Any other key may pass only its own organization's ID here; another organization returns a 404. A key with no organization of its own must always pass `organization_id`.

- `page: optional string`

  Opaque cursor from a previous response's `next_page`.

- `"resolution_ids[]": optional array of string`

  Only the requests these decisions answered (`resolution_id` values, prefixed `rsln_`); at most 100.

- `"status[]": optional array of BetaConnectorRequestStatus`

  Only requests with these statuses. Omit for all.

  - `"approved"`

  - `"denied"`

  - `"pending"`

### Headers

- `"anthropic-beta": array of AnthropicBeta`

  This endpoint is in beta: requests must send `ce-connectors-2026-09-16` in this header.

  - `string`

  - `"computer-use-2024-10-22"`

  - `"computer-use-2025-01-24"`

  - `"output-128k-2025-02-19"`

  - `"mcp-client-2025-04-04"`

  - `"mcp-client-2025-11-20"`

  - `"dev-full-thinking-2025-05-14"`

  - `"interleaved-thinking-2025-05-14"`

  - `"code-execution-2025-05-22"`

  - `"context-1m-2025-08-07"`

  - `"context-management-2025-06-27"`

  - `"model-context-window-exceeded-2025-08-26"`

  - `"fast-mode-2026-02-01"`

  - `"output-300k-2026-03-24"`

  - `"user-profiles-2026-03-24"`

  - `"user-profiles-2026-08-18"`

  - `"user-profiles-2026-09-04"`

  - `"advisor-tool-2026-03-01"`

  - `"managed-agents-2026-04-01"`

  - `"dreaming-2026-04-21"`

  - `"thinking-token-count-2026-05-13"`

  - `"server-side-fallback-2026-06-01"`

  - `"server-side-fallback-2026-07-01"`

  - `"fallback-credit-2026-06-01"`

  - `"fallback-credit-2026-07-01"`

  - `"agent-memory-2026-07-22"`

  - `"mid-conversation-tool-changes-2026-07-01"`

  - `"compact-2026-01-12"`

  - `"computer-use-2025-11-24"`

  - `"mcp-tunnels-2026-06-22"`

  - `"structured-outputs-2025-11-13"`

  - `"task-budgets-2026-03-13"`

  - `"thinking-display-updates-2026-08-18"`

  - `"mid-conversation-output-config-2026-07-01"`

  - `"thinking-binding-controls-2026-08-01"`

  - `"mid-conversation-system-clear-at-2026-08-21"`

  - `"compact-2026-09-04"`

  - `"inline-tools-2026-09-15"`

  - `"mcp-client-2026-09-15"`

  - `"ce-plugins-2026-09-01"`

  - `"spend-limit-reads-2026-09-26"`

  - `"telemetry-destinations-2026-08-11"`

  - `"webhooks-2026-10-07"`

  - `"admin-user-sign-out-2026-10-08"`

  - `"message-threads-2026-08-12"`

  - `"analytics-usage-cost-2026-08-24"`

  - `"experimental-claude-tag-2026-10-21"`

  - `"admin-ip-allowlist-2026-10-22"`

  - `"ce-claude-code-managed-settings-2026-10-06"`

  - `"ce-connectors-2026-09-16"`

  - `"ce-project-tags-2026-10-09"`

  - `"efs-2026-10-01"`

  - `"google-managed-data-controls-2026-09-01"`

  - `"mcp-client-2026-11-21"`

  - `"platform-efs-attestation-2026-11-05"`

  - `"resumption-2026-10-08"`

  - `"thinking-display-titles-2026-12-01"`

  - `"user-profiles-billing-2026-10-01"`

### Returns

- `data: array of BetaConnectorRequestRequester`

  - `type: "connector_request_requester"`

    Object type. Always `connector_request_requester`.

    default: connector_request_requester

  - `actor: BetaConnectorUserActor or BetaConnectorAPIActor`

    The member who asked, as a `user_actor`.

    - `BetaConnectorUserActor object`

      A member of the organization, by identity only: their user ID, name and
      email address.

      - `type: "user_actor"`

        Actor type. Always `user_actor`.

        default: user_actor

      - `email_address: string or null`

        The member's email address; null if the account was deleted.

      - `name: string or null`

        The member's full name; null if not set or the account was deleted.

      - `user_id: string`

        Tagged ID of the user (`user_` prefix).

    - `BetaConnectorAPIActor object`

      The Admin API key that acted, identified by its ID.

      - `type: "api_actor"`

        Actor type. Always `api_actor`.

        default: api_actor

      - `api_key_id: string`

        Tagged ID of the API key (`apikey_` prefix).

  - `created_at: string`

    RFC 3339 datetime string: when the member asked.

    format: date-time

  - `directory_connector_id: string`

    The Connector Request this entry belongs to: the directory connector's ID (prefixed `mcpd_`).

  - `resolution_id: string or null`

    Identifies the decision that answered this request (prefixed `rsln_`), as on a Connector Request's `resolution_id`, and null in the same cases.

  - `resolved_at: string or null`

    RFC 3339 datetime string: when this request was decided; null while `pending`.

    format: date-time

  - `resolved_by: BetaConnectorRequestResolvedBy or null`

    Who decided this request, as on a Connector Request's `resolved_by`, and null in the same cases.

    - `BetaConnectorUserActor object`

      A member of the organization, by identity only: their user ID, name and
      email address.

    - `BetaConnectorAPIActor object`

      The Admin API key that acted, identified by its ID.

  - `status: BetaConnectorRequestStatus`

    `pending` until this request is decided, then `approved` or `denied`.

    - `"approved"`

    - `"denied"`

    - `"pending"`

- `next_page: string or null`

  Token to provide in as `page` in the subsequent request to retrieve the next page of data.

### Errors

Any method can also return the general [HTTP errors](https://platform.claude.com/docs/en/api/errors?sdk=http).

Each code below is the value of `error.details.error_code` in the response body.

- `too_many_connector_requests` (HTTP status 400)

  There are more connector requests than this endpoint can read in one call, and retrying will not help. The message says which filter, if any, narrows the call.

### Example

```bash
curl https://api.anthropic.com/v1/organizations/connector_requests/$DIRECTORY_CONNECTOR_ID/requesters \
    -H 'anthropic-version: 2026-10-21' \
    -H 'anthropic-beta: ce-connectors-2026-09-16' \
    -H "Authorization: Bearer $ANTHROPIC_API_KEY"
```

#### Response (200)

```json
{
  "data": [
    {
      "actor": {
        "email_address": "email_address",
        "name": "name",
        "type": "user_actor",
        "user_id": "user_id"
      },
      "created_at": "2019-12-27T18:11:19.117Z",
      "directory_connector_id": "directory_connector_id",
      "resolution_id": "resolution_id",
      "resolved_at": "2019-12-27T18:11:19.117Z",
      "resolved_by": {
        "email_address": "email_address",
        "name": "name",
        "type": "user_actor",
        "user_id": "user_id"
      },
      "status": "approved",
      "type": "connector_request_requester"
    }
  ],
  "next_page": "next_page"
}
```

## Domain types

### Beta Connector Request Requester

- `BetaConnectorRequestRequester object`

  One member's request for the connector, listed under its Connector Request. A
  member who asked again after a decision appears once per request. It has no ID.

  - `type: "connector_request_requester"`

    Object type. Always `connector_request_requester`.

    default: connector_request_requester

  - `actor: BetaConnectorUserActor or BetaConnectorAPIActor`

    The member who asked, as a `user_actor`.

    - `BetaConnectorUserActor object`

      A member of the organization, by identity only: their user ID, name and
      email address.

      - `type: "user_actor"`

        Actor type. Always `user_actor`.

        default: user_actor

      - `email_address: string or null`

        The member's email address; null if the account was deleted.

      - `name: string or null`

        The member's full name; null if not set or the account was deleted.

      - `user_id: string`

        Tagged ID of the user (`user_` prefix).

    - `BetaConnectorAPIActor object`

      The Admin API key that acted, identified by its ID.

      - `type: "api_actor"`

        Actor type. Always `api_actor`.

        default: api_actor

      - `api_key_id: string`

        Tagged ID of the API key (`apikey_` prefix).

  - `created_at: string`

    RFC 3339 datetime string: when the member asked.

    format: date-time

  - `directory_connector_id: string`

    The Connector Request this entry belongs to: the directory connector's ID (prefixed `mcpd_`).

  - `resolution_id: string or null`

    Identifies the decision that answered this request (prefixed `rsln_`), as on a Connector Request's `resolution_id`, and null in the same cases.

  - `resolved_at: string or null`

    RFC 3339 datetime string: when this request was decided; null while `pending`.

    format: date-time

  - `resolved_by: BetaConnectorRequestResolvedBy or null`

    Who decided this request, as on a Connector Request's `resolved_by`, and null in the same cases.

    - `BetaConnectorUserActor object`

      A member of the organization, by identity only: their user ID, name and
      email address.

    - `BetaConnectorAPIActor object`

      The Admin API key that acted, identified by its ID.

  - `status: BetaConnectorRequestStatus`

    `pending` until this request is decided, then `approved` or `denied`.

    - `"approved"`

    - `"denied"`

    - `"pending"`