---
title: Resources
url: https://platform.claude.com/docs/en/api/beta/sessions/resources
---

# Resources

## Add Session Resource

**POST** `/v1/sessions/{session_id}/resources`

Add Session Resource

### Path parameters

- `session_id: string`

### Headers

- `"anthropic-version": optional string`

  The version of the Claude API you want to use.

  Read more about versioning and our version history [here](https://platform.claude.com/docs/en/api/versioning?sdk=http).

- `"anthropic-beta": optional array of AnthropicBeta`

  This endpoint is in beta: requests must send `managed-agents-2026-04-01` in this header.

  - `string`

  - `"computer-use-2024-10-22"`

  - `"computer-use-2025-01-24"`

  - `"output-128k-2025-02-19"`

  - `"mcp-client-2025-04-04"`

  - `"mcp-client-2025-11-20"`

  - `"dev-full-thinking-2025-05-14"`

  - `"interleaved-thinking-2025-05-14"`

  - `"code-execution-2025-05-22"`

  - `"context-1m-2025-08-07"`

  - `"context-management-2025-06-27"`

  - `"model-context-window-exceeded-2025-08-26"`

  - `"fast-mode-2026-02-01"`

  - `"output-300k-2026-03-24"`

  - `"user-profiles-2026-03-24"`

  - `"user-profiles-2026-08-18"`

  - `"user-profiles-2026-09-04"`

  - `"advisor-tool-2026-03-01"`

  - `"managed-agents-2026-04-01"`

  - `"dreaming-2026-04-21"`

  - `"thinking-token-count-2026-05-13"`

  - `"server-side-fallback-2026-06-01"`

  - `"server-side-fallback-2026-07-01"`

  - `"fallback-credit-2026-06-01"`

  - `"fallback-credit-2026-07-01"`

  - `"agent-memory-2026-07-22"`

  - `"mid-conversation-tool-changes-2026-07-01"`

  - `"compact-2026-01-12"`

  - `"computer-use-2025-11-24"`

  - `"mcp-tunnels-2026-06-22"`

  - `"structured-outputs-2025-11-13"`

  - `"task-budgets-2026-03-13"`

  - `"thinking-display-updates-2026-08-18"`

  - `"mid-conversation-output-config-2026-07-01"`

  - `"thinking-binding-controls-2026-08-01"`

  - `"mid-conversation-system-clear-at-2026-08-21"`

  - `"compact-2026-09-04"`

  - `"inline-tools-2026-09-15"`

  - `"mcp-client-2026-09-15"`

  - `"ce-plugins-2026-09-01"`

  - `"spend-limit-reads-2026-09-26"`

  - `"telemetry-destinations-2026-08-11"`

  - `"webhooks-2026-10-07"`

  - `"admin-user-sign-out-2026-10-08"`

  - `"message-threads-2026-08-12"`

  - `"analytics-usage-cost-2026-08-24"`

  - `"experimental-claude-tag-2026-10-21"`

  - `"admin-ip-allowlist-2026-10-22"`

  - `"ce-claude-code-managed-settings-2026-10-06"`

  - `"ce-connectors-2026-09-16"`

  - `"ce-project-tags-2026-10-09"`

  - `"efs-2026-10-01"`

  - `"google-managed-data-controls-2026-09-01"`

  - `"mcp-client-2026-11-21"`

  - `"platform-efs-attestation-2026-11-05"`

  - `"resumption-2026-10-08"`

  - `"thinking-display-titles-2026-12-01"`

  - `"user-profiles-billing-2026-10-01"`

- `"anthropic-workspace-id": optional string`

  Optional header to select the Workspace for this request. The value is a Workspace ID (for example, `wrkspc_011CZkZaBF1tNoB5wlCeusgy`).

  Only needed for credentials that can act on more than one Workspace. A credential that belongs to a specific Workspace may omit it; if sent, it must match that Workspace.

### Body parameters

- `file_id: string`

  ID of a previously uploaded file.

  minLength: 1, maxLength: 128

- `type: "file"`

- `mount_path: optional string or null`

  Mount path in the container. Defaults to `/mnt/session/uploads/<file_id>`.

  minLength: 1, maxLength: 4096

### Returns

- `BetaManagedAgentsFileResource object`

  - `type: "file"`

  - `id: string`

  - `created_at: string`

    A timestamp in RFC 3339 format

    format: date-time

  - `file_id: string`

  - `mount_path: string`

  - `updated_at: string`

    A timestamp in RFC 3339 format

    format: date-time

### Example

```bash
curl https://api.anthropic.com/v1/sessions/$SESSION_ID/resources \
    -H 'Content-Type: application/json' \
    -H 'anthropic-version: 2026-10-21' \
    -H 'anthropic-beta: managed-agents-2026-04-01' \
    -H "Authorization: Bearer $ANTHROPIC_API_KEY" \
    -d '{
          "file_id": "file_011CNha8iCJcU1wXNR6q4V8w",
          "type": "file",
          "mount_path": "/uploads/receipt.pdf"
        }'
```

#### Response (200)

```json
{
  "id": "sesrsc_011CZkZBJq5dWxk9fVLNcPht",
  "created_at": "2026-03-15T10:00:00Z",
  "file_id": "file_011CNha8iCJcU1wXNR6q4V8w",
  "mount_path": "/uploads/receipt.pdf",
  "type": "file",
  "updated_at": "2026-03-15T10:00:00Z"
}
```

### Example (Claude Platform on AWS)

```bash
curl https://aws-external-anthropic.$AWS_REGION.api.aws/v1/sessions/$SESSION_ID/resources \
    -H 'Content-Type: application/json' \
    -H 'anthropic-version: 2026-10-21' \
    -H 'anthropic-beta: managed-agents-2026-04-01' \
    --aws-sigv4 "aws:amz:$AWS_REGION:aws-external-anthropic" \
    --user "$AWS_ACCESS_KEY_ID:$AWS_SECRET_ACCESS_KEY" \
    -H "x-amz-security-token: $AWS_SESSION_TOKEN" \
    -H "anthropic-workspace-id: $ANTHROPIC_AWS_WORKSPACE_ID" \
    -d '{
          "file_id": "file_011CNha8iCJcU1wXNR6q4V8w",
          "type": "file",
          "mount_path": "/uploads/receipt.pdf"
        }'
```

### Example (Google Cloud, Anthropic managed)

```bash
curl https://claude.googleapis.com/v1/projects/$ANTHROPIC_GOOGLE_CLOUD_PROJECT/locations/global/workspaces/$ANTHROPIC_GOOGLE_CLOUD_WORKSPACE_ID/invoke/v1/sessions/$SESSION_ID/resources \
    -H 'Content-Type: application/json' \
    -H 'anthropic-version: 2026-10-21' \
    -H 'anthropic-beta: managed-agents-2026-04-01' \
    -H "Authorization: Bearer $(gcloud auth application-default print-access-token)" \
    -d '{
          "file_id": "file_011CNha8iCJcU1wXNR6q4V8w",
          "type": "file",
          "mount_path": "/uploads/receipt.pdf"
        }'
```

## List Session Resources

**GET** `/v1/sessions/{session_id}/resources`

List Session Resources

### Path parameters

- `session_id: string`

### Query parameters

- `limit: optional number`

  Maximum number of resources to return per page (max 1000). If omitted, returns all resources.

  format: int32, maximum: 1000

- `page: optional string`

  Opaque cursor from a previous response's `next_page` field.

### Headers

- `"anthropic-version": optional string`

  The version of the Claude API you want to use.

  Read more about versioning and our version history [here](https://platform.claude.com/docs/en/api/versioning?sdk=http).

- `"anthropic-beta": optional array of AnthropicBeta`

  This endpoint is in beta: requests must send `managed-agents-2026-04-01` in this header.

  - `string`

  - `"computer-use-2024-10-22"`

  - `"computer-use-2025-01-24"`

  - `"output-128k-2025-02-19"`

  - `"mcp-client-2025-04-04"`

  - `"mcp-client-2025-11-20"`

  - `"dev-full-thinking-2025-05-14"`

  - `"interleaved-thinking-2025-05-14"`

  - `"code-execution-2025-05-22"`

  - `"context-1m-2025-08-07"`

  - `"context-management-2025-06-27"`

  - `"model-context-window-exceeded-2025-08-26"`

  - `"fast-mode-2026-02-01"`

  - `"output-300k-2026-03-24"`

  - `"user-profiles-2026-03-24"`

  - `"user-profiles-2026-08-18"`

  - `"user-profiles-2026-09-04"`

  - `"advisor-tool-2026-03-01"`

  - `"managed-agents-2026-04-01"`

  - `"dreaming-2026-04-21"`

  - `"thinking-token-count-2026-05-13"`

  - `"server-side-fallback-2026-06-01"`

  - `"server-side-fallback-2026-07-01"`

  - `"fallback-credit-2026-06-01"`

  - `"fallback-credit-2026-07-01"`

  - `"agent-memory-2026-07-22"`

  - `"mid-conversation-tool-changes-2026-07-01"`

  - `"compact-2026-01-12"`

  - `"computer-use-2025-11-24"`

  - `"mcp-tunnels-2026-06-22"`

  - `"structured-outputs-2025-11-13"`

  - `"task-budgets-2026-03-13"`

  - `"thinking-display-updates-2026-08-18"`

  - `"mid-conversation-output-config-2026-07-01"`

  - `"thinking-binding-controls-2026-08-01"`

  - `"mid-conversation-system-clear-at-2026-08-21"`

  - `"compact-2026-09-04"`

  - `"inline-tools-2026-09-15"`

  - `"mcp-client-2026-09-15"`

  - `"ce-plugins-2026-09-01"`

  - `"spend-limit-reads-2026-09-26"`

  - `"telemetry-destinations-2026-08-11"`

  - `"webhooks-2026-10-07"`

  - `"admin-user-sign-out-2026-10-08"`

  - `"message-threads-2026-08-12"`

  - `"analytics-usage-cost-2026-08-24"`

  - `"experimental-claude-tag-2026-10-21"`

  - `"admin-ip-allowlist-2026-10-22"`

  - `"ce-claude-code-managed-settings-2026-10-06"`

  - `"ce-connectors-2026-09-16"`

  - `"ce-project-tags-2026-10-09"`

  - `"efs-2026-10-01"`

  - `"google-managed-data-controls-2026-09-01"`

  - `"mcp-client-2026-11-21"`

  - `"platform-efs-attestation-2026-11-05"`

  - `"resumption-2026-10-08"`

  - `"thinking-display-titles-2026-12-01"`

  - `"user-profiles-billing-2026-10-01"`

- `"anthropic-workspace-id": optional string`

  Optional header to select the Workspace for this request. The value is a Workspace ID (for example, `wrkspc_011CZkZaBF1tNoB5wlCeusgy`).

  Only needed for credentials that can act on more than one Workspace. A credential that belongs to a specific Workspace may omit it; if sent, it must match that Workspace.

### Returns

- `data: array of BetaManagedAgentsSessionResource`

  Resources for the session, ordered by `created_at`.

  - `BetaManagedAgentsGitHubRepositoryResource object`

    - `type: "github_repository"`

    - `id: string`

    - `created_at: string`

      A timestamp in RFC 3339 format

      format: date-time

    - `mount_path: string`

    - `updated_at: string`

      A timestamp in RFC 3339 format

      format: date-time

    - `url: string`

    - `checkout: optional BetaManagedAgentsBranchCheckout or BetaManagedAgentsCommitCheckout or null`

      - `BetaManagedAgentsBranchCheckout object`

        - `type: "branch"`

        - `name: string`

          Branch name to check out.

          minLength: 1, maxLength: 255

      - `BetaManagedAgentsCommitCheckout object`

        - `type: "commit"`

        - `sha: string`

          Full commit SHA to check out.

          minLength: 7, maxLength: 64, pattern: ^[0-9a-fA-F]+$

  - `BetaManagedAgentsFileResource object`

    - `type: "file"`

    - `id: string`

    - `created_at: string`

      A timestamp in RFC 3339 format

      format: date-time

    - `file_id: string`

    - `mount_path: string`

    - `updated_at: string`

      A timestamp in RFC 3339 format

      format: date-time

  - `BetaManagedAgentsMemoryStoreResource object`

    A memory store attached to an agent session.

    - `type: "memory_store"`

    - `memory_store_id: string`

      The memory store ID (memstore_...). Must belong to the caller's organization and workspace.

      pattern: ^memstore_[a-zA-Z0-9_]+$

    - `access: optional "read_write" or "read_only" or null`

      Access mode for the mounted store. Defaults to `read_write`. `read_only` mounts the store as a read-only filesystem.

      - `"read_write"`

      - `"read_only"`

    - `description: optional string`

      Description of the memory store, snapshotted at attach time. Rendered into the agent's system prompt. Empty string when the store has no description.

    - `instructions: optional string or null`

      Per-attachment guidance for the agent on how to use this store. Rendered into the memory section of the system prompt. Max 4096 chars.

      maxLength: 4096

    - `mount_path: optional string or null`

      Filesystem path where the store is mounted in the session container, e.g. /mnt/memory/user-preferences. Derived from the store's name. Output-only.

    - `name: optional string or null`

      Display name of the memory store, snapshotted at attach time. Later edits to the store's name do not propagate to this resource.

- `next_page: optional string or null`

  Opaque cursor for the next page. Null when no more results.

### Example

```bash
curl https://api.anthropic.com/v1/sessions/$SESSION_ID/resources \
    -H 'anthropic-version: 2026-10-21' \
    -H 'anthropic-beta: managed-agents-2026-04-01' \
    -H "Authorization: Bearer $ANTHROPIC_API_KEY"
```

#### Response (200)

```json
{
  "data": [
    {
      "id": "sesrsc_011CZkZBJq5dWxk9fVLNcPht",
      "created_at": "2026-03-15T10:00:00Z",
      "file_id": "file_011CNha8iCJcU1wXNR6q4V8w",
      "mount_path": "/uploads/receipt.pdf",
      "type": "file",
      "updated_at": "2026-03-15T10:00:00Z"
    },
    {
      "id": "sesrsc_011CZkZCKr6eXym1gWMPdQiu",
      "created_at": "2026-03-15T10:00:00Z",
      "mount_path": "/workspace/example-repo",
      "type": "github_repository",
      "updated_at": "2026-03-15T10:00:00Z",
      "url": "https://github.com/example-org/example-repo",
      "checkout": {
        "name": "main",
        "type": "branch"
      }
    }
  ],
  "next_page": "page_MjAyNS0wNS0xNFQwMDowMDowMFo="
}
```

### Example (Claude Platform on AWS)

```bash
curl https://aws-external-anthropic.$AWS_REGION.api.aws/v1/sessions/$SESSION_ID/resources \
    -H 'anthropic-version: 2026-10-21' \
    -H 'anthropic-beta: managed-agents-2026-04-01' \
    --aws-sigv4 "aws:amz:$AWS_REGION:aws-external-anthropic" \
    --user "$AWS_ACCESS_KEY_ID:$AWS_SECRET_ACCESS_KEY" \
    -H "x-amz-security-token: $AWS_SESSION_TOKEN" \
    -H "anthropic-workspace-id: $ANTHROPIC_AWS_WORKSPACE_ID"
```

### Example (Google Cloud, Anthropic managed)

```bash
curl https://claude.googleapis.com/v1/projects/$ANTHROPIC_GOOGLE_CLOUD_PROJECT/locations/global/workspaces/$ANTHROPIC_GOOGLE_CLOUD_WORKSPACE_ID/invoke/v1/sessions/$SESSION_ID/resources \
    -H 'anthropic-version: 2026-10-21' \
    -H 'anthropic-beta: managed-agents-2026-04-01' \
    -H "Authorization: Bearer $(gcloud auth application-default print-access-token)"
```

## Get Session Resource

**GET** `/v1/sessions/{session_id}/resources/{resource_id}`

Get Session Resource

### Path parameters

- `session_id: string`

- `resource_id: string`

### Headers

- `"anthropic-version": optional string`

  The version of the Claude API you want to use.

  Read more about versioning and our version history [here](https://platform.claude.com/docs/en/api/versioning?sdk=http).

- `"anthropic-beta": optional array of AnthropicBeta`

  This endpoint is in beta: requests must send `managed-agents-2026-04-01` in this header.

  - `string`

  - `"computer-use-2024-10-22"`

  - `"computer-use-2025-01-24"`

  - `"output-128k-2025-02-19"`

  - `"mcp-client-2025-04-04"`

  - `"mcp-client-2025-11-20"`

  - `"dev-full-thinking-2025-05-14"`

  - `"interleaved-thinking-2025-05-14"`

  - `"code-execution-2025-05-22"`

  - `"context-1m-2025-08-07"`

  - `"context-management-2025-06-27"`

  - `"model-context-window-exceeded-2025-08-26"`

  - `"fast-mode-2026-02-01"`

  - `"output-300k-2026-03-24"`

  - `"user-profiles-2026-03-24"`

  - `"user-profiles-2026-08-18"`

  - `"user-profiles-2026-09-04"`

  - `"advisor-tool-2026-03-01"`

  - `"managed-agents-2026-04-01"`

  - `"dreaming-2026-04-21"`

  - `"thinking-token-count-2026-05-13"`

  - `"server-side-fallback-2026-06-01"`

  - `"server-side-fallback-2026-07-01"`

  - `"fallback-credit-2026-06-01"`

  - `"fallback-credit-2026-07-01"`

  - `"agent-memory-2026-07-22"`

  - `"mid-conversation-tool-changes-2026-07-01"`

  - `"compact-2026-01-12"`

  - `"computer-use-2025-11-24"`

  - `"mcp-tunnels-2026-06-22"`

  - `"structured-outputs-2025-11-13"`

  - `"task-budgets-2026-03-13"`

  - `"thinking-display-updates-2026-08-18"`

  - `"mid-conversation-output-config-2026-07-01"`

  - `"thinking-binding-controls-2026-08-01"`

  - `"mid-conversation-system-clear-at-2026-08-21"`

  - `"compact-2026-09-04"`

  - `"inline-tools-2026-09-15"`

  - `"mcp-client-2026-09-15"`

  - `"ce-plugins-2026-09-01"`

  - `"spend-limit-reads-2026-09-26"`

  - `"telemetry-destinations-2026-08-11"`

  - `"webhooks-2026-10-07"`

  - `"admin-user-sign-out-2026-10-08"`

  - `"message-threads-2026-08-12"`

  - `"analytics-usage-cost-2026-08-24"`

  - `"experimental-claude-tag-2026-10-21"`

  - `"admin-ip-allowlist-2026-10-22"`

  - `"ce-claude-code-managed-settings-2026-10-06"`

  - `"ce-connectors-2026-09-16"`

  - `"ce-project-tags-2026-10-09"`

  - `"efs-2026-10-01"`

  - `"google-managed-data-controls-2026-09-01"`

  - `"mcp-client-2026-11-21"`

  - `"platform-efs-attestation-2026-11-05"`

  - `"resumption-2026-10-08"`

  - `"thinking-display-titles-2026-12-01"`

  - `"user-profiles-billing-2026-10-01"`

- `"anthropic-workspace-id": optional string`

  Optional header to select the Workspace for this request. The value is a Workspace ID (for example, `wrkspc_011CZkZaBF1tNoB5wlCeusgy`).

  Only needed for credentials that can act on more than one Workspace. A credential that belongs to a specific Workspace may omit it; if sent, it must match that Workspace.

### Returns

- `BetaManagedAgentsGitHubRepositoryResource object`

  - `type: "github_repository"`

  - `id: string`

  - `created_at: string`

    A timestamp in RFC 3339 format

    format: date-time

  - `mount_path: string`

  - `updated_at: string`

    A timestamp in RFC 3339 format

    format: date-time

  - `url: string`

  - `checkout: optional BetaManagedAgentsBranchCheckout or BetaManagedAgentsCommitCheckout or null`

    - `BetaManagedAgentsBranchCheckout object`

      - `type: "branch"`

      - `name: string`

        Branch name to check out.

        minLength: 1, maxLength: 255

    - `BetaManagedAgentsCommitCheckout object`

      - `type: "commit"`

      - `sha: string`

        Full commit SHA to check out.

        minLength: 7, maxLength: 64, pattern: ^[0-9a-fA-F]+$

- `BetaManagedAgentsFileResource object`

  - `type: "file"`

  - `id: string`

  - `created_at: string`

    A timestamp in RFC 3339 format

    format: date-time

  - `file_id: string`

  - `mount_path: string`

  - `updated_at: string`

    A timestamp in RFC 3339 format

    format: date-time

- `BetaManagedAgentsMemoryStoreResource object`

  A memory store attached to an agent session.

  - `type: "memory_store"`

  - `memory_store_id: string`

    The memory store ID (memstore_...). Must belong to the caller's organization and workspace.

    pattern: ^memstore_[a-zA-Z0-9_]+$

  - `access: optional "read_write" or "read_only" or null`

    Access mode for the mounted store. Defaults to `read_write`. `read_only` mounts the store as a read-only filesystem.

    - `"read_write"`

    - `"read_only"`

  - `description: optional string`

    Description of the memory store, snapshotted at attach time. Rendered into the agent's system prompt. Empty string when the store has no description.

  - `instructions: optional string or null`

    Per-attachment guidance for the agent on how to use this store. Rendered into the memory section of the system prompt. Max 4096 chars.

    maxLength: 4096

  - `mount_path: optional string or null`

    Filesystem path where the store is mounted in the session container, e.g. /mnt/memory/user-preferences. Derived from the store's name. Output-only.

  - `name: optional string or null`

    Display name of the memory store, snapshotted at attach time. Later edits to the store's name do not propagate to this resource.

### Example

```bash
curl https://api.anthropic.com/v1/sessions/$SESSION_ID/resources/$RESOURCE_ID \
    -H 'anthropic-version: 2026-10-21' \
    -H 'anthropic-beta: managed-agents-2026-04-01' \
    -H "Authorization: Bearer $ANTHROPIC_API_KEY"
```

#### Response (200)

```json
{
  "id": "sesrsc_011CZkZCKr6eXym1gWMPdQiu",
  "created_at": "2026-03-15T10:00:00Z",
  "mount_path": "/workspace/example-repo",
  "type": "github_repository",
  "updated_at": "2026-03-15T10:00:00Z",
  "url": "https://github.com/example-org/example-repo",
  "checkout": {
    "name": "main",
    "type": "branch"
  }
}
```

### Example (Claude Platform on AWS)

```bash
curl https://aws-external-anthropic.$AWS_REGION.api.aws/v1/sessions/$SESSION_ID/resources/$RESOURCE_ID \
    -H 'anthropic-version: 2026-10-21' \
    -H 'anthropic-beta: managed-agents-2026-04-01' \
    --aws-sigv4 "aws:amz:$AWS_REGION:aws-external-anthropic" \
    --user "$AWS_ACCESS_KEY_ID:$AWS_SECRET_ACCESS_KEY" \
    -H "x-amz-security-token: $AWS_SESSION_TOKEN" \
    -H "anthropic-workspace-id: $ANTHROPIC_AWS_WORKSPACE_ID"
```

### Example (Google Cloud, Anthropic managed)

```bash
curl https://claude.googleapis.com/v1/projects/$ANTHROPIC_GOOGLE_CLOUD_PROJECT/locations/global/workspaces/$ANTHROPIC_GOOGLE_CLOUD_WORKSPACE_ID/invoke/v1/sessions/$SESSION_ID/resources/$RESOURCE_ID \
    -H 'anthropic-version: 2026-10-21' \
    -H 'anthropic-beta: managed-agents-2026-04-01' \
    -H "Authorization: Bearer $(gcloud auth application-default print-access-token)"
```

## Update Session Resource

**POST** `/v1/sessions/{session_id}/resources/{resource_id}`

Update Session Resource

### Path parameters

- `session_id: string`

- `resource_id: string`

### Headers

- `"anthropic-version": optional string`

  The version of the Claude API you want to use.

  Read more about versioning and our version history [here](https://platform.claude.com/docs/en/api/versioning?sdk=http).

- `"anthropic-beta": optional array of AnthropicBeta`

  This endpoint is in beta: requests must send `managed-agents-2026-04-01` in this header.

  - `string`

  - `"computer-use-2024-10-22"`

  - `"computer-use-2025-01-24"`

  - `"output-128k-2025-02-19"`

  - `"mcp-client-2025-04-04"`

  - `"mcp-client-2025-11-20"`

  - `"dev-full-thinking-2025-05-14"`

  - `"interleaved-thinking-2025-05-14"`

  - `"code-execution-2025-05-22"`

  - `"context-1m-2025-08-07"`

  - `"context-management-2025-06-27"`

  - `"model-context-window-exceeded-2025-08-26"`

  - `"fast-mode-2026-02-01"`

  - `"output-300k-2026-03-24"`

  - `"user-profiles-2026-03-24"`

  - `"user-profiles-2026-08-18"`

  - `"user-profiles-2026-09-04"`

  - `"advisor-tool-2026-03-01"`

  - `"managed-agents-2026-04-01"`

  - `"dreaming-2026-04-21"`

  - `"thinking-token-count-2026-05-13"`

  - `"server-side-fallback-2026-06-01"`

  - `"server-side-fallback-2026-07-01"`

  - `"fallback-credit-2026-06-01"`

  - `"fallback-credit-2026-07-01"`

  - `"agent-memory-2026-07-22"`

  - `"mid-conversation-tool-changes-2026-07-01"`

  - `"compact-2026-01-12"`

  - `"computer-use-2025-11-24"`

  - `"mcp-tunnels-2026-06-22"`

  - `"structured-outputs-2025-11-13"`

  - `"task-budgets-2026-03-13"`

  - `"thinking-display-updates-2026-08-18"`

  - `"mid-conversation-output-config-2026-07-01"`

  - `"thinking-binding-controls-2026-08-01"`

  - `"mid-conversation-system-clear-at-2026-08-21"`

  - `"compact-2026-09-04"`

  - `"inline-tools-2026-09-15"`

  - `"mcp-client-2026-09-15"`

  - `"ce-plugins-2026-09-01"`

  - `"spend-limit-reads-2026-09-26"`

  - `"telemetry-destinations-2026-08-11"`

  - `"webhooks-2026-10-07"`

  - `"admin-user-sign-out-2026-10-08"`

  - `"message-threads-2026-08-12"`

  - `"analytics-usage-cost-2026-08-24"`

  - `"experimental-claude-tag-2026-10-21"`

  - `"admin-ip-allowlist-2026-10-22"`

  - `"ce-claude-code-managed-settings-2026-10-06"`

  - `"ce-connectors-2026-09-16"`

  - `"ce-project-tags-2026-10-09"`

  - `"efs-2026-10-01"`

  - `"google-managed-data-controls-2026-09-01"`

  - `"mcp-client-2026-11-21"`

  - `"platform-efs-attestation-2026-11-05"`

  - `"resumption-2026-10-08"`

  - `"thinking-display-titles-2026-12-01"`

  - `"user-profiles-billing-2026-10-01"`

- `"anthropic-workspace-id": optional string`

  Optional header to select the Workspace for this request. The value is a Workspace ID (for example, `wrkspc_011CZkZaBF1tNoB5wlCeusgy`).

  Only needed for credentials that can act on more than one Workspace. A credential that belongs to a specific Workspace may omit it; if sent, it must match that Workspace.

### Body parameters

- `authorization_token: string`

  New authorization token for the resource. Currently only `github_repository` resources support token rotation.

  minLength: 1, maxLength: 4096

### Returns

- `BetaManagedAgentsGitHubRepositoryResource object`

  - `type: "github_repository"`

  - `id: string`

  - `created_at: string`

    A timestamp in RFC 3339 format

    format: date-time

  - `mount_path: string`

  - `updated_at: string`

    A timestamp in RFC 3339 format

    format: date-time

  - `url: string`

  - `checkout: optional BetaManagedAgentsBranchCheckout or BetaManagedAgentsCommitCheckout or null`

    - `BetaManagedAgentsBranchCheckout object`

      - `type: "branch"`

      - `name: string`

        Branch name to check out.

        minLength: 1, maxLength: 255

    - `BetaManagedAgentsCommitCheckout object`

      - `type: "commit"`

      - `sha: string`

        Full commit SHA to check out.

        minLength: 7, maxLength: 64, pattern: ^[0-9a-fA-F]+$

- `BetaManagedAgentsFileResource object`

  - `type: "file"`

  - `id: string`

  - `created_at: string`

    A timestamp in RFC 3339 format

    format: date-time

  - `file_id: string`

  - `mount_path: string`

  - `updated_at: string`

    A timestamp in RFC 3339 format

    format: date-time

- `BetaManagedAgentsMemoryStoreResource object`

  A memory store attached to an agent session.

  - `type: "memory_store"`

  - `memory_store_id: string`

    The memory store ID (memstore_...). Must belong to the caller's organization and workspace.

    pattern: ^memstore_[a-zA-Z0-9_]+$

  - `access: optional "read_write" or "read_only" or null`

    Access mode for the mounted store. Defaults to `read_write`. `read_only` mounts the store as a read-only filesystem.

    - `"read_write"`

    - `"read_only"`

  - `description: optional string`

    Description of the memory store, snapshotted at attach time. Rendered into the agent's system prompt. Empty string when the store has no description.

  - `instructions: optional string or null`

    Per-attachment guidance for the agent on how to use this store. Rendered into the memory section of the system prompt. Max 4096 chars.

    maxLength: 4096

  - `mount_path: optional string or null`

    Filesystem path where the store is mounted in the session container, e.g. /mnt/memory/user-preferences. Derived from the store's name. Output-only.

  - `name: optional string or null`

    Display name of the memory store, snapshotted at attach time. Later edits to the store's name do not propagate to this resource.

### Example

```bash
curl https://api.anthropic.com/v1/sessions/$SESSION_ID/resources/$RESOURCE_ID \
    -H 'Content-Type: application/json' \
    -H 'anthropic-version: 2026-10-21' \
    -H 'anthropic-beta: managed-agents-2026-04-01' \
    -H "Authorization: Bearer $ANTHROPIC_API_KEY" \
    -d '{
          "authorization_token": "ghp_exampletoken"
        }'
```

#### Response (200)

```json
{
  "id": "sesrsc_011CZkZCKr6eXym1gWMPdQiu",
  "created_at": "2026-03-15T10:00:00Z",
  "mount_path": "/workspace/example-repo",
  "type": "github_repository",
  "updated_at": "2026-03-15T10:00:00Z",
  "url": "https://github.com/example-org/example-repo",
  "checkout": {
    "name": "main",
    "type": "branch"
  }
}
```

### Example (Claude Platform on AWS)

```bash
curl https://aws-external-anthropic.$AWS_REGION.api.aws/v1/sessions/$SESSION_ID/resources/$RESOURCE_ID \
    -H 'Content-Type: application/json' \
    -H 'anthropic-version: 2026-10-21' \
    -H 'anthropic-beta: managed-agents-2026-04-01' \
    --aws-sigv4 "aws:amz:$AWS_REGION:aws-external-anthropic" \
    --user "$AWS_ACCESS_KEY_ID:$AWS_SECRET_ACCESS_KEY" \
    -H "x-amz-security-token: $AWS_SESSION_TOKEN" \
    -H "anthropic-workspace-id: $ANTHROPIC_AWS_WORKSPACE_ID" \
    -d '{
          "authorization_token": "ghp_exampletoken"
        }'
```

### Example (Google Cloud, Anthropic managed)

```bash
curl https://claude.googleapis.com/v1/projects/$ANTHROPIC_GOOGLE_CLOUD_PROJECT/locations/global/workspaces/$ANTHROPIC_GOOGLE_CLOUD_WORKSPACE_ID/invoke/v1/sessions/$SESSION_ID/resources/$RESOURCE_ID \
    -H 'Content-Type: application/json' \
    -H 'anthropic-version: 2026-10-21' \
    -H 'anthropic-beta: managed-agents-2026-04-01' \
    -H "Authorization: Bearer $(gcloud auth application-default print-access-token)" \
    -d '{
          "authorization_token": "ghp_exampletoken"
        }'
```

## Delete Session Resource

**DELETE** `/v1/sessions/{session_id}/resources/{resource_id}`

Delete Session Resource

### Path parameters

- `session_id: string`

- `resource_id: string`

### Headers

- `"anthropic-version": optional string`

  The version of the Claude API you want to use.

  Read more about versioning and our version history [here](https://platform.claude.com/docs/en/api/versioning?sdk=http).

- `"anthropic-beta": optional array of AnthropicBeta`

  This endpoint is in beta: requests must send `managed-agents-2026-04-01` in this header.

  - `string`

  - `"computer-use-2024-10-22"`

  - `"computer-use-2025-01-24"`

  - `"output-128k-2025-02-19"`

  - `"mcp-client-2025-04-04"`

  - `"mcp-client-2025-11-20"`

  - `"dev-full-thinking-2025-05-14"`

  - `"interleaved-thinking-2025-05-14"`

  - `"code-execution-2025-05-22"`

  - `"context-1m-2025-08-07"`

  - `"context-management-2025-06-27"`

  - `"model-context-window-exceeded-2025-08-26"`

  - `"fast-mode-2026-02-01"`

  - `"output-300k-2026-03-24"`

  - `"user-profiles-2026-03-24"`

  - `"user-profiles-2026-08-18"`

  - `"user-profiles-2026-09-04"`

  - `"advisor-tool-2026-03-01"`

  - `"managed-agents-2026-04-01"`

  - `"dreaming-2026-04-21"`

  - `"thinking-token-count-2026-05-13"`

  - `"server-side-fallback-2026-06-01"`

  - `"server-side-fallback-2026-07-01"`

  - `"fallback-credit-2026-06-01"`

  - `"fallback-credit-2026-07-01"`

  - `"agent-memory-2026-07-22"`

  - `"mid-conversation-tool-changes-2026-07-01"`

  - `"compact-2026-01-12"`

  - `"computer-use-2025-11-24"`

  - `"mcp-tunnels-2026-06-22"`

  - `"structured-outputs-2025-11-13"`

  - `"task-budgets-2026-03-13"`

  - `"thinking-display-updates-2026-08-18"`

  - `"mid-conversation-output-config-2026-07-01"`

  - `"thinking-binding-controls-2026-08-01"`

  - `"mid-conversation-system-clear-at-2026-08-21"`

  - `"compact-2026-09-04"`

  - `"inline-tools-2026-09-15"`

  - `"mcp-client-2026-09-15"`

  - `"ce-plugins-2026-09-01"`

  - `"spend-limit-reads-2026-09-26"`

  - `"telemetry-destinations-2026-08-11"`

  - `"webhooks-2026-10-07"`

  - `"admin-user-sign-out-2026-10-08"`

  - `"message-threads-2026-08-12"`

  - `"analytics-usage-cost-2026-08-24"`

  - `"experimental-claude-tag-2026-10-21"`

  - `"admin-ip-allowlist-2026-10-22"`

  - `"ce-claude-code-managed-settings-2026-10-06"`

  - `"ce-connectors-2026-09-16"`

  - `"ce-project-tags-2026-10-09"`

  - `"efs-2026-10-01"`

  - `"google-managed-data-controls-2026-09-01"`

  - `"mcp-client-2026-11-21"`

  - `"platform-efs-attestation-2026-11-05"`

  - `"resumption-2026-10-08"`

  - `"thinking-display-titles-2026-12-01"`

  - `"user-profiles-billing-2026-10-01"`

- `"anthropic-workspace-id": optional string`

  Optional header to select the Workspace for this request. The value is a Workspace ID (for example, `wrkspc_011CZkZaBF1tNoB5wlCeusgy`).

  Only needed for credentials that can act on more than one Workspace. A credential that belongs to a specific Workspace may omit it; if sent, it must match that Workspace.

### Returns

- `BetaManagedAgentsDeleteSessionResource object`

  Confirmation of resource deletion.

  - `type: "session_resource_deleted"`

  - `session_resource_id: string`

    ID of the deleted session resource.

  - `id: string`

    **Deprecated**: Use `session_resource_id` instead; `id` always has the same value.

### Example

```bash
curl https://api.anthropic.com/v1/sessions/$SESSION_ID/resources/$RESOURCE_ID \
    -X DELETE \
    -H 'anthropic-version: 2026-10-21' \
    -H 'anthropic-beta: managed-agents-2026-04-01' \
    -H "Authorization: Bearer $ANTHROPIC_API_KEY"
```

#### Response (200)

```json
{
  "id": "sesrsc_011CZkZBJq5dWxk9fVLNcPht",
  "session_resource_id": "sesrsc_011CZkZBJq5dWxk9fVLNcPht",
  "type": "session_resource_deleted"
}
```

### Example (Claude Platform on AWS)

```bash
curl https://aws-external-anthropic.$AWS_REGION.api.aws/v1/sessions/$SESSION_ID/resources/$RESOURCE_ID \
    -X DELETE \
    -H 'anthropic-version: 2026-10-21' \
    -H 'anthropic-beta: managed-agents-2026-04-01' \
    --aws-sigv4 "aws:amz:$AWS_REGION:aws-external-anthropic" \
    --user "$AWS_ACCESS_KEY_ID:$AWS_SECRET_ACCESS_KEY" \
    -H "x-amz-security-token: $AWS_SESSION_TOKEN" \
    -H "anthropic-workspace-id: $ANTHROPIC_AWS_WORKSPACE_ID"
```

### Example (Google Cloud, Anthropic managed)

```bash
curl https://claude.googleapis.com/v1/projects/$ANTHROPIC_GOOGLE_CLOUD_PROJECT/locations/global/workspaces/$ANTHROPIC_GOOGLE_CLOUD_WORKSPACE_ID/invoke/v1/sessions/$SESSION_ID/resources/$RESOURCE_ID \
    -X DELETE \
    -H 'anthropic-version: 2026-10-21' \
    -H 'anthropic-beta: managed-agents-2026-04-01' \
    -H "Authorization: Bearer $(gcloud auth application-default print-access-token)"
```

## Domain types

### Beta Managed Agents Delete Session Resource

- `BetaManagedAgentsDeleteSessionResource object`

  Confirmation of resource deletion.

  - `type: "session_resource_deleted"`

  - `session_resource_id: string`

    ID of the deleted session resource.

  - `id: string`

    **Deprecated**: Use `session_resource_id` instead; `id` always has the same value.

### Beta Managed Agents File Resource

- `BetaManagedAgentsFileResource object`

  - `type: "file"`

  - `id: string`

  - `created_at: string`

    A timestamp in RFC 3339 format

    format: date-time

  - `file_id: string`

  - `mount_path: string`

  - `updated_at: string`

    A timestamp in RFC 3339 format

    format: date-time

### Beta Managed Agents GitHub Repository Resource

- `BetaManagedAgentsGitHubRepositoryResource object`

  - `type: "github_repository"`

  - `id: string`

  - `created_at: string`

    A timestamp in RFC 3339 format

    format: date-time

  - `mount_path: string`

  - `updated_at: string`

    A timestamp in RFC 3339 format

    format: date-time

  - `url: string`

  - `checkout: optional BetaManagedAgentsBranchCheckout or BetaManagedAgentsCommitCheckout or null`

    - `BetaManagedAgentsBranchCheckout object`

      - `type: "branch"`

      - `name: string`

        Branch name to check out.

        minLength: 1, maxLength: 255

    - `BetaManagedAgentsCommitCheckout object`

      - `type: "commit"`

      - `sha: string`

        Full commit SHA to check out.

        minLength: 7, maxLength: 64, pattern: ^[0-9a-fA-F]+$

### Beta Managed Agents Memory Store Resource

- `BetaManagedAgentsMemoryStoreResource object`

  A memory store attached to an agent session.

  - `type: "memory_store"`

  - `memory_store_id: string`

    The memory store ID (memstore_...). Must belong to the caller's organization and workspace.

    pattern: ^memstore_[a-zA-Z0-9_]+$

  - `access: optional "read_write" or "read_only" or null`

    Access mode for the mounted store. Defaults to `read_write`. `read_only` mounts the store as a read-only filesystem.

    - `"read_write"`

    - `"read_only"`

  - `description: optional string`

    Description of the memory store, snapshotted at attach time. Rendered into the agent's system prompt. Empty string when the store has no description.

  - `instructions: optional string or null`

    Per-attachment guidance for the agent on how to use this store. Rendered into the memory section of the system prompt. Max 4096 chars.

    maxLength: 4096

  - `mount_path: optional string or null`

    Filesystem path where the store is mounted in the session container, e.g. /mnt/memory/user-preferences. Derived from the store's name. Output-only.

  - `name: optional string or null`

    Display name of the memory store, snapshotted at attach time. Later edits to the store's name do not propagate to this resource.

### Beta Managed Agents Session Resource

- `BetaManagedAgentsSessionResource = BetaManagedAgentsGitHubRepositoryResource or BetaManagedAgentsFileResource or BetaManagedAgentsMemoryStoreResource`

  - `BetaManagedAgentsGitHubRepositoryResource object`

    - `type: "github_repository"`

    - `id: string`

    - `created_at: string`

      A timestamp in RFC 3339 format

      format: date-time

    - `mount_path: string`

    - `updated_at: string`

      A timestamp in RFC 3339 format

      format: date-time

    - `url: string`

    - `checkout: optional BetaManagedAgentsBranchCheckout or BetaManagedAgentsCommitCheckout or null`

      - `BetaManagedAgentsBranchCheckout object`

        - `type: "branch"`

        - `name: string`

          Branch name to check out.

          minLength: 1, maxLength: 255

      - `BetaManagedAgentsCommitCheckout object`

        - `type: "commit"`

        - `sha: string`

          Full commit SHA to check out.

          minLength: 7, maxLength: 64, pattern: ^[0-9a-fA-F]+$

  - `BetaManagedAgentsFileResource object`

    - `type: "file"`

    - `id: string`

    - `created_at: string`

      A timestamp in RFC 3339 format

      format: date-time

    - `file_id: string`

    - `mount_path: string`

    - `updated_at: string`

      A timestamp in RFC 3339 format

      format: date-time

  - `BetaManagedAgentsMemoryStoreResource object`

    A memory store attached to an agent session.

    - `type: "memory_store"`

    - `memory_store_id: string`

      The memory store ID (memstore_...). Must belong to the caller's organization and workspace.

      pattern: ^memstore_[a-zA-Z0-9_]+$

    - `access: optional "read_write" or "read_only" or null`

      Access mode for the mounted store. Defaults to `read_write`. `read_only` mounts the store as a read-only filesystem.

      - `"read_write"`

      - `"read_only"`

    - `description: optional string`

      Description of the memory store, snapshotted at attach time. Rendered into the agent's system prompt. Empty string when the store has no description.

    - `instructions: optional string or null`

      Per-attachment guidance for the agent on how to use this store. Rendered into the memory section of the system prompt. Max 4096 chars.

      maxLength: 4096

    - `mount_path: optional string or null`

      Filesystem path where the store is mounted in the session container, e.g. /mnt/memory/user-preferences. Derived from the store's name. Output-only.

    - `name: optional string or null`

      Display name of the memory store, snapshotted at attach time. Later edits to the store's name do not propagate to this resource.

### Resource Retrieve Response

- `ResourceRetrieveResponse = BetaManagedAgentsGitHubRepositoryResource or BetaManagedAgentsFileResource or BetaManagedAgentsMemoryStoreResource`

  The requested session resource.

  - `BetaManagedAgentsGitHubRepositoryResource object`

    - `type: "github_repository"`

    - `id: string`

    - `created_at: string`

      A timestamp in RFC 3339 format

      format: date-time

    - `mount_path: string`

    - `updated_at: string`

      A timestamp in RFC 3339 format

      format: date-time

    - `url: string`

    - `checkout: optional BetaManagedAgentsBranchCheckout or BetaManagedAgentsCommitCheckout or null`

      - `BetaManagedAgentsBranchCheckout object`

        - `type: "branch"`

        - `name: string`

          Branch name to check out.

          minLength: 1, maxLength: 255

      - `BetaManagedAgentsCommitCheckout object`

        - `type: "commit"`

        - `sha: string`

          Full commit SHA to check out.

          minLength: 7, maxLength: 64, pattern: ^[0-9a-fA-F]+$

  - `BetaManagedAgentsFileResource object`

    - `type: "file"`

    - `id: string`

    - `created_at: string`

      A timestamp in RFC 3339 format

      format: date-time

    - `file_id: string`

    - `mount_path: string`

    - `updated_at: string`

      A timestamp in RFC 3339 format

      format: date-time

  - `BetaManagedAgentsMemoryStoreResource object`

    A memory store attached to an agent session.

    - `type: "memory_store"`

    - `memory_store_id: string`

      The memory store ID (memstore_...). Must belong to the caller's organization and workspace.

      pattern: ^memstore_[a-zA-Z0-9_]+$

    - `access: optional "read_write" or "read_only" or null`

      Access mode for the mounted store. Defaults to `read_write`. `read_only` mounts the store as a read-only filesystem.

      - `"read_write"`

      - `"read_only"`

    - `description: optional string`

      Description of the memory store, snapshotted at attach time. Rendered into the agent's system prompt. Empty string when the store has no description.

    - `instructions: optional string or null`

      Per-attachment guidance for the agent on how to use this store. Rendered into the memory section of the system prompt. Max 4096 chars.

      maxLength: 4096

    - `mount_path: optional string or null`

      Filesystem path where the store is mounted in the session container, e.g. /mnt/memory/user-preferences. Derived from the store's name. Output-only.

    - `name: optional string or null`

      Display name of the memory store, snapshotted at attach time. Later edits to the store's name do not propagate to this resource.

### Resource Update Response

- `ResourceUpdateResponse = BetaManagedAgentsGitHubRepositoryResource or BetaManagedAgentsFileResource or BetaManagedAgentsMemoryStoreResource`

  The updated session resource.

  - `BetaManagedAgentsGitHubRepositoryResource object`

    - `type: "github_repository"`

    - `id: string`

    - `created_at: string`

      A timestamp in RFC 3339 format

      format: date-time

    - `mount_path: string`

    - `updated_at: string`

      A timestamp in RFC 3339 format

      format: date-time

    - `url: string`

    - `checkout: optional BetaManagedAgentsBranchCheckout or BetaManagedAgentsCommitCheckout or null`

      - `BetaManagedAgentsBranchCheckout object`

        - `type: "branch"`

        - `name: string`

          Branch name to check out.

          minLength: 1, maxLength: 255

      - `BetaManagedAgentsCommitCheckout object`

        - `type: "commit"`

        - `sha: string`

          Full commit SHA to check out.

          minLength: 7, maxLength: 64, pattern: ^[0-9a-fA-F]+$

  - `BetaManagedAgentsFileResource object`

    - `type: "file"`

    - `id: string`

    - `created_at: string`

      A timestamp in RFC 3339 format

      format: date-time

    - `file_id: string`

    - `mount_path: string`

    - `updated_at: string`

      A timestamp in RFC 3339 format

      format: date-time

  - `BetaManagedAgentsMemoryStoreResource object`

    A memory store attached to an agent session.

    - `type: "memory_store"`

    - `memory_store_id: string`

      The memory store ID (memstore_...). Must belong to the caller's organization and workspace.

      pattern: ^memstore_[a-zA-Z0-9_]+$

    - `access: optional "read_write" or "read_only" or null`

      Access mode for the mounted store. Defaults to `read_write`. `read_only` mounts the store as a read-only filesystem.

      - `"read_write"`

      - `"read_only"`

    - `description: optional string`

      Description of the memory store, snapshotted at attach time. Rendered into the agent's system prompt. Empty string when the store has no description.

    - `instructions: optional string or null`

      Per-attachment guidance for the agent on how to use this store. Rendered into the memory section of the system prompt. Max 4096 chars.

      maxLength: 4096

    - `mount_path: optional string or null`

      Filesystem path where the store is mounted in the session container, e.g. /mnt/memory/user-preferences. Derived from the store's name. Output-only.

    - `name: optional string or null`

      Display name of the memory store, snapshotted at attach time. Later edits to the store's name do not propagate to this resource.