---
title: Respond to Review Case
url: https://platform.claude.com/docs/en/api/beta/compliance/review/cases/respond
---

# Respond to Review Case

**POST** `/v1/compliance/review/cases/{case_id}/respond`

Send your conclusion on a review case. A response closes the case, and a closed case can't be reopened.

Only the first response counts. A request is safe to send again: if the closed case has a response with the same field values, in any list order, the API returns 200 and changes nothing. If the closed case has a different response, or none, the API returns a 400 with `case_closed` in `error.details.error_code`.

If your end customer reviews this case instead of you, the API returns a 403 with `case_reviewed_by_end_customer` in `error.details.error_code`.

An Admin API key with the `write:compliance_review_cases` scope can call this endpoint.

## Path parameters

- `case_id: string`

  The ID of the case (`rvc_...`).

## Headers

- `"anthropic-version": optional string`

  The version of the Claude API you want to use.

  Read more about versioning and our version history [here](https://platform.claude.com/docs/en/api/versioning?sdk=http).

- `"anthropic-beta": optional array of AnthropicBeta`

  Optional header to specify the beta version(s) you want to use.

  - `string`

  - `"computer-use-2024-10-22"`

  - `"computer-use-2025-01-24"`

  - `"output-128k-2025-02-19"`

  - `"mcp-client-2025-04-04"`

  - `"mcp-client-2025-11-20"`

  - `"dev-full-thinking-2025-05-14"`

  - `"interleaved-thinking-2025-05-14"`

  - `"code-execution-2025-05-22"`

  - `"context-1m-2025-08-07"`

  - `"context-management-2025-06-27"`

  - `"model-context-window-exceeded-2025-08-26"`

  - `"fast-mode-2026-02-01"`

  - `"output-300k-2026-03-24"`

  - `"user-profiles-2026-03-24"`

  - `"user-profiles-2026-08-18"`

  - `"user-profiles-2026-09-04"`

  - `"advisor-tool-2026-03-01"`

  - `"managed-agents-2026-04-01"`

  - `"dreaming-2026-04-21"`

  - `"thinking-token-count-2026-05-13"`

  - `"server-side-fallback-2026-06-01"`

  - `"server-side-fallback-2026-07-01"`

  - `"fallback-credit-2026-06-01"`

  - `"fallback-credit-2026-07-01"`

  - `"agent-memory-2026-07-22"`

  - `"mid-conversation-tool-changes-2026-07-01"`

  - `"compact-2026-01-12"`

  - `"computer-use-2025-11-24"`

  - `"mcp-tunnels-2026-06-22"`

  - `"structured-outputs-2025-11-13"`

  - `"task-budgets-2026-03-13"`

  - `"thinking-display-updates-2026-08-18"`

  - `"mid-conversation-output-config-2026-07-01"`

  - `"thinking-binding-controls-2026-08-01"`

  - `"mid-conversation-system-clear-at-2026-08-21"`

  - `"compact-2026-09-04"`

  - `"inline-tools-2026-09-15"`

  - `"mcp-client-2026-09-15"`

  - `"ce-plugins-2026-09-01"`

  - `"spend-limit-reads-2026-09-26"`

  - `"telemetry-destinations-2026-08-11"`

  - `"webhooks-2026-10-07"`

  - `"admin-user-sign-out-2026-10-08"`

  - `"message-threads-2026-08-12"`

  - `"analytics-usage-cost-2026-08-24"`

  - `"experimental-claude-tag-2026-10-21"`

  - `"admin-ip-allowlist-2026-10-22"`

  - `"ce-claude-code-managed-settings-2026-10-06"`

  - `"ce-connectors-2026-09-16"`

  - `"ce-project-tags-2026-10-09"`

  - `"efs-2026-10-01"`

  - `"google-managed-data-controls-2026-09-01"`

  - `"mcp-client-2026-11-21"`

  - `"platform-efs-attestation-2026-11-05"`

  - `"resumption-2026-10-08"`

  - `"thinking-display-titles-2026-12-01"`

  - `"user-profiles-billing-2026-10-01"`

## Body parameters

- `determination: BetaComplianceReviewDetermination`

  Your conclusion on the case as a whole. Anthropic doesn't check it against `verdicts`.

  - `"violation"`

    The messages violated a policy.

  - `"no_violation"`

    The messages violated no policy.

- `policy_categories: optional array of BetaComplianceReviewViolatedPolicyCategory`

  The policy categories that you found were violated. Send one to four with `violation`, and none with `no_violation`. They need not match the case's own. Each value is one of `cyber`, `bio`, `chem`, `radnuc` (radiological or nuclear weapons), `cgw` (conventional weapons), `mgw` (military-grade weapons systems), `io` (influence operations), `fraud`, `violent_extremism`, `surveillance`, `human_exploitation`, `self_harm`, `adult_content`, `reasoning_extraction`, `frontier_llm` (use of the model to accelerate frontier AI research and development in restricted ways), `compromised_key` or `other`, and can appear once.

  - `"cyber"`

  - `"bio"`

  - `"chem"`

  - `"radnuc"`

  - `"cgw"`

  - `"mgw"`

  - `"io"`

  - `"fraud"`

  - `"violent_extremism"`

  - `"surveillance"`

  - `"human_exploitation"`

  - `"self_harm"`

  - `"adult_content"`

  - `"reasoning_extraction"`

  - `"frontier_llm"`

  - `"compromised_key"`

  - `"other"`

- `verdicts: optional array of BetaComplianceReviewVerdictParam`

  Your conclusions on individual messages of the case. They need not cover every message, and each `item_id` can appear once.

  - `determination: BetaComplianceReviewDetermination`

    Your conclusion on this message.

  - `item_id: string`

    The `item_id` of one of the case's `transcripts`.

  - `policy_category: optional BetaComplianceReviewViolatedPolicyCategory or null`

    The policy category that this message violated, from the values that the request's `policy_categories` accepts. Optional with `violation`. Leave it out with `no_violation`.

    - `"cyber"`

    - `"bio"`

    - `"chem"`

    - `"radnuc"`

    - `"cgw"`

    - `"mgw"`

    - `"io"`

    - `"fraud"`

    - `"violent_extremism"`

    - `"surveillance"`

    - `"human_exploitation"`

    - `"self_harm"`

    - `"adult_content"`

    - `"reasoning_extraction"`

    - `"frontier_llm"`

    - `"compromised_key"`

    - `"other"`

## Returns

- `BetaComplianceReviewCase object`

  A record of an organization's messages that Anthropic flagged and sent to the organization to review. It lists the messages by ID and doesn't include their content.

  - `type: "compliance_review_case"`

    The object type, always `compliance_review_case`.

  - `id: string`

    The unique ID of the case (`rvc_...`).

  - `created_at: string`

    When Anthropic sent the case. The time you have to respond starts here.

    format: date-time

  - `enforcement_actions: array of BetaComplianceReviewCaseAction`

    The enforcement actions that Anthropic recorded on the case, oldest first. Anthropic can add actions after sending the case. An action will stay in the list even if Anthropic lifts it.

    - `BetaComplianceReviewRefusalAction object`

      At least one listed message ended in a refusal.

      - `type: "refusal"`

    - `BetaComplianceReviewWarningLetterAction object`

      Anthropic emailed the organization a warning.

      - `type: "warning_letter"`

    - `BetaComplianceReviewOrganizationBannedAction object`

      Anthropic suspended the whole organization.

      - `type: "organization_banned"`

  - `organization_id: string`

    The UUID of the organization that sent the flagged messages, which the case belongs to.

  - `policy_categories: array of BetaComplianceReviewPolicyCategory`

    Anthropic's labels for why the messages were flagged, such as `cyber` or `fraud`. There is at least one. New values can appear, so accept a value that you don't know.

    - `"cyber"`

    - `"bio"`

    - `"chem"`

    - `"radnuc"`

    - `"cgw"`

    - `"mgw"`

    - `"io"`

    - `"fraud"`

    - `"violent_extremism"`

    - `"surveillance"`

    - `"human_exploitation"`

    - `"self_harm"`

    - `"adult_content"`

    - `"reasoning_extraction"`

    - `"frontier_llm"`

    - `"compromised_key"`

    - `"benign"`

    - `"other"`

    - `"undetermined"`

  - `status: BetaComplianceReviewCaseStatus`

    Whether Anthropic is still waiting for a response.

    - `BetaComplianceReviewCaseOpen object`

      Anthropic is waiting for a response to the case.

      - `type: "open"`

    - `BetaComplianceReviewCaseClosed object`

      Anthropic has stopped waiting for a response. A closed case stays closed.

      - `type: "closed"`

      - `reason: BetaComplianceReviewCaseCloseReason`

        Why the case closed. It doesn't change afterwards.

        - `type: "responded" or "window_ended" or "ended_by_anthropic"`

          `responded` means that Anthropic recorded a response. `window_ended` means that the time to respond ended with no response. `ended_by_anthropic` means that Anthropic ended the case before that time was over. New values can appear, so accept a value that you don't know.

          - `"responded"`

          - `"window_ended"`

          - `"ended_by_anthropic"`

  - `transcripts: array of BetaComplianceReviewTranscript`

    The flagged messages. There is at least one, and the list isn't paginated.

    - `item_id: string`

      The ID of the flagged message.

    - `user_profile_id: string or null`

      The ID of the user profile that the message belongs to. Null when the message belongs to none, or when the profile can no longer be looked up.

  - `updated_at: string`

    When the case last changed. It changes when Anthropic sends the case, when the case closes, and when Anthropic sends a notice about the case.

    format: date-time

  - `workspace_id: string or null`

    The ID of the workspace that sent the flagged messages (`wrkspc_...`). Null when the messages have no workspace, and it can be null for the default workspace.

  - `enforcement_action: BetaComplianceReviewEnforcementAction or null`

    **Deprecated**: Use `enforcement_actions` instead. It also lists warnings and bans.

    The case's refusal. Null when no refusal applied to the case. This field never has another type.

    - `BetaComplianceReviewRefusalAction object`

      At least one listed message ended in a refusal.

## Example

```bash
curl https://api.anthropic.com/v1/compliance/review/cases/$CASE_ID/respond \
    -H 'Content-Type: application/json' \
    -H 'anthropic-version: 2026-10-21' \
    -H "Authorization: Bearer $ANTHROPIC_API_KEY" \
    -d '{
          "determination": "no_violation"
        }'
```

### Response (200)

```json
{
  "id": "id",
  "created_at": "2019-12-27T18:11:19.117Z",
  "enforcement_action": {
    "type": "refusal"
  },
  "enforcement_actions": [
    {
      "type": "refusal"
    }
  ],
  "organization_id": "organization_id",
  "policy_categories": [
    "cyber"
  ],
  "status": {
    "type": "open"
  },
  "transcripts": [
    {
      "item_id": "item_id",
      "user_profile_id": "user_profile_id"
    }
  ],
  "type": "compliance_review_case",
  "updated_at": "2019-12-27T18:11:19.117Z",
  "workspace_id": "workspace_id"
}
```

## Example (Claude Platform on AWS)

```bash
curl https://aws-external-anthropic.$AWS_REGION.api.aws/v1/compliance/review/cases/$CASE_ID/respond \
    -H 'Content-Type: application/json' \
    -H 'anthropic-version: 2026-10-21' \
    --aws-sigv4 "aws:amz:$AWS_REGION:aws-external-anthropic" \
    --user "$AWS_ACCESS_KEY_ID:$AWS_SECRET_ACCESS_KEY" \
    -H "x-amz-security-token: $AWS_SESSION_TOKEN" \
    -H "anthropic-workspace-id: $ANTHROPIC_AWS_WORKSPACE_ID" \
    -d '{
          "determination": "no_violation"
        }'
```

## Example (Google Cloud, Anthropic managed)

```bash
curl https://claude.googleapis.com/v1/projects/$ANTHROPIC_GOOGLE_CLOUD_PROJECT/locations/global/claudeOrganization/invoke/v1/compliance/review/cases/$CASE_ID/respond \
    -H 'Content-Type: application/json' \
    -H 'anthropic-version: 2026-10-21' \
    -H "Authorization: Bearer $(gcloud auth application-default print-access-token)" \
    -d '{
          "determination": "no_violation"
        }'
```