---
title: Retrieve a Credential
url: https://platform.claude.com/docs/en/api/beta/vaults/credentials/retrieve
---

# Retrieve a Credential

**GET** `/v1/vaults/{vault_id}/credentials/{credential_id}`

Retrieve a Credential

## Path parameters

- `vault_id: string`

  Identifier of the vault containing the credential.

- `credential_id: string`

  Unique identifier of the credential to retrieve.

## Headers

- `"anthropic-version": optional string`

  The version of the Claude API you want to use.

  Read more about versioning and our version history [here](https://platform.claude.com/docs/en/api/versioning?sdk=http).

- `"anthropic-beta": optional array of AnthropicBeta`

  This endpoint is in beta: requests must send `managed-agents-2026-04-01` in this header.

  - `string`

  - `"computer-use-2024-10-22"`

  - `"computer-use-2025-01-24"`

  - `"output-128k-2025-02-19"`

  - `"mcp-client-2025-04-04"`

  - `"mcp-client-2025-11-20"`

  - `"dev-full-thinking-2025-05-14"`

  - `"interleaved-thinking-2025-05-14"`

  - `"code-execution-2025-05-22"`

  - `"context-1m-2025-08-07"`

  - `"context-management-2025-06-27"`

  - `"model-context-window-exceeded-2025-08-26"`

  - `"fast-mode-2026-02-01"`

  - `"output-300k-2026-03-24"`

  - `"user-profiles-2026-03-24"`

  - `"user-profiles-2026-08-18"`

  - `"user-profiles-2026-09-04"`

  - `"advisor-tool-2026-03-01"`

  - `"managed-agents-2026-04-01"`

  - `"dreaming-2026-04-21"`

  - `"thinking-token-count-2026-05-13"`

  - `"server-side-fallback-2026-06-01"`

  - `"server-side-fallback-2026-07-01"`

  - `"fallback-credit-2026-06-01"`

  - `"fallback-credit-2026-07-01"`

  - `"agent-memory-2026-07-22"`

  - `"mid-conversation-tool-changes-2026-07-01"`

  - `"compact-2026-01-12"`

  - `"computer-use-2025-11-24"`

  - `"mcp-tunnels-2026-06-22"`

  - `"structured-outputs-2025-11-13"`

  - `"task-budgets-2026-03-13"`

  - `"thinking-display-updates-2026-08-18"`

  - `"mid-conversation-output-config-2026-07-01"`

  - `"thinking-binding-controls-2026-08-01"`

  - `"mid-conversation-system-clear-at-2026-08-21"`

  - `"compact-2026-09-04"`

  - `"inline-tools-2026-09-15"`

  - `"mcp-client-2026-09-15"`

  - `"ce-plugins-2026-09-01"`

  - `"spend-limit-reads-2026-09-26"`

  - `"telemetry-destinations-2026-08-11"`

  - `"webhooks-2026-10-07"`

  - `"admin-user-sign-out-2026-10-08"`

  - `"message-threads-2026-08-12"`

  - `"analytics-usage-cost-2026-08-24"`

  - `"experimental-claude-tag-2026-10-21"`

  - `"admin-ip-allowlist-2026-10-22"`

  - `"ce-claude-code-managed-settings-2026-10-06"`

  - `"ce-connectors-2026-09-16"`

  - `"ce-project-tags-2026-10-09"`

  - `"efs-2026-10-01"`

  - `"google-managed-data-controls-2026-09-01"`

  - `"mcp-client-2026-11-21"`

  - `"platform-efs-attestation-2026-11-05"`

  - `"resumption-2026-10-08"`

  - `"thinking-display-titles-2026-12-01"`

  - `"user-profiles-billing-2026-10-01"`

- `"anthropic-workspace-id": optional string`

  Optional header to select the Workspace for this request. The value is a Workspace ID (for example, `wrkspc_011CZkZaBF1tNoB5wlCeusgy`).

  Only needed for credentials that can act on more than one Workspace. A credential that belongs to a specific Workspace may omit it; if sent, it must match that Workspace.

## Returns

- `BetaManagedAgentsCredential object`

  A credential stored in a vault. Sensitive fields are never returned in responses.

  - `type: "vault_credential"`

  - `id: string`

    The unique ID of the credential (`vcrd_...`).

  - `archived_at: string or null`

    When the credential was archived. Null if not archived.

    format: date-time

  - `auth: BetaManagedAgentsMCPOAuthAuthResponse or BetaManagedAgentsStaticBearerAuthResponse or BetaManagedAgentsEnvironmentVariableAuthResponse`

    Authentication configuration for this credential.

    - `BetaManagedAgentsMCPOAuthAuthResponse object`

      OAuth credential details for an MCP server.

      - `type: "mcp_oauth"`

      - `mcp_server_url: string`

        URL of the MCP server this credential authenticates against.

      - `expires_at: optional string or null`

        When the credential's access token expires, in RFC 3339. Absent if the expiry isn't known.

        format: date-time

      - `refresh: optional BetaManagedAgentsMCPOAuthRefreshResponse or null`

        Refresh token configuration, if the credential supports token refresh.

        - `client_id: string`

          The OAuth client ID used when refreshing the access token.

        - `token_endpoint: string`

          Token endpoint URL used to refresh the access token.

        - `token_endpoint_auth: BetaManagedAgentsTokenEndpointAuthNoneResponse or BetaManagedAgentsTokenEndpointAuthBasicResponse or BetaManagedAgentsTokenEndpointAuthPostResponse`

          - `BetaManagedAgentsTokenEndpointAuthNoneResponse object`

            Token endpoint requires no client authentication.

            - `type: "none"`

          - `BetaManagedAgentsTokenEndpointAuthBasicResponse object`

            Token endpoint uses HTTP Basic authentication with client credentials.

            - `type: "client_secret_basic"`

          - `BetaManagedAgentsTokenEndpointAuthPostResponse object`

            Token endpoint uses POST body authentication with client credentials.

            - `type: "client_secret_post"`

        - `resource: optional string or null`

          OAuth resource indicator.

        - `scope: optional string or null`

          OAuth scope for the refresh request.

    - `BetaManagedAgentsStaticBearerAuthResponse object`

      Static bearer token credential details for an MCP server.

      - `type: "static_bearer"`

      - `mcp_server_url: string`

        URL of the MCP server this credential authenticates against.

    - `BetaManagedAgentsEnvironmentVariableAuthResponse object`

      Environment variable credential details. The secret value is never returned.

      - `type: "environment_variable"`

      - `injection_location: BetaManagedAgentsInjectionLocationResponse`

        Where in the outbound request the secret value is substituted.

        - `body: boolean`

          Whether the placeholder is substituted in the request body.

        - `header: boolean`

          Whether the placeholder is substituted in request header values.

      - `networking: BetaManagedAgentsUnrestrictedCredentialNetworkingResponse or BetaManagedAgentsLimitedCredentialNetworkingResponse`

        Outbound hosts the secret value is substituted on.

        - `BetaManagedAgentsUnrestrictedCredentialNetworkingResponse object`

          The secret is substituted on any host the session's Environment network policy permits egress to.

          - `type: "unrestricted"`

        - `BetaManagedAgentsLimitedCredentialNetworkingResponse object`

          The secret is substituted only on requests to the listed hosts.

          - `type: "limited"`

          - `allowed_hosts: array of string`

            The destination hosts of the outbound requests that the credential's secret is substituted into.

            An entry matches the request host exactly. An entry such as `*.example.com` matches any subdomain of `example.com` but not `example.com` itself.

      - `secret_name: string`

        Name of the environment variable.

  - `created_at: string`

    A timestamp in RFC 3339 format

    format: date-time

  - `metadata: map[string]`

    Arbitrary key-value metadata attached to the credential.

  - `updated_at: string`

    A timestamp in RFC 3339 format

    format: date-time

  - `vault_id: string`

    Identifier of the vault this credential belongs to.

  - `display_name: optional string or null`

    Human-readable name for the credential.

## Example

```bash
curl https://api.anthropic.com/v1/vaults/$VAULT_ID/credentials/$CREDENTIAL_ID \
    -H 'anthropic-version: 2026-10-21' \
    -H 'anthropic-beta: managed-agents-2026-04-01' \
    -H "Authorization: Bearer $ANTHROPIC_API_KEY"
```

### Response (200)

```json
{
  "id": "vcrd_011CZkZEMt8gZan2iYPQfSkw",
  "archived_at": null,
  "auth": {
    "mcp_server_url": "https://example-server.modelcontextprotocol.io/sse",
    "type": "static_bearer"
  },
  "created_at": "2026-03-15T10:00:00Z",
  "metadata": {
    "environment": "production"
  },
  "type": "vault_credential",
  "updated_at": "2026-03-15T10:00:00Z",
  "vault_id": "vlt_011CZkZDLs7fYzm1hXNPeRjv",
  "display_name": "Example credential"
}
```

## Example (Claude Platform on AWS)

```bash
curl https://aws-external-anthropic.$AWS_REGION.api.aws/v1/vaults/$VAULT_ID/credentials/$CREDENTIAL_ID \
    -H 'anthropic-version: 2026-10-21' \
    -H 'anthropic-beta: managed-agents-2026-04-01' \
    --aws-sigv4 "aws:amz:$AWS_REGION:aws-external-anthropic" \
    --user "$AWS_ACCESS_KEY_ID:$AWS_SECRET_ACCESS_KEY" \
    -H "x-amz-security-token: $AWS_SESSION_TOKEN" \
    -H "anthropic-workspace-id: $ANTHROPIC_AWS_WORKSPACE_ID"
```

## Example (Google Cloud, Anthropic managed)

```bash
curl https://claude.googleapis.com/v1/projects/$ANTHROPIC_GOOGLE_CLOUD_PROJECT/locations/global/workspaces/$ANTHROPIC_GOOGLE_CLOUD_WORKSPACE_ID/invoke/v1/vaults/$VAULT_ID/credentials/$CREDENTIAL_ID \
    -H 'anthropic-version: 2026-10-21' \
    -H 'anthropic-beta: managed-agents-2026-04-01' \
    -H "Authorization: Bearer $(gcloud auth application-default print-access-token)"
```