---
title: Retrieve a Memory (Amazon Bedrock)
url: https://platform.claude.com/docs/en/api/beta/bedrock/memory_stores/memories/retrieve
---

# Retrieve a Memory (Amazon Bedrock)

**GET** `/anthropic/v1/memory_stores/{memory_store_id}/memories/{memory_id}`

Retrieve a Memory

## Path parameters

- `memory_store_id: string`

  The ID of the memory store that holds the memory (`memstore_...`).

- `memory_id: string`

  The ID of the memory to retrieve (`mem_...`).

## Query parameters

- `view: optional BetaManagedAgentsMemoryView`

  Whether a `memory` or `memory_version` in the response includes its `content`. Defaults to `full` on retrieve operations and to `basic` on list, create, and update operations.

  With `full`, list operations return at most 20 items per page.

  - `"basic"`

    Return the object with `content` set to `null`. The `content_size_bytes` and `content_sha256` fields remain populated, so sync clients can diff without fetching content.

  - `"full"`

    Return the object with `content` populated. On list endpoints, `view=full` caps `limit` at 20.

## Headers

- `"anthropic-version": optional string`

  The version of the Claude API you want to use.

  Read more about versioning and our version history [here](https://platform.claude.com/docs/en/api/versioning?sdk=http).

- `"anthropic-beta": optional array of AnthropicBeta`

  This endpoint is in beta: requests must send `managed-agents-2026-04-01` in this header.

  - `string`

  - `"computer-use-2024-10-22"`

  - `"computer-use-2025-01-24"`

  - `"output-128k-2025-02-19"`

  - `"mcp-client-2025-04-04"`

  - `"mcp-client-2025-11-20"`

  - `"dev-full-thinking-2025-05-14"`

  - `"interleaved-thinking-2025-05-14"`

  - `"code-execution-2025-05-22"`

  - `"context-1m-2025-08-07"`

  - `"context-management-2025-06-27"`

  - `"model-context-window-exceeded-2025-08-26"`

  - `"fast-mode-2026-02-01"`

  - `"output-300k-2026-03-24"`

  - `"user-profiles-2026-03-24"`

  - `"user-profiles-2026-08-18"`

  - `"user-profiles-2026-09-04"`

  - `"advisor-tool-2026-03-01"`

  - `"managed-agents-2026-04-01"`

  - `"dreaming-2026-04-21"`

  - `"thinking-token-count-2026-05-13"`

  - `"server-side-fallback-2026-06-01"`

  - `"server-side-fallback-2026-07-01"`

  - `"fallback-credit-2026-06-01"`

  - `"fallback-credit-2026-07-01"`

  - `"agent-memory-2026-07-22"`

  - `"mid-conversation-tool-changes-2026-07-01"`

  - `"compact-2026-01-12"`

  - `"computer-use-2025-11-24"`

  - `"mcp-tunnels-2026-06-22"`

  - `"structured-outputs-2025-11-13"`

  - `"task-budgets-2026-03-13"`

  - `"thinking-display-updates-2026-08-18"`

  - `"mid-conversation-output-config-2026-07-01"`

  - `"thinking-binding-controls-2026-08-01"`

  - `"mid-conversation-system-clear-at-2026-08-21"`

  - `"compact-2026-09-04"`

  - `"inline-tools-2026-09-15"`

  - `"mcp-client-2026-09-15"`

  - `"ce-plugins-2026-09-01"`

  - `"spend-limit-reads-2026-09-26"`

  - `"telemetry-destinations-2026-08-11"`

  - `"webhooks-2026-10-07"`

  - `"admin-user-sign-out-2026-10-08"`

  - `"message-threads-2026-08-12"`

  - `"analytics-usage-cost-2026-08-24"`

  - `"experimental-claude-tag-2026-10-21"`

  - `"admin-ip-allowlist-2026-10-22"`

  - `"ce-claude-code-managed-settings-2026-10-06"`

  - `"ce-connectors-2026-09-16"`

  - `"ce-project-tags-2026-10-09"`

  - `"efs-2026-10-01"`

  - `"google-managed-data-controls-2026-09-01"`

  - `"mcp-client-2026-11-21"`

  - `"platform-efs-attestation-2026-11-05"`

  - `"resumption-2026-10-08"`

  - `"thinking-display-titles-2026-12-01"`

  - `"user-profiles-billing-2026-10-01"`

## Returns

- `BetaManagedAgentsMemory object`

  A text document at a path inside a memory store.

  `content` is `null` when the response uses `view=basic`. `content_size_bytes` and `content_sha256` are always set, so you can detect changes without fetching the content. To retrieve, update, or delete a memory, pass its ID, which stays the same when its path changes.

  See the [memory guide](https://platform.claude.com/docs/en/managed-agents/memory?sdk=http#view-and-edit-memories) to learn more about working with memories.

  - `type: "memory"`

  - `id: string`

    The unique ID of the memory (`mem_...`). It stays the same when the memory's path changes.

    To retrieve, update, or delete the memory, pass this ID.

  - `content_sha256: string`

    Lowercase hex SHA-256 digest of the UTF-8 `content` bytes (64 characters). The server applies no normalization, so clients can compute the same hash locally for staleness checks and as the value for a `content_sha256` precondition on update. Always populated, regardless of `view`.

  - `content_size_bytes: number`

    The size of the memory's `content` in UTF-8 bytes. It is set regardless of `view`.

    format: int32

  - `created_at: string`

    When this memory was created, in RFC 3339 format.

    format: date-time

  - `memory_store_id: string`

    ID of the memory store this memory belongs to (a `memstore_...` value).

  - `memory_version_id: string`

    The ID of the memory version that holds the memory's current content (`memver_...`).

    Memory versions don't have a flag that marks the latest one. Compare their IDs with this field instead.

    See the [memory guide](https://platform.claude.com/docs/en/managed-agents/memory?sdk=http#audit-memory-changes) to learn more about memory versions.

  - `path: string`

    Hierarchical path of the memory within the store, e.g. `/projects/foo/notes.md`. Always starts with `/`. Paths are case-sensitive and unique within a store. Maximum 1,024 bytes.

  - `updated_at: string`

    When the memory was last changed, in RFC 3339.

    To find out who made the change, look at `created_by` on the memory version that `memory_version_id` references.

    format: date-time

  - `content: optional string or null`

    The memory's UTF-8 text content, or `null` when the response uses `view=basic`.

    The maximum size is 100 kB (102,400 bytes).

## Example

```bash
curl https://bedrock.$AWS_REGION.amazonaws.com/anthropic/v1/memory_stores/$MEMORY_STORE_ID/memories/$MEMORY_ID \
    -H 'anthropic-version: 2026-10-21' \
    -H 'anthropic-beta: managed-agents-2026-04-01' \
    --aws-sigv4 "aws:amz:$AWS_REGION:bedrock" \
    --user "$AWS_ACCESS_KEY_ID:$AWS_SECRET_ACCESS_KEY" \
    -H "x-amz-security-token: $AWS_SESSION_TOKEN"
```

### Response (200)

```json
{
  "id": "id",
  "content_sha256": "content_sha256",
  "content_size_bytes": 0,
  "created_at": "2019-12-27T18:11:19.117Z",
  "memory_store_id": "memory_store_id",
  "memory_version_id": "memory_version_id",
  "path": "path",
  "type": "memory",
  "updated_at": "2019-12-27T18:11:19.117Z",
  "content": "content"
}
```