---
title: Retrieve a Memory
url: https://platform.claude.com/docs/en/api/beta/memory_stores/memories/retrieve
---

# Retrieve a Memory

See the [Amazon Bedrock version](/docs/en/api/http/beta/bedrock/memory_stores/memories/retrieve.md) of this page.

**GET** `/v1/memory_stores/{memory_store_id}/memories/{memory_id}`

Retrieve a Memory

## Path parameters

- `memory_store_id: string`

  The ID of the memory store that holds the memory (`memstore_...`).

- `memory_id: string`

  The ID of the memory to retrieve (`mem_...`).

## Query parameters

- `view: optional BetaManagedAgentsMemoryView`

  Whether a `memory` or `memory_version` in the response includes its `content`. Defaults to `full` on retrieve operations and to `basic` on list, create, and update operations.

  With `full`, list operations return at most 20 items per page.

  - `"basic"`

    Return the object with `content` set to `null`. The `content_size_bytes` and `content_sha256` fields remain populated, so sync clients can diff without fetching content.

  - `"full"`

    Return the object with `content` populated. On list endpoints, `view=full` caps `limit` at 20.

## Headers

- `"anthropic-version": optional string`

  The version of the Claude API you want to use.

  Read more about versioning and our version history [here](https://platform.claude.com/docs/en/api/versioning?sdk=http).

- `"anthropic-beta": optional array of AnthropicBeta`

  This endpoint is in beta: requests must send `agent-memory-2026-07-22` or `managed-agents-2026-04-01` in this header.

  - `string`

  - `"computer-use-2024-10-22"`

  - `"computer-use-2025-01-24"`

  - `"output-128k-2025-02-19"`

  - `"mcp-client-2025-04-04"`

  - `"mcp-client-2025-11-20"`

  - `"dev-full-thinking-2025-05-14"`

  - `"interleaved-thinking-2025-05-14"`

  - `"code-execution-2025-05-22"`

  - `"context-1m-2025-08-07"`

  - `"context-management-2025-06-27"`

  - `"model-context-window-exceeded-2025-08-26"`

  - `"fast-mode-2026-02-01"`

  - `"output-300k-2026-03-24"`

  - `"user-profiles-2026-03-24"`

  - `"user-profiles-2026-08-18"`

  - `"user-profiles-2026-09-04"`

  - `"advisor-tool-2026-03-01"`

  - `"managed-agents-2026-04-01"`

  - `"dreaming-2026-04-21"`

  - `"thinking-token-count-2026-05-13"`

  - `"server-side-fallback-2026-06-01"`

  - `"server-side-fallback-2026-07-01"`

  - `"fallback-credit-2026-06-01"`

  - `"fallback-credit-2026-07-01"`

  - `"agent-memory-2026-07-22"`

  - `"mid-conversation-tool-changes-2026-07-01"`

  - `"compact-2026-01-12"`

  - `"computer-use-2025-11-24"`

  - `"mcp-tunnels-2026-06-22"`

  - `"structured-outputs-2025-11-13"`

  - `"task-budgets-2026-03-13"`

  - `"thinking-display-updates-2026-08-18"`

  - `"mid-conversation-output-config-2026-07-01"`

  - `"thinking-binding-controls-2026-08-01"`

  - `"mid-conversation-system-clear-at-2026-08-21"`

  - `"compact-2026-09-04"`

  - `"inline-tools-2026-09-15"`

  - `"mcp-client-2026-09-15"`

  - `"ce-plugins-2026-09-01"`

  - `"spend-limit-reads-2026-09-26"`

  - `"telemetry-destinations-2026-08-11"`

  - `"webhooks-2026-10-07"`

  - `"admin-user-sign-out-2026-10-08"`

  - `"message-threads-2026-08-12"`

  - `"analytics-usage-cost-2026-08-24"`

  - `"experimental-claude-tag-2026-10-21"`

  - `"admin-ip-allowlist-2026-10-22"`

  - `"ce-claude-code-managed-settings-2026-10-06"`

  - `"ce-connectors-2026-09-16"`

  - `"ce-project-tags-2026-10-09"`

  - `"efs-2026-10-01"`

  - `"google-managed-data-controls-2026-09-01"`

  - `"mcp-client-2026-11-21"`

  - `"platform-efs-attestation-2026-11-05"`

  - `"resumption-2026-10-08"`

  - `"thinking-display-titles-2026-12-01"`

  - `"user-profiles-billing-2026-10-01"`

- `"anthropic-workspace-id": optional string`

  Optional header to select the Workspace for this request. The value is a Workspace ID (for example, `wrkspc_011CZkZaBF1tNoB5wlCeusgy`).

  Only needed for credentials that can act on more than one Workspace. A credential that belongs to a specific Workspace may omit it; if sent, it must match that Workspace.

## Returns

- `BetaManagedAgentsMemory object`

  A text document at a path inside a memory store.

  `content` is `null` when the response uses `view=basic`. `content_size_bytes` and `content_sha256` are always set, so you can detect changes without fetching the content. To retrieve, update, or delete a memory, pass its ID, which stays the same when its path changes.

  See the [memory guide](https://platform.claude.com/docs/en/managed-agents/memory?sdk=http#view-and-edit-memories) to learn more about working with memories.

  - `type: "memory"`

  - `id: string`

    The unique ID of the memory (`mem_...`). It stays the same when the memory's path changes.

    To retrieve, update, or delete the memory, pass this ID.

  - `content_sha256: string`

    Lowercase hex SHA-256 digest of the UTF-8 `content` bytes (64 characters). The server applies no normalization, so clients can compute the same hash locally for staleness checks and as the value for a `content_sha256` precondition on update. Always populated, regardless of `view`.

  - `content_size_bytes: number`

    The size of the memory's `content` in UTF-8 bytes. It is set regardless of `view`.

    format: int32

  - `created_at: string`

    When this memory was created, in RFC 3339 format.

    format: date-time

  - `memory_store_id: string`

    ID of the memory store this memory belongs to (a `memstore_...` value).

  - `memory_version_id: string`

    The ID of the memory version that holds the memory's current content (`memver_...`).

    Memory versions don't have a flag that marks the latest one. Compare their IDs with this field instead.

    See the [memory guide](https://platform.claude.com/docs/en/managed-agents/memory?sdk=http#audit-memory-changes) to learn more about memory versions.

  - `path: string`

    Hierarchical path of the memory within the store, e.g. `/projects/foo/notes.md`. Always starts with `/`. Paths are case-sensitive and unique within a store. Maximum 1,024 bytes.

  - `updated_at: string`

    When the memory was last changed, in RFC 3339.

    To find out who made the change, look at `created_by` on the memory version that `memory_version_id` references.

    format: date-time

  - `content: optional string or null`

    The memory's UTF-8 text content, or `null` when the response uses `view=basic`.

    The maximum size is 100 kB (102,400 bytes).

## Example

```bash
curl https://api.anthropic.com/v1/memory_stores/$MEMORY_STORE_ID/memories/$MEMORY_ID \
    -H 'anthropic-version: 2026-10-21' \
    -H 'anthropic-beta: agent-memory-2026-07-22' \
    -H "Authorization: Bearer $ANTHROPIC_API_KEY"
```

### Response (200)

```json
{
  "id": "id",
  "content_sha256": "content_sha256",
  "content_size_bytes": 0,
  "created_at": "2019-12-27T18:11:19.117Z",
  "memory_store_id": "memory_store_id",
  "memory_version_id": "memory_version_id",
  "path": "path",
  "type": "memory",
  "updated_at": "2019-12-27T18:11:19.117Z",
  "content": "content"
}
```

## Example (Claude Platform on AWS)

```bash
curl https://aws-external-anthropic.$AWS_REGION.api.aws/v1/memory_stores/$MEMORY_STORE_ID/memories/$MEMORY_ID \
    -H 'anthropic-version: 2026-10-21' \
    -H 'anthropic-beta: agent-memory-2026-07-22' \
    --aws-sigv4 "aws:amz:$AWS_REGION:aws-external-anthropic" \
    --user "$AWS_ACCESS_KEY_ID:$AWS_SECRET_ACCESS_KEY" \
    -H "x-amz-security-token: $AWS_SESSION_TOKEN" \
    -H "anthropic-workspace-id: $ANTHROPIC_AWS_WORKSPACE_ID"
```

## Example (Google Cloud, Anthropic managed)

```bash
curl https://claude.googleapis.com/v1/projects/$ANTHROPIC_GOOGLE_CLOUD_PROJECT/locations/global/workspaces/$ANTHROPIC_GOOGLE_CLOUD_WORKSPACE_ID/invoke/v1/memory_stores/$MEMORY_STORE_ID/memories/$MEMORY_ID \
    -H 'anthropic-version: 2026-10-21' \
    -H 'anthropic-beta: agent-memory-2026-07-22' \
    -H "Authorization: Bearer $(gcloud auth application-default print-access-token)"
```