---
title: Retrieve a Memory Store (Amazon Bedrock)
url: https://platform.claude.com/docs/en/api/beta/bedrock/memory_stores/retrieve
---

# Retrieve a Memory Store (Amazon Bedrock)

**GET** `/anthropic/v1/memory_stores/{memory_store_id}`

Retrieve a Memory Store

## Path parameters

- `memory_store_id: string`

  The ID of the memory store to retrieve (`memstore_...`).

## Headers

- `"anthropic-version": optional string`

  The version of the Claude API you want to use.

  Read more about versioning and our version history [here](https://platform.claude.com/docs/en/api/versioning?sdk=http).

- `"anthropic-beta": optional array of AnthropicBeta`

  This endpoint is in beta: requests must send `managed-agents-2026-04-01` in this header.

  - `string`

  - `"computer-use-2024-10-22"`

  - `"computer-use-2025-01-24"`

  - `"output-128k-2025-02-19"`

  - `"mcp-client-2025-04-04"`

  - `"mcp-client-2025-11-20"`

  - `"dev-full-thinking-2025-05-14"`

  - `"interleaved-thinking-2025-05-14"`

  - `"code-execution-2025-05-22"`

  - `"context-1m-2025-08-07"`

  - `"context-management-2025-06-27"`

  - `"model-context-window-exceeded-2025-08-26"`

  - `"fast-mode-2026-02-01"`

  - `"output-300k-2026-03-24"`

  - `"user-profiles-2026-03-24"`

  - `"user-profiles-2026-08-18"`

  - `"user-profiles-2026-09-04"`

  - `"advisor-tool-2026-03-01"`

  - `"managed-agents-2026-04-01"`

  - `"dreaming-2026-04-21"`

  - `"thinking-token-count-2026-05-13"`

  - `"server-side-fallback-2026-06-01"`

  - `"server-side-fallback-2026-07-01"`

  - `"fallback-credit-2026-06-01"`

  - `"fallback-credit-2026-07-01"`

  - `"agent-memory-2026-07-22"`

  - `"mid-conversation-tool-changes-2026-07-01"`

  - `"compact-2026-01-12"`

  - `"computer-use-2025-11-24"`

  - `"mcp-tunnels-2026-06-22"`

  - `"structured-outputs-2025-11-13"`

  - `"task-budgets-2026-03-13"`

  - `"thinking-display-updates-2026-08-18"`

  - `"mid-conversation-output-config-2026-07-01"`

  - `"thinking-binding-controls-2026-08-01"`

  - `"mid-conversation-system-clear-at-2026-08-21"`

  - `"compact-2026-09-04"`

  - `"inline-tools-2026-09-15"`

  - `"mcp-client-2026-09-15"`

  - `"ce-plugins-2026-09-01"`

  - `"spend-limit-reads-2026-09-26"`

  - `"telemetry-destinations-2026-08-11"`

  - `"webhooks-2026-10-07"`

  - `"admin-user-sign-out-2026-10-08"`

  - `"message-threads-2026-08-12"`

  - `"analytics-usage-cost-2026-08-24"`

  - `"experimental-claude-tag-2026-10-21"`

  - `"admin-ip-allowlist-2026-10-22"`

  - `"ce-claude-code-managed-settings-2026-10-06"`

  - `"ce-connectors-2026-09-16"`

  - `"ce-project-tags-2026-10-09"`

  - `"efs-2026-10-01"`

  - `"google-managed-data-controls-2026-09-01"`

  - `"mcp-client-2026-11-21"`

  - `"platform-efs-attestation-2026-11-05"`

  - `"resumption-2026-10-08"`

  - `"thinking-display-titles-2026-12-01"`

  - `"user-profiles-billing-2026-10-01"`

## Returns

- `BetaManagedAgentsBedrockMemoryStore object`

  A `memory_store` on Amazon Bedrock: a named container for agent memories. Attach a store to a session via `resources[]`.

  - `type: "memory_store"`

  - `id: string`

    The unique ID of the memory store (`memstore_...`). Use it to attach the store to a session.

    pattern: ^memstore_(local_)?[0-9A-Za-z]{24}$

  - `archived_at: string or null`

    When the memory store was archived. Null if it hasn't been.

    format: date-time

  - `backend: BetaManagedAgentsMemoryStoreBackend`

    Where the store's memories are kept. It never changes.

    - `BetaManagedAgentsManagedMemoryStoreBackend object`

      The service manages the memories. You supply no S3 bucket, and nothing is mounted in the sandbox.

      - `type: "managed"`

  - `created_at: string`

    When the memory store was created.

    format: date-time

  - `created_by: BetaManagedAgentsCallerIdentity or null`

    The caller that created the memory store. Null when no creator was recorded.

    - `BetaManagedAgentsPersonActor object`

      A person who signed in through an identity provider.

      - `type: "person_actor"`

      - `issuer: string`

        The person's identity provider.

        maxLength: 512

      - `subject: string`

        The person's subject at that identity provider.

        maxLength: 1024

    - `BetaManagedAgentsRoleActor object`

      An IAM role.

      - `type: "role_actor"`

      - `arn: string`

        The IAM role's ARN.

        maxLength: 768

      - `role_id: string`

        The IAM role's unique ID.

        maxLength: 128

    - `BetaManagedAgentsIAMUserActor object`

      An IAM user.

      - `type: "iam_user_actor"`

      - `arn: string`

        The IAM user's ARN at the time of the request. Renaming the user changes its ARN and not its ID.

        maxLength: 768

      - `iam_user_id: string`

        The IAM user's unique ID.

        maxLength: 128

    - `BetaManagedAgentsRootUserActor object`

      The root user of an AWS account.

      - `type: "root_user_actor"`

      - `arn: string`

        The root user's ARN.

        maxLength: 768

  - `description: string`

    Free-text description of what the store contains. Empty string when unset.

  - `metadata: map[string]`

    Key-value pairs for your own use.

  - `name: string`

    Human-readable name for the store.

  - `resource_arn: string or null`

    ARN of the memory store itself, not of an IAM role. It never changes. Null for a store that was created without one.

    maxLength: 512

  - `updated_at: string`

    When the memory store was last changed. Archiving the store sets it too, the first time only.

    format: date-time

## Example

```bash
curl https://bedrock.$AWS_REGION.amazonaws.com/anthropic/v1/memory_stores/$MEMORY_STORE_ID \
    -H 'anthropic-version: 2026-10-21' \
    -H 'anthropic-beta: managed-agents-2026-04-01' \
    --aws-sigv4 "aws:amz:$AWS_REGION:bedrock" \
    --user "$AWS_ACCESS_KEY_ID:$AWS_SECRET_ACCESS_KEY" \
    -H "x-amz-security-token: $AWS_SESSION_TOKEN"
```

### Response (200)

```json
{
  "id": "memstore_01Wf3kQ8tZxB2mVr7HcJ4aNd",
  "archived_at": null,
  "backend": {
    "type": "managed"
  },
  "created_at": "2026-03-15T10:00:00Z",
  "created_by": {
    "arn": "arn:aws:iam::111122223333:role/ExampleRole",
    "role_id": "AROAEXAMPLEID",
    "type": "role_actor"
  },
  "description": "Per-user preferences and project context.",
  "metadata": {},
  "name": "User Preferences",
  "resource_arn": null,
  "type": "memory_store",
  "updated_at": "2026-03-15T10:00:00Z"
}
```