---
title: Retrieve a Memory Store
url: https://platform.claude.com/docs/en/api/beta/memory_stores/retrieve
---

# Retrieve a Memory Store

See the [Amazon Bedrock version](/docs/en/api/http/beta/bedrock/memory_stores/retrieve.md) of this page.

**GET** `/v1/memory_stores/{memory_store_id}`

Retrieve a Memory Store

## Path parameters

- `memory_store_id: string`

  The ID of the memory store to retrieve (`memstore_...`).

## Headers

- `"anthropic-version": optional string`

  The version of the Claude API you want to use.

  Read more about versioning and our version history [here](https://platform.claude.com/docs/en/api/versioning?sdk=http).

- `"anthropic-beta": optional array of AnthropicBeta`

  This endpoint is in beta: requests must send `agent-memory-2026-07-22` or `managed-agents-2026-04-01` in this header.

  - `string`

  - `"computer-use-2024-10-22"`

  - `"computer-use-2025-01-24"`

  - `"output-128k-2025-02-19"`

  - `"mcp-client-2025-04-04"`

  - `"mcp-client-2025-11-20"`

  - `"dev-full-thinking-2025-05-14"`

  - `"interleaved-thinking-2025-05-14"`

  - `"code-execution-2025-05-22"`

  - `"context-1m-2025-08-07"`

  - `"context-management-2025-06-27"`

  - `"model-context-window-exceeded-2025-08-26"`

  - `"fast-mode-2026-02-01"`

  - `"output-300k-2026-03-24"`

  - `"user-profiles-2026-03-24"`

  - `"user-profiles-2026-08-18"`

  - `"user-profiles-2026-09-04"`

  - `"advisor-tool-2026-03-01"`

  - `"managed-agents-2026-04-01"`

  - `"dreaming-2026-04-21"`

  - `"thinking-token-count-2026-05-13"`

  - `"server-side-fallback-2026-06-01"`

  - `"server-side-fallback-2026-07-01"`

  - `"fallback-credit-2026-06-01"`

  - `"fallback-credit-2026-07-01"`

  - `"agent-memory-2026-07-22"`

  - `"mid-conversation-tool-changes-2026-07-01"`

  - `"compact-2026-01-12"`

  - `"computer-use-2025-11-24"`

  - `"mcp-tunnels-2026-06-22"`

  - `"structured-outputs-2025-11-13"`

  - `"task-budgets-2026-03-13"`

  - `"thinking-display-updates-2026-08-18"`

  - `"mid-conversation-output-config-2026-07-01"`

  - `"thinking-binding-controls-2026-08-01"`

  - `"mid-conversation-system-clear-at-2026-08-21"`

  - `"compact-2026-09-04"`

  - `"inline-tools-2026-09-15"`

  - `"mcp-client-2026-09-15"`

  - `"ce-plugins-2026-09-01"`

  - `"spend-limit-reads-2026-09-26"`

  - `"telemetry-destinations-2026-08-11"`

  - `"webhooks-2026-10-07"`

  - `"admin-user-sign-out-2026-10-08"`

  - `"message-threads-2026-08-12"`

  - `"analytics-usage-cost-2026-08-24"`

  - `"experimental-claude-tag-2026-10-21"`

  - `"admin-ip-allowlist-2026-10-22"`

  - `"ce-claude-code-managed-settings-2026-10-06"`

  - `"ce-connectors-2026-09-16"`

  - `"ce-project-tags-2026-10-09"`

  - `"efs-2026-10-01"`

  - `"google-managed-data-controls-2026-09-01"`

  - `"mcp-client-2026-11-21"`

  - `"platform-efs-attestation-2026-11-05"`

  - `"resumption-2026-10-08"`

  - `"thinking-display-titles-2026-12-01"`

  - `"user-profiles-billing-2026-10-01"`

- `"anthropic-workspace-id": optional string`

  Optional header to select the Workspace for this request. The value is a Workspace ID (for example, `wrkspc_011CZkZaBF1tNoB5wlCeusgy`).

  Only needed for credentials that can act on more than one Workspace. A credential that belongs to a specific Workspace may omit it; if sent, it must match that Workspace.

## Returns

- `BetaManagedAgentsMemoryStore object`

  A `memory_store`: a named container for agent memories, scoped to a workspace. Attach a store to a session via `resources[]` to mount it as a directory the agent can read and write.

  - `type: "memory_store"`

  - `id: string`

    The unique ID of the memory store (`memstore_...`). Use it to attach the store to a session.

  - `archived_at: string or null`

    When the memory store was archived, in RFC 3339, or `null` if it hasn't been.

    Archiving can't be undone. An archived store can't be attached to new sessions. You can't create or update its memories or update the store. You can still read and delete its memories, redact their versions, and delete the store.

    See the [memory guide](https://platform.claude.com/docs/en/managed-agents/memory?sdk=http#archive-a-store) to learn more about archiving.

    format: date-time

  - `created_at: string`

    When the memory store was created, in RFC 3339.

    format: date-time

  - `description: string`

    Free-text description of what the store contains, up to 1,024 characters. Included in the agent's system prompt when the store is attached, so word it to be useful to the agent. Empty string when unset.

  - `metadata: map[string]`

    Key-value pairs for your own use, such as the end user that the store belongs to.

    A store has at most 16 pairs. Keys are 1 to 64 characters long and values at most 512 characters. You can't filter lists by metadata.

  - `name: string`

    Human-readable name for the store. 1–255 characters. The store's mount-path slug under `/mnt/memory/` is derived from this name.

  - `updated_at: string`

    When the memory store was last changed, in RFC 3339.

    Changing its `name`, `description`, or `metadata` updates it. Archiving the store does too. Changes to the store's memories don't.

    format: date-time

## Example

```bash
curl https://api.anthropic.com/v1/memory_stores/$MEMORY_STORE_ID \
    -H 'anthropic-version: 2026-10-21' \
    -H 'anthropic-beta: agent-memory-2026-07-22' \
    -H "Authorization: Bearer $ANTHROPIC_API_KEY"
```

### Response (200)

```json
{
  "id": "id",
  "archived_at": "2019-12-27T18:11:19.117Z",
  "created_at": "2019-12-27T18:11:19.117Z",
  "description": "description",
  "metadata": {
    "foo": "string"
  },
  "name": "name",
  "type": "memory_store",
  "updated_at": "2019-12-27T18:11:19.117Z"
}
```

## Example (Claude Platform on AWS)

```bash
curl https://aws-external-anthropic.$AWS_REGION.api.aws/v1/memory_stores/$MEMORY_STORE_ID \
    -H 'anthropic-version: 2026-10-21' \
    -H 'anthropic-beta: agent-memory-2026-07-22' \
    --aws-sigv4 "aws:amz:$AWS_REGION:aws-external-anthropic" \
    --user "$AWS_ACCESS_KEY_ID:$AWS_SECRET_ACCESS_KEY" \
    -H "x-amz-security-token: $AWS_SESSION_TOKEN" \
    -H "anthropic-workspace-id: $ANTHROPIC_AWS_WORKSPACE_ID"
```

## Example (Google Cloud, Anthropic managed)

```bash
curl https://claude.googleapis.com/v1/projects/$ANTHROPIC_GOOGLE_CLOUD_PROJECT/locations/global/workspaces/$ANTHROPIC_GOOGLE_CLOUD_WORKSPACE_ID/invoke/v1/memory_stores/$MEMORY_STORE_ID \
    -H 'anthropic-version: 2026-10-21' \
    -H 'anthropic-beta: agent-memory-2026-07-22' \
    -H "Authorization: Bearer $(gcloud auth application-default print-access-token)"
```