---
title: Retrieve a Memory Version (Amazon Bedrock)
url: https://platform.claude.com/docs/en/api/beta/bedrock/memory_stores/memory_versions/retrieve
---

# Retrieve a Memory Version (Amazon Bedrock)

**GET** `/anthropic/v1/memory_stores/{memory_store_id}/memory_versions/{memory_version_id}`

Retrieve a Memory Version

## Path parameters

- `memory_store_id: string`

  The ID of the memory store that holds the version (`memstore_...`).

- `memory_version_id: string`

  The ID of the memory version to retrieve (`memver_...`).

## Query parameters

- `view: optional BetaManagedAgentsMemoryView`

  Whether a `memory` or `memory_version` in the response includes its `content`. Defaults to `full` on retrieve operations and to `basic` on list, create, and update operations.

  With `full`, list operations return at most 20 items per page.

  - `"basic"`

    Return the object with `content` set to `null`. The `content_size_bytes` and `content_sha256` fields remain populated, so sync clients can diff without fetching content.

  - `"full"`

    Return the object with `content` populated. On list endpoints, `view=full` caps `limit` at 20.

## Headers

- `"anthropic-version": optional string`

  The version of the Claude API you want to use.

  Read more about versioning and our version history [here](https://platform.claude.com/docs/en/api/versioning?sdk=http).

- `"anthropic-beta": optional array of AnthropicBeta`

  This endpoint is in beta: requests must send `managed-agents-2026-04-01` in this header.

  - `string`

  - `"computer-use-2024-10-22"`

  - `"computer-use-2025-01-24"`

  - `"output-128k-2025-02-19"`

  - `"mcp-client-2025-04-04"`

  - `"mcp-client-2025-11-20"`

  - `"dev-full-thinking-2025-05-14"`

  - `"interleaved-thinking-2025-05-14"`

  - `"code-execution-2025-05-22"`

  - `"context-1m-2025-08-07"`

  - `"context-management-2025-06-27"`

  - `"model-context-window-exceeded-2025-08-26"`

  - `"fast-mode-2026-02-01"`

  - `"output-300k-2026-03-24"`

  - `"user-profiles-2026-03-24"`

  - `"user-profiles-2026-08-18"`

  - `"user-profiles-2026-09-04"`

  - `"advisor-tool-2026-03-01"`

  - `"managed-agents-2026-04-01"`

  - `"dreaming-2026-04-21"`

  - `"thinking-token-count-2026-05-13"`

  - `"server-side-fallback-2026-06-01"`

  - `"server-side-fallback-2026-07-01"`

  - `"fallback-credit-2026-06-01"`

  - `"fallback-credit-2026-07-01"`

  - `"agent-memory-2026-07-22"`

  - `"mid-conversation-tool-changes-2026-07-01"`

  - `"compact-2026-01-12"`

  - `"computer-use-2025-11-24"`

  - `"mcp-tunnels-2026-06-22"`

  - `"structured-outputs-2025-11-13"`

  - `"task-budgets-2026-03-13"`

  - `"thinking-display-updates-2026-08-18"`

  - `"mid-conversation-output-config-2026-07-01"`

  - `"thinking-binding-controls-2026-08-01"`

  - `"mid-conversation-system-clear-at-2026-08-21"`

  - `"compact-2026-09-04"`

  - `"inline-tools-2026-09-15"`

  - `"mcp-client-2026-09-15"`

  - `"ce-plugins-2026-09-01"`

  - `"spend-limit-reads-2026-09-26"`

  - `"telemetry-destinations-2026-08-11"`

  - `"webhooks-2026-10-07"`

  - `"admin-user-sign-out-2026-10-08"`

  - `"message-threads-2026-08-12"`

  - `"analytics-usage-cost-2026-08-24"`

  - `"experimental-claude-tag-2026-10-21"`

  - `"admin-ip-allowlist-2026-10-22"`

  - `"ce-claude-code-managed-settings-2026-10-06"`

  - `"ce-connectors-2026-09-16"`

  - `"ce-project-tags-2026-10-09"`

  - `"efs-2026-10-01"`

  - `"google-managed-data-controls-2026-09-01"`

  - `"mcp-client-2026-11-21"`

  - `"platform-efs-attestation-2026-11-05"`

  - `"resumption-2026-10-08"`

  - `"thinking-display-titles-2026-12-01"`

  - `"user-profiles-billing-2026-10-01"`

## Returns

- `BetaManagedAgentsBedrockMemoryVersion object`

  One entry in a memory's history on Amazon Bedrock, recording a single change and who made it.

  Every change to a memory adds one version, whether it came through the API or through a memory tool. Retrieving a redacted version succeeds, with `content`, `path`, `content_size_bytes`, and `content_sha256` set to `null`. Check `redacted_at` to find out whether a version was redacted.

  - `type: "memory_version"`

  - `id: string`

    Unique identifier for this version (a `memver_...` value).

    pattern: ^memver_(local_)?[0-9A-Za-z]{24}$

  - `content: string or null`

    The memory's UTF-8 text content as of this version. `null` when `view=basic`, when `operation` is `deleted`, or when redacted.

  - `content_sha256: string or null`

    Lowercase hex SHA-256 digest of `content` as of this version (64 characters). `null` when `operation` is `deleted` or when redacted.

  - `content_size_bytes: number or null`

    Size of `content` in bytes as of this version. `null` when `operation` is `deleted` or when redacted.

    format: int32

  - `created_at: string`

    When this version was written.

    format: date-time

  - `created_by: BetaManagedAgentsBedrockMemoryActor`

    Who made this change to the memory. Redacting the version doesn't change this field.

    - `BetaManagedAgentsBedrockSessionActor object`

      A write that an agent made through a memory tool.

      - `type: "session_actor"`

      - `session_id: string`

        ID of the session (`sesn_...`).

      - `session_thread_id: string`

        ID of the thread whose agent made the call (`sthr_...`).

        pattern: ^sthr_(local_)?01[1-9A-HJ-NP-Za-km-z]{22}$

      - `tool_use_id: string`

        The `id` of the call's `agent.tool_use` event (`sevt_...`).

        pattern: ^sevt_(local_)?01[1-9A-HJ-NP-Za-km-z]{22}$

    - `BetaManagedAgentsPersonActor object`

      A person who signed in through an identity provider.

      - `type: "person_actor"`

      - `issuer: string`

        The person's identity provider.

        maxLength: 512

      - `subject: string`

        The person's subject at that identity provider.

        maxLength: 1024

    - `BetaManagedAgentsRoleActor object`

      An IAM role.

      - `type: "role_actor"`

      - `arn: string`

        The IAM role's ARN.

        maxLength: 768

      - `role_id: string`

        The IAM role's unique ID.

        maxLength: 128

    - `BetaManagedAgentsIAMUserActor object`

      An IAM user.

      - `type: "iam_user_actor"`

      - `arn: string`

        The IAM user's ARN at the time of the request. Renaming the user changes its ARN and not its ID.

        maxLength: 768

      - `iam_user_id: string`

        The IAM user's unique ID.

        maxLength: 128

    - `BetaManagedAgentsRootUserActor object`

      The root user of an AWS account.

      - `type: "root_user_actor"`

      - `arn: string`

        The root user's ARN.

        maxLength: 768

  - `memory_id: string`

    The ID of the memory that this version belongs to (`mem_...`). It stays valid as a filter after the memory is deleted.

    pattern: ^mem_(local_)?[0-9A-Za-z]{24}$

  - `memory_store_id: string`

    ID of the memory store this version belongs to (a `memstore_...` value).

    pattern: ^memstore_(local_)?[0-9A-Za-z]{24}$

  - `operation: BetaManagedAgentsMemoryVersionOperation`

    The kind of change this version records: `created`, `modified`, or `deleted`.

    - `"created"`

      The memory was created. The first version in any memory's lineage.

    - `"modified"`

      The memory's `content`, `path`, or both were changed via update. Writes the agent makes through the filesystem mount also appear as `modified`.

    - `"deleted"`

      The memory was deleted. The `content`, `content_size_bytes`, and `content_sha256` fields are `null` on this version. The preceding version, while it is retained, records the deleted content's size and hash.

  - `path: string or null`

    The memory's path at the time of this write. `null` when redacted.

  - `redacted_at: string or null`

    When the version was redacted, or `null` if it hasn't been.

    format: date-time

  - `redacted_by: BetaManagedAgentsCallerIdentity or null`

    The caller that redacted this version, or `null` if it has not been redacted. Never a session: no memory tool redacts.

    - `BetaManagedAgentsPersonActor object`

      A person who signed in through an identity provider.

    - `BetaManagedAgentsRoleActor object`

      An IAM role.

    - `BetaManagedAgentsIAMUserActor object`

      An IAM user.

    - `BetaManagedAgentsRootUserActor object`

      The root user of an AWS account.

## Example

```bash
curl https://bedrock.$AWS_REGION.amazonaws.com/anthropic/v1/memory_stores/$MEMORY_STORE_ID/memory_versions/$MEMORY_VERSION_ID \
    -H 'anthropic-version: 2026-10-21' \
    -H 'anthropic-beta: managed-agents-2026-04-01' \
    --aws-sigv4 "aws:amz:$AWS_REGION:bedrock" \
    --user "$AWS_ACCESS_KEY_ID:$AWS_SECRET_ACCESS_KEY" \
    -H "x-amz-security-token: $AWS_SESSION_TOKEN"
```

### Response (200)

```json
{
  "id": "memver_011CZkZBJq5dWxk9fVLNcPht",
  "content": null,
  "content_sha256": "ba7936d94c84d948a2232088f78228f175df6a8353b2d5bc9228eee5794a0024",
  "content_size_bytes": 28,
  "created_at": "2026-03-15T10:00:00Z",
  "created_by": {
    "session_id": "sesn_011CZkZAtmR3yMPDzynEDxu7",
    "session_thread_id": "sthr_011CZkZVWa6oJjw1rgXZpnBt",
    "tool_use_id": "sevt_011CZkZHLu7fYzm1hXNPeRjv",
    "type": "session_actor"
  },
  "memory_id": "mem_011CZkZ9X2dpNyB6YbtxvB6e",
  "memory_store_id": "memstore_01Wf3kQ8tZxB2mVr7HcJ4aNd",
  "operation": "created",
  "path": "/preferences/formatting.md",
  "redacted_at": null,
  "redacted_by": null,
  "type": "memory_version"
}
```