---
title: Retrieve a Memory Version
url: https://platform.claude.com/docs/en/api/beta/memory_stores/memory_versions/retrieve
---

# Retrieve a Memory Version

See the [Amazon Bedrock version](/docs/en/api/http/beta/bedrock/memory_stores/memory_versions/retrieve.md) of this page.

**GET** `/v1/memory_stores/{memory_store_id}/memory_versions/{memory_version_id}`

Retrieve a Memory Version

## Path parameters

- `memory_store_id: string`

  The ID of the memory store that holds the version (`memstore_...`).

- `memory_version_id: string`

  The ID of the memory version to retrieve (`memver_...`).

## Query parameters

- `view: optional BetaManagedAgentsMemoryView`

  Whether a `memory` or `memory_version` in the response includes its `content`. Defaults to `full` on retrieve operations and to `basic` on list, create, and update operations.

  With `full`, list operations return at most 20 items per page.

  - `"basic"`

    Return the object with `content` set to `null`. The `content_size_bytes` and `content_sha256` fields remain populated, so sync clients can diff without fetching content.

  - `"full"`

    Return the object with `content` populated. On list endpoints, `view=full` caps `limit` at 20.

## Headers

- `"anthropic-version": optional string`

  The version of the Claude API you want to use.

  Read more about versioning and our version history [here](https://platform.claude.com/docs/en/api/versioning?sdk=http).

- `"anthropic-beta": optional array of AnthropicBeta`

  This endpoint is in beta: requests must send `agent-memory-2026-07-22` or `managed-agents-2026-04-01` in this header.

  - `string`

  - `"computer-use-2024-10-22"`

  - `"computer-use-2025-01-24"`

  - `"output-128k-2025-02-19"`

  - `"mcp-client-2025-04-04"`

  - `"mcp-client-2025-11-20"`

  - `"dev-full-thinking-2025-05-14"`

  - `"interleaved-thinking-2025-05-14"`

  - `"code-execution-2025-05-22"`

  - `"context-1m-2025-08-07"`

  - `"context-management-2025-06-27"`

  - `"model-context-window-exceeded-2025-08-26"`

  - `"fast-mode-2026-02-01"`

  - `"output-300k-2026-03-24"`

  - `"user-profiles-2026-03-24"`

  - `"user-profiles-2026-08-18"`

  - `"user-profiles-2026-09-04"`

  - `"advisor-tool-2026-03-01"`

  - `"managed-agents-2026-04-01"`

  - `"dreaming-2026-04-21"`

  - `"thinking-token-count-2026-05-13"`

  - `"server-side-fallback-2026-06-01"`

  - `"server-side-fallback-2026-07-01"`

  - `"fallback-credit-2026-06-01"`

  - `"fallback-credit-2026-07-01"`

  - `"agent-memory-2026-07-22"`

  - `"mid-conversation-tool-changes-2026-07-01"`

  - `"compact-2026-01-12"`

  - `"computer-use-2025-11-24"`

  - `"mcp-tunnels-2026-06-22"`

  - `"structured-outputs-2025-11-13"`

  - `"task-budgets-2026-03-13"`

  - `"thinking-display-updates-2026-08-18"`

  - `"mid-conversation-output-config-2026-07-01"`

  - `"thinking-binding-controls-2026-08-01"`

  - `"mid-conversation-system-clear-at-2026-08-21"`

  - `"compact-2026-09-04"`

  - `"inline-tools-2026-09-15"`

  - `"mcp-client-2026-09-15"`

  - `"ce-plugins-2026-09-01"`

  - `"spend-limit-reads-2026-09-26"`

  - `"telemetry-destinations-2026-08-11"`

  - `"webhooks-2026-10-07"`

  - `"admin-user-sign-out-2026-10-08"`

  - `"message-threads-2026-08-12"`

  - `"analytics-usage-cost-2026-08-24"`

  - `"experimental-claude-tag-2026-10-21"`

  - `"admin-ip-allowlist-2026-10-22"`

  - `"ce-claude-code-managed-settings-2026-10-06"`

  - `"ce-connectors-2026-09-16"`

  - `"ce-project-tags-2026-10-09"`

  - `"efs-2026-10-01"`

  - `"google-managed-data-controls-2026-09-01"`

  - `"mcp-client-2026-11-21"`

  - `"platform-efs-attestation-2026-11-05"`

  - `"resumption-2026-10-08"`

  - `"thinking-display-titles-2026-12-01"`

  - `"user-profiles-billing-2026-10-01"`

- `"anthropic-workspace-id": optional string`

  Optional header to select the Workspace for this request. The value is a Workspace ID (for example, `wrkspc_011CZkZaBF1tNoB5wlCeusgy`).

  Only needed for credentials that can act on more than one Workspace. A credential that belongs to a specific Workspace may omit it; if sent, it must match that Workspace.

## Returns

- `BetaManagedAgentsMemoryVersion object`

  One entry in a memory's history, recording a single change and who made it.

  Every change to a memory adds one version. Only redaction can change a version after that. Versions belong to the memory store and stay after the memory is deleted. Each version is retained for at least the version retention period after it was written, unless the store itself is deleted.

  Retrieving a redacted version succeeds, with `content`, `path`, `content_size_bytes`, and `content_sha256` set to `null`. Check `redacted_at` to find out whether a version was redacted.

  See the [memory guide](https://platform.claude.com/docs/en/managed-agents/memory?sdk=http#audit-memory-changes) to learn more about memory versions.

  - `type: "memory_version"`

  - `id: string`

    Unique identifier for this version (a `memver_...` value).

  - `created_at: string`

    When this version was written, in RFC 3339 format.

    format: date-time

  - `memory_id: string`

    The ID of the memory that this version belongs to (`mem_...`).

    The ID stays valid after the memory is deleted. Pass it as `memory_id` to [List Memory Versions](https://platform.claude.com/docs/en/api/beta/memory_stores/memory_versions/list?sdk=http) to get the memory's retained versions, including its `deleted` version while the lineage is retained.

  - `memory_store_id: string`

    ID of the memory store this version belongs to (a `memstore_...` value).

  - `operation: BetaManagedAgentsMemoryVersionOperation`

    The kind of mutation this version records: `created`, `modified`, or `deleted`.

    - `"created"`

      The memory was created. The first version in any memory's lineage.

    - `"modified"`

      The memory's `content`, `path`, or both were changed via update. Writes the agent makes through the filesystem mount also appear as `modified`.

    - `"deleted"`

      The memory was deleted. The `content`, `content_size_bytes`, and `content_sha256` fields are `null` on this version. The preceding version, while it is retained, records the deleted content's size and hash.

  - `content: optional string or null`

    The memory's UTF-8 text content as of this version. `null` when `view=basic`, when `operation` is `deleted`, or when `redacted_at` is set.

  - `content_sha256: optional string or null`

    Lowercase hex SHA-256 digest of `content` as of this version (64 characters). `null` when `redacted_at` is set or `operation` is `deleted`. Populated regardless of `view` otherwise.

  - `content_size_bytes: optional number or null`

    Size of `content` in bytes as of this version. `null` when `redacted_at` is set or `operation` is `deleted`. Populated regardless of `view` otherwise.

    format: int32

  - `created_by: optional BetaManagedAgentsActor`

    Who made this change to the memory, or `null` if the author wasn't recorded.

    Redacting the version doesn't change this field. A `session_actor` here is an agent that wrote through the store's mounted filesystem at `/mnt/memory/`. The version doesn't record the API key that created that session. So the author in `created_by` is who made the change, not who is ultimately responsible for it.

    You can [retrieve the session](https://platform.claude.com/docs/en/api/beta/sessions/retrieve?sdk=http) to learn more about where the change came from.

    - `BetaManagedAgentsSessionActor object`

      An agent acting during a session, for example through the session's mounted filesystem. It names the session itself, not the user or API key that started the session.

      - `type: "session_actor"`

      - `session_id: string`

        ID of the session (a `sesn_...` value). Look up the session via [Retrieve a session](https://platform.claude.com/docs/en/api/beta/sessions/retrieve?sdk=http) for further provenance.

        minLength: 1

    - `BetaManagedAgentsAPIActor object`

      A direct caller of the public API, identified by the API key that authenticated the request.

      - `type: "api_actor"`

      - `api_key_id: string`

        ID of the API key (an `apikey_...` value). This identifies the key, not the secret.

        minLength: 1

    - `BetaManagedAgentsUserActor object`

      A human user, for example acting through the Anthropic Console.

      - `type: "user_actor"`

      - `user_id: string`

        ID of the user (a `user_...` value).

        minLength: 1

    - `BetaManagedAgentsServiceAccountActor object`

      A workload authenticated as a service account, for example via Workload Identity Federation.

      - `type: "service_account_actor"`

      - `service_account_id: string`

        ID of the service account (a `svac_...` value).

        minLength: 1

  - `path: optional string or null`

    The memory's path at the time of this write. `null` if and only if `redacted_at` is set.

  - `redacted_at: optional string or null`

    When the version was redacted, in RFC 3339, or `null` if it hasn't been.

    When set, `content`, `path`, `content_size_bytes`, and `content_sha256` are `null`.

    See the [memory guide](https://platform.claude.com/docs/en/managed-agents/memory?sdk=http#redact-a-version) to learn more about redaction.

    format: date-time

  - `redacted_by: optional BetaManagedAgentsActor`

    Who redacted this version, or `null` if it has not been redacted. In practice always an `api_actor`, `user_actor`, or `service_account_actor` (agents do not have a redact capability).

## Example

```bash
curl https://api.anthropic.com/v1/memory_stores/$MEMORY_STORE_ID/memory_versions/$MEMORY_VERSION_ID \
    -H 'anthropic-version: 2026-10-21' \
    -H 'anthropic-beta: agent-memory-2026-07-22' \
    -H "Authorization: Bearer $ANTHROPIC_API_KEY"
```

### Response (200)

```json
{
  "id": "id",
  "created_at": "2019-12-27T18:11:19.117Z",
  "memory_id": "memory_id",
  "memory_store_id": "memory_store_id",
  "operation": "created",
  "type": "memory_version",
  "content": "content",
  "content_sha256": "content_sha256",
  "content_size_bytes": 0,
  "created_by": {
    "session_id": "x",
    "type": "session_actor"
  },
  "path": "path",
  "redacted_at": "2019-12-27T18:11:19.117Z",
  "redacted_by": {
    "session_id": "x",
    "type": "session_actor"
  }
}
```

## Example (Claude Platform on AWS)

```bash
curl https://aws-external-anthropic.$AWS_REGION.api.aws/v1/memory_stores/$MEMORY_STORE_ID/memory_versions/$MEMORY_VERSION_ID \
    -H 'anthropic-version: 2026-10-21' \
    -H 'anthropic-beta: agent-memory-2026-07-22' \
    --aws-sigv4 "aws:amz:$AWS_REGION:aws-external-anthropic" \
    --user "$AWS_ACCESS_KEY_ID:$AWS_SECRET_ACCESS_KEY" \
    -H "x-amz-security-token: $AWS_SESSION_TOKEN" \
    -H "anthropic-workspace-id: $ANTHROPIC_AWS_WORKSPACE_ID"
```

## Example (Google Cloud, Anthropic managed)

```bash
curl https://claude.googleapis.com/v1/projects/$ANTHROPIC_GOOGLE_CLOUD_PROJECT/locations/global/workspaces/$ANTHROPIC_GOOGLE_CLOUD_WORKSPACE_ID/invoke/v1/memory_stores/$MEMORY_STORE_ID/memory_versions/$MEMORY_VERSION_ID \
    -H 'anthropic-version: 2026-10-21' \
    -H 'anthropic-beta: agent-memory-2026-07-22' \
    -H "Authorization: Bearer $(gcloud auth application-default print-access-token)"
```