---
title: Retrieve a Message Batch
url: https://platform.claude.com/docs/en/api/beta/messages/batches/retrieve
---

# Retrieve a Message Batch

**GET** `/v1/messages/batches/{message_batch_id}`

This endpoint is idempotent and can be used to poll for Message Batch completion. To access the results of a Message Batch, make a request to the `results_url` field in the response.

Learn more about the Message Batches API in our [user guide](https://platform.claude.com/docs/en/build-with-claude/batch-processing?sdk=http)

## Path parameters

- `message_batch_id: string`

  ID of the Message Batch.

## Headers

- `"anthropic-version": optional string`

  The version of the Claude API you want to use.

  Read more about versioning and our version history [here](https://platform.claude.com/docs/en/api/versioning?sdk=http).

- `"anthropic-beta": optional array of AnthropicBeta`

  Optional header to specify the beta version(s) you want to use.

  - `string`

  - `"computer-use-2024-10-22"`

  - `"computer-use-2025-01-24"`

  - `"output-128k-2025-02-19"`

  - `"mcp-client-2025-04-04"`

  - `"mcp-client-2025-11-20"`

  - `"dev-full-thinking-2025-05-14"`

  - `"interleaved-thinking-2025-05-14"`

  - `"code-execution-2025-05-22"`

  - `"context-1m-2025-08-07"`

  - `"context-management-2025-06-27"`

  - `"model-context-window-exceeded-2025-08-26"`

  - `"fast-mode-2026-02-01"`

  - `"output-300k-2026-03-24"`

  - `"user-profiles-2026-03-24"`

  - `"user-profiles-2026-08-18"`

  - `"user-profiles-2026-09-04"`

  - `"advisor-tool-2026-03-01"`

  - `"managed-agents-2026-04-01"`

  - `"dreaming-2026-04-21"`

  - `"thinking-token-count-2026-05-13"`

  - `"server-side-fallback-2026-06-01"`

  - `"server-side-fallback-2026-07-01"`

  - `"fallback-credit-2026-06-01"`

  - `"fallback-credit-2026-07-01"`

  - `"agent-memory-2026-07-22"`

  - `"mid-conversation-tool-changes-2026-07-01"`

  - `"compact-2026-01-12"`

  - `"computer-use-2025-11-24"`

  - `"mcp-tunnels-2026-06-22"`

  - `"structured-outputs-2025-11-13"`

  - `"task-budgets-2026-03-13"`

  - `"thinking-display-updates-2026-08-18"`

  - `"mid-conversation-output-config-2026-07-01"`

  - `"thinking-binding-controls-2026-08-01"`

  - `"mid-conversation-system-clear-at-2026-08-21"`

  - `"compact-2026-09-04"`

  - `"inline-tools-2026-09-15"`

  - `"mcp-client-2026-09-15"`

  - `"ce-plugins-2026-09-01"`

  - `"spend-limit-reads-2026-09-26"`

  - `"telemetry-destinations-2026-08-11"`

  - `"webhooks-2026-10-07"`

  - `"admin-user-sign-out-2026-10-08"`

  - `"message-threads-2026-08-12"`

  - `"analytics-usage-cost-2026-08-24"`

  - `"experimental-claude-tag-2026-10-21"`

  - `"admin-ip-allowlist-2026-10-22"`

  - `"ce-claude-code-managed-settings-2026-10-06"`

  - `"ce-connectors-2026-09-16"`

  - `"ce-project-tags-2026-10-09"`

  - `"efs-2026-10-01"`

  - `"google-managed-data-controls-2026-09-01"`

  - `"mcp-client-2026-11-21"`

  - `"platform-efs-attestation-2026-11-05"`

  - `"resumption-2026-10-08"`

  - `"thinking-display-titles-2026-12-01"`

  - `"user-profiles-billing-2026-10-01"`

- `"anthropic-workspace-id": optional string`

  Optional header to select the Workspace for this request. The value is a Workspace ID (for example, `wrkspc_011CZkZaBF1tNoB5wlCeusgy`).

  Only needed for credentials that can act on more than one Workspace. A credential that belongs to a specific Workspace may omit it; if sent, it must match that Workspace.

## Returns

- `BetaMessageBatch object`

  - `type: "message_batch"`

    Object type.

    For Message Batches, this is always `"message_batch"`.

    default: message_batch

  - `id: string`

    Unique object identifier.

    The format and length of IDs may change over time.

  - `archived_at: string or null`

    RFC 3339 datetime string representing the time at which the Message Batch was archived and its results became unavailable.

    format: date-time

  - `cancel_initiated_at: string or null`

    RFC 3339 datetime string representing the time at which cancellation was initiated for the Message Batch. Specified only if cancellation was initiated.

    format: date-time

  - `created_at: string`

    RFC 3339 datetime string representing the time at which the Message Batch was created.

    format: date-time

  - `ended_at: string or null`

    RFC 3339 datetime string representing the time at which processing for the Message Batch ended. Specified only once processing ends.

    Processing ends when every request in a Message Batch has either succeeded, errored, canceled, or expired.

    format: date-time

  - `expires_at: string`

    RFC 3339 datetime string representing the time at which the Message Batch will expire and end processing, which is 24 hours after creation.

    format: date-time

  - `processing_status: "in_progress" or "canceling" or "ended"`

    Processing status of the Message Batch.

    - `"in_progress"`

    - `"canceling"`

    - `"ended"`

  - `request_counts: BetaMessageBatchRequestCounts`

    Tallies requests within the Message Batch, categorized by their status.

    Requests start as `processing` and move to one of the other statuses only once processing of the entire batch ends. The sum of all values always matches the total number of requests in the batch.

    - `canceled: number`

      Number of requests in the Message Batch that have been canceled.

      This is zero until processing of the entire Message Batch has ended.

      default: 0

    - `errored: number`

      Number of requests in the Message Batch that encountered an error.

      This is zero until processing of the entire Message Batch has ended.

      default: 0

    - `expired: number`

      Number of requests in the Message Batch that have expired.

      This is zero until processing of the entire Message Batch has ended.

      default: 0

    - `processing: number`

      Number of requests in the Message Batch that are processing.

      default: 0

    - `succeeded: number`

      Number of requests in the Message Batch that have completed successfully.

      This is zero until processing of the entire Message Batch has ended.

      default: 0

  - `results_url: string or null`

    URL to a `.jsonl` file containing the results of the Message Batch requests. Specified only once processing ends.

    Results in the file are not guaranteed to be in the same order as requests. Use the `custom_id` field to match results to requests.

## Errors

Any method can also return the general [HTTP errors](https://platform.claude.com/docs/en/api/errors?sdk=http).

Each code below is the value of `error.details.error_code` in the response body.

- `claude_code_key_creator_not_member` (HTTP status 400)

  The API key belongs to the Claude Code workspace, and the user who created it is no longer a member of the organization or of that workspace.

- `organization_on_hold` (HTTP status 400)

  Anthropic has disabled the organization for trust and safety reasons. An organization disabled for any other reason, such as billing, does not get this code. `appeal_url`, when present, is where the organization can appeal.

## Example

```bash
curl https://api.anthropic.com/v1/messages/batches/$MESSAGE_BATCH_ID \
    -H 'anthropic-version: 2026-10-21' \
    -H "Authorization: Bearer $ANTHROPIC_API_KEY"
```

### Response (200)

```json
{
  "id": "msgbatch_013Zva2CMHLNnXjNJJKqJ2EF",
  "archived_at": "2024-08-20T18:37:24.100435Z",
  "cancel_initiated_at": "2024-08-20T18:37:24.100435Z",
  "created_at": "2024-08-20T18:37:24.100435Z",
  "ended_at": "2024-08-20T18:37:24.100435Z",
  "expires_at": "2024-08-20T18:37:24.100435Z",
  "processing_status": "in_progress",
  "request_counts": {
    "canceled": 10,
    "errored": 30,
    "expired": 10,
    "processing": 100,
    "succeeded": 50
  },
  "results_url": "https://api.anthropic.com/v1/messages/batches/msgbatch_013Zva2CMHLNnXjNJJKqJ2EF/results",
  "type": "message_batch"
}
```

## Example (Claude Platform on AWS)

```bash
curl https://aws-external-anthropic.$AWS_REGION.api.aws/v1/messages/batches/$MESSAGE_BATCH_ID \
    -H 'anthropic-version: 2026-10-21' \
    --aws-sigv4 "aws:amz:$AWS_REGION:aws-external-anthropic" \
    --user "$AWS_ACCESS_KEY_ID:$AWS_SECRET_ACCESS_KEY" \
    -H "x-amz-security-token: $AWS_SESSION_TOKEN" \
    -H "anthropic-workspace-id: $ANTHROPIC_AWS_WORKSPACE_ID"
```

## Example (Google Cloud, Anthropic managed)

```bash
curl https://claude.googleapis.com/v1/projects/$ANTHROPIC_GOOGLE_CLOUD_PROJECT/locations/global/workspaces/$ANTHROPIC_GOOGLE_CLOUD_WORKSPACE_ID/invoke/v1/messages/batches/$MESSAGE_BATCH_ID \
    -H 'anthropic-version: 2026-10-21' \
    -H "Authorization: Bearer $(gcloud auth application-default print-access-token)"
```