---
title: Retrieve a Telemetry Destination
url: https://platform.claude.com/docs/en/api/beta/organization/telemetry_destinations/retrieve
---

# Retrieve a Telemetry Destination

**GET** `/v1/organizations/telemetry_destinations/{destination_id}`

Read a destination's configuration, state, and most recent delivery results.

See the [OpenTelemetry export guide](https://platform.claude.com/docs/en/manage-claude/opentelemetry/api?sdk=http#delivery-and-health) to learn how the API delivers spans and when it disables a destination.

## Path parameters

- `destination_id: string`

  ID of the destination (`tdst_...`).

## Headers

- `"anthropic-version": optional string`

  The version of the Claude API you want to use.

  Read more about versioning and our version history [here](https://platform.claude.com/docs/en/api/versioning?sdk=http).

- `"anthropic-beta": optional array of AnthropicBeta`

  Optional header to specify the beta version(s) you want to use.

  - `string`

  - `"computer-use-2024-10-22"`

  - `"computer-use-2025-01-24"`

  - `"output-128k-2025-02-19"`

  - `"mcp-client-2025-04-04"`

  - `"mcp-client-2025-11-20"`

  - `"dev-full-thinking-2025-05-14"`

  - `"interleaved-thinking-2025-05-14"`

  - `"code-execution-2025-05-22"`

  - `"context-1m-2025-08-07"`

  - `"context-management-2025-06-27"`

  - `"model-context-window-exceeded-2025-08-26"`

  - `"fast-mode-2026-02-01"`

  - `"output-300k-2026-03-24"`

  - `"user-profiles-2026-03-24"`

  - `"user-profiles-2026-08-18"`

  - `"user-profiles-2026-09-04"`

  - `"advisor-tool-2026-03-01"`

  - `"managed-agents-2026-04-01"`

  - `"dreaming-2026-04-21"`

  - `"thinking-token-count-2026-05-13"`

  - `"server-side-fallback-2026-06-01"`

  - `"server-side-fallback-2026-07-01"`

  - `"fallback-credit-2026-06-01"`

  - `"fallback-credit-2026-07-01"`

  - `"agent-memory-2026-07-22"`

  - `"mid-conversation-tool-changes-2026-07-01"`

  - `"compact-2026-01-12"`

  - `"computer-use-2025-11-24"`

  - `"mcp-tunnels-2026-06-22"`

  - `"structured-outputs-2025-11-13"`

  - `"task-budgets-2026-03-13"`

  - `"thinking-display-updates-2026-08-18"`

  - `"mid-conversation-output-config-2026-07-01"`

  - `"thinking-binding-controls-2026-08-01"`

  - `"mid-conversation-system-clear-at-2026-08-21"`

  - `"compact-2026-09-04"`

  - `"inline-tools-2026-09-15"`

  - `"mcp-client-2026-09-15"`

  - `"ce-plugins-2026-09-01"`

  - `"spend-limit-reads-2026-09-26"`

  - `"telemetry-destinations-2026-08-11"`

  - `"webhooks-2026-10-07"`

  - `"admin-user-sign-out-2026-10-08"`

  - `"message-threads-2026-08-12"`

  - `"analytics-usage-cost-2026-08-24"`

  - `"experimental-claude-tag-2026-10-21"`

  - `"admin-ip-allowlist-2026-10-22"`

  - `"ce-claude-code-managed-settings-2026-10-06"`

  - `"ce-connectors-2026-09-16"`

  - `"ce-project-tags-2026-10-09"`

  - `"efs-2026-10-01"`

  - `"google-managed-data-controls-2026-09-01"`

  - `"mcp-client-2026-11-21"`

  - `"platform-efs-attestation-2026-11-05"`

  - `"resumption-2026-10-08"`

  - `"thinking-display-titles-2026-12-01"`

  - `"user-profiles-billing-2026-10-01"`

## Returns

- `BetaTelemetryDestination object`

  An OpenTelemetry destination: an OTLP/HTTP endpoint, the request headers sent with every delivery to it, what the exported spans contain, and which workspaces it covers. A destination belongs to an organization. A workspace's spans go to every enabled destination that covers it.

  - `type: "telemetry_destination"`

  - `id: string`

    The unique ID of the destination (`tdst_...`).

  - `created_at: string`

    Time the destination was created.

    format: date-time

  - `delivery_health: BetaTelemetryDestinationDeliveryHealth`

    The most recent delivery results for this destination.

    - `traces: BetaTelemetryDestinationSignalDeliveryHealth`

      The most recent results of the deliveries of spans to this destination.

      - `last_error: string or null`

        A message that describes the most recent failed delivery to the destination, or `null` if no delivery has failed yet.

        Examples are `temporary DNS failure`, `TLS failure`, `timeout`, `connection failure`, `invalid address`, `HTTP error (status 503)`, and `redirect (status 301)`. The message is `invalid address` both for a hostname that doesn't exist and for an address that isn't publicly routable. It never contains the endpoint's response body, a header value, a network address, or TLS details.

        `last_error` and `last_error_at` always change together. A later successful delivery doesn't clear them. If `last_success_at` is later than `last_error_at`, a delivery has succeeded since this failure.

        See the [OpenTelemetry export guide](https://platform.claude.com/docs/en/manage-claude/opentelemetry/api?sdk=http#delivery-errors) to learn the likely cause of each error.

      - `last_error_at: string or null`

        Time of the failure that `last_error` describes. Changes together with `last_error`. Null until a delivery first fails.

        format: date-time

      - `last_success_at: string or null`

        Time of the most recent successful delivery to the destination, or `null` if no delivery has succeeded yet.

        format: date-time

  - `display_name: string or null`

    Human-readable name for the destination. Null when none was set.

  - `endpoint_url: string`

    The base URL of the destination's OTLP/HTTP endpoint, exactly as registered.

    The API appends the per-signal path, such as `/v1/traces`, on delivery, unless `traces.endpoint_url` is set.

  - `header_names: array of string`

    Names of the registered request headers. Header values are write-only and are never returned.

  - `state: BetaTelemetryDestinationState`

    Whether the destination receives deliveries.

    - `BetaTelemetryDestinationStateEnabled object`

      The telemetry destination receives the spans of the workspaces that it covers.

      - `type: "enabled"`

    - `BetaTelemetryDestinationStateDisabled object`

      The API doesn't deliver anything to the telemetry destination.

      Spans produced while it is disabled aren't delivered later.

      - `type: "disabled"`

      - `reason: BetaTelemetryDestinationDisabledReason`

        Whether a caller or the API disabled the destination and, when the API did, why. Read-only.

        - `BetaTelemetryDestinationDisabledReasonCaller object`

          A caller disabled the destination with an update that set `state` to `disabled`.

          - `type: "caller"`

        - `BetaTelemetryDestinationDisabledReasonSustainedFailure object`

          The API disabled the destination because deliveries to it failed, with no successful delivery in between, for longer than a threshold that Anthropic configures and that is not part of this contract. The reason is `invalid_address` instead when the most recent failed delivery failed with an invalid address.

          - `type: "sustained_failure"`

        - `BetaTelemetryDestinationDisabledReasonInvalidAddress object`

          The API disabled the destination because deliveries to it failed for longer than the same threshold as for `sustained_failure`, and the most recent failed delivery failed with an invalid address: the DNS answer says that the endpoint's hostname doesn't exist or doesn't have an address, or the address that the API would connect to isn't publicly routable or is reserved, for example a loopback, link-local, private-network, or cloud-metadata address. The API doesn't connect to such an address, and retries the delivery a bounded number of times as it does after a timeout. A timeout or a server failure of the DNS lookup is a temporary DNS failure instead, not an invalid address.

          - `type: "invalid_address"`

        - `BetaTelemetryDestinationDisabledReasonRedirect object`

          The API disabled the destination because the endpoint answered a delivery with a 3xx status. Redirects are never followed, and one such answer disables the destination at once.

          - `type: "redirect"`

  - `traces: BetaTelemetryDestinationTraces`

    The destination's settings for the traces it receives.

    - `content_mode: BetaTelemetryDestinationContentMode`

      What the exported spans contain.

      - `"metadata_only"`

        The spans contain identifiers, timing, status, token counts, and similar metadata. They don't contain prompt text, completion text, or tool inputs and outputs.

      - `"content"`

        The spans contain the same metadata as `metadata_only`, plus message and tool content.

        An organization with a data-handling restriction, such as under HIPAA, can't choose this mode. The API exports only metadata for such an organization, even to a destination that already has `content`.

    - `enabled: boolean`

      Whether the destination receives traces. A destination whose `enabled` is false keeps its other settings.

    - `endpoint_url: string or null`

      The full URL that the API posts traces to, exactly as registered, or `null` if the destination doesn't have one.

      When it is `null`, the API posts traces to the destination's `endpoint_url` with `/v1/traces` appended.

    - `max_content_bytes: number or null`

      The most bytes of content that one exported span can contain, or `null` if only the API's maximum applies.

      Content means model prompts and responses, and tool inputs and outputs. The API shortens longer content to this size before it delivers the span. A destination whose `content_mode` is `metadata_only` keeps this value. It applies once `content_mode` is `content`.

      format: int32

  - `updated_at: string`

    Time of the last change to the destination's configuration or state. Changes to `delivery_health` don't change it.

    An update that sets a header value always changes it, even when the value is the same as before. Adding or removing a single workspace on the destination's list doesn't change it. An update that changes the list does.

    format: date-time

  - `workspaces: BetaTelemetryDestinationWorkspaces`

    Which of the organization's workspaces the destination covers.

    - `BetaTelemetryDestinationWorkspacesAll object`

      The destination covers every workspace of the organization, including the default workspace, archived workspaces, and workspaces created later. It doesn't have a list.

      - `type: "all"`

    - `BetaTelemetryDestinationWorkspacesInclude object`

      The destination covers the workspaces on its list, and no others.

      - `type: "include"`

    - `BetaTelemetryDestinationWorkspacesExclude object`

      The destination covers every workspace of the organization except the workspaces on its list. A workspace created later is covered until it is added to the list.

      - `type: "exclude"`

## Example

```bash
curl https://api.anthropic.com/v1/organizations/telemetry_destinations/$DESTINATION_ID \
    -H 'anthropic-version: 2026-10-21' \
    -H "Authorization: Bearer $ANTHROPIC_API_KEY"
```

### Response (200)

```json
{
  "id": "id",
  "created_at": "2019-12-27T18:11:19.117Z",
  "delivery_health": {
    "traces": {
      "last_error": "last_error",
      "last_error_at": "2019-12-27T18:11:19.117Z",
      "last_success_at": "2019-12-27T18:11:19.117Z"
    }
  },
  "display_name": "display_name",
  "endpoint_url": "endpoint_url",
  "header_names": [
    "string"
  ],
  "state": {
    "type": "enabled"
  },
  "traces": {
    "content_mode": "metadata_only",
    "enabled": true,
    "endpoint_url": "endpoint_url",
    "max_content_bytes": 0
  },
  "type": "telemetry_destination",
  "updated_at": "2019-12-27T18:11:19.117Z",
  "workspaces": {
    "type": "all"
  }
}
```

## Example (Claude Platform on AWS)

```bash
curl https://aws-external-anthropic.$AWS_REGION.api.aws/v1/organizations/telemetry_destinations/$DESTINATION_ID \
    -H 'anthropic-version: 2026-10-21' \
    --aws-sigv4 "aws:amz:$AWS_REGION:aws-external-anthropic" \
    --user "$AWS_ACCESS_KEY_ID:$AWS_SECRET_ACCESS_KEY" \
    -H "x-amz-security-token: $AWS_SESSION_TOKEN" \
    -H "anthropic-workspace-id: $ANTHROPIC_AWS_WORKSPACE_ID"
```

## Example (Google Cloud, Anthropic managed)

```bash
curl https://claude.googleapis.com/v1/projects/$ANTHROPIC_GOOGLE_CLOUD_PROJECT/locations/global/claudeOrganization/invoke/v1/organizations/telemetry_destinations/$DESTINATION_ID \
    -H 'anthropic-version: 2026-10-21' \
    -H "Authorization: Bearer $(gcloud auth application-default print-access-token)"
```