---
title: Retrieve a Vault
url: https://platform.claude.com/docs/en/api/beta/vaults/retrieve
---

# Retrieve a Vault

**GET** `/v1/vaults/{vault_id}`

Retrieve a Vault

## Path parameters

- `vault_id: string`

  Unique identifier of the vault to retrieve.

## Headers

- `"anthropic-version": optional string`

  The version of the Claude API you want to use.

  Read more about versioning and our version history [here](https://platform.claude.com/docs/en/api/versioning?sdk=http).

- `"anthropic-beta": optional array of AnthropicBeta`

  This endpoint is in beta: requests must send `managed-agents-2026-04-01` in this header.

  - `string`

  - `"computer-use-2024-10-22"`

  - `"computer-use-2025-01-24"`

  - `"output-128k-2025-02-19"`

  - `"mcp-client-2025-04-04"`

  - `"mcp-client-2025-11-20"`

  - `"dev-full-thinking-2025-05-14"`

  - `"interleaved-thinking-2025-05-14"`

  - `"code-execution-2025-05-22"`

  - `"context-1m-2025-08-07"`

  - `"context-management-2025-06-27"`

  - `"model-context-window-exceeded-2025-08-26"`

  - `"fast-mode-2026-02-01"`

  - `"output-300k-2026-03-24"`

  - `"user-profiles-2026-03-24"`

  - `"user-profiles-2026-08-18"`

  - `"user-profiles-2026-09-04"`

  - `"advisor-tool-2026-03-01"`

  - `"managed-agents-2026-04-01"`

  - `"dreaming-2026-04-21"`

  - `"thinking-token-count-2026-05-13"`

  - `"server-side-fallback-2026-06-01"`

  - `"server-side-fallback-2026-07-01"`

  - `"fallback-credit-2026-06-01"`

  - `"fallback-credit-2026-07-01"`

  - `"agent-memory-2026-07-22"`

  - `"mid-conversation-tool-changes-2026-07-01"`

  - `"compact-2026-01-12"`

  - `"computer-use-2025-11-24"`

  - `"mcp-tunnels-2026-06-22"`

  - `"structured-outputs-2025-11-13"`

  - `"task-budgets-2026-03-13"`

  - `"thinking-display-updates-2026-08-18"`

  - `"mid-conversation-output-config-2026-07-01"`

  - `"thinking-binding-controls-2026-08-01"`

  - `"mid-conversation-system-clear-at-2026-08-21"`

  - `"compact-2026-09-04"`

  - `"inline-tools-2026-09-15"`

  - `"mcp-client-2026-09-15"`

  - `"ce-plugins-2026-09-01"`

  - `"spend-limit-reads-2026-09-26"`

  - `"telemetry-destinations-2026-08-11"`

  - `"webhooks-2026-10-07"`

  - `"admin-user-sign-out-2026-10-08"`

  - `"message-threads-2026-08-12"`

  - `"analytics-usage-cost-2026-08-24"`

  - `"experimental-claude-tag-2026-10-21"`

  - `"admin-ip-allowlist-2026-10-22"`

  - `"ce-claude-code-managed-settings-2026-10-06"`

  - `"ce-connectors-2026-09-16"`

  - `"ce-project-tags-2026-10-09"`

  - `"efs-2026-10-01"`

  - `"google-managed-data-controls-2026-09-01"`

  - `"mcp-client-2026-11-21"`

  - `"platform-efs-attestation-2026-11-05"`

  - `"resumption-2026-10-08"`

  - `"thinking-display-titles-2026-12-01"`

  - `"user-profiles-billing-2026-10-01"`

- `"anthropic-workspace-id": optional string`

  Optional header to select the Workspace for this request. The value is a Workspace ID (for example, `wrkspc_011CZkZaBF1tNoB5wlCeusgy`).

  Only needed for credentials that can act on more than one Workspace. A credential that belongs to a specific Workspace may omit it; if sent, it must match that Workspace.

## Returns

- `BetaManagedAgentsVault object`

  A vault that stores credentials for use by agents during sessions.

  - `type: "vault"`

  - `id: string`

    The unique ID of the vault (`vlt_...`).

  - `archived_at: string or null`

    When the vault was archived. Null if not archived.

    format: date-time

  - `created_at: string`

    A timestamp in RFC 3339 format

    format: date-time

  - `display_name: string`

    Human-readable name for the vault.

  - `metadata: map[string]`

    Arbitrary key-value metadata attached to the vault.

  - `updated_at: string`

    A timestamp in RFC 3339 format

    format: date-time

## Example

```bash
curl https://api.anthropic.com/v1/vaults/$VAULT_ID \
    -H 'anthropic-version: 2026-10-21' \
    -H 'anthropic-beta: managed-agents-2026-04-01' \
    -H "Authorization: Bearer $ANTHROPIC_API_KEY"
```

### Response (200)

```json
{
  "id": "vlt_011CZkZDLs7fYzm1hXNPeRjv",
  "archived_at": null,
  "created_at": "2026-03-15T10:00:00Z",
  "display_name": "Example vault",
  "metadata": {
    "environment": "production"
  },
  "type": "vault",
  "updated_at": "2026-03-15T10:00:00Z"
}
```

## Example (Claude Platform on AWS)

```bash
curl https://aws-external-anthropic.$AWS_REGION.api.aws/v1/vaults/$VAULT_ID \
    -H 'anthropic-version: 2026-10-21' \
    -H 'anthropic-beta: managed-agents-2026-04-01' \
    --aws-sigv4 "aws:amz:$AWS_REGION:aws-external-anthropic" \
    --user "$AWS_ACCESS_KEY_ID:$AWS_SECRET_ACCESS_KEY" \
    -H "x-amz-security-token: $AWS_SESSION_TOKEN" \
    -H "anthropic-workspace-id: $ANTHROPIC_AWS_WORKSPACE_ID"
```

## Example (Google Cloud, Anthropic managed)

```bash
curl https://claude.googleapis.com/v1/projects/$ANTHROPIC_GOOGLE_CLOUD_PROJECT/locations/global/workspaces/$ANTHROPIC_GOOGLE_CLOUD_WORKSPACE_ID/invoke/v1/vaults/$VAULT_ID \
    -H 'anthropic-version: 2026-10-21' \
    -H 'anthropic-beta: managed-agents-2026-04-01' \
    -H "Authorization: Bearer $(gcloud auth application-default print-access-token)"
```