---
title: Retrieve API Key (Admin API)
url: https://platform.claude.com/docs/en/api/beta/organization/api_keys/retrieve
---

# Retrieve API Key (Admin API)

**GET** `/v1/organizations/api_keys/{api_key_id}`

Retrieve information about a single API key in your organization, looked up by its ID. This Admin API endpoint requires an Admin API key, is intended for programmatic key management, and never returns the key's secret value. To view or create your own API keys, go to [API keys](https://platform.claude.com/keys/api-keys) in the Claude Console.

## Path parameters

- `api_key_id: string`

  ID of the API key.

## Headers

- `"anthropic-version": optional string`

  The version of the Claude API you want to use.

  Read more about versioning and our version history [here](https://platform.claude.com/docs/en/api/versioning?sdk=http).

## Returns

- `BetaAPIKey object`

  - `type: "api_key"`

    Object type.

    For API Keys, this is always `"api_key"`.

    default: api_key

  - `id: string`

    ID of the API key.

  - `created_at: string`

    RFC 3339 datetime string indicating when the API Key was created.

    format: date-time

  - `created_by: BetaAPIKeyCreatedBy or null`

    The ID and type of the actor that created the API key, or `null` when the
    creator is not recorded (legacy, workload-identity-federated, or
    system-created keys).

    - `type: "service_account" or "user"`

      Type of the actor that created the object.

      - `"service_account"`

      - `"user"`

    - `id: string`

      ID of the actor that created the object.

  - `expires_at: string or null`

    RFC 3339 datetime string indicating when the API Key expires, or `null` if it never expires.

    format: date-time

  - `key_type: BetaAPIKeyType`

    Type of the API key.

    - `"user"` or `"service_account"`: acts as the user or service account in `principal`.
    - `"legacy_workspace"`: has a Workspace and no `principal`.
    - `"legacy_admin"`: an Admin API key, which has no Workspace and no `principal`.

    No type will ever need more data, because `principal` and `scope` hold it.

    - `"legacy_admin"`

    - `"legacy_workspace"`

    - `"service_account"`

    - `"user"`

  - `name: string`

    Name of the API key.

  - `partial_key_hint: string or null`

    Partially redacted hint for the API key.

  - `principal: BetaAPIKeyUserActor or BetaAPIKeyServiceAccountActor or null`

    The principal the API key acts as (a User or a Service Account), or `null` if the API key is not bound to a principal.

    - `BetaAPIKeyUserActor object`

      - `type: "user_actor"`

        Principal type. Always `"user_actor"` for a User.

        default: user_actor

      - `user_id: string`

        ID of the User the API key acts as.

    - `BetaAPIKeyServiceAccountActor object`

      - `type: "service_account_actor"`

        Principal type. Always `"service_account_actor"` for a Service Account.

        default: service_account_actor

      - `service_account_id: string`

        ID of the Service Account the API key acts as.

  - `scope: BetaAPIKeyOrganizationScope or BetaAPIKeyWorkspaceScope`

    Where the API key belongs: its Workspace (`{"type": "workspace", "workspace_id": "wrkspc_..."}`, with the Workspace's real ID even when it is the organization's default Workspace), or the organization (`{"type": "organization"}`) for an Admin API key or a principal-bound API key that has no Workspace.

    - `BetaAPIKeyOrganizationScope object`

      - `type: "organization"`

        Scope type. Always `"organization"`: the API key has no Workspace. Only a principal-bound API key or an Admin API key can have this scope.

        default: organization

    - `BetaAPIKeyWorkspaceScope object`

      - `type: "workspace"`

        Scope type. Always `"workspace"`: the API key belongs to one Workspace.

        default: workspace

      - `workspace_id: string`

        ID of the Workspace the API key belongs to, including when it is the organization's default Workspace.

  - `status: "active" or "archived" or "expired" or "inactive"`

    Status of the API key.

    - `"active"`

    - `"archived"`

    - `"expired"`

    - `"inactive"`

## Example

```bash
curl https://api.anthropic.com/v1/organizations/api_keys/$API_KEY_ID \
    -H 'anthropic-version: 2026-10-21' \
    -H "Authorization: Bearer $ANTHROPIC_API_KEY"
```

### Response (200)

```json
{
  "id": "apikey_01BcDeFgHjKmNpQrStUvWxYz",
  "created_at": "2024-10-30T23:58:27.427722Z",
  "created_by": {
    "id": "user_01WxYzAbCdEfGhJkMnPqRsTu",
    "type": "user"
  },
  "expires_at": "2024-10-30T23:58:27.427722Z",
  "key_type": "user",
  "name": "Developer Key",
  "partial_key_hint": "sk-ant-api03-R2D...igAA",
  "principal": {
    "type": "user_actor",
    "user_id": "user_01WxYzAbCdEfGhJkMnPqRsTu"
  },
  "scope": {
    "type": "workspace",
    "workspace_id": "wrkspc_01AbCdEfGhJkLmNpQrStUvWx"
  },
  "status": "active",
  "type": "api_key"
}
```