---
title: Retrieve Message Batch results
url: https://platform.claude.com/docs/en/api/beta/messages/batches/results
---

# Retrieve Message Batch results

**GET** `/v1/messages/batches/{message_batch_id}/results`

Streams the results of a Message Batch as a `.jsonl` file.

Each line in the file is a JSON object containing the result of a single request in the Message Batch. Results are not guaranteed to be in the same order as requests. Use the `custom_id` field to match results to requests.

Learn more about the Message Batches API in our [user guide](https://platform.claude.com/docs/en/build-with-claude/batch-processing?sdk=http)

## Path parameters

- `message_batch_id: string`

  ID of the Message Batch.

## Headers

- `"anthropic-version": optional string`

  The version of the Claude API you want to use.

  Read more about versioning and our version history [here](https://platform.claude.com/docs/en/api/versioning?sdk=http).

- `"anthropic-beta": optional array of AnthropicBeta`

  Optional header to specify the beta version(s) you want to use.

  - `string`

  - `"computer-use-2024-10-22"`

  - `"computer-use-2025-01-24"`

  - `"output-128k-2025-02-19"`

  - `"mcp-client-2025-04-04"`

  - `"mcp-client-2025-11-20"`

  - `"dev-full-thinking-2025-05-14"`

  - `"interleaved-thinking-2025-05-14"`

  - `"code-execution-2025-05-22"`

  - `"context-1m-2025-08-07"`

  - `"context-management-2025-06-27"`

  - `"model-context-window-exceeded-2025-08-26"`

  - `"fast-mode-2026-02-01"`

  - `"output-300k-2026-03-24"`

  - `"user-profiles-2026-03-24"`

  - `"user-profiles-2026-08-18"`

  - `"user-profiles-2026-09-04"`

  - `"advisor-tool-2026-03-01"`

  - `"managed-agents-2026-04-01"`

  - `"dreaming-2026-04-21"`

  - `"thinking-token-count-2026-05-13"`

  - `"server-side-fallback-2026-06-01"`

  - `"server-side-fallback-2026-07-01"`

  - `"fallback-credit-2026-06-01"`

  - `"fallback-credit-2026-07-01"`

  - `"agent-memory-2026-07-22"`

  - `"mid-conversation-tool-changes-2026-07-01"`

  - `"compact-2026-01-12"`

  - `"computer-use-2025-11-24"`

  - `"mcp-tunnels-2026-06-22"`

  - `"structured-outputs-2025-11-13"`

  - `"task-budgets-2026-03-13"`

  - `"thinking-display-updates-2026-08-18"`

  - `"mid-conversation-output-config-2026-07-01"`

  - `"thinking-binding-controls-2026-08-01"`

  - `"mid-conversation-system-clear-at-2026-08-21"`

  - `"compact-2026-09-04"`

  - `"inline-tools-2026-09-15"`

  - `"mcp-client-2026-09-15"`

  - `"ce-plugins-2026-09-01"`

  - `"spend-limit-reads-2026-09-26"`

  - `"telemetry-destinations-2026-08-11"`

  - `"webhooks-2026-10-07"`

  - `"admin-user-sign-out-2026-10-08"`

  - `"message-threads-2026-08-12"`

  - `"analytics-usage-cost-2026-08-24"`

  - `"experimental-claude-tag-2026-10-21"`

  - `"admin-ip-allowlist-2026-10-22"`

  - `"ce-claude-code-managed-settings-2026-10-06"`

  - `"ce-connectors-2026-09-16"`

  - `"ce-project-tags-2026-10-09"`

  - `"efs-2026-10-01"`

  - `"google-managed-data-controls-2026-09-01"`

  - `"mcp-client-2026-11-21"`

  - `"platform-efs-attestation-2026-11-05"`

  - `"resumption-2026-10-08"`

  - `"thinking-display-titles-2026-12-01"`

  - `"user-profiles-billing-2026-10-01"`

- `"anthropic-workspace-id": optional string`

  Optional header to select the Workspace for this request. The value is a Workspace ID (for example, `wrkspc_011CZkZaBF1tNoB5wlCeusgy`).

  Only needed for credentials that can act on more than one Workspace. A credential that belongs to a specific Workspace may omit it; if sent, it must match that Workspace.

## Returns

- `BetaMessageBatchIndividualResponse object`

  This is a single line in the response `.jsonl` file and does not represent the response as a whole.

  - `custom_id: string`

    Developer-provided ID created for each request in a Message Batch. Useful for matching results to requests, as results may be given out of request order.

    Must be unique for each request within the Message Batch.

  - `result: BetaMessageBatchResult`

    Processing result for this request.

    Contains a Message output if processing was successful, an error response if processing failed, or the reason why processing was not attempted, such as cancellation or expiration.

    - `BetaMessageBatchSucceededResult object`

      - `type: "succeeded"`

        default: succeeded

      - `message: BetaMessage`

        - `type: "message"`

          Object type.

          For Messages, this is always `"message"`.

          default: message

        - `id: string`

          Unique object identifier.

          The format and length of IDs may change over time.

        - `container: BetaContainer or null`

          Information about the container used in this request.

          This will be non-null if a container tool (e.g. code execution) was used.

          - `id: string`

            Identifier for the container used in this request

          - `expires_at: string`

            The time at which the container will expire.

            format: date-time

          - `skills: array of BetaContainerSkill or null`

            Skills loaded in the container

            - `type: "anthropic" or "custom"`

              Type of skill - either 'anthropic' (built-in) or 'custom' (user-defined)

              - `"anthropic"`

              - `"custom"`

            - `skill_id: string`

              Skill ID

              minLength: 1, maxLength: 64

            - `version: string`

              The resolved version: a skill version ID for custom skills.

              minLength: 1, maxLength: 64

        - `content: array of BetaContentBlock`

          Content generated by the model.

          This is an array of content blocks, each of which has a `type` that determines its shape.

          Example:

          ```json
          [{"type": "text", "text": "Hi, I'm Claude."}]
          ```

          If the request input `messages` ended with an `assistant` turn, then the response `content` will continue directly from that last turn. You can use this to constrain the model's output.

          For example, if the input `messages` were:

          ```json
          [
            {"role": "user", "content": "What's the Greek name for Sun? (A) Sol (B) Helios (C) Sun"},
            {"role": "assistant", "content": "The best answer is ("}
          ]
          ```

          Then the response `content` might be:

          ```json
          [{"type": "text", "text": "B)"}]
          ```

          - `BetaTextBlock object`

            - `type: "text"`

              default: text

            - `citations: array of BetaTextCitation or null`

              Citations supporting the text block.

              The type of citation returned will depend on the type of document being cited. Citing a PDF results in `page_location`, plain text results in `char_location`, and content document results in `content_block_location`.

              - `BetaCitationCharLocation object`

                - `type: "char_location"`

                  default: char_location

                - `cited_text: string`

                - `document_index: number`

                  minimum: 0

                - `document_title: string or null`

                - `end_char_index: number`

                - `file_id: string or null`

                - `start_char_index: number`

                  minimum: 0

              - `BetaCitationPageLocation object`

                - `type: "page_location"`

                  default: page_location

                - `cited_text: string`

                - `document_index: number`

                  minimum: 0

                - `document_title: string or null`

                - `end_page_number: number`

                - `file_id: string or null`

                - `start_page_number: number`

                  minimum: 1

              - `BetaCitationContentBlockLocation object`

                - `type: "content_block_location"`

                  default: content_block_location

                - `cited_text: string`

                  The full text of the cited block range, concatenated.

                  Always equals the contents of `content[start_block_index:end_block_index]` joined together. The text block is the minimal citable unit; this field is never a substring of a single block. Not counted toward output tokens, and not counted toward input tokens when sent back in subsequent turns.

                - `document_index: number`

                  minimum: 0

                - `document_title: string or null`

                - `end_block_index: number`

                  Exclusive 0-based end index of the cited block range in the source's `content` array.

                  Always greater than `start_block_index`; a single-block citation has `end_block_index = start_block_index + 1`.

                - `file_id: string or null`

                - `start_block_index: number`

                  0-based index of the first cited block in the source's `content` array.

                  minimum: 0

              - `BetaCitationsWebSearchResultLocation object`

                - `type: "web_search_result_location"`

                  default: web_search_result_location

                - `cited_text: string`

                - `encrypted_index: string`

                - `title: string or null`

                  maxLength: 512

                - `url: string`

              - `BetaCitationSearchResultLocation object`

                - `type: "search_result_location"`

                  default: search_result_location

                - `cited_text: string`

                  The full text of the cited block range, concatenated.

                  Always equals the contents of `content[start_block_index:end_block_index]` joined together. The text block is the minimal citable unit; this field is never a substring of a single block. Not counted toward output tokens, and not counted toward input tokens when sent back in subsequent turns.

                - `end_block_index: number`

                  Exclusive 0-based end index of the cited block range in the source's `content` array.

                  Always greater than `start_block_index`; a single-block citation has `end_block_index = start_block_index + 1`.

                - `search_result_index: number`

                  0-based index of the cited search result among all `search_result` content blocks in the request, in the order they appear across messages and tool results.

                  Counted separately from `document_index`; server-side web search results are not included in this count.

                  minimum: 0

                - `source: string`

                - `start_block_index: number`

                  0-based index of the first cited block in the source's `content` array.

                  minimum: 0

                - `title: string or null`

            - `text: string`

          - `BetaThinkingBlock object`

            - `type: "thinking"`

              default: thinking

            - `signature: string`

              A value used to verify that this thinking block was generated by Claude when it is passed back to the API.

              This is an opaque field and should not be interpreted or parsed. When passing thinking blocks back to the API (required when using tools with extended thinking), pass them back exactly as received, with this field intact.

              See [extended thinking](https://platform.claude.com/docs/en/build-with-claude/extended-thinking?sdk=http) for details.

            - `thinking: string`

              The text of Claude's thinking process for this block.

          - `BetaRedactedThinkingBlock object`

            - `type: "redacted_thinking"`

              default: redacted_thinking

            - `data: string`

              The contents of this redacted thinking block, returned when portions of the model's thinking were safety-redacted. This field is opaque and encrypted, with no readable content.

              Pass `redacted_thinking` blocks back to the API unchanged when continuing a multi-turn conversation.

              See [extended thinking](https://platform.claude.com/docs/en/build-with-claude/extended-thinking?sdk=http#redacted-thinking-blocks) for details.

          - `BetaToolUseBlock object`

            - `type: "tool_use"`

              default: tool_use

            - `id: string`

              pattern: ^[a-zA-Z0-9_-]+$

            - `input: map[unknown]`

            - `name: string`

              minLength: 1

            - `caller: optional BetaDirectCaller or BetaServerToolCaller or BetaServerToolCaller20260120`

              - `BetaDirectCaller object`

                Tool invocation directly from the model.

                - `type: "direct"`

              - `BetaServerToolCaller object`

                Tool invocation generated by a server-side tool.

                - `type: "code_execution_20250825"`

                - `tool_id: string`

                  pattern: ^srvtoolu_[a-zA-Z0-9_]+$

              - `BetaServerToolCaller20260120 object`

                - `type: "code_execution_20260120"`

                - `tool_id: string`

                  pattern: ^srvtoolu_[a-zA-Z0-9_]+$

            - `toolset_name: optional string or null`

              For a toolset member tool_use, the toolset family.

              minLength: 1, maxLength: 64, pattern: ^[a-zA-Z0-9_-]+$

          - `BetaServerToolUseBlock object`

            - `type: "server_tool_use"`

              default: server_tool_use

            - `id: string`

              pattern: ^srvtoolu_[a-zA-Z0-9_]+$

            - `input: map[unknown]`

            - `name: "advisor" or "web_search" or "web_fetch" or 5 more`

              - `"advisor"`

              - `"web_search"`

              - `"web_fetch"`

              - `"code_execution"`

              - `"bash_code_execution"`

              - `"text_editor_code_execution"`

              - `"tool_search_tool_regex"`

              - `"tool_search_tool_bm25"`

            - `caller: optional BetaDirectCaller or BetaServerToolCaller or BetaServerToolCaller20260120`

              - `BetaDirectCaller object`

                Tool invocation directly from the model.

              - `BetaServerToolCaller object`

                Tool invocation generated by a server-side tool.

              - `BetaServerToolCaller20260120 object`

          - `BetaWebSearchToolResultBlock object`

            - `type: "web_search_tool_result"`

              default: web_search_tool_result

            - `content: BetaWebSearchToolResultBlockContent`

              - `BetaWebSearchToolResultErrorObject object`

                - `type: "web_search_tool_result_error"`

                  default: web_search_tool_result_error

                - `error_code: BetaWebSearchToolResultErrorCode`

                  - `"invalid_tool_input"`

                  - `"unavailable"`

                  - `"max_uses_exceeded"`

                  - `"too_many_requests"`

                  - `"query_too_long"`

                  - `"request_too_large"`

              - `array of BetaWebSearchResultBlock`

                - `type: "web_search_result"`

                  default: web_search_result

                - `encrypted_content: string`

                - `page_age: string or null`

                - `title: string`

                - `url: string`

            - `tool_use_id: string`

              pattern: ^srvtoolu_[a-zA-Z0-9_]+$

            - `caller: optional BetaDirectCaller or BetaServerToolCaller or BetaServerToolCaller20260120`

              - `BetaDirectCaller object`

                Tool invocation directly from the model.

              - `BetaServerToolCaller object`

                Tool invocation generated by a server-side tool.

              - `BetaServerToolCaller20260120 object`

          - `BetaWebFetchToolResultBlock object`

            - `type: "web_fetch_tool_result"`

              default: web_fetch_tool_result

            - `content: BetaWebFetchToolResultErrorBlock or BetaWebFetchBlock`

              - `BetaWebFetchToolResultErrorBlock object`

                - `type: "web_fetch_tool_result_error"`

                  default: web_fetch_tool_result_error

                - `error_code: BetaWebFetchToolResultErrorCode`

                  - `"invalid_tool_input"`

                  - `"url_too_long"`

                  - `"url_not_allowed"`

                  - `"url_not_in_prior_context"`

                  - `"url_not_accessible"`

                  - `"unsupported_content_type"`

                  - `"too_many_requests"`

                  - `"max_uses_exceeded"`

                  - `"unavailable"`

                  - `"content_too_large"`

              - `BetaWebFetchBlock object`

                - `type: "web_fetch_result"`

                  default: web_fetch_result

                - `content: BetaDocumentBlock`

                  - `type: "document"`

                    default: document

                  - `citations: BetaCitationConfig or null`

                    Citation configuration for the document

                    - `enabled: boolean`

                      default: false

                  - `source: BetaBase64PDFSource or BetaPlainTextSource`

                    - `BetaBase64PDFSource object`

                      - `type: "base64"`

                      - `data: string`

                        format: byte

                      - `media_type: "application/pdf"`

                    - `BetaPlainTextSource object`

                      - `type: "text"`

                      - `data: string`

                      - `media_type: "text/plain"`

                  - `title: string or null`

                    The title of the document

                - `retrieved_at: string or null`

                  ISO 8601 timestamp when the content was retrieved

                - `url: string`

                  Fetched content URL

            - `tool_use_id: string`

              pattern: ^srvtoolu_[a-zA-Z0-9_]+$

            - `caller: optional BetaDirectCaller or BetaServerToolCaller or BetaServerToolCaller20260120`

              - `BetaDirectCaller object`

                Tool invocation directly from the model.

              - `BetaServerToolCaller object`

                Tool invocation generated by a server-side tool.

              - `BetaServerToolCaller20260120 object`

          - `BetaAdvisorToolResultBlock object`

            - `type: "advisor_tool_result"`

              default: advisor_tool_result

            - `content: BetaAdvisorToolResultErrorObject or BetaAdvisorResultBlock or BetaAdvisorRedactedResultBlock`

              - `BetaAdvisorToolResultErrorObject object`

                - `type: "advisor_tool_result_error"`

                  default: advisor_tool_result_error

                - `error_code: "max_uses_exceeded" or "prompt_too_long" or "too_many_requests" or 4 more`

                  - `"max_uses_exceeded"`

                  - `"prompt_too_long"`

                  - `"too_many_requests"`

                  - `"overloaded"`

                  - `"unavailable"`

                  - `"execution_time_exceeded"`

                  - `"model_not_found"`

              - `BetaAdvisorResultBlock object`

                - `type: "advisor_result"`

                  default: advisor_result

                - `stop_reason: string or null`

                  The advisor sub-inference's stop reason (same values as the top-level message `stop_reason`). `max_tokens` indicates the advisor's output was truncated at the tool's `max_tokens` value or the advisor model's policy cap.

                - `text: string`

              - `BetaAdvisorRedactedResultBlock object`

                - `type: "advisor_redacted_result"`

                  default: advisor_redacted_result

                - `encrypted_content: string`

                  Opaque blob containing the advisor's output. Round-trip verbatim; do not inspect or modify.

                - `stop_reason: string or null`

                  The advisor sub-inference's stop reason (same values as the top-level message `stop_reason`).

            - `tool_use_id: string`

              pattern: ^srvtoolu_[a-zA-Z0-9_]+$

          - `BetaCodeExecutionToolResultBlock object`

            - `type: "code_execution_tool_result"`

              default: code_execution_tool_result

            - `content: BetaCodeExecutionToolResultBlockContent`

              - `BetaCodeExecutionToolResultErrorObject object`

                - `type: "code_execution_tool_result_error"`

                  default: code_execution_tool_result_error

                - `error_code: BetaCodeExecutionToolResultErrorCode`

                  - `"invalid_tool_input"`

                  - `"unavailable"`

                  - `"too_many_requests"`

                  - `"execution_time_exceeded"`

              - `BetaCodeExecutionResultBlock object`

                - `type: "code_execution_result"`

                  default: code_execution_result

                - `content: array of BetaCodeExecutionOutputBlock`

                  - `type: "code_execution_output"`

                    default: code_execution_output

                  - `file_id: string`

                - `return_code: number`

                - `stderr: string`

                - `stdout: string`

              - `BetaEncryptedCodeExecutionResultBlock object`

                The output and exit code of Python code that Claude ran with the code execution tool, with standard output in encrypted form.

                The API returns this block in place of `code_execution_result` when the code called the web search tool.

                See the [programmatic tool calling guide](https://platform.claude.com/docs/en/agents-and-tools/tool-use/programmatic-tool-calling?sdk=http) to learn more about programmatic tool calling.

                - `type: "encrypted_code_execution_result"`

                  default: encrypted_code_execution_result

                - `content: array of BetaCodeExecutionOutputBlock`

                  - `type: "code_execution_output"`

                    default: code_execution_output

                  - `file_id: string`

                - `encrypted_stdout: string`

                - `return_code: number`

                - `stderr: string`

            - `tool_use_id: string`

              pattern: ^srvtoolu_[a-zA-Z0-9_]+$

          - `BetaBashCodeExecutionToolResultBlock object`

            - `type: "bash_code_execution_tool_result"`

              default: bash_code_execution_tool_result

            - `content: BetaBashCodeExecutionToolResultErrorObject or BetaBashCodeExecutionResultBlock`

              - `BetaBashCodeExecutionToolResultErrorObject object`

                - `type: "bash_code_execution_tool_result_error"`

                  default: bash_code_execution_tool_result_error

                - `error_code: "invalid_tool_input" or "unavailable" or "too_many_requests" or 2 more`

                  - `"invalid_tool_input"`

                  - `"unavailable"`

                  - `"too_many_requests"`

                  - `"execution_time_exceeded"`

                  - `"output_file_too_large"`

              - `BetaBashCodeExecutionResultBlock object`

                - `type: "bash_code_execution_result"`

                  default: bash_code_execution_result

                - `content: array of BetaBashCodeExecutionOutputBlock`

                  - `type: "bash_code_execution_output"`

                    default: bash_code_execution_output

                  - `file_id: string`

                - `return_code: number`

                - `stderr: string`

                - `stdout: string`

            - `tool_use_id: string`

              pattern: ^srvtoolu_[a-zA-Z0-9_]+$

          - `BetaTextEditorCodeExecutionToolResultBlock object`

            - `type: "text_editor_code_execution_tool_result"`

              default: text_editor_code_execution_tool_result

            - `content: BetaTextEditorCodeExecutionToolResultErrorObject or BetaTextEditorCodeExecutionViewResultBlock or BetaTextEditorCodeExecutionCreateResultBlock or BetaTextEditorCodeExecutionStrReplaceResultBlock`

              - `BetaTextEditorCodeExecutionToolResultErrorObject object`

                - `type: "text_editor_code_execution_tool_result_error"`

                  default: text_editor_code_execution_tool_result_error

                - `error_code: "invalid_tool_input" or "unavailable" or "too_many_requests" or 2 more`

                  - `"invalid_tool_input"`

                  - `"unavailable"`

                  - `"too_many_requests"`

                  - `"execution_time_exceeded"`

                  - `"file_not_found"`

                - `error_message: string or null`

              - `BetaTextEditorCodeExecutionViewResultBlock object`

                - `type: "text_editor_code_execution_view_result"`

                  default: text_editor_code_execution_view_result

                - `content: string`

                - `file_type: "text" or "image" or "pdf"`

                  - `"text"`

                  - `"image"`

                  - `"pdf"`

                - `num_lines: number or null`

                - `start_line: number or null`

                - `total_lines: number or null`

              - `BetaTextEditorCodeExecutionCreateResultBlock object`

                - `type: "text_editor_code_execution_create_result"`

                  default: text_editor_code_execution_create_result

                - `is_file_update: boolean`

              - `BetaTextEditorCodeExecutionStrReplaceResultBlock object`

                - `type: "text_editor_code_execution_str_replace_result"`

                  default: text_editor_code_execution_str_replace_result

                - `lines: array of string or null`

                - `new_lines: number or null`

                - `new_start: number or null`

                - `old_lines: number or null`

                - `old_start: number or null`

            - `tool_use_id: string`

              pattern: ^srvtoolu_[a-zA-Z0-9_]+$

          - `BetaToolSearchToolResultBlock object`

            - `type: "tool_search_tool_result"`

              default: tool_search_tool_result

            - `content: BetaToolSearchToolResultErrorObject or BetaToolSearchToolSearchResultBlock`

              - `BetaToolSearchToolResultErrorObject object`

                - `type: "tool_search_tool_result_error"`

                  default: tool_search_tool_result_error

                - `error_code: "invalid_tool_input" or "unavailable" or "too_many_requests" or "execution_time_exceeded"`

                  - `"invalid_tool_input"`

                  - `"unavailable"`

                  - `"too_many_requests"`

                  - `"execution_time_exceeded"`

                - `error_message: string or null`

              - `BetaToolSearchToolSearchResultBlock object`

                - `type: "tool_search_tool_search_result"`

                  default: tool_search_tool_search_result

                - `tool_references: array of BetaToolReferenceBlock`

                  - `type: "tool_reference"`

                    default: tool_reference

                  - `tool_name: string`

                    minLength: 1, maxLength: 256, pattern: ^[a-zA-Z0-9_-]{1,256}$

            - `tool_use_id: string`

              pattern: ^srvtoolu_[a-zA-Z0-9_]+$

          - `BetaMCPToolUseBlock object`

            - `type: "mcp_tool_use"`

              default: mcp_tool_use

            - `id: string`

              pattern: ^[a-zA-Z0-9_-]+$

            - `input: map[unknown]`

            - `name: string`

              The name of the MCP tool

            - `server_name: string`

              The name of the MCP server

          - `BetaMCPToolResultBlock object`

            - `type: "mcp_tool_result"`

              default: mcp_tool_result

            - `content: string or array of BetaMCPToolResultContent`

              - `string`

              - `BetaMCPToolResultBlockContent = array of BetaMCPToolResultContent`

                - `BetaTextBlock object`

                - `BetaMCPToolResultImageBlock object`

                  An image that an MCP tool returned. A `text` block takes the place of an image that is left out.

                  - `type: "image"`

                    default: image

                  - `source: BetaBase64ImageSource`

                    The image's media type and base64 data.

                    - `BetaBase64ImageSource object`

                      - `type: "base64"`

                      - `data: string`

                        format: byte

                      - `media_type: "image/jpeg" or "image/png" or "image/gif" or "image/webp"`

                        - `"image/jpeg"`

                        - `"image/png"`

                        - `"image/gif"`

                        - `"image/webp"`

            - `is_error: boolean`

              default: false

            - `tool_use_id: string`

              pattern: ^[a-zA-Z0-9_-]+$

          - `BetaContainerUploadBlock object`

            Response model for a file uploaded to the container.

            - `type: "container_upload"`

              default: container_upload

            - `file_id: string`

          - `BetaCompactionBlock object`

            A summary that stands in for the messages it summarizes.

            A block that carries a `signature` (the compact-2026-09-04 beta) never has
            null content. A block without a `signature` has null content when no
            summary was produced. A block with null content can be sent back as
            returned, and the server ignores it.

            - `type: "compaction"`

              default: compaction

            - `content: string or null`

              The summary text, or null when no summary was produced. Never null on a block that carries a `signature`.

            - `encrypted_content: string or null`

              Opaque metadata from prior compaction, to be round-tripped verbatim

            - `signature: optional string or null`

              Signature over the summary, to be sent back with the block verbatim

            - `tool_changes: optional array of BetaResponseToolAdditionBlock or BetaResponseToolRemovalBlock or null`

              Under compact-2026-09-04, the `tool_addition` and `tool_removal` blocks that take the request's `tools` to the tool set in effect when the summarized messages end. Absent, never `[]`, when those messages held no tool block or the server did not record the changes. The request's `tools` then apply after the summary, and a caller that still needs the changes sends them itself in a `role: "system"` message after the block. Send the block back unchanged. `null` and `[]` sent back mean absent.

              - `BetaResponseToolAdditionBlock object`

                An entry of a `compaction` block's `tool_changes`: a tool the
                compacted range made available, as a reference to a `tools` entry or
                MCP toolset, or as the tool definition in effect at the end of the
                range, by value. Send it back unchanged.

                - `type: "tool_addition"`

                  default: tool_addition

                - `tool: BetaResponseToolChangeToolReference or BetaResponseToolChangeMCPToolReference or BetaResponseToolChangeMCPToolsetReference or BetaToolChangeToolDefinition`

                  The tool made available: a reference to a `tools` entry or MCP toolset, or a `tool_definition` carrying the definition by value.

                  - `BetaResponseToolChangeToolReference object`

                    Reference to a single tool, by the name the model uses to call it, as
                    a `compaction` block's `tool_changes` entry reports it: a tool
                    declared in `tools` or defined by an earlier `tool_addition` block.
                    Send it back unchanged with the block.

                    - `type: "tool_reference"`

                      default: tool_reference

                    - `name: string`

                  - `BetaResponseToolChangeMCPToolReference object`

                    Reference to a single MCP tool, by its server and its name on that
                    server, as a `compaction` block's `tool_changes` entry reports it.
                    Send it back unchanged with the block.

                    - `type: "mcp_tool_reference"`

                      default: mcp_tool_reference

                    - `name: string`

                    - `server_name: string`

                  - `BetaResponseToolChangeMCPToolsetReference object`

                    Reference to every tool in the named MCP server's toolset, as a
                    `compaction` block's `tool_changes` entry reports it. Send it back
                    unchanged with the block.

                    - `type: "mcp_toolset_reference"`

                      default: mcp_toolset_reference

                    - `server_name: string`

                  - `BetaToolChangeToolDefinition object`

                    A tool defined by value, as a `compaction` block's `tool_changes` entry
                    reports it: `definition` is the tool's definition as it was sent, in the
                    form of a `tools` entry, without `cache_control`. Send it back unchanged
                    with the block.

                    - `type: "tool_definition"`

                      default: tool_definition

                    - `definition: BetaResponseToolUnion`

                      - `BetaResponseTool object`

                        A custom tool definition, as sent.

                        - `type: optional "custom" or null`

                        - `input_schema: BetaResponseToolInputSchema`

                          [JSON schema](https://json-schema.org/draft/2020-12) for this tool's input.

                          This defines the shape of the `input` that your tool accepts and that the model will produce.

                          - `type: "object"`

                          - `properties: optional map[unknown] or null`

                          - `required: optional array of string or null`

                        - `name: string`

                          Name of the tool.

                          This is how the tool will be called by the model and in `tool_use` blocks.

                          minLength: 1, maxLength: 128, pattern: ^[a-zA-Z0-9_-]{1,128}$

                        - `allowed_callers: optional array of "direct" or "code_execution_20250825" or "code_execution_20260120" or "code_execution_20260521"`

                          - `"direct"`

                          - `"code_execution_20250825"`

                          - `"code_execution_20260120"`

                          - `"code_execution_20260521"`

                        - `defer_loading: optional boolean`

                          If true, tool will not be included in initial system prompt. Only loaded when returned via tool_reference from tool search.

                        - `description: optional string`

                          Description of what this tool does.

                          Tool descriptions should be as detailed as possible. The more information that the model has about what the tool is and how to use it, the better it will perform. You can use natural language descriptions to reinforce important aspects of the tool input JSON schema.

                        - `eager_input_streaming: optional boolean or null`

                          Enable eager input streaming for this tool. When true, tool input parameters will be streamed incrementally as they are generated, and types will be inferred on-the-fly rather than buffering the full JSON output. When false, streaming is disabled for this tool even if the fine-grained-tool-streaming beta is active. When null (default), uses the default behavior based on beta headers.

                        - `input_examples: optional array of map[unknown]`

                        - `strict: optional boolean`

                          When true, guarantees schema validation on tool names and inputs

                      - `BetaToolBash20241022 object`

                        - `type: "bash_20241022"`

                        - `name: "bash"`

                          Name of the tool.

                          This is how the tool will be called by the model and in `tool_use` blocks.

                        - `allowed_callers: optional array of "direct" or "code_execution_20250825" or "code_execution_20260120" or "code_execution_20260521"`

                          - `"direct"`

                          - `"code_execution_20250825"`

                          - `"code_execution_20260120"`

                          - `"code_execution_20260521"`

                        - `cache_control: optional BetaCacheControlEphemeral or null`

                          Create a cache control breakpoint at this content block.

                          - `type: "ephemeral"`

                          - `ttl: optional "5m" or "1h"`

                            The time-to-live for the cache control breakpoint.

                            This may be one the following values:

                            - `5m`: 5 minutes
                            - `1h`: 1 hour

                            Defaults to `5m`. See [prompt caching pricing](https://platform.claude.com/docs/en/build-with-claude/prompt-caching?sdk=http) for details.

                            - `"5m"`

                            - `"1h"`

                        - `defer_loading: optional boolean`

                          If true, tool will not be included in initial system prompt. Only loaded when returned via tool_reference from tool search.

                        - `input_examples: optional array of map[unknown]`

                        - `strict: optional boolean`

                          When true, guarantees schema validation on tool names and inputs

                      - `BetaToolBash20250124 object`

                        - `type: "bash_20250124"`

                        - `name: "bash"`

                          Name of the tool.

                          This is how the tool will be called by the model and in `tool_use` blocks.

                        - `allowed_callers: optional array of "direct" or "code_execution_20250825" or "code_execution_20260120" or "code_execution_20260521"`

                          - `"direct"`

                          - `"code_execution_20250825"`

                          - `"code_execution_20260120"`

                          - `"code_execution_20260521"`

                        - `cache_control: optional BetaCacheControlEphemeral or null`

                          Create a cache control breakpoint at this content block.

                        - `defer_loading: optional boolean`

                          If true, tool will not be included in initial system prompt. Only loaded when returned via tool_reference from tool search.

                        - `input_examples: optional array of map[unknown]`

                        - `strict: optional boolean`

                          When true, guarantees schema validation on tool names and inputs

                      - `BetaCodeExecutionTool20250522 object`

                        - `type: "code_execution_20250522"`

                        - `name: "code_execution"`

                          Name of the tool.

                          This is how the tool will be called by the model and in `tool_use` blocks.

                        - `allowed_callers: optional array of "direct" or "code_execution_20250825" or "code_execution_20260120" or "code_execution_20260521"`

                          - `"direct"`

                          - `"code_execution_20250825"`

                          - `"code_execution_20260120"`

                          - `"code_execution_20260521"`

                        - `cache_control: optional BetaCacheControlEphemeral or null`

                          Create a cache control breakpoint at this content block.

                        - `defer_loading: optional boolean`

                          If true, tool will not be included in initial system prompt. Only loaded when returned via tool_reference from tool search.

                        - `strict: optional boolean`

                          When true, guarantees schema validation on tool names and inputs

                      - `BetaCodeExecutionTool20250825 object`

                        - `type: "code_execution_20250825"`

                        - `name: "code_execution"`

                          Name of the tool.

                          This is how the tool will be called by the model and in `tool_use` blocks.

                        - `allowed_callers: optional array of "direct" or "code_execution_20250825" or "code_execution_20260120" or "code_execution_20260521"`

                          - `"direct"`

                          - `"code_execution_20250825"`

                          - `"code_execution_20260120"`

                          - `"code_execution_20260521"`

                        - `cache_control: optional BetaCacheControlEphemeral or null`

                          Create a cache control breakpoint at this content block.

                        - `defer_loading: optional boolean`

                          If true, tool will not be included in initial system prompt. Only loaded when returned via tool_reference from tool search.

                        - `strict: optional boolean`

                          When true, guarantees schema validation on tool names and inputs

                      - `BetaCodeExecutionTool20260120 object`

                        A `tools` entry for the code execution tool, version `code_execution_20260120`. It adds REPL state persistence to version `code_execution_20250825`.

                        REPL state persistence applies with programmatic tool calling. With it, the Python interpreter state, such as variable bindings, persists across requests that reuse the container.

                        See the [code execution tool guide](https://platform.claude.com/docs/en/agents-and-tools/tool-use/code-execution-tool?sdk=http#tool-versions) to learn what each tool version adds.

                        - `type: "code_execution_20260120"`

                        - `name: "code_execution"`

                          Name of the tool.

                          This is how the tool will be called by the model and in `tool_use` blocks.

                        - `allowed_callers: optional array of "direct" or "code_execution_20250825" or "code_execution_20260120" or "code_execution_20260521"`

                          - `"direct"`

                          - `"code_execution_20250825"`

                          - `"code_execution_20260120"`

                          - `"code_execution_20260521"`

                        - `cache_control: optional BetaCacheControlEphemeral or null`

                          Create a cache control breakpoint at this content block.

                        - `defer_loading: optional boolean`

                          If true, tool will not be included in initial system prompt. Only loaded when returned via tool_reference from tool search.

                        - `strict: optional boolean`

                          When true, guarantees schema validation on tool names and inputs

                      - `BetaCodeExecutionTool20260521 object`

                        Code execution tool with REPL state persistence.

                        - `type: "code_execution_20260521"`

                        - `name: "code_execution"`

                          Name of the tool.

                          This is how the tool will be called by the model and in `tool_use` blocks.

                        - `allowed_callers: optional array of "direct" or "code_execution_20250825" or "code_execution_20260120" or "code_execution_20260521"`

                          - `"direct"`

                          - `"code_execution_20250825"`

                          - `"code_execution_20260120"`

                          - `"code_execution_20260521"`

                        - `cache_control: optional BetaCacheControlEphemeral or null`

                          Create a cache control breakpoint at this content block.

                        - `defer_loading: optional boolean`

                          If true, tool will not be included in initial system prompt. Only loaded when returned via tool_reference from tool search.

                        - `strict: optional boolean`

                          When true, guarantees schema validation on tool names and inputs

                      - `BetaBrowserToolset20260801 object`

                        The browser toolset: a single `tools[]` entry (carrying no
                        `name`) that declares the browser tool family. The model is served
                        the family's tool with any members disabled via `configs` removed
                        from its schema.

                        - `type: "browser_toolset_20260801"`

                        - `cache_control: optional BetaCacheControlEphemeral or null`

                          Create a cache control breakpoint at this content block.

                        - `configs: optional BetaBrowserToolsetConfigs or null`

                          Sparse per-member overrides, keyed by member name. Absent, null, and {} are equivalent; a member's defaults apply wherever its key is absent.

                          - `type: optional BetaBrowserTypeConfig or null`

                            `type`'s config overrides.

                            - `defer_loading: optional boolean or null`

                              Defer loading for this member. Must resolve to the same value on every enabled member of the toolset.

                            - `enabled: optional boolean or null`

                              Whether this member is offered to the model. Default is per member, per the toolset's documentation. A member whose enabled resolves false is withheld from the served schema.

                          - `close_tab: optional BetaBrowserCloseTabConfig or null`

                            `close_tab`'s config overrides.

                            - `defer_loading: optional boolean or null`

                              Defer loading for this member. Must resolve to the same value on every enabled member of the toolset.

                            - `enabled: optional boolean or null`

                              Whether this member is offered to the model. Default is per member, per the toolset's documentation. A member whose enabled resolves false is withheld from the served schema.

                          - `double_click: optional BetaBrowserDoubleClickConfig or null`

                            `double_click`'s config overrides.

                            - `defer_loading: optional boolean or null`

                              Defer loading for this member. Must resolve to the same value on every enabled member of the toolset.

                            - `enabled: optional boolean or null`

                              Whether this member is offered to the model. Default is per member, per the toolset's documentation. A member whose enabled resolves false is withheld from the served schema.

                          - `file_upload: optional BetaBrowserFileUploadConfig or null`

                            `file_upload`'s config overrides.

                            - `defer_loading: optional boolean or null`

                              Defer loading for this member. Must resolve to the same value on every enabled member of the toolset.

                            - `enabled: optional boolean or null`

                              Whether this member is offered to the model. Default is per member, per the toolset's documentation. A member whose enabled resolves false is withheld from the served schema.

                          - `find: optional BetaBrowserFindConfig or null`

                            `find`'s config overrides.

                            - `defer_loading: optional boolean or null`

                              Defer loading for this member. Must resolve to the same value on every enabled member of the toolset.

                            - `enabled: optional boolean or null`

                              Whether this member is offered to the model. Default is per member, per the toolset's documentation. A member whose enabled resolves false is withheld from the served schema.

                          - `form_input: optional BetaBrowserFormInputConfig or null`

                            `form_input`'s config overrides.

                            - `defer_loading: optional boolean or null`

                              Defer loading for this member. Must resolve to the same value on every enabled member of the toolset.

                            - `enabled: optional boolean or null`

                              Whether this member is offered to the model. Default is per member, per the toolset's documentation. A member whose enabled resolves false is withheld from the served schema.

                          - `get_page_text: optional BetaBrowserGetPageTextConfig or null`

                            `get_page_text`'s config overrides.

                            - `defer_loading: optional boolean or null`

                              Defer loading for this member. Must resolve to the same value on every enabled member of the toolset.

                            - `enabled: optional boolean or null`

                              Whether this member is offered to the model. Default is per member, per the toolset's documentation. A member whose enabled resolves false is withheld from the served schema.

                          - `hold_key: optional BetaBrowserHoldKeyConfig or null`

                            `hold_key`'s config overrides.

                            - `defer_loading: optional boolean or null`

                              Defer loading for this member. Must resolve to the same value on every enabled member of the toolset.

                            - `enabled: optional boolean or null`

                              Whether this member is offered to the model. Default is per member, per the toolset's documentation. A member whose enabled resolves false is withheld from the served schema.

                          - `hover: optional BetaBrowserHoverConfig or null`

                            `hover`'s config overrides.

                            - `defer_loading: optional boolean or null`

                              Defer loading for this member. Must resolve to the same value on every enabled member of the toolset.

                            - `enabled: optional boolean or null`

                              Whether this member is offered to the model. Default is per member, per the toolset's documentation. A member whose enabled resolves false is withheld from the served schema.

                          - `javascript_exec: optional BetaBrowserJavaScriptExecConfig or null`

                            `javascript_exec`'s config overrides.

                            - `defer_loading: optional boolean or null`

                              Defer loading for this member. Must resolve to the same value on every enabled member of the toolset.

                            - `enabled: optional boolean or null`

                              Whether this member is offered to the model. Default is per member, per the toolset's documentation. A member whose enabled resolves false is withheld from the served schema.

                          - `key: optional BetaBrowserKeyConfig or null`

                            `key`'s config overrides.

                            - `defer_loading: optional boolean or null`

                              Defer loading for this member. Must resolve to the same value on every enabled member of the toolset.

                            - `enabled: optional boolean or null`

                              Whether this member is offered to the model. Default is per member, per the toolset's documentation. A member whose enabled resolves false is withheld from the served schema.

                          - `left_click: optional BetaBrowserLeftClickConfig or null`

                            `left_click`'s config overrides.

                            - `defer_loading: optional boolean or null`

                              Defer loading for this member. Must resolve to the same value on every enabled member of the toolset.

                            - `enabled: optional boolean or null`

                              Whether this member is offered to the model. Default is per member, per the toolset's documentation. A member whose enabled resolves false is withheld from the served schema.

                          - `left_click_drag: optional BetaBrowserLeftClickDragConfig or null`

                            `left_click_drag`'s config overrides.

                            - `defer_loading: optional boolean or null`

                              Defer loading for this member. Must resolve to the same value on every enabled member of the toolset.

                            - `enabled: optional boolean or null`

                              Whether this member is offered to the model. Default is per member, per the toolset's documentation. A member whose enabled resolves false is withheld from the served schema.

                          - `left_mouse_down: optional BetaBrowserLeftMouseDownConfig or null`

                            `left_mouse_down`'s config overrides.

                            - `defer_loading: optional boolean or null`

                              Defer loading for this member. Must resolve to the same value on every enabled member of the toolset.

                            - `enabled: optional boolean or null`

                              Whether this member is offered to the model. Default is per member, per the toolset's documentation. A member whose enabled resolves false is withheld from the served schema.

                          - `left_mouse_up: optional BetaBrowserLeftMouseUpConfig or null`

                            `left_mouse_up`'s config overrides.

                            - `defer_loading: optional boolean or null`

                              Defer loading for this member. Must resolve to the same value on every enabled member of the toolset.

                            - `enabled: optional boolean or null`

                              Whether this member is offered to the model. Default is per member, per the toolset's documentation. A member whose enabled resolves false is withheld from the served schema.

                          - `list_tabs: optional BetaBrowserListTabsConfig or null`

                            `list_tabs`'s config overrides.

                            - `defer_loading: optional boolean or null`

                              Defer loading for this member. Must resolve to the same value on every enabled member of the toolset.

                            - `enabled: optional boolean or null`

                              Whether this member is offered to the model. Default is per member, per the toolset's documentation. A member whose enabled resolves false is withheld from the served schema.

                          - `middle_click: optional BetaBrowserMiddleClickConfig or null`

                            `middle_click`'s config overrides.

                            - `defer_loading: optional boolean or null`

                              Defer loading for this member. Must resolve to the same value on every enabled member of the toolset.

                            - `enabled: optional boolean or null`

                              Whether this member is offered to the model. Default is per member, per the toolset's documentation. A member whose enabled resolves false is withheld from the served schema.

                          - `mouse_move: optional BetaBrowserMouseMoveConfig or null`

                            `mouse_move`'s config overrides.

                            - `defer_loading: optional boolean or null`

                              Defer loading for this member. Must resolve to the same value on every enabled member of the toolset.

                            - `enabled: optional boolean or null`

                              Whether this member is offered to the model. Default is per member, per the toolset's documentation. A member whose enabled resolves false is withheld from the served schema.

                          - `navigate: optional BetaBrowserNavigateConfig or null`

                            `navigate`'s config overrides.

                            - `defer_loading: optional boolean or null`

                              Defer loading for this member. Must resolve to the same value on every enabled member of the toolset.

                            - `enabled: optional boolean or null`

                              Whether this member is offered to the model. Default is per member, per the toolset's documentation. A member whose enabled resolves false is withheld from the served schema.

                          - `new_tab: optional BetaBrowserNewTabConfig or null`

                            `new_tab`'s config overrides.

                            - `defer_loading: optional boolean or null`

                              Defer loading for this member. Must resolve to the same value on every enabled member of the toolset.

                            - `enabled: optional boolean or null`

                              Whether this member is offered to the model. Default is per member, per the toolset's documentation. A member whose enabled resolves false is withheld from the served schema.

                          - `read_console: optional BetaBrowserReadConsoleConfig or null`

                            `read_console`'s config overrides.

                            - `defer_loading: optional boolean or null`

                              Defer loading for this member. Must resolve to the same value on every enabled member of the toolset.

                            - `enabled: optional boolean or null`

                              Whether this member is offered to the model. Default is per member, per the toolset's documentation. A member whose enabled resolves false is withheld from the served schema.

                          - `read_network: optional BetaBrowserReadNetworkConfig or null`

                            `read_network`'s config overrides.

                            - `defer_loading: optional boolean or null`

                              Defer loading for this member. Must resolve to the same value on every enabled member of the toolset.

                            - `enabled: optional boolean or null`

                              Whether this member is offered to the model. Default is per member, per the toolset's documentation. A member whose enabled resolves false is withheld from the served schema.

                          - `read_page: optional BetaBrowserReadPageConfig or null`

                            `read_page`'s config overrides.

                            - `defer_loading: optional boolean or null`

                              Defer loading for this member. Must resolve to the same value on every enabled member of the toolset.

                            - `enabled: optional boolean or null`

                              Whether this member is offered to the model. Default is per member, per the toolset's documentation. A member whose enabled resolves false is withheld from the served schema.

                          - `right_click: optional BetaBrowserRightClickConfig or null`

                            `right_click`'s config overrides.

                            - `defer_loading: optional boolean or null`

                              Defer loading for this member. Must resolve to the same value on every enabled member of the toolset.

                            - `enabled: optional boolean or null`

                              Whether this member is offered to the model. Default is per member, per the toolset's documentation. A member whose enabled resolves false is withheld from the served schema.

                          - `screenshot: optional BetaBrowserScreenshotConfig or null`

                            `screenshot`'s config overrides.

                            - `defer_loading: optional boolean or null`

                              Defer loading for this member. Must resolve to the same value on every enabled member of the toolset.

                            - `enabled: optional boolean or null`

                              Whether this member is offered to the model. Default is per member, per the toolset's documentation. A member whose enabled resolves false is withheld from the served schema.

                          - `scroll: optional BetaBrowserScrollConfig or null`

                            `scroll`'s config overrides.

                            - `defer_loading: optional boolean or null`

                              Defer loading for this member. Must resolve to the same value on every enabled member of the toolset.

                            - `enabled: optional boolean or null`

                              Whether this member is offered to the model. Default is per member, per the toolset's documentation. A member whose enabled resolves false is withheld from the served schema.

                          - `scroll_to: optional BetaBrowserScrollToConfig or null`

                            `scroll_to`'s config overrides.

                            - `defer_loading: optional boolean or null`

                              Defer loading for this member. Must resolve to the same value on every enabled member of the toolset.

                            - `enabled: optional boolean or null`

                              Whether this member is offered to the model. Default is per member, per the toolset's documentation. A member whose enabled resolves false is withheld from the served schema.

                          - `switch_tab: optional BetaBrowserSwitchTabConfig or null`

                            `switch_tab`'s config overrides.

                            - `defer_loading: optional boolean or null`

                              Defer loading for this member. Must resolve to the same value on every enabled member of the toolset.

                            - `enabled: optional boolean or null`

                              Whether this member is offered to the model. Default is per member, per the toolset's documentation. A member whose enabled resolves false is withheld from the served schema.

                          - `triple_click: optional BetaBrowserTripleClickConfig or null`

                            `triple_click`'s config overrides.

                            - `defer_loading: optional boolean or null`

                              Defer loading for this member. Must resolve to the same value on every enabled member of the toolset.

                            - `enabled: optional boolean or null`

                              Whether this member is offered to the model. Default is per member, per the toolset's documentation. A member whose enabled resolves false is withheld from the served schema.

                          - `wait: optional BetaBrowserWaitConfig or null`

                            `wait`'s config overrides.

                            - `defer_loading: optional boolean or null`

                              Defer loading for this member. Must resolve to the same value on every enabled member of the toolset.

                            - `enabled: optional boolean or null`

                              Whether this member is offered to the model. Default is per member, per the toolset's documentation. A member whose enabled resolves false is withheld from the served schema.

                          - `zoom: optional BetaBrowserZoomConfig or null`

                            `zoom`'s config overrides.

                            - `defer_loading: optional boolean or null`

                              Defer loading for this member. Must resolve to the same value on every enabled member of the toolset.

                            - `enabled: optional boolean or null`

                              Whether this member is offered to the model. Default is per member, per the toolset's documentation. A member whose enabled resolves false is withheld from the served schema.

                      - `BetaToolComputerUse20241022 object`

                        - `type: "computer_20241022"`

                        - `display_height_px: number`

                          The height of the display in pixels.

                          minimum: 1

                        - `display_width_px: number`

                          The width of the display in pixels.

                          minimum: 1

                        - `name: "computer"`

                          Name of the tool.

                          This is how the tool will be called by the model and in `tool_use` blocks.

                        - `allowed_callers: optional array of "direct" or "code_execution_20250825" or "code_execution_20260120" or "code_execution_20260521"`

                          - `"direct"`

                          - `"code_execution_20250825"`

                          - `"code_execution_20260120"`

                          - `"code_execution_20260521"`

                        - `cache_control: optional BetaCacheControlEphemeral or null`

                          Create a cache control breakpoint at this content block.

                        - `defer_loading: optional boolean`

                          If true, tool will not be included in initial system prompt. Only loaded when returned via tool_reference from tool search.

                        - `display_number: optional number or null`

                          The X11 display number (e.g. 0, 1) for the display.

                          minimum: 0

                        - `input_examples: optional array of map[unknown]`

                        - `strict: optional boolean`

                          When true, guarantees schema validation on tool names and inputs

                      - `BetaMemoryTool20250818 object`

                        - `type: "memory_20250818"`

                        - `name: "memory"`

                          Name of the tool.

                          This is how the tool will be called by the model and in `tool_use` blocks.

                        - `allowed_callers: optional array of "direct" or "code_execution_20250825" or "code_execution_20260120" or "code_execution_20260521"`

                          - `"direct"`

                          - `"code_execution_20250825"`

                          - `"code_execution_20260120"`

                          - `"code_execution_20260521"`

                        - `cache_control: optional BetaCacheControlEphemeral or null`

                          Create a cache control breakpoint at this content block.

                        - `defer_loading: optional boolean`

                          If true, tool will not be included in initial system prompt. Only loaded when returned via tool_reference from tool search.

                        - `input_examples: optional array of map[unknown]`

                        - `strict: optional boolean`

                          When true, guarantees schema validation on tool names and inputs

                      - `BetaToolComputerUse20250124 object`

                        - `type: "computer_20250124"`

                        - `display_height_px: number`

                          The height of the display in pixels.

                          minimum: 1

                        - `display_width_px: number`

                          The width of the display in pixels.

                          minimum: 1

                        - `name: "computer"`

                          Name of the tool.

                          This is how the tool will be called by the model and in `tool_use` blocks.

                        - `allowed_callers: optional array of "direct" or "code_execution_20250825" or "code_execution_20260120" or "code_execution_20260521"`

                          - `"direct"`

                          - `"code_execution_20250825"`

                          - `"code_execution_20260120"`

                          - `"code_execution_20260521"`

                        - `cache_control: optional BetaCacheControlEphemeral or null`

                          Create a cache control breakpoint at this content block.

                        - `defer_loading: optional boolean`

                          If true, tool will not be included in initial system prompt. Only loaded when returned via tool_reference from tool search.

                        - `display_number: optional number or null`

                          The X11 display number (e.g. 0, 1) for the display.

                          minimum: 0

                        - `input_examples: optional array of map[unknown]`

                        - `strict: optional boolean`

                          When true, guarantees schema validation on tool names and inputs

                      - `BetaToolTextEditor20241022 object`

                        - `type: "text_editor_20241022"`

                        - `name: "str_replace_editor"`

                          Name of the tool.

                          This is how the tool will be called by the model and in `tool_use` blocks.

                        - `allowed_callers: optional array of "direct" or "code_execution_20250825" or "code_execution_20260120" or "code_execution_20260521"`

                          - `"direct"`

                          - `"code_execution_20250825"`

                          - `"code_execution_20260120"`

                          - `"code_execution_20260521"`

                        - `cache_control: optional BetaCacheControlEphemeral or null`

                          Create a cache control breakpoint at this content block.

                        - `defer_loading: optional boolean`

                          If true, tool will not be included in initial system prompt. Only loaded when returned via tool_reference from tool search.

                        - `input_examples: optional array of map[unknown]`

                        - `strict: optional boolean`

                          When true, guarantees schema validation on tool names and inputs

                      - `BetaToolComputerUse20251124 object`

                        - `type: "computer_20251124"`

                        - `display_height_px: number`

                          The height of the display in pixels.

                          minimum: 1

                        - `display_width_px: number`

                          The width of the display in pixels.

                          minimum: 1

                        - `name: "computer"`

                          Name of the tool.

                          This is how the tool will be called by the model and in `tool_use` blocks.

                        - `allowed_callers: optional array of "direct" or "code_execution_20250825" or "code_execution_20260120" or "code_execution_20260521"`

                          - `"direct"`

                          - `"code_execution_20250825"`

                          - `"code_execution_20260120"`

                          - `"code_execution_20260521"`

                        - `cache_control: optional BetaCacheControlEphemeral or null`

                          Create a cache control breakpoint at this content block.

                        - `defer_loading: optional boolean`

                          If true, tool will not be included in initial system prompt. Only loaded when returned via tool_reference from tool search.

                        - `display_number: optional number or null`

                          The X11 display number (e.g. 0, 1) for the display.

                          minimum: 0

                        - `enable_zoom: optional boolean`

                          Whether to enable an action to take a zoomed-in screenshot of the screen.

                        - `input_examples: optional array of map[unknown]`

                        - `strict: optional boolean`

                          When true, guarantees schema validation on tool names and inputs

                      - `BetaComputerToolset20260801 object`

                        The computer toolset: a single `tools[]` entry (carrying no
                        `name`) that declares the computer tool family. The model is
                        served the family's tool with any members disabled via `configs`
                        removed from its schema. Every member is enabled by default, zoom
                        included. The single-tool options `display_number` and
                        `enable_zoom` are not fields of a toolset entry — it carries only
                        `type`, `configs`, and `cache_control`; zoom is controlled
                        via `configs.zoom.enabled`.

                        - `type: "computer_toolset_20260801"`

                        - `cache_control: optional BetaCacheControlEphemeral or null`

                          Create a cache control breakpoint at this content block.

                        - `configs: optional BetaComputerToolsetConfigs or null`

                          Sparse per-member overrides, keyed by member name. Absent, null, and {} are equivalent; a member's defaults apply wherever its key is absent.

                          - `type: optional BetaComputerTypeConfig or null`

                            `type`'s config overrides.

                            - `defer_loading: optional boolean or null`

                              Defer loading for this member. Must resolve to the same value on every enabled member of the toolset.

                            - `enabled: optional boolean or null`

                              Whether this member is offered to the model. Default is per member, per the toolset's documentation. A member whose enabled resolves false is withheld from the served schema.

                          - `cursor_position: optional BetaComputerCursorPositionConfig or null`

                            `cursor_position`'s config overrides.

                            - `defer_loading: optional boolean or null`

                              Defer loading for this member. Must resolve to the same value on every enabled member of the toolset.

                            - `enabled: optional boolean or null`

                              Whether this member is offered to the model. Default is per member, per the toolset's documentation. A member whose enabled resolves false is withheld from the served schema.

                          - `double_click: optional BetaComputerDoubleClickConfig or null`

                            `double_click`'s config overrides.

                            - `defer_loading: optional boolean or null`

                              Defer loading for this member. Must resolve to the same value on every enabled member of the toolset.

                            - `enabled: optional boolean or null`

                              Whether this member is offered to the model. Default is per member, per the toolset's documentation. A member whose enabled resolves false is withheld from the served schema.

                          - `hold_key: optional BetaComputerHoldKeyConfig or null`

                            `hold_key`'s config overrides.

                            - `defer_loading: optional boolean or null`

                              Defer loading for this member. Must resolve to the same value on every enabled member of the toolset.

                            - `enabled: optional boolean or null`

                              Whether this member is offered to the model. Default is per member, per the toolset's documentation. A member whose enabled resolves false is withheld from the served schema.

                          - `key: optional BetaComputerKeyConfig or null`

                            `key`'s config overrides.

                            - `defer_loading: optional boolean or null`

                              Defer loading for this member. Must resolve to the same value on every enabled member of the toolset.

                            - `enabled: optional boolean or null`

                              Whether this member is offered to the model. Default is per member, per the toolset's documentation. A member whose enabled resolves false is withheld from the served schema.

                          - `left_click: optional BetaComputerLeftClickConfig or null`

                            `left_click`'s config overrides.

                            - `defer_loading: optional boolean or null`

                              Defer loading for this member. Must resolve to the same value on every enabled member of the toolset.

                            - `enabled: optional boolean or null`

                              Whether this member is offered to the model. Default is per member, per the toolset's documentation. A member whose enabled resolves false is withheld from the served schema.

                          - `left_click_drag: optional BetaComputerLeftClickDragConfig or null`

                            `left_click_drag`'s config overrides.

                            - `defer_loading: optional boolean or null`

                              Defer loading for this member. Must resolve to the same value on every enabled member of the toolset.

                            - `enabled: optional boolean or null`

                              Whether this member is offered to the model. Default is per member, per the toolset's documentation. A member whose enabled resolves false is withheld from the served schema.

                          - `left_mouse_down: optional BetaComputerLeftMouseDownConfig or null`

                            `left_mouse_down`'s config overrides.

                            - `defer_loading: optional boolean or null`

                              Defer loading for this member. Must resolve to the same value on every enabled member of the toolset.

                            - `enabled: optional boolean or null`

                              Whether this member is offered to the model. Default is per member, per the toolset's documentation. A member whose enabled resolves false is withheld from the served schema.

                          - `left_mouse_up: optional BetaComputerLeftMouseUpConfig or null`

                            `left_mouse_up`'s config overrides.

                            - `defer_loading: optional boolean or null`

                              Defer loading for this member. Must resolve to the same value on every enabled member of the toolset.

                            - `enabled: optional boolean or null`

                              Whether this member is offered to the model. Default is per member, per the toolset's documentation. A member whose enabled resolves false is withheld from the served schema.

                          - `middle_click: optional BetaComputerMiddleClickConfig or null`

                            `middle_click`'s config overrides.

                            - `defer_loading: optional boolean or null`

                              Defer loading for this member. Must resolve to the same value on every enabled member of the toolset.

                            - `enabled: optional boolean or null`

                              Whether this member is offered to the model. Default is per member, per the toolset's documentation. A member whose enabled resolves false is withheld from the served schema.

                          - `mouse_move: optional BetaComputerMouseMoveConfig or null`

                            `mouse_move`'s config overrides.

                            - `defer_loading: optional boolean or null`

                              Defer loading for this member. Must resolve to the same value on every enabled member of the toolset.

                            - `enabled: optional boolean or null`

                              Whether this member is offered to the model. Default is per member, per the toolset's documentation. A member whose enabled resolves false is withheld from the served schema.

                          - `right_click: optional BetaComputerRightClickConfig or null`

                            `right_click`'s config overrides.

                            - `defer_loading: optional boolean or null`

                              Defer loading for this member. Must resolve to the same value on every enabled member of the toolset.

                            - `enabled: optional boolean or null`

                              Whether this member is offered to the model. Default is per member, per the toolset's documentation. A member whose enabled resolves false is withheld from the served schema.

                          - `screenshot: optional BetaComputerScreenshotConfig or null`

                            `screenshot`'s config overrides.

                            - `defer_loading: optional boolean or null`

                              Defer loading for this member. Must resolve to the same value on every enabled member of the toolset.

                            - `enabled: optional boolean or null`

                              Whether this member is offered to the model. Default is per member, per the toolset's documentation. A member whose enabled resolves false is withheld from the served schema.

                          - `scroll: optional BetaComputerScrollConfig or null`

                            `scroll`'s config overrides.

                            - `defer_loading: optional boolean or null`

                              Defer loading for this member. Must resolve to the same value on every enabled member of the toolset.

                            - `enabled: optional boolean or null`

                              Whether this member is offered to the model. Default is per member, per the toolset's documentation. A member whose enabled resolves false is withheld from the served schema.

                          - `triple_click: optional BetaComputerTripleClickConfig or null`

                            `triple_click`'s config overrides.

                            - `defer_loading: optional boolean or null`

                              Defer loading for this member. Must resolve to the same value on every enabled member of the toolset.

                            - `enabled: optional boolean or null`

                              Whether this member is offered to the model. Default is per member, per the toolset's documentation. A member whose enabled resolves false is withheld from the served schema.

                          - `wait: optional BetaComputerWaitConfig or null`

                            `wait`'s config overrides.

                            - `defer_loading: optional boolean or null`

                              Defer loading for this member. Must resolve to the same value on every enabled member of the toolset.

                            - `enabled: optional boolean or null`

                              Whether this member is offered to the model. Default is per member, per the toolset's documentation. A member whose enabled resolves false is withheld from the served schema.

                          - `zoom: optional BetaComputerZoomConfig or null`

                            `zoom`'s config overrides.

                            - `defer_loading: optional boolean or null`

                              Defer loading for this member. Must resolve to the same value on every enabled member of the toolset.

                            - `enabled: optional boolean or null`

                              Whether this member is offered to the model. Default is per member, per the toolset's documentation. A member whose enabled resolves false is withheld from the served schema.

                      - `BetaToolTextEditor20250124 object`

                        - `type: "text_editor_20250124"`

                        - `name: "str_replace_editor"`

                          Name of the tool.

                          This is how the tool will be called by the model and in `tool_use` blocks.

                        - `allowed_callers: optional array of "direct" or "code_execution_20250825" or "code_execution_20260120" or "code_execution_20260521"`

                          - `"direct"`

                          - `"code_execution_20250825"`

                          - `"code_execution_20260120"`

                          - `"code_execution_20260521"`

                        - `cache_control: optional BetaCacheControlEphemeral or null`

                          Create a cache control breakpoint at this content block.

                        - `defer_loading: optional boolean`

                          If true, tool will not be included in initial system prompt. Only loaded when returned via tool_reference from tool search.

                        - `input_examples: optional array of map[unknown]`

                        - `strict: optional boolean`

                          When true, guarantees schema validation on tool names and inputs

                      - `BetaToolTextEditor20250429 object`

                        - `type: "text_editor_20250429"`

                        - `name: "str_replace_based_edit_tool"`

                          Name of the tool.

                          This is how the tool will be called by the model and in `tool_use` blocks.

                        - `allowed_callers: optional array of "direct" or "code_execution_20250825" or "code_execution_20260120" or "code_execution_20260521"`

                          - `"direct"`

                          - `"code_execution_20250825"`

                          - `"code_execution_20260120"`

                          - `"code_execution_20260521"`

                        - `cache_control: optional BetaCacheControlEphemeral or null`

                          Create a cache control breakpoint at this content block.

                        - `defer_loading: optional boolean`

                          If true, tool will not be included in initial system prompt. Only loaded when returned via tool_reference from tool search.

                        - `input_examples: optional array of map[unknown]`

                        - `strict: optional boolean`

                          When true, guarantees schema validation on tool names and inputs

                      - `BetaToolTextEditor20250728 object`

                        - `type: "text_editor_20250728"`

                        - `name: "str_replace_based_edit_tool"`

                          Name of the tool.

                          This is how the tool will be called by the model and in `tool_use` blocks.

                        - `allowed_callers: optional array of "direct" or "code_execution_20250825" or "code_execution_20260120" or "code_execution_20260521"`

                          - `"direct"`

                          - `"code_execution_20250825"`

                          - `"code_execution_20260120"`

                          - `"code_execution_20260521"`

                        - `cache_control: optional BetaCacheControlEphemeral or null`

                          Create a cache control breakpoint at this content block.

                        - `defer_loading: optional boolean`

                          If true, tool will not be included in initial system prompt. Only loaded when returned via tool_reference from tool search.

                        - `input_examples: optional array of map[unknown]`

                        - `max_characters: optional number or null`

                          Maximum number of characters to display when viewing a file. If not specified, defaults to displaying the full file.

                          minimum: 1

                        - `strict: optional boolean`

                          When true, guarantees schema validation on tool names and inputs

                      - `BetaWebSearchTool20250305 object`

                        - `type: "web_search_20250305"`

                        - `name: "web_search"`

                          Name of the tool.

                          This is how the tool will be called by the model and in `tool_use` blocks.

                        - `allowed_callers: optional array of "direct" or "code_execution_20250825" or "code_execution_20260120" or "code_execution_20260521"`

                          - `"direct"`

                          - `"code_execution_20250825"`

                          - `"code_execution_20260120"`

                          - `"code_execution_20260521"`

                        - `allowed_domains: optional array of string or null`

                          If provided, only these domains will be included in results. Cannot be used alongside `blocked_domains`.

                        - `blocked_domains: optional array of string or null`

                          If provided, these domains will never appear in results. Cannot be used alongside `allowed_domains`.

                        - `cache_control: optional BetaCacheControlEphemeral or null`

                          Create a cache control breakpoint at this content block.

                        - `defer_loading: optional boolean`

                          If true, tool will not be included in initial system prompt. Only loaded when returned via tool_reference from tool search.

                        - `max_uses: optional number or null`

                          Maximum number of times the tool can be used in the API request.

                          minimum: 1

                        - `strict: optional boolean`

                          When true, guarantees schema validation on tool names and inputs

                        - `user_location: optional BetaUserLocation or null`

                          Parameters for the user's location. Used to provide more relevant search results.

                          - `type: "approximate"`

                          - `city: optional string or null`

                            The city of the user.

                            minLength: 1, maxLength: 255

                          - `country: optional string or null`

                            The two letter [ISO country code](https://en.wikipedia.org/wiki/ISO_3166-1_alpha-2) of the user.

                            minLength: 2, maxLength: 2

                          - `region: optional string or null`

                            The region of the user.

                            minLength: 1, maxLength: 255

                          - `timezone: optional string or null`

                            The [IANA timezone](https://nodatime.org/TimeZones) of the user.

                            minLength: 1, maxLength: 255

                      - `BetaWebFetchTool20250910 object`

                        - `type: "web_fetch_20250910"`

                        - `name: "web_fetch"`

                          Name of the tool.

                          This is how the tool will be called by the model and in `tool_use` blocks.

                        - `allowed_callers: optional array of "direct" or "code_execution_20250825" or "code_execution_20260120" or "code_execution_20260521"`

                          - `"direct"`

                          - `"code_execution_20250825"`

                          - `"code_execution_20260120"`

                          - `"code_execution_20260521"`

                        - `allowed_domains: optional array of string or null`

                          List of domains to allow fetching from

                        - `blocked_domains: optional array of string or null`

                          List of domains to block fetching from

                        - `cache_control: optional BetaCacheControlEphemeral or null`

                          Create a cache control breakpoint at this content block.

                        - `citations: optional BetaCitationsConfigParam or null`

                          Citations configuration for fetched documents. Citations are disabled by default.

                          - `enabled: optional boolean`

                        - `defer_loading: optional boolean`

                          If true, tool will not be included in initial system prompt. Only loaded when returned via tool_reference from tool search.

                        - `max_content_tokens: optional number or null`

                          Maximum number of tokens used by including web page text content in the context. The limit is approximate and does not apply to binary content such as PDFs.

                          minimum: 1

                        - `max_uses: optional number or null`

                          Maximum number of times the tool can be used in the API request.

                          minimum: 1

                        - `strict: optional boolean`

                          When true, guarantees schema validation on tool names and inputs

                        - `url_sources: optional BetaWebFetchURLSources or null`

                          Which sources contribute to the set of URLs the tool may fetch. Omitted means every source.

                          - `client_tool_results: optional BetaWebFetchURLSourceAll or BetaWebFetchURLSourceNone or BetaWebFetchURLSourceOnly or BetaWebFetchURLSourceExcept`

                            Which client tools' results contribute fetchable URLs: "all", "none", or an only or except list of client tool names from tools[].

                            - `BetaWebFetchURLSourceAll object`

                              The `url_sources` variant under which a source contributes in
                              full: every result of the tool filter's source, or all user input.

                              - `type: "all"`

                            - `BetaWebFetchURLSourceNone object`

                              The `url_sources` variant under which a source contributes nothing:
                              no result of the tool filter's source, or no user input.

                              - `type: "none"`

                            - `BetaWebFetchURLSourceOnly object`

                              The tool filter variant under which only the named tools' results
                              contribute.

                              - `type: "only"`

                              - `tools: array of BetaWebFetchURLSourceToolReference`

                                - `type: "tool_reference"`

                                - `name: string`

                            - `BetaWebFetchURLSourceExcept object`

                              The tool filter variant under which every result but the named
                              tools' contributes.

                              - `type: "except"`

                              - `tools: array of BetaWebFetchURLSourceToolReference`

                                - `type: "tool_reference"`

                                - `name: string`

                          - `server_tool_results: optional BetaWebFetchURLSourceAll or BetaWebFetchURLSourceNone or BetaWebFetchURLSourceOnly or BetaWebFetchURLSourceExcept`

                            Which server tools' results contribute fetchable URLs: "all", "none", or an only or except list of server tool names from tools[]; only web_search and web_fetch results ever contribute.

                            - `BetaWebFetchURLSourceAll object`

                              The `url_sources` variant under which a source contributes in
                              full: every result of the tool filter's source, or all user input.

                            - `BetaWebFetchURLSourceNone object`

                              The `url_sources` variant under which a source contributes nothing:
                              no result of the tool filter's source, or no user input.

                            - `BetaWebFetchURLSourceOnly object`

                              The tool filter variant under which only the named tools' results
                              contribute.

                            - `BetaWebFetchURLSourceExcept object`

                              The tool filter variant under which every result but the named
                              tools' contributes.

                          - `user_input: optional BetaWebFetchURLSourceAll or BetaWebFetchURLSourceNone`

                            Whether URLs in user messages are fetchable: "all" or "none".

                            - `BetaWebFetchURLSourceAll object`

                              The `url_sources` variant under which a source contributes in
                              full: every result of the tool filter's source, or all user input.

                            - `BetaWebFetchURLSourceNone object`

                              The `url_sources` variant under which a source contributes nothing:
                              no result of the tool filter's source, or no user input.

                      - `BetaWebSearchTool20260209 object`

                        - `type: "web_search_20260209"`

                        - `name: "web_search"`

                          Name of the tool.

                          This is how the tool will be called by the model and in `tool_use` blocks.

                        - `allowed_callers: optional array of "direct" or "code_execution_20250825" or "code_execution_20260120" or "code_execution_20260521"`

                          - `"direct"`

                          - `"code_execution_20250825"`

                          - `"code_execution_20260120"`

                          - `"code_execution_20260521"`

                        - `allowed_domains: optional array of string or null`

                          If provided, only these domains will be included in results. Cannot be used alongside `blocked_domains`.

                        - `blocked_domains: optional array of string or null`

                          If provided, these domains will never appear in results. Cannot be used alongside `allowed_domains`.

                        - `cache_control: optional BetaCacheControlEphemeral or null`

                          Create a cache control breakpoint at this content block.

                        - `defer_loading: optional boolean`

                          If true, tool will not be included in initial system prompt. Only loaded when returned via tool_reference from tool search.

                        - `max_uses: optional number or null`

                          Maximum number of times the tool can be used in the API request.

                          minimum: 1

                        - `strict: optional boolean`

                          When true, guarantees schema validation on tool names and inputs

                        - `user_location: optional BetaUserLocation or null`

                          Parameters for the user's location. Used to provide more relevant search results.

                      - `BetaWebFetchTool20260209 object`

                        - `type: "web_fetch_20260209"`

                        - `name: "web_fetch"`

                          Name of the tool.

                          This is how the tool will be called by the model and in `tool_use` blocks.

                        - `allowed_callers: optional array of "direct" or "code_execution_20250825" or "code_execution_20260120" or "code_execution_20260521"`

                          - `"direct"`

                          - `"code_execution_20250825"`

                          - `"code_execution_20260120"`

                          - `"code_execution_20260521"`

                        - `allowed_domains: optional array of string or null`

                          List of domains to allow fetching from

                        - `blocked_domains: optional array of string or null`

                          List of domains to block fetching from

                        - `cache_control: optional BetaCacheControlEphemeral or null`

                          Create a cache control breakpoint at this content block.

                        - `citations: optional BetaCitationsConfigParam or null`

                          Citations configuration for fetched documents. Citations are disabled by default.

                        - `defer_loading: optional boolean`

                          If true, tool will not be included in initial system prompt. Only loaded when returned via tool_reference from tool search.

                        - `max_content_tokens: optional number or null`

                          Maximum number of tokens used by including web page text content in the context. The limit is approximate and does not apply to binary content such as PDFs.

                          minimum: 1

                        - `max_uses: optional number or null`

                          Maximum number of times the tool can be used in the API request.

                          minimum: 1

                        - `strict: optional boolean`

                          When true, guarantees schema validation on tool names and inputs

                        - `url_sources: optional BetaWebFetchURLSources or null`

                          Which sources contribute to the set of URLs the tool may fetch. Omitted means every source.

                      - `BetaWebFetchTool20260309 object`

                        Web fetch tool with use_cache parameter for bypassing cached content.

                        - `type: "web_fetch_20260309"`

                        - `name: "web_fetch"`

                          Name of the tool.

                          This is how the tool will be called by the model and in `tool_use` blocks.

                        - `allowed_callers: optional array of "direct" or "code_execution_20250825" or "code_execution_20260120" or "code_execution_20260521"`

                          - `"direct"`

                          - `"code_execution_20250825"`

                          - `"code_execution_20260120"`

                          - `"code_execution_20260521"`

                        - `allowed_domains: optional array of string or null`

                          List of domains to allow fetching from

                        - `blocked_domains: optional array of string or null`

                          List of domains to block fetching from

                        - `cache_control: optional BetaCacheControlEphemeral or null`

                          Create a cache control breakpoint at this content block.

                        - `citations: optional BetaCitationsConfigParam or null`

                          Citations configuration for fetched documents. Citations are disabled by default.

                        - `defer_loading: optional boolean`

                          If true, tool will not be included in initial system prompt. Only loaded when returned via tool_reference from tool search.

                        - `max_content_tokens: optional number or null`

                          Maximum number of tokens used by including web page text content in the context. The limit is approximate and does not apply to binary content such as PDFs.

                          minimum: 1

                        - `max_uses: optional number or null`

                          Maximum number of times the tool can be used in the API request.

                          minimum: 1

                        - `strict: optional boolean`

                          When true, guarantees schema validation on tool names and inputs

                        - `url_sources: optional BetaWebFetchURLSources or null`

                          Which sources contribute to the set of URLs the tool may fetch. Omitted means every source.

                        - `use_cache: optional boolean`

                          Whether to use cached content. Set to false to bypass the cache and fetch fresh content. Only set to false when the user explicitly requests fresh content or when fetching rapidly-changing sources.

                      - `BetaWebSearchTool20260318 object`

                        - `type: "web_search_20260318"`

                        - `name: "web_search"`

                          Name of the tool.

                          This is how the tool will be called by the model and in `tool_use` blocks.

                        - `allowed_callers: optional array of "direct" or "code_execution_20250825" or "code_execution_20260120" or "code_execution_20260521"`

                          - `"direct"`

                          - `"code_execution_20250825"`

                          - `"code_execution_20260120"`

                          - `"code_execution_20260521"`

                        - `allowed_domains: optional array of string or null`

                          If provided, only these domains will be included in results. Cannot be used alongside `blocked_domains`.

                        - `blocked_domains: optional array of string or null`

                          If provided, these domains will never appear in results. Cannot be used alongside `allowed_domains`.

                        - `cache_control: optional BetaCacheControlEphemeral or null`

                          Create a cache control breakpoint at this content block.

                        - `defer_loading: optional boolean`

                          If true, tool will not be included in initial system prompt. Only loaded when returned via tool_reference from tool search.

                        - `max_uses: optional number or null`

                          Maximum number of times the tool can be used in the API request.

                          minimum: 1

                        - `response_inclusion: optional "full" or "excluded"`

                          How this tool's result blocks appear in the API response when the result was consumed by a completed code_execution call in the same turn. 'full' returns the complete content (default). 'excluded' drops the nested server_tool_use and result block pair entirely. Results from direct calls, or from code_execution calls that paused before completing, are always returned in full so they can be sent back on the next turn.

                          - `"full"`

                          - `"excluded"`

                        - `strict: optional boolean`

                          When true, guarantees schema validation on tool names and inputs

                        - `user_location: optional BetaUserLocation or null`

                          Parameters for the user's location. Used to provide more relevant search results.

                      - `BetaWebFetchTool20260318 object`

                        - `type: "web_fetch_20260318"`

                        - `name: "web_fetch"`

                          Name of the tool.

                          This is how the tool will be called by the model and in `tool_use` blocks.

                        - `allowed_callers: optional array of "direct" or "code_execution_20250825" or "code_execution_20260120" or "code_execution_20260521"`

                          - `"direct"`

                          - `"code_execution_20250825"`

                          - `"code_execution_20260120"`

                          - `"code_execution_20260521"`

                        - `allowed_domains: optional array of string or null`

                          List of domains to allow fetching from

                        - `blocked_domains: optional array of string or null`

                          List of domains to block fetching from

                        - `cache_control: optional BetaCacheControlEphemeral or null`

                          Create a cache control breakpoint at this content block.

                        - `citations: optional BetaCitationsConfigParam or null`

                          Citations configuration for fetched documents. Citations are disabled by default.

                        - `defer_loading: optional boolean`

                          If true, tool will not be included in initial system prompt. Only loaded when returned via tool_reference from tool search.

                        - `max_content_tokens: optional number or null`

                          Maximum number of tokens used by including web page text content in the context. The limit is approximate and does not apply to binary content such as PDFs.

                          minimum: 1

                        - `max_uses: optional number or null`

                          Maximum number of times the tool can be used in the API request.

                          minimum: 1

                        - `response_inclusion: optional "full" or "excluded"`

                          How this tool's result blocks appear in the API response when the result was consumed by a completed code_execution call in the same turn. 'full' returns the complete content (default). 'excluded' drops the nested server_tool_use and result block pair entirely. Results from direct calls, or from code_execution calls that paused before completing, are always returned in full so they can be sent back on the next turn.

                          - `"full"`

                          - `"excluded"`

                        - `strict: optional boolean`

                          When true, guarantees schema validation on tool names and inputs

                        - `url_sources: optional BetaWebFetchURLSources or null`

                          Which sources contribute to the set of URLs the tool may fetch. Omitted means every source.

                        - `use_cache: optional boolean`

                          Whether to use cached content. Set to false to bypass the cache and fetch fresh content. Only set to false when the user explicitly requests fresh content or when fetching rapidly-changing sources.

                      - `BetaAdvisorTool20260301 object`

                        - `type: "advisor_20260301"`

                        - `model: Model`

                          The model that will complete your prompt.

                          See [models](https://docs.anthropic.com/en/docs/models-overview) for additional details and options.

                          - `"claude-opus-5-6"`

                            Powerful intelligence for coding, knowledge work, and long-running agents

                          - `"claude-sonnet-5-6"`

                            Efficient model for coding and agents

                          - `"claude-fable-5-2"`

                            Built for the most ambitious work in coding, enterprise workflows, and the sciences

                          - `"claude-mythos-5-2"`

                            Built for the most demanding cybersecurity and life sciences research, available through verification programs

                          - `"claude-haiku-5-5"`

                            Fastest model for high-volume, real-time tasks

                          - `"claude-sonnet-5-5"`

                            Efficient model for coding and agents

                          - `"claude-fable-5-1"`

                            Frontier intelligence for ambitious tasks across coding, scientific discovery, and enterprise workflows

                          - `"claude-opus-5-5"`

                            Powerful intelligence for coding, knowledge work, and long-running agents

                          - `"claude-mythos-5-1"`

                            Our most capable model for cybersecurity and biology research, available through trusted access programs

                          - `"claude-sonnet-5"`

                            Efficient model for coding and agents

                          - `"claude-fable-5"`

                            Next generation of intelligence for the hardest knowledge work and coding problems

                          - `"claude-mythos-5"`

                            Most capable model for cybersecurity and biology research

                          - `"claude-opus-5"`

                            Powerful intelligence for long-running agents and coding

                          - `"claude-opus-4-8"`

                            Powerful intelligence for long-running agents and coding

                          - `"claude-opus-4-7"`

                            Powerful intelligence for long-running agents and coding

                          - `"claude-opus-4-6"`

                            Powerful intelligence for long-running agents and coding

                          - `"claude-sonnet-4-6"`

                            Best combination of speed and intelligence

                          - `"claude-haiku-4-5"`

                          - `"claude-haiku-4-5-20251001"`

                          - `"claude-opus-4-5"`

                            **Deprecated**: Will reach end-of-life on January 22, 2027. Please migrate to claude-opus-5-5. Visit https://docs.anthropic.com/en/docs/resources/model-deprecations for more information.

                            Powerful intelligence for long-running agents and coding

                          - `"claude-opus-4-5-20251101"`

                            **Deprecated**: Will reach end-of-life on January 22, 2027. Please migrate to claude-opus-5-5. Visit https://docs.anthropic.com/en/docs/resources/model-deprecations for more information.

                            Powerful intelligence for long-running agents and coding

                          - `string`

                        - `name: "advisor"`

                          Name of the tool.

                          This is how the tool will be called by the model and in `tool_use` blocks.

                        - `allowed_callers: optional array of "direct" or "code_execution_20250825" or "code_execution_20260120" or "code_execution_20260521"`

                          - `"direct"`

                          - `"code_execution_20250825"`

                          - `"code_execution_20260120"`

                          - `"code_execution_20260521"`

                        - `cache_control: optional BetaCacheControlEphemeral or null`

                          Create a cache control breakpoint at this content block.

                        - `caching: optional BetaCacheControlEphemeral or null`

                          Caching for the advisor's own prompt. When set, each advisor call writes a cache entry at the given TTL so subsequent calls in the same conversation read the stable prefix. When omitted, the advisor prompt is not cached.

                        - `defer_loading: optional boolean`

                          If true, tool will not be included in initial system prompt. Only loaded when returned via tool_reference from tool search.

                        - `max_tokens: optional number or null`

                          Bounds the advisor's total output (thinking + text) per call. When the advisor hits this cap, the returned advisor_result or advisor_redacted_result block carries stop_reason='max_tokens', and a truncation note is appended to the advice text the worker model sees (inside the encrypted blob in redacted mode). When set, the API also passes the advisor its remaining-token budget, so the advisor shapes its output toward the cap. When omitted, the advisor model's default output cap applies and the API doesn't pass a budget.

                          minimum: 1024

                        - `max_uses: optional number or null`

                          Maximum number of times the tool can be used in the API request.

                          minimum: 1

                        - `strict: optional boolean`

                          When true, guarantees schema validation on tool names and inputs

                      - `BetaToolSearchToolBM25_20251119 object`

                        - `type: "tool_search_tool_bm25_20251119" or "tool_search_tool_bm25"`

                          - `"tool_search_tool_bm25_20251119"`

                          - `"tool_search_tool_bm25"`

                        - `name: "tool_search_tool_bm25"`

                          Name of the tool.

                          This is how the tool will be called by the model and in `tool_use` blocks.

                        - `allowed_callers: optional array of "direct" or "code_execution_20250825" or "code_execution_20260120" or "code_execution_20260521"`

                          - `"direct"`

                          - `"code_execution_20250825"`

                          - `"code_execution_20260120"`

                          - `"code_execution_20260521"`

                        - `cache_control: optional BetaCacheControlEphemeral or null`

                          Create a cache control breakpoint at this content block.

                        - `defer_loading: optional boolean`

                          If true, tool will not be included in initial system prompt. Only loaded when returned via tool_reference from tool search.

                        - `strict: optional boolean`

                          When true, guarantees schema validation on tool names and inputs

                      - `BetaToolSearchToolRegex20251119 object`

                        - `type: "tool_search_tool_regex_20251119" or "tool_search_tool_regex"`

                          - `"tool_search_tool_regex_20251119"`

                          - `"tool_search_tool_regex"`

                        - `name: "tool_search_tool_regex"`

                          Name of the tool.

                          This is how the tool will be called by the model and in `tool_use` blocks.

                        - `allowed_callers: optional array of "direct" or "code_execution_20250825" or "code_execution_20260120" or "code_execution_20260521"`

                          - `"direct"`

                          - `"code_execution_20250825"`

                          - `"code_execution_20260120"`

                          - `"code_execution_20260521"`

                        - `cache_control: optional BetaCacheControlEphemeral or null`

                          Create a cache control breakpoint at this content block.

                        - `defer_loading: optional boolean`

                          If true, tool will not be included in initial system prompt. Only loaded when returned via tool_reference from tool search.

                        - `strict: optional boolean`

                          When true, guarantees schema validation on tool names and inputs

                      - `BetaMCPToolset object`

                        Configuration for a group of tools from an MCP server.

                        Allows configuring enabled status and defer_loading for all tools
                        from an MCP server, with optional per-tool overrides.

                        - `type: "mcp_toolset"`

                        - `mcp_server_name: string`

                          Name of the MCP server to configure tools for

                          minLength: 1, maxLength: 255

                        - `cache_control: optional BetaCacheControlEphemeral or null`

                          Create a cache control breakpoint at this content block.

                        - `configs: optional map[BetaMCPToolConfig] or null`

                          Configuration overrides for specific tools, keyed by tool name

                          - `defer_loading: optional boolean`

                          - `enabled: optional boolean`

                        - `default_config: optional BetaMCPToolDefaultConfig`

                          Default configuration applied to all tools from this server

                          - `defer_loading: optional boolean`

                          - `enabled: optional boolean`

                        - `tools: optional array of BetaMCPToolParam or null`

                          The server's tool listing, pinned: when present, the server is not asked for its tools before sampling and exactly these entries, with `default_config` and `configs` applied, are the toolset's tools. Copy it from the `mcp_tool_listing` block of an earlier response.

                          - `input_schema: map[unknown]`

                            The tool's input schema as the MCP server lists it, verbatim.

                          - `name: string`

                            The tool's name as the MCP server lists it (not prefixed with the server name).

                            minLength: 1

                          - `description: optional string or null`

                            The tool's description as the MCP server lists it.

                      - `BetaWaitTool20261101 object`

                        The tool that the model calls when it has nothing to do until a running
                        tool call has a result.

                        Declare it from the first request of a conversation, so that `tools` does not
                        change midway. A request must declare it once `messages` holds a `tool_result`
                        whose `status` is `running`, or a later result for the same call.

                        The API does not wait. After a `wait` call, send your next request when a
                        result is ready, or when any `timeout_seconds` in the `wait` call's input or
                        your `max_wait_seconds` has passed. In that request, answer the `wait` call
                        with a `tool_result` of its own, and send each ready result as a `tool_result`
                        with the `tool_use_id` of the call that it belongs to.

                        - `type: "wait_20261101"`

                        - `name: "wait"`

                          Name of the tool.

                          This is how the tool will be called by the model and in `tool_use` blocks.

                        - `cache_control: optional BetaCacheControlEphemeral or null`

                          Create a cache control breakpoint at this content block.

                        - `max_wait_seconds: optional number`

                          The longest that one wait may last, in seconds. The model is told this limit. The API does not enforce it, so your code must end the wait.

                          minimum: 1, maximum: 86400

              - `BetaResponseToolRemovalBlock object`

                An entry of a `compaction` block's `tool_changes`: a tool of the
                request's `tools` (or an MCP tool or toolset) that the compacted range
                withdrew. Send it back unchanged.

                - `type: "tool_removal"`

                  default: tool_removal

                - `tool: BetaResponseToolChangeToolReference or BetaResponseToolChangeMCPToolReference or BetaResponseToolChangeMCPToolsetReference`

                  A reference to the withdrawn `tools` entry, MCP tool or MCP toolset.

                  - `BetaResponseToolChangeToolReference object`

                    Reference to a single tool, by the name the model uses to call it, as
                    a `compaction` block's `tool_changes` entry reports it: a tool
                    declared in `tools` or defined by an earlier `tool_addition` block.
                    Send it back unchanged with the block.

                  - `BetaResponseToolChangeMCPToolReference object`

                    Reference to a single MCP tool, by its server and its name on that
                    server, as a `compaction` block's `tool_changes` entry reports it.
                    Send it back unchanged with the block.

                  - `BetaResponseToolChangeMCPToolsetReference object`

                    Reference to every tool in the named MCP server's toolset, as a
                    `compaction` block's `tool_changes` entry reports it. Send it back
                    unchanged with the block.

          - `BetaFallbackBlock object`

            Marks the point in `content` where one model's output gives way to the next.

            One block appears per hop where a preceding model actually ran this turn and
            declined. A turn where no preceding model ran and declined has no such
            boundary and carries no block — the signal for whether a fallback model
            served the response is the presence of a `fallback_message` entry in
            `usage.iterations`, not this block.

            The block is treated like a server-tool content block for streaming: it
            arrives via the standard `content_block_start` / `content_block_stop`
            pair and carries no deltas.

            - `type: "fallback"`

              default: fallback

            - `from: BetaFallbackInfo`

              The model whose output ends at this point — the model that declined at this hop. When the declining hop is the requested model, its `model` echoes the top-level `model` string the caller sent (alias or canonical); when the declining hop is a fallback model, its `model` is that model's canonical id.

              - `model: Model`

                The model that will complete your prompt.

                See [models](https://docs.anthropic.com/en/docs/models-overview) for additional details and options.

            - `to: BetaFallbackInfo`

              The fallback model producing the content that follows this block. Its `model` is always the canonical id.

            - `trigger: BetaFallbackRefusalTrigger`

              What caused the `from` model to hand over at this hop.

              - `type: "refusal"`

                default: refusal

              - `category: "cyber" or "bio" or "frontier_llm" or 3 more or null`

                The policy category that triggered the `from` model's refusal at this hop. `null` when the refusal doesn't map to a named category. Same vocabulary as `stop_details.category`.

                - `"cyber"`

                  The request could enable cyber harm, such as malware or exploit development. Benign cybersecurity work can also trigger this category.

                - `"bio"`

                  The request could enable biological harm, such as dangerous lab methods. Beneficial life sciences work can also trigger this category.

                - `"frontier_llm"`

                  The request may involve work that could speed up frontier AI development. Adjacent AI research work can also trigger this category.

                - `"reasoning_extraction"`

                  The request asks the model to reproduce its internal reasoning in the response text. To get reasoning in a structured form instead, use [adaptive thinking](https://platform.claude.com/docs/en/build-with-claude/adaptive-thinking?sdk=http).

                - `"general_harms"`

                  The request could be related to an area that was determined as harmful. Benign work might sometimes trigger this category.

                - `"cryptanalysis"`

                  The request could help with research aimed at breaking widely used cryptography deployed in real-world systems, including legacy or deprecated schemes, or at solving the math problems that this cryptography relies on. Benign math and cybersecurity work can also trigger this category.

          - `BetaMCPToolListingBlock object`

            The tool listing the server fetched from an MCP server while producing
            this response. Send the assistant message back unchanged, this block
            included, so later requests use this listing instead of asking the MCP
            server again.

            - `type: "mcp_tool_listing"`

              default: mcp_tool_listing

            - `mcp_server_name: string`

            - `tools: array of BetaMCPTool`

              - `input_schema: map[unknown]`

              - `name: string`

              - `description: optional string`

        - `context_management: BetaContextManagementResponse or null`

          Context management response.

          Information about context management strategies applied during the request.

          - `applied_edits: array of BetaClearToolUses20250919EditResponse or BetaClearThinking20251015EditResponse`

            List of context management edits that were applied.

            - `BetaClearToolUses20250919EditResponse object`

              - `type: "clear_tool_uses_20250919"`

                The type of context management edit applied.

                default: clear_tool_uses_20250919

              - `cleared_input_tokens: number`

                Number of input tokens cleared by this edit.

                minimum: 0

              - `cleared_tool_uses: number`

                Number of tool uses that were cleared.

                minimum: 0

            - `BetaClearThinking20251015EditResponse object`

              - `type: "clear_thinking_20251015"`

                The type of context management edit applied.

                default: clear_thinking_20251015

              - `cleared_input_tokens: number`

                Number of input tokens cleared by this edit.

                minimum: 0

              - `cleared_thinking_turns: number`

                Number of thinking turns that were cleared.

                minimum: 0

        - `diagnostics: BetaDiagnostics or null`

          Request-level diagnostics. `null` when the request did not supply `diagnostics`, or when it did and no prompt-cache divergence was detected.

          - `cache_miss_reason: BetaCacheMissReason or null`

            Explains why the prompt cache could not fully reuse the prefix from the request identified by `diagnostics.previous_message_id`. `null` means diagnosis is still pending — the response was serialized before the background comparison completed.

            - `BetaCacheMissModelChanged object`

              A `cache_miss_reason` for a request whose `model` or `speed` differs from the previous request's.

              See the [cache diagnostics guide](https://platform.claude.com/docs/en/build-with-claude/cache-diagnostics?sdk=http#cache-miss-reason-types) to learn what to change for each reason.

              - `type: "model_changed"`

                default: model_changed

              - `cache_missed_input_tokens: number`

                Approximate number of input tokens that would have been read from cache had the prefix matched the previous request.

            - `BetaCacheMissSystemChanged object`

              A `cache_miss_reason` for a request whose `system` differs from the previous request's.

              See the [cache diagnostics guide](https://platform.claude.com/docs/en/build-with-claude/cache-diagnostics?sdk=http#cache-miss-reason-types) to learn what to change for each reason.

              - `type: "system_changed"`

                default: system_changed

              - `cache_missed_input_tokens: number`

                Approximate number of input tokens that would have been read from cache had the prefix matched the previous request.

            - `BetaCacheMissToolsChanged object`

              A `cache_miss_reason` for a request whose `tools` differ from the previous request's, for example because tools were added, removed, or reordered.

              See the [cache diagnostics guide](https://platform.claude.com/docs/en/build-with-claude/cache-diagnostics?sdk=http#cache-miss-reason-types) to learn what to change for each reason.

              - `type: "tools_changed"`

                default: tools_changed

              - `cache_missed_input_tokens: number`

                Approximate number of input tokens that would have been read from cache had the prefix matched the previous request.

            - `BetaCacheMissMessagesChanged object`

              A `cache_miss_reason` for a request whose `messages` differ from the previous request's in an earlier entry, instead of only having entries appended. The `model`, `system`, and `tools` match.

              See the [cache diagnostics guide](https://platform.claude.com/docs/en/build-with-claude/cache-diagnostics?sdk=http#cache-miss-reason-types) to learn what to change for each reason.

              - `type: "messages_changed"`

                default: messages_changed

              - `cache_missed_input_tokens: number`

                Approximate number of input tokens that would have been read from cache had the prefix matched the previous request.

            - `BetaCacheMissPreviousMessageNotFound object`

              A `cache_miss_reason` for when the API doesn't have a stored record of the request that `diagnostics.previous_message_id` references.

              This doesn't mean that this request changed.

              See the [cache diagnostics guide](https://platform.claude.com/docs/en/build-with-claude/cache-diagnostics?sdk=http#cache-miss-reason-types) to learn what to change for each reason.

              - `type: "previous_message_not_found"`

                default: previous_message_not_found

            - `BetaCacheMissUnavailable object`

              A `cache_miss_reason` for when the API can't give a diagnosis. The request itself was processed normally.

              This includes a request whose `model`, `system`, and `tools` match the previous request's but whose other prompt-affecting parameters, such as `thinking` or `tool_choice`, differ.

              See the [cache diagnostics guide](https://platform.claude.com/docs/en/build-with-claude/cache-diagnostics?sdk=http#cache-miss-reason-types) to learn what to change for each reason.

              - `type: "unavailable"`

                default: unavailable

        - `model: Model`

          The model that will complete your prompt.

          See [models](https://docs.anthropic.com/en/docs/models-overview) for additional details and options.

        - `role: "assistant"`

          Conversational role of the generated message.

          This will always be `"assistant"`.

          default: assistant

        - `stop_details: BetaStopDetails or null`

          Structured information about why model output stopped.

          This is `null` when the `stop_reason` has no additional detail to report.

          - `BetaRefusalStopDetails object`

            Structured information about a refusal.

            - `type: "refusal"`

              default: refusal

            - `category: "cyber" or "bio" or "frontier_llm" or 3 more or null`

              The policy category that triggered the refusal.

              `null` when the refusal doesn't map to a named category.

              - `"cyber"`

                The request could enable cyber harm, such as malware or exploit development. Benign cybersecurity work can also trigger this category.

              - `"bio"`

                The request could enable biological harm, such as dangerous lab methods. Beneficial life sciences work can also trigger this category.

              - `"frontier_llm"`

                The request may involve work that could speed up frontier AI development. Adjacent AI research work can also trigger this category.

              - `"reasoning_extraction"`

                The request asks the model to reproduce its internal reasoning in the response text. To get reasoning in a structured form instead, use [adaptive thinking](https://platform.claude.com/docs/en/build-with-claude/adaptive-thinking?sdk=http).

              - `"general_harms"`

                The request could be related to an area that was determined as harmful. Benign work might sometimes trigger this category.

              - `"cryptanalysis"`

                The request could help with research aimed at breaking widely used cryptography deployed in real-world systems, including legacy or deprecated schemes, or at solving the math problems that this cryptography relies on. Benign math and cybersecurity work can also trigger this category.

            - `explanation: string or null`

              Human-readable explanation of the refusal.

              This text is not guaranteed to be stable. `null` when no explanation is available for the category.

            - `fallback_credit_token: string or null`

              Opaque code that refunds the cache-miss cost when retrying this refused
              request on the fallback model. Pass it as `fallback_credit_token` on the
              retry request. Expires 5 minutes after the refusal.

              The retry is sent either with the same request body (`system`, `messages`,
              `tools`, and other render-shaping fields), or with the same body plus one
              appended `assistant` message whose content is the partial text (with any
              trailing whitespace stripped from the final text block) and paired
              server-tool blocks from this refusal — which also authorizes that
              appended turn as an assistant-prefill continuation on models that otherwise
              disallow prefill. A token minted mid-server-tool-loop whose partial content
              was continuable may only be redeemed the second way — if a same-body retry
              is rejected with a 400 saying the token must be redeemed by continuing the
              partial response, retry the second way instead. Either way: same workspace,
              same platform; a mismatch is a 400. Resending a token for an already-warm
              prefix is permitted but yields no additional credit.

              `null` when the refused model isn't eligible for a fallback credit.

            - `fallback_has_prefill_claim: boolean or null`

              Whether the accompanying `fallback_credit_token` may be redeemed with the
              appended-assistant retry form. Only set when `fallback_credit_token` is
              present.

              `true`: retry by resending the same request body plus one appended
              `assistant` message whose content is this response's `content` with any
              trailing whitespace stripped from the final text block and unpaired
              `tool_use` blocks omitted (the same appended-turn shape described on
              `fallback_credit_token`), with the token attached. `false`: retry by
              resending the original request body unchanged, with the token attached —
              the appended-assistant form is not available for this refusal (no
              continuable partial content, or the request uses `output_format` or a
              `tool_choice` that forces tool use). One exception: when the request used
              `output_format` or a forced `tool_choice` and the refusal arrived after
              server tools (including MCP connector tools) had already executed, the
              token may not be redeemable by either retry form; if the exact-body retry
              is then rejected with a 400 saying the token must be redeemed by
              continuing the partial response, discard the token and retry without it.

              Advisory: if an appended-assistant retry is rejected with a 400 despite
              `true`, fall back to resending the original request body with the token.

            - `recommended_model: string or null`

              The server's suggested retry target for this refusal. Populated when a fallback attempt could not be made (the fallback model's rate limit was exhausted, or it was overloaded); names the fallback model the caller can retry directly. Null otherwise.

            - `resumption: BetaRefusalStopDetailsResumption or null`

              Whether another model can take over the turn with a token. `null` when the request does not enable `resumption`. When it is set, `fallback_credit_token` and `fallback_has_prefill_claim` are `null`.

              - `BetaResumptionAvailableOnOtherModel object`

                This refusal has a token for another model.

                - `type: "available_on_other_model"`

                  default: available_on_other_model

                - `token: string`

                  Opaque token that lets another model take over the turn. Send the request again with `model` set to a permitted fallback target of the model that refused, without `fallbacks`, and with `resumption` set to `{"type": "enabled", "token": "..."}`, using this value as the token. To continue the turn, end `messages` in all of the complete blocks of the turn. To start again, send none of them. The token expires 5 minutes after the refusal.

              - `BetaResumptionUnavailable object`

                This stop has no token.

                - `type: "unavailable"`

                  default: unavailable

          - `BetaPauseStopDetails object`

            The server paused the turn. The caller continues it by sending the request again with the response's content at the end of `messages` in an `assistant` message. That request also sends the token, or disables `resumption`.

            - `type: "pause_turn"`

              default: pause_turn

            - `resumption: BetaStopDetailsResumption`

              Whether this stop has a token.

              - `BetaResumptionAvailable object`

                This stop has a token.

                - `type: "available"`

                  default: available

                - `token: string`

                  Opaque token that continues the turn. Send the request again with the response's content at the end of `messages` in an `assistant` message, and `resumption` set to `{"type": "enabled", "token": "..."}`, using this value as the token.

                  Store the token and send it back unchanged, within 24 hours. It can be far larger than the rest of the response, and its size and encoding can change.

              - `BetaResumptionUnavailable object`

                This stop has no token.

          - `BetaMaxTokensStopDetails object`

            The response reached `max_tokens`.

            - `type: "max_tokens"`

              default: max_tokens

            - `resumption: BetaStopDetailsResumption`

              Whether this stop has a token.

          - `BetaServerTimeoutStopDetails object`

            The response reached the server timeout.

            - `type: "server_timeout"`

              default: server_timeout

            - `resumption: BetaStopDetailsResumption`

              Whether this stop has a token.

          - `BetaEndTurnStopDetails object`

            The model reached a natural stopping point.

            - `type: "end_turn"`

              default: end_turn

          - `BetaToolUseStopDetails object`

            The model called one or more tools.

            - `type: "tool_use"`

              default: tool_use

          - `BetaStopSequenceStopDetails object`

            The model wrote a stop sequence.

            - `type: "stop_sequence"`

              default: stop_sequence

          - `BetaCompactionStopDetails object`

            The server compacted the conversation.

            - `type: "compaction"`

              default: compaction

          - `BetaModelContextWindowExceededStopDetails object`

            The turn filled the model's context window.

            - `type: "model_context_window_exceeded"`

              default: model_context_window_exceeded

          - `BetaSchemaEnforcementFailedStopDetails object`

            The model's output didn't match your schema.

            - `type: "schema_enforcement_failed"`

              default: schema_enforcement_failed

        - `stop_reason: BetaStopReason or null`

          The reason the response stopped.

          Possible values:

          * `"end_turn"`: The model reached a natural stopping point.
          * `"max_tokens"`: The response reached your `max_tokens` limit or the model's maximum.
          * `"stop_sequence"`: The model generated one of your `stop_sequences`.
          * `"tool_use"`: The model called one or more tools.
          * `"pause_turn"`: The API paused a long-running turn. To continue, send the response back as-is in another request.
          * `"refusal"`: Streaming classifiers intervened to handle a possible policy violation.
          * `"model_context_window_exceeded"`: The model reached its context window limit.
          * `"schema_enforcement_failed"`: The model's output didn't match the schema of your output format or strict tool. Discard the response, and don't run its tool calls.

          This value is null only in the `message_start` event of a streaming response.

          - `"end_turn"`

          - `"max_tokens"`

          - `"stop_sequence"`

          - `"tool_use"`

          - `"pause_turn"`

          - `"server_timeout"`

          - `"compaction"`

          - `"refusal"`

          - `"model_context_window_exceeded"`

          - `"schema_enforcement_failed"`

        - `stop_sequence: string or null`

          Which custom stop sequence was generated, if any.

          This value will be a non-null string if one of your custom stop sequences was generated.

        - `usage: BetaUsage`

          Billing and rate-limit usage.

          Anthropic's API bills and rate-limits by token counts, as tokens represent the underlying cost to our systems.

          Under the hood, the API transforms requests into a format suitable for the model. The model's output then goes through a parsing stage before becoming an API response. As a result, the token counts in `usage` will not match one-to-one with the exact visible content of an API request or response.

          For example, `output_tokens` will be non-zero, even for an empty string response from Claude.

          Total input tokens in a request is the summation of `input_tokens`, `cache_creation_input_tokens`, and `cache_read_input_tokens`.

          - `cache_creation: BetaCacheCreation or null`

            Breakdown of cached tokens by TTL

            - `ephemeral_1h_input_tokens: number`

              The number of input tokens used to create the 1 hour cache entry.

              default: 0, minimum: 0

            - `ephemeral_5m_input_tokens: number`

              The number of input tokens used to create the 5 minute cache entry.

              default: 0, minimum: 0

          - `cache_creation_input_tokens: number or null`

            The number of input tokens used to create the cache entry.

            minimum: 0

          - `cache_read_input_tokens: number or null`

            The number of input tokens read from the cache.

            minimum: 0

          - `fallback_credit: BetaFallbackCreditUsage or null`

            Outcome of the `fallback_credit_token` presented on this request.

            Present on every response to a non-batch request that carried a
            `fallback_credit_token`, in either redemption mode; absent otherwise (batch
            items accept and ignore the token and carry no outcome object).

            - `status: BetaFallbackCreditRedeemed or BetaFallbackCreditNotApplied`

              Whether the fallback-credit reprice was applied to this response's billing.

              A union discriminated on `type`. `redeemed`: the retry is billed as if
              the conversation had been on the retry model all along — including when the
              resulting shift is zero because there was nothing to move. `not_applied`:
              no reprice was applied; the arm's `reason` says why.

              - `BetaFallbackCreditRedeemed object`

                The reprice was applied: the retry is billed as if the conversation
                had been on the retry model all along.

                - `type: "redeemed"`

                  default: redeemed

              - `BetaFallbackCreditNotApplied object`

                No reprice was applied; `reason` says why.

                - `type: "not_applied"`

                  default: not_applied

                - `reason: "body_mismatch" or "continuation_excluded" or "continuation_only" or 9 more`

                  Why the reprice was not applied.

                  A closed enum; additions to the redemption-check vocabulary arrive as
                  deliberate schema updates.

                  - `"body_mismatch"`

                  - `"continuation_excluded"`

                  - `"continuation_only"`

                  - `"expired"`

                  - `"invalid_target_model"`

                  - `"not_enabled"`

                  - `"reprice_unavailable"`

                  - `"temporarily_unavailable"`

                  - `"variant_fields_present"`

                  - `"wrong_organization"`

                  - `"wrong_platform"`

                  - `"wrong_workspace"`

                - `remove_to_redeem: optional array of string or null`

                  Request fields to remove before retrying, so the retry can redeem this
                  token.

                  Present exactly when `reason` is `variant_fields_present` — never null,
                  never an empty array; absent otherwise. Fields are named only from your own request, and only after
                  the sealed variant hash matched. A served best-effort retry has already
                  been billed at normal price; nothing redeems retroactively, but a corrected
                  re-send inside the token's five-minute window can still redeem.

          - `inference_geo: string or null`

            The geographic region where inference was performed for this request.

          - `input_tokens: number`

            The number of input tokens which were used.

            minimum: 0

          - `iterations: BetaIterationsUsage or null`

            Per-iteration token usage breakdown.

            Each entry represents one sampling iteration, with its own input/output token counts and cache statistics, discriminated by `type`. For `message` entries (model sampling iterations, such as the turns of a server-side tool use loop), this allows you to:

            - Calculate the context window size from the last `message` entry
            - Understand token accumulation across server-side tool use loops

            A `compaction` entry reports the token usage of the compaction operation itself — the server-side request that summarizes the context being closed — NOT the size of the context that was compacted away, and its token counts can be much smaller than that closed context (for example, a compaction that closes a ~200k-token context can report only a few thousand tokens). Do not derive the context window size from a `compaction` entry, even when it is the last entry. A `compaction` entry's tokens are not included in the top-level `usage` fields. When an input-token trigger is in effect (the default — 150,000 tokens unless configured otherwise), each `compaction` entry closes a context that had reached at least that threshold, though the context can exceed it by the final iteration's output and tool results.

            - `BetaMessageIterationUsage object`

              Token usage for a sampling iteration.

              - `type: "message"`

                Usage for a sampling iteration

                default: message

              - `cache_creation: BetaCacheCreation or null`

                Breakdown of cached tokens by TTL

              - `cache_creation_input_tokens: number`

                The number of input tokens used to create the cache entry.

                default: 0, minimum: 0

              - `cache_read_input_tokens: number`

                The number of input tokens read from the cache.

                default: 0, minimum: 0

              - `input_tokens: number`

                The number of input tokens which were used.

                minimum: 0

              - `model: Model or null`

                The model that will complete your prompt.

                See [models](https://docs.anthropic.com/en/docs/models-overview) for additional details and options.

              - `output_tokens: number`

                The number of output tokens which were used.

                minimum: 0

            - `BetaCompactionIterationUsage object`

              Token usage for a compaction iteration.

              - `type: "compaction"`

                Usage for a compaction iteration

                default: compaction

              - `cache_creation: BetaCacheCreation or null`

                Breakdown of cached tokens by TTL

              - `cache_creation_input_tokens: number`

                The number of input tokens used to create the cache entry.

                default: 0, minimum: 0

              - `cache_read_input_tokens: number`

                The number of input tokens read from the cache.

                default: 0, minimum: 0

              - `input_tokens: number`

                The number of input tokens which were used.

                minimum: 0

              - `output_tokens: number`

                The number of output tokens which were used.

                minimum: 0

            - `BetaAdvisorMessageIterationUsage object`

              Token usage for an advisor sub-inference iteration.

              - `type: "advisor_message"`

                Usage for an advisor sub-inference iteration

                default: advisor_message

              - `cache_creation: BetaCacheCreation or null`

                Breakdown of cached tokens by TTL

              - `cache_creation_input_tokens: number`

                The number of input tokens used to create the cache entry.

                default: 0, minimum: 0

              - `cache_read_input_tokens: number`

                The number of input tokens read from the cache.

                default: 0, minimum: 0

              - `input_tokens: number`

                The number of input tokens which were used.

                minimum: 0

              - `model: Model`

                The model that will complete your prompt.

                See [models](https://docs.anthropic.com/en/docs/models-overview) for additional details and options.

              - `output_tokens: number`

                The number of output tokens which were used.

                minimum: 0

            - `BetaFallbackMessageIterationUsage object`

              Token usage for the fallback-model attempt of a server-side fallback request.

              The terminal entry of a fallback-served turn: when a fallback hop's
              output is the returned message, the entry for the iteration that
              completed it carries this type in place of `message`. A declined hop
              and the serving hop's earlier tool-loop iterations produce `message`
              entries. Whether a fallback model served the response is signalled by
              the presence of this entry in `usage.iterations`.

              - `type: "fallback_message"`

                Usage for the fallback-model attempt that served the response

                default: fallback_message

              - `cache_creation: BetaCacheCreation or null`

                Breakdown of cached tokens by TTL

              - `cache_creation_input_tokens: number`

                The number of input tokens used to create the cache entry.

                default: 0, minimum: 0

              - `cache_read_input_tokens: number`

                The number of input tokens read from the cache.

                default: 0, minimum: 0

              - `input_tokens: number`

                The number of input tokens which were used.

                minimum: 0

              - `model: Model`

                The model that will complete your prompt.

                See [models](https://docs.anthropic.com/en/docs/models-overview) for additional details and options.

              - `output_tokens: number`

                The number of output tokens which were used.

                minimum: 0

          - `output_tokens: number`

            The number of output tokens which were used.

            minimum: 0

          - `output_tokens_details: BetaOutputTokensDetails or null`

            Breakdown of output tokens by category.

            `output_tokens` remains the inclusive, authoritative total used for billing.
            This object provides a read-only decomposition for observability — for example,
            how many of the billed output tokens were spent on internal reasoning that may
            have been summarized before being returned to you.

            - `thinking_tokens: number`

              Number of output tokens the model generated as internal reasoning, including
              the thinking-block delimiter tokens.

              Reflects the raw reasoning the model produced, not the (possibly shorter)
              summarized thinking text returned in the response body. It may differ from the model's exact
              generation count by a small number of tokens. Always ≤ `output_tokens`;
              `output_tokens - thinking_tokens` approximates the non-reasoning output.

              default: 0, minimum: 0

          - `server_tool_use: BetaServerToolUsage or null`

            The number of server tool requests.

            - `web_fetch_requests: number`

              The number of web fetch tool requests.

              default: 0, minimum: 0

            - `web_search_requests: number`

              The number of web search tool requests.

              default: 0, minimum: 0

          - `service_tier: "standard" or "priority" or "batch" or null`

            If the request used the priority, standard, or batch tier.

            - `"standard"`

            - `"priority"`

            - `"batch"`

          - `speed: "standard" or "fast" or null`

            The inference speed mode used for this request.

            - `"standard"`

            - `"fast"`

        - `incomplete_content: optional array of BetaIncompleteContentBlock`

          The block that was left out of `content` because the response stopped before the block finished. `[]` when no block was left out or the block is not shown, and in `message_start`: a streaming client builds the list from the block that closes with `incomplete: true`. Do not send an item back in a request.

          - `BetaIncompleteTextBlock object`

            - `type: "incomplete_text"`

              default: incomplete_text

            - `citations: array of BetaTextCitation or null`

              - `BetaCitationCharLocation object`

              - `BetaCitationPageLocation object`

              - `BetaCitationContentBlockLocation object`

              - `BetaCitationsWebSearchResultLocation object`

              - `BetaCitationSearchResultLocation object`

            - `text: string`

          - `BetaIncompleteThinkingBlock object`

            - `type: "incomplete_thinking"`

              default: incomplete_thinking

            - `thinking: string`

          - `BetaIncompleteToolUseBlock object`

            - `type: "incomplete_tool_use"`

              default: incomplete_tool_use

            - `name: string`

            - `partial_json: string`

              The input so far. It can be empty, and it can be invalid JSON.

            - `tool_use_id: string`

            - `toolset_name: string or null`

            - `caller: optional BetaToolUseCaller`

              Which party invoked the tool call: the model directly, or a server tool on its behalf.

              - `BetaDirectCaller object`

                Tool invocation directly from the model.

              - `BetaServerToolCaller object`

                Tool invocation generated by a server-side tool.

              - `BetaServerToolCaller20260120 object`

          - `BetaIncompleteServerToolUseBlock object`

            - `type: "incomplete_server_tool_use"`

              default: incomplete_server_tool_use

            - `name: string`

            - `partial_json: string`

              The input so far. It can be empty, and it can be invalid JSON.

            - `tool_use_id: string`

            - `caller: optional BetaToolUseCaller`

              Which party invoked the tool call: the model directly, or a server tool on its behalf.

          - `BetaIncompleteMCPToolUseBlock object`

            - `type: "incomplete_mcp_tool_use"`

              default: incomplete_mcp_tool_use

            - `name: string`

            - `partial_json: string`

              The input so far. It can be empty, and it can be invalid JSON.

            - `server_name: string`

            - `tool_use_id: string`

        - `input_transformations: optional array of BetaInputTransformation or null`

          Changes the API made to the request's input before showing it to the model,
          and blocks that failed a binding check but were left unchanged: one entry per
          block, in request order. Two entry types today. `thinking_dropped` — a
          `thinking`, `redacted_thinking` or `connector_text` block from the request's
          `messages` that was removed from the prompt instead of being shown to the
          model because it failed a binding check. `thinking_mismatch_allowed` — a
          `thinking` or `redacted_thinking` block that failed the conversation check
          (the conversation before it differs from the one it was created in, or it
          carries no record of one on a model that requires it) and was shown to the
          model all the same, because that check is not enforced for this request.
          More entry types may be added over time; ignore types you do not recognize.

          Requires `anthropic-beta: thinking-binding-controls-2026-08-01`. With this
          header, models that support extended thinking always return this array, even
          if it's empty (`[]`). Without the header, the API can still remove blocks but
          won't report them. Removed blocks don't count toward `usage.input_tokens`;
          blocks left in place do. When streaming, the array arrives in `message_start`.
          If a `message_delta` event sends the array again, use the last copy. After a
          mid-stream server-side model fallback, that copy lists the entries for the
          model that served the response.

          - `BetaThinkingDroppedInputTransformation object`

            - `type: "thinking_dropped"`

              Always `thinking_dropped` for this entry type.

              default: thinking_dropped

            - `path: string`

              Where the removed block was in your request, as `messages.{i}.content.{j}`:
              `i` indexes the `messages` array you sent and `j` that message's `content`
              array — the same form error messages use.

            - `reason: "model_binding_mismatch" or "prefix_binding_mismatch" or "organization_binding_mismatch" or "end_user_binding_mismatch"`

              Which binding check removed the block: `model_binding_mismatch` — it was
              created by a model whose reasoning the requested model may not read;
              `prefix_binding_mismatch` — the conversation before it differs from the
              conversation it was created in (the rest of that turn's consecutive thinking
              blocks are removed with it, each with this reason);
              `organization_binding_mismatch` — it was created under a different
              organization (an Anthropic organization, AWS account or Google Cloud project)
              and this organization is not one of its additional organizations;
              `end_user_binding_mismatch` — it was created for a different end user, or
              was removed by the consumer-organization binding. A block that would fail
              several checks reports one reason, in this order of precedence:
              `organization_binding_mismatch`, `end_user_binding_mismatch`,
              `model_binding_mismatch`, `prefix_binding_mismatch`.

              - `"model_binding_mismatch"`

              - `"prefix_binding_mismatch"`

              - `"organization_binding_mismatch"`

              - `"end_user_binding_mismatch"`

          - `BetaThinkingMismatchAllowedInputTransformation object`

            - `type: "thinking_mismatch_allowed"`

              Always `thinking_mismatch_allowed` for this entry type.

              default: thinking_mismatch_allowed

            - `path: string`

              Where the block is in your request, as `messages.{i}.content.{j}`:
              `i` indexes the `messages` array you sent and `j` that message's `content`
              array — the same form error messages use.

            - `reason: "model_binding_mismatch" or "prefix_binding_mismatch" or "organization_binding_mismatch" or "end_user_binding_mismatch"`

              Which binding check the block failed; the block was shown to the model all
              the same. Always `prefix_binding_mismatch` today — the conversation before
              the block differs from the conversation it was created in, or the block
              carries no record of one on a model that requires it. Were the check
              enforced for this request, the block would have been removed or the request
              rejected (`thinking.block_binding.prefix_mismatch_behavior`). A removal also
              takes the rest of that turn's consecutive thinking blocks, whereas here each
              block is checked on its own, so `thinking_mismatch_allowed` entries are a
              lower bound on what enforcement would remove.

              - `"model_binding_mismatch"`

              - `"prefix_binding_mismatch"`

              - `"organization_binding_mismatch"`

              - `"end_user_binding_mismatch"`

    - `BetaMessageBatchErroredResult object`

      - `type: "errored"`

        default: errored

      - `error: BetaErrorResponse`

        - `type: "error"`

          default: error

        - `error: BetaErrorObject`

          - `BetaInvalidRequestErrorObject object`

            - `type: "invalid_request_error"`

              The broad category of the error.

              default: invalid_request_error

            - `message: string`

              A human-readable explanation of the error. Its wording can change, so don't match on it.

              default: Invalid request

          - `BetaAuthenticationErrorObject object`

            - `type: "authentication_error"`

              The broad category of the error.

              default: authentication_error

            - `message: string`

              A human-readable explanation of the error. Its wording can change, so don't match on it.

              default: Authentication error

          - `BetaBillingErrorObject object`

            - `type: "billing_error"`

              The broad category of the error.

              default: billing_error

            - `message: string`

              A human-readable explanation of the error. Its wording can change, so don't match on it.

              default: Billing error

          - `BetaPermissionErrorObject object`

            - `type: "permission_error"`

              The broad category of the error.

              default: permission_error

            - `message: string`

              A human-readable explanation of the error. Its wording can change, so don't match on it.

              default: Permission denied

          - `BetaNotFoundErrorObject object`

            - `type: "not_found_error"`

              The broad category of the error.

              default: not_found_error

            - `message: string`

              A human-readable explanation of the error. Its wording can change, so don't match on it.

              default: Not found

          - `BetaRateLimitErrorObject object`

            - `type: "rate_limit_error"`

              The broad category of the error.

              default: rate_limit_error

            - `message: string`

              A human-readable explanation of the error. Its wording can change, so don't match on it.

              default: Rate limited

          - `BetaGatewayTimeoutErrorObject object`

            - `type: "timeout_error"`

              The broad category of the error.

              default: timeout_error

            - `message: string`

              A human-readable explanation of the error. Its wording can change, so don't match on it.

              default: Request timeout

          - `BetaAPIErrorObject object`

            - `type: "api_error"`

              The broad category of the error.

              default: api_error

            - `message: string`

              A human-readable explanation of the error. Its wording can change, so don't match on it.

              default: Internal server error

          - `BetaOverloadedErrorObject object`

            - `type: "overloaded_error"`

              The broad category of the error.

              default: overloaded_error

            - `message: string`

              A human-readable explanation of the error. Its wording can change, so don't match on it.

              default: Overloaded

        - `request_id: string or null`

    - `BetaMessageBatchCanceledResult object`

      - `type: "canceled"`

        default: canceled

    - `BetaMessageBatchExpiredResult object`

      - `type: "expired"`

        default: expired

## Errors

Any method can also return the general [HTTP errors](https://platform.claude.com/docs/en/api/errors?sdk=http).

Each code below is the value of `error.details.error_code` in the response body.

- `claude_code_key_creator_not_member` (HTTP status 400)

  The API key belongs to the Claude Code workspace, and the user who created it is no longer a member of the organization or of that workspace.

- `cmek_key_disabled` (HTTP status 400)

  The workspace's customer-managed encryption key is disabled or revoked. Re-enable the key, then retry.

- `organization_on_hold` (HTTP status 400)

  Anthropic has disabled the organization for trust and safety reasons. An organization disabled for any other reason, such as billing, does not get this code. `appeal_url`, when present, is where the organization can appeal.

## Example

```bash
curl https://api.anthropic.com/v1/messages/batches/$MESSAGE_BATCH_ID/results \
    -H 'anthropic-version: 2026-10-21' \
    -H "Authorization: Bearer $ANTHROPIC_API_KEY"
```

## Example (Claude Platform on AWS)

```bash
curl https://aws-external-anthropic.$AWS_REGION.api.aws/v1/messages/batches/$MESSAGE_BATCH_ID/results \
    -H 'anthropic-version: 2026-10-21' \
    --aws-sigv4 "aws:amz:$AWS_REGION:aws-external-anthropic" \
    --user "$AWS_ACCESS_KEY_ID:$AWS_SECRET_ACCESS_KEY" \
    -H "x-amz-security-token: $AWS_SESSION_TOKEN" \
    -H "anthropic-workspace-id: $ANTHROPIC_AWS_WORKSPACE_ID"
```

## Example (Google Cloud, Anthropic managed)

```bash
curl https://claude.googleapis.com/v1/projects/$ANTHROPIC_GOOGLE_CLOUD_PROJECT/locations/global/workspaces/$ANTHROPIC_GOOGLE_CLOUD_WORKSPACE_ID/invoke/v1/messages/batches/$MESSAGE_BATCH_ID/results \
    -H 'anthropic-version: 2026-10-21' \
    -H "Authorization: Bearer $(gcloud auth application-default print-access-token)"
```