---
title: Reveal Tunnel Token
url: https://platform.claude.com/docs/en/api/beta/tunnels/reveal_token
---

# Reveal Tunnel Token

**POST** `/v1/tunnels/{tunnel_id}/reveal_token`

The Tunnels API is in research preview. It requires the `anthropic-beta: mcp-tunnels-2026-06-22` header and may change without a deprecation period. It supersedes the Admin API endpoints at `/v1/organizations/tunnels`, which remain available during a migration window.

Reveals a tunnel's connector token. The value is fetched live on each call; Anthropic does not store it. Repeated calls return the same value until the token is rotated. Exposed as POST so the token does not appear in intermediary access logs.

## Path parameters

- `tunnel_id: string`

  ID of the tunnel (`tnl_...`).

## Headers

- `"anthropic-version": optional string`

  The version of the Claude API you want to use.

  Read more about versioning and our version history [here](https://platform.claude.com/docs/en/api/versioning?sdk=http).

- `"anthropic-beta": optional array of AnthropicBeta`

  This endpoint is in beta: requests must send `mcp-tunnels-2026-06-22` in this header.

  - `string`

  - `"computer-use-2024-10-22"`

  - `"computer-use-2025-01-24"`

  - `"output-128k-2025-02-19"`

  - `"mcp-client-2025-04-04"`

  - `"mcp-client-2025-11-20"`

  - `"dev-full-thinking-2025-05-14"`

  - `"interleaved-thinking-2025-05-14"`

  - `"code-execution-2025-05-22"`

  - `"context-1m-2025-08-07"`

  - `"context-management-2025-06-27"`

  - `"model-context-window-exceeded-2025-08-26"`

  - `"fast-mode-2026-02-01"`

  - `"output-300k-2026-03-24"`

  - `"user-profiles-2026-03-24"`

  - `"user-profiles-2026-08-18"`

  - `"user-profiles-2026-09-04"`

  - `"advisor-tool-2026-03-01"`

  - `"managed-agents-2026-04-01"`

  - `"dreaming-2026-04-21"`

  - `"thinking-token-count-2026-05-13"`

  - `"server-side-fallback-2026-06-01"`

  - `"server-side-fallback-2026-07-01"`

  - `"fallback-credit-2026-06-01"`

  - `"fallback-credit-2026-07-01"`

  - `"agent-memory-2026-07-22"`

  - `"mid-conversation-tool-changes-2026-07-01"`

  - `"compact-2026-01-12"`

  - `"computer-use-2025-11-24"`

  - `"mcp-tunnels-2026-06-22"`

  - `"structured-outputs-2025-11-13"`

  - `"task-budgets-2026-03-13"`

  - `"thinking-display-updates-2026-08-18"`

  - `"mid-conversation-output-config-2026-07-01"`

  - `"thinking-binding-controls-2026-08-01"`

  - `"mid-conversation-system-clear-at-2026-08-21"`

  - `"compact-2026-09-04"`

  - `"inline-tools-2026-09-15"`

  - `"mcp-client-2026-09-15"`

  - `"ce-plugins-2026-09-01"`

  - `"spend-limit-reads-2026-09-26"`

  - `"telemetry-destinations-2026-08-11"`

  - `"webhooks-2026-10-07"`

  - `"admin-user-sign-out-2026-10-08"`

  - `"message-threads-2026-08-12"`

  - `"analytics-usage-cost-2026-08-24"`

  - `"experimental-claude-tag-2026-10-21"`

  - `"admin-ip-allowlist-2026-10-22"`

  - `"ce-claude-code-managed-settings-2026-10-06"`

  - `"ce-connectors-2026-09-16"`

  - `"ce-project-tags-2026-10-09"`

  - `"efs-2026-10-01"`

  - `"google-managed-data-controls-2026-09-01"`

  - `"mcp-client-2026-11-21"`

  - `"platform-efs-attestation-2026-11-05"`

  - `"resumption-2026-10-08"`

  - `"thinking-display-titles-2026-12-01"`

  - `"user-profiles-billing-2026-10-01"`

- `"anthropic-workspace-id": optional string`

  Optional header to select the Workspace for this request. The value is a Workspace ID (for example, `wrkspc_011CZkZaBF1tNoB5wlCeusgy`).

  Only needed for credentials that can act on more than one Workspace. A credential that belongs to a specific Workspace may omit it; if sent, it must match that Workspace.

## Returns

- `BetaTunnelToken object`

  A tunnel's connector token.

  - `type: "tunnel_token"`

  - `id: string`

    Stable identifier for the current token value. Changes when the token is rotated.

  - `tunnel_token: string`

    The connector token used to run the tunnel. Treat as a credential.

## Example

```bash
curl https://api.anthropic.com/v1/tunnels/$TUNNEL_ID/reveal_token \
    -X POST \
    -H 'Content-Length: 0' \
    -H 'anthropic-version: 2026-10-21' \
    -H 'anthropic-beta: mcp-tunnels-2026-06-22' \
    -H "Authorization: Bearer $ANTHROPIC_API_KEY"
```

### Response (200)

```json
{
  "id": "id",
  "tunnel_token": "tunnel_token",
  "type": "tunnel_token"
}
```