---
title: Reveal Tunnel Token
url: https://platform.claude.com/docs/en/api/beta/organization/mcp_tunnels/reveal_token
---

# Reveal Tunnel Token

**POST** `/v1/organizations/tunnels/{tunnel_id}/reveal_token`

**Deprecated**

**Deprecated.** This Admin API endpoint is superseded by `/v1/tunnels` on the Claude API and will be removed after a migration window. New integrations should use [`/v1/tunnels`](https://platform.claude.com/docs/en/api/beta/tunnels?sdk=http) with the `anthropic-beta: mcp-tunnels-2026-06-22` header and a WIF token carrying the `workspace:manage_tunnels` scope. Existing integrations continue to work with the `mcp-tunnels-2026-05-19` header and `org:manage_tunnels` scope during the migration window.

Return the tunnel's current connection token.

The value is fetched live on each call; Anthropic does not store it.
Repeated calls return the same value until the token is rotated.
Exposed as `POST` so the token does not appear in intermediary
access logs.

## Path parameters

- `tunnel_id: string`

  ID of the Tunnel.

## Headers

- `"anthropic-version": optional string`

  The version of the Claude API you want to use.

  Read more about versioning and our version history [here](https://platform.claude.com/docs/en/api/versioning?sdk=http).

- `"anthropic-beta": array of AnthropicBeta`

  This endpoint is in beta: requests must send `mcp-tunnels-2026-05-19` in this header.

  - `string`

  - `"computer-use-2024-10-22"`

  - `"computer-use-2025-01-24"`

  - `"output-128k-2025-02-19"`

  - `"mcp-client-2025-04-04"`

  - `"mcp-client-2025-11-20"`

  - `"dev-full-thinking-2025-05-14"`

  - `"interleaved-thinking-2025-05-14"`

  - `"code-execution-2025-05-22"`

  - `"context-1m-2025-08-07"`

  - `"context-management-2025-06-27"`

  - `"model-context-window-exceeded-2025-08-26"`

  - `"fast-mode-2026-02-01"`

  - `"output-300k-2026-03-24"`

  - `"user-profiles-2026-03-24"`

  - `"user-profiles-2026-08-18"`

  - `"user-profiles-2026-09-04"`

  - `"advisor-tool-2026-03-01"`

  - `"managed-agents-2026-04-01"`

  - `"dreaming-2026-04-21"`

  - `"thinking-token-count-2026-05-13"`

  - `"server-side-fallback-2026-06-01"`

  - `"server-side-fallback-2026-07-01"`

  - `"fallback-credit-2026-06-01"`

  - `"fallback-credit-2026-07-01"`

  - `"agent-memory-2026-07-22"`

  - `"mid-conversation-tool-changes-2026-07-01"`

  - `"compact-2026-01-12"`

  - `"computer-use-2025-11-24"`

  - `"mcp-tunnels-2026-06-22"`

  - `"structured-outputs-2025-11-13"`

  - `"task-budgets-2026-03-13"`

  - `"thinking-display-updates-2026-08-18"`

  - `"mid-conversation-output-config-2026-07-01"`

  - `"thinking-binding-controls-2026-08-01"`

  - `"mid-conversation-system-clear-at-2026-08-21"`

  - `"compact-2026-09-04"`

  - `"inline-tools-2026-09-15"`

  - `"mcp-client-2026-09-15"`

  - `"ce-plugins-2026-09-01"`

  - `"spend-limit-reads-2026-09-26"`

  - `"telemetry-destinations-2026-08-11"`

  - `"webhooks-2026-10-07"`

  - `"admin-user-sign-out-2026-10-08"`

  - `"message-threads-2026-08-12"`

  - `"analytics-usage-cost-2026-08-24"`

  - `"experimental-claude-tag-2026-10-21"`

  - `"admin-ip-allowlist-2026-10-22"`

  - `"ce-claude-code-managed-settings-2026-10-06"`

  - `"ce-connectors-2026-09-16"`

  - `"ce-project-tags-2026-10-09"`

  - `"efs-2026-10-01"`

  - `"google-managed-data-controls-2026-09-01"`

  - `"mcp-client-2026-11-21"`

  - `"platform-efs-attestation-2026-11-05"`

  - `"resumption-2026-10-08"`

  - `"thinking-display-titles-2026-12-01"`

  - `"user-profiles-billing-2026-10-01"`

## Returns

- `BetaOrganizationTunnelToken object`

  - `type: "tunnel_token"`

    Object type. Always `tunnel_token` for Tunnel Tokens.

    default: tunnel_token

  - `id: string`

    Stable identifier for the current token value. Changes when the token is
    rotated.

  - `tunnel_token: string`

    The tunnel's connection token.

## Errors

Any method can also return the general [HTTP errors](https://platform.claude.com/docs/en/api/errors?sdk=http).

Each code below is the value of `error.details.error_code` in the response body.

- `sandbox_egress_restricted` (HTTP status 403)

  The request came from a Claude sandbox with restricted network access, which is not allowed to make this request. Send it from outside the sandbox, or from a sandbox with unrestricted network access.

## Example

```bash
curl https://api.anthropic.com/v1/organizations/tunnels/$TUNNEL_ID/reveal_token \
    -X POST \
    -H 'Content-Length: 0' \
    -H 'anthropic-version: 2026-10-21' \
    -H 'anthropic-beta: mcp-tunnels-2026-05-19' \
    -H "Authorization: Bearer $ANTHROPIC_API_KEY"
```

### Response (200)

```json
{
  "id": "ttkn_bb97000eaec162831399ca9b6684a4fdf5be49ace5683057b017aab5c87e19e0",
  "tunnel_token": "eyJhIjoiRVhBTVBMRSIsInQiOiJFWEFNUExFIiwicyI6IkVYQU1QTEUifQ==",
  "type": "tunnel_token"
}
```