---
title: Review
url: https://platform.claude.com/docs/en/api/beta/compliance/review
---

# Review

## Domain types

### Beta Compliance Review Order

- `BetaComplianceReviewOrder = "asc" or "desc"`

  A sort direction: `asc` or `desc`.

  - `"asc"`

    Oldest first.

  - `"desc"`

    Newest first.

## Review › Cases

### List Review Cases

**GET** `/v1/compliance/review/cases`

List the review cases of every organization that the API key can reach, newest first by default. Both open and closed cases are returned unless `status` is set.

To sync, store the largest `updated_at` you have read, and send it as the at-or-after filter on `updated_at`, sorted by `updated_at` ascending. That finds new cases, newly closed cases, and cases with a new notice. Read every page, match results by `id`, and store the new largest value after the last page.

A request with the `anthropic-user-profile-id` header and no `user_profile_id` parameter returns a 400 error.

An Admin API key with the `read:compliance_review_cases` scope can call this endpoint.

#### Query parameters

- `"created_at[gt]": optional string`

  Return only cases whose `created_at` is after this time.

  format: date-time

- `"created_at[gte]": optional string`

  Return only cases whose `created_at` is at or after this time.

  format: date-time

- `"created_at[lt]": optional string`

  Return only cases whose `created_at` is before this time.

  format: date-time

- `"created_at[lte]": optional string`

  Return only cases whose `created_at` is at or before this time.

  format: date-time

- `limit: optional number`

  Number of cases to return per page, between 1 and 100. Defaults to 20.

  format: int32

- `order: optional BetaComplianceReviewOrder`

  Sort direction, by `order_by` and then by `id`. Defaults to `desc`.

  - `"asc"`

    Oldest first.

  - `"desc"`

    Newest first.

- `order_by: optional BetaComplianceReviewCaseOrderBy`

  The field to sort by. Defaults to `created_at`.

  - `"created_at"`

    Sort by when Anthropic sent the case.

  - `"updated_at"`

    Sort by when the case last changed.

- `page: optional string`

  Opaque cursor from a previous response's `next_page`. Leave it out to get the first page. A cursor works only with the filters and sort order of the request that returned it.

- `status: optional BetaComplianceReviewCaseStatusFilter`

  Return only cases with this status. Leave it out to get both open and closed cases.

  - `"open"`

    Cases that Anthropic is waiting for a response to.

  - `"closed"`

    Cases that Anthropic has stopped waiting on.

- `"updated_at[gt]": optional string`

  Return only cases whose `updated_at` is after this time.

  format: date-time

- `"updated_at[gte]": optional string`

  Return cases whose `updated_at` is at or after this time. Cases slightly older than this time are also returned, so that a sync misses no change.

  format: date-time

- `"updated_at[lt]": optional string`

  Return only cases whose `updated_at` is before this time.

  format: date-time

- `"updated_at[lte]": optional string`

  Return only cases whose `updated_at` is at or before this time.

  format: date-time

- `user_profile_id: optional string`

  Return only cases where a message's `user_profile_id` is this ID, including cases that also have messages of other user profiles. A case stops matching once its messages' `user_profile_id` is null. An ID that matches no reachable case returns no cases. A request that sends the `anthropic-user-profile-id` header without this parameter returns a 400 error.

#### Headers

- `"anthropic-version": optional string`

  The version of the Claude API you want to use.

  Read more about versioning and our version history [here](https://platform.claude.com/docs/en/api/versioning?sdk=http).

- `"anthropic-beta": optional array of AnthropicBeta`

  Optional header to specify the beta version(s) you want to use.

  - `string`

  - `"computer-use-2024-10-22"`

  - `"computer-use-2025-01-24"`

  - `"output-128k-2025-02-19"`

  - `"mcp-client-2025-04-04"`

  - `"mcp-client-2025-11-20"`

  - `"dev-full-thinking-2025-05-14"`

  - `"interleaved-thinking-2025-05-14"`

  - `"code-execution-2025-05-22"`

  - `"context-1m-2025-08-07"`

  - `"context-management-2025-06-27"`

  - `"model-context-window-exceeded-2025-08-26"`

  - `"fast-mode-2026-02-01"`

  - `"output-300k-2026-03-24"`

  - `"user-profiles-2026-03-24"`

  - `"user-profiles-2026-08-18"`

  - `"user-profiles-2026-09-04"`

  - `"advisor-tool-2026-03-01"`

  - `"managed-agents-2026-04-01"`

  - `"dreaming-2026-04-21"`

  - `"thinking-token-count-2026-05-13"`

  - `"server-side-fallback-2026-06-01"`

  - `"server-side-fallback-2026-07-01"`

  - `"fallback-credit-2026-06-01"`

  - `"fallback-credit-2026-07-01"`

  - `"agent-memory-2026-07-22"`

  - `"mid-conversation-tool-changes-2026-07-01"`

  - `"compact-2026-01-12"`

  - `"computer-use-2025-11-24"`

  - `"mcp-tunnels-2026-06-22"`

  - `"structured-outputs-2025-11-13"`

  - `"task-budgets-2026-03-13"`

  - `"thinking-display-updates-2026-08-18"`

  - `"mid-conversation-output-config-2026-07-01"`

  - `"thinking-binding-controls-2026-08-01"`

  - `"mid-conversation-system-clear-at-2026-08-21"`

  - `"compact-2026-09-04"`

  - `"inline-tools-2026-09-15"`

  - `"mcp-client-2026-09-15"`

  - `"ce-plugins-2026-09-01"`

  - `"spend-limit-reads-2026-09-26"`

  - `"telemetry-destinations-2026-08-11"`

  - `"webhooks-2026-10-07"`

  - `"admin-user-sign-out-2026-10-08"`

  - `"message-threads-2026-08-12"`

  - `"analytics-usage-cost-2026-08-24"`

  - `"experimental-claude-tag-2026-10-21"`

  - `"admin-ip-allowlist-2026-10-22"`

  - `"ce-claude-code-managed-settings-2026-10-06"`

  - `"ce-connectors-2026-09-16"`

  - `"ce-project-tags-2026-10-09"`

  - `"efs-2026-10-01"`

  - `"google-managed-data-controls-2026-09-01"`

  - `"mcp-client-2026-11-21"`

  - `"platform-efs-attestation-2026-11-05"`

  - `"resumption-2026-10-08"`

  - `"thinking-display-titles-2026-12-01"`

  - `"user-profiles-billing-2026-10-01"`

#### Returns

- `data: array of BetaComplianceReviewCase`

  The cases on this page.

  - `type: "compliance_review_case"`

    The object type, always `compliance_review_case`.

  - `id: string`

    The unique ID of the case (`rvc_...`).

  - `created_at: string`

    When Anthropic sent the case. The time you have to respond starts here.

    format: date-time

  - `enforcement_actions: array of BetaComplianceReviewCaseAction`

    The enforcement actions that Anthropic recorded on the case, oldest first. Anthropic can add actions after sending the case. An action will stay in the list even if Anthropic lifts it.

    - `BetaComplianceReviewRefusalAction object`

      At least one listed message ended in a refusal.

      - `type: "refusal"`

    - `BetaComplianceReviewWarningLetterAction object`

      Anthropic emailed the organization a warning.

      - `type: "warning_letter"`

    - `BetaComplianceReviewOrganizationBannedAction object`

      Anthropic suspended the whole organization.

      - `type: "organization_banned"`

  - `organization_id: string`

    The UUID of the organization that sent the flagged messages, which the case belongs to.

  - `policy_categories: array of BetaComplianceReviewPolicyCategory`

    Anthropic's labels for why the messages were flagged, such as `cyber` or `fraud`. There is at least one. New values can appear, so accept a value that you don't know.

    - `"cyber"`

    - `"bio"`

    - `"chem"`

    - `"radnuc"`

    - `"cgw"`

    - `"mgw"`

    - `"io"`

    - `"fraud"`

    - `"violent_extremism"`

    - `"surveillance"`

    - `"human_exploitation"`

    - `"self_harm"`

    - `"adult_content"`

    - `"reasoning_extraction"`

    - `"frontier_llm"`

    - `"compromised_key"`

    - `"benign"`

    - `"other"`

    - `"undetermined"`

  - `status: BetaComplianceReviewCaseStatus`

    Whether Anthropic is still waiting for a response.

    - `BetaComplianceReviewCaseOpen object`

      Anthropic is waiting for a response to the case.

      - `type: "open"`

    - `BetaComplianceReviewCaseClosed object`

      Anthropic has stopped waiting for a response. A closed case stays closed.

      - `type: "closed"`

      - `reason: BetaComplianceReviewCaseCloseReason`

        Why the case closed. It doesn't change afterwards.

        - `type: "responded" or "window_ended" or "ended_by_anthropic"`

          `responded` means that Anthropic recorded a response. `window_ended` means that the time to respond ended with no response. `ended_by_anthropic` means that Anthropic ended the case before that time was over. New values can appear, so accept a value that you don't know.

          - `"responded"`

          - `"window_ended"`

          - `"ended_by_anthropic"`

  - `transcripts: array of BetaComplianceReviewTranscript`

    The flagged messages. There is at least one, and the list isn't paginated.

    - `item_id: string`

      The ID of the flagged message.

    - `user_profile_id: string or null`

      The ID of the user profile that the message belongs to. Null when the message belongs to none, or when the profile can no longer be looked up.

  - `updated_at: string`

    When the case last changed. It changes when Anthropic sends the case, when the case closes, and when Anthropic sends a notice about the case.

    format: date-time

  - `workspace_id: string or null`

    The ID of the workspace that sent the flagged messages (`wrkspc_...`). Null when the messages have no workspace, and it can be null for the default workspace.

  - `enforcement_action: BetaComplianceReviewEnforcementAction or null`

    **Deprecated**: Use `enforcement_actions` instead. It also lists warnings and bans.

    The case's refusal. Null when no refusal applied to the case. This field never has another type.

    - `BetaComplianceReviewRefusalAction object`

      At least one listed message ended in a refusal.

- `next_page: string or null`

  Cursor for the next page. Null on the last page. A page can be short or empty while this is set.

#### Example

```bash
curl https://api.anthropic.com/v1/compliance/review/cases \
    -H 'anthropic-version: 2026-10-21' \
    -H "Authorization: Bearer $ANTHROPIC_API_KEY"
```

##### Response (200)

```json
{
  "data": [
    {
      "id": "id",
      "created_at": "2019-12-27T18:11:19.117Z",
      "enforcement_action": {
        "type": "refusal"
      },
      "enforcement_actions": [
        {
          "type": "refusal"
        }
      ],
      "organization_id": "organization_id",
      "policy_categories": [
        "cyber"
      ],
      "status": {
        "type": "open"
      },
      "transcripts": [
        {
          "item_id": "item_id",
          "user_profile_id": "user_profile_id"
        }
      ],
      "type": "compliance_review_case",
      "updated_at": "2019-12-27T18:11:19.117Z",
      "workspace_id": "workspace_id"
    }
  ],
  "next_page": "next_page"
}
```

#### Example (Claude Platform on AWS)

```bash
curl https://aws-external-anthropic.$AWS_REGION.api.aws/v1/compliance/review/cases \
    -H 'anthropic-version: 2026-10-21' \
    --aws-sigv4 "aws:amz:$AWS_REGION:aws-external-anthropic" \
    --user "$AWS_ACCESS_KEY_ID:$AWS_SECRET_ACCESS_KEY" \
    -H "x-amz-security-token: $AWS_SESSION_TOKEN" \
    -H "anthropic-workspace-id: $ANTHROPIC_AWS_WORKSPACE_ID"
```

#### Example (Google Cloud, Anthropic managed)

```bash
curl https://claude.googleapis.com/v1/projects/$ANTHROPIC_GOOGLE_CLOUD_PROJECT/locations/global/claudeOrganization/invoke/v1/compliance/review/cases \
    -H 'anthropic-version: 2026-10-21' \
    -H "Authorization: Bearer $(gcloud auth application-default print-access-token)"
```

### Get Review Case

**GET** `/v1/compliance/review/cases/{case_id}`

Read one review case.

A case that the API key can't reach, or that Anthropic hasn't sent, returns the same 404 as a case that doesn't exist.

An Admin API key with the `read:compliance_review_cases` scope can call this endpoint.

#### Path parameters

- `case_id: string`

  The ID of the case (`rvc_...`).

#### Headers

- `"anthropic-version": optional string`

  The version of the Claude API you want to use.

  Read more about versioning and our version history [here](https://platform.claude.com/docs/en/api/versioning?sdk=http).

- `"anthropic-beta": optional array of AnthropicBeta`

  Optional header to specify the beta version(s) you want to use.

  - `string`

  - `"computer-use-2024-10-22"`

  - `"computer-use-2025-01-24"`

  - `"output-128k-2025-02-19"`

  - `"mcp-client-2025-04-04"`

  - `"mcp-client-2025-11-20"`

  - `"dev-full-thinking-2025-05-14"`

  - `"interleaved-thinking-2025-05-14"`

  - `"code-execution-2025-05-22"`

  - `"context-1m-2025-08-07"`

  - `"context-management-2025-06-27"`

  - `"model-context-window-exceeded-2025-08-26"`

  - `"fast-mode-2026-02-01"`

  - `"output-300k-2026-03-24"`

  - `"user-profiles-2026-03-24"`

  - `"user-profiles-2026-08-18"`

  - `"user-profiles-2026-09-04"`

  - `"advisor-tool-2026-03-01"`

  - `"managed-agents-2026-04-01"`

  - `"dreaming-2026-04-21"`

  - `"thinking-token-count-2026-05-13"`

  - `"server-side-fallback-2026-06-01"`

  - `"server-side-fallback-2026-07-01"`

  - `"fallback-credit-2026-06-01"`

  - `"fallback-credit-2026-07-01"`

  - `"agent-memory-2026-07-22"`

  - `"mid-conversation-tool-changes-2026-07-01"`

  - `"compact-2026-01-12"`

  - `"computer-use-2025-11-24"`

  - `"mcp-tunnels-2026-06-22"`

  - `"structured-outputs-2025-11-13"`

  - `"task-budgets-2026-03-13"`

  - `"thinking-display-updates-2026-08-18"`

  - `"mid-conversation-output-config-2026-07-01"`

  - `"thinking-binding-controls-2026-08-01"`

  - `"mid-conversation-system-clear-at-2026-08-21"`

  - `"compact-2026-09-04"`

  - `"inline-tools-2026-09-15"`

  - `"mcp-client-2026-09-15"`

  - `"ce-plugins-2026-09-01"`

  - `"spend-limit-reads-2026-09-26"`

  - `"telemetry-destinations-2026-08-11"`

  - `"webhooks-2026-10-07"`

  - `"admin-user-sign-out-2026-10-08"`

  - `"message-threads-2026-08-12"`

  - `"analytics-usage-cost-2026-08-24"`

  - `"experimental-claude-tag-2026-10-21"`

  - `"admin-ip-allowlist-2026-10-22"`

  - `"ce-claude-code-managed-settings-2026-10-06"`

  - `"ce-connectors-2026-09-16"`

  - `"ce-project-tags-2026-10-09"`

  - `"efs-2026-10-01"`

  - `"google-managed-data-controls-2026-09-01"`

  - `"mcp-client-2026-11-21"`

  - `"platform-efs-attestation-2026-11-05"`

  - `"resumption-2026-10-08"`

  - `"thinking-display-titles-2026-12-01"`

  - `"user-profiles-billing-2026-10-01"`

#### Returns

- `BetaComplianceReviewCase object`

  A record of an organization's messages that Anthropic flagged and sent to the organization to review. It lists the messages by ID and doesn't include their content.

  - `type: "compliance_review_case"`

    The object type, always `compliance_review_case`.

  - `id: string`

    The unique ID of the case (`rvc_...`).

  - `created_at: string`

    When Anthropic sent the case. The time you have to respond starts here.

    format: date-time

  - `enforcement_actions: array of BetaComplianceReviewCaseAction`

    The enforcement actions that Anthropic recorded on the case, oldest first. Anthropic can add actions after sending the case. An action will stay in the list even if Anthropic lifts it.

    - `BetaComplianceReviewRefusalAction object`

      At least one listed message ended in a refusal.

      - `type: "refusal"`

    - `BetaComplianceReviewWarningLetterAction object`

      Anthropic emailed the organization a warning.

      - `type: "warning_letter"`

    - `BetaComplianceReviewOrganizationBannedAction object`

      Anthropic suspended the whole organization.

      - `type: "organization_banned"`

  - `organization_id: string`

    The UUID of the organization that sent the flagged messages, which the case belongs to.

  - `policy_categories: array of BetaComplianceReviewPolicyCategory`

    Anthropic's labels for why the messages were flagged, such as `cyber` or `fraud`. There is at least one. New values can appear, so accept a value that you don't know.

    - `"cyber"`

    - `"bio"`

    - `"chem"`

    - `"radnuc"`

    - `"cgw"`

    - `"mgw"`

    - `"io"`

    - `"fraud"`

    - `"violent_extremism"`

    - `"surveillance"`

    - `"human_exploitation"`

    - `"self_harm"`

    - `"adult_content"`

    - `"reasoning_extraction"`

    - `"frontier_llm"`

    - `"compromised_key"`

    - `"benign"`

    - `"other"`

    - `"undetermined"`

  - `status: BetaComplianceReviewCaseStatus`

    Whether Anthropic is still waiting for a response.

    - `BetaComplianceReviewCaseOpen object`

      Anthropic is waiting for a response to the case.

      - `type: "open"`

    - `BetaComplianceReviewCaseClosed object`

      Anthropic has stopped waiting for a response. A closed case stays closed.

      - `type: "closed"`

      - `reason: BetaComplianceReviewCaseCloseReason`

        Why the case closed. It doesn't change afterwards.

        - `type: "responded" or "window_ended" or "ended_by_anthropic"`

          `responded` means that Anthropic recorded a response. `window_ended` means that the time to respond ended with no response. `ended_by_anthropic` means that Anthropic ended the case before that time was over. New values can appear, so accept a value that you don't know.

          - `"responded"`

          - `"window_ended"`

          - `"ended_by_anthropic"`

  - `transcripts: array of BetaComplianceReviewTranscript`

    The flagged messages. There is at least one, and the list isn't paginated.

    - `item_id: string`

      The ID of the flagged message.

    - `user_profile_id: string or null`

      The ID of the user profile that the message belongs to. Null when the message belongs to none, or when the profile can no longer be looked up.

  - `updated_at: string`

    When the case last changed. It changes when Anthropic sends the case, when the case closes, and when Anthropic sends a notice about the case.

    format: date-time

  - `workspace_id: string or null`

    The ID of the workspace that sent the flagged messages (`wrkspc_...`). Null when the messages have no workspace, and it can be null for the default workspace.

  - `enforcement_action: BetaComplianceReviewEnforcementAction or null`

    **Deprecated**: Use `enforcement_actions` instead. It also lists warnings and bans.

    The case's refusal. Null when no refusal applied to the case. This field never has another type.

    - `BetaComplianceReviewRefusalAction object`

      At least one listed message ended in a refusal.

#### Example

```bash
curl https://api.anthropic.com/v1/compliance/review/cases/$CASE_ID \
    -H 'anthropic-version: 2026-10-21' \
    -H "Authorization: Bearer $ANTHROPIC_API_KEY"
```

##### Response (200)

```json
{
  "id": "id",
  "created_at": "2019-12-27T18:11:19.117Z",
  "enforcement_action": {
    "type": "refusal"
  },
  "enforcement_actions": [
    {
      "type": "refusal"
    }
  ],
  "organization_id": "organization_id",
  "policy_categories": [
    "cyber"
  ],
  "status": {
    "type": "open"
  },
  "transcripts": [
    {
      "item_id": "item_id",
      "user_profile_id": "user_profile_id"
    }
  ],
  "type": "compliance_review_case",
  "updated_at": "2019-12-27T18:11:19.117Z",
  "workspace_id": "workspace_id"
}
```

#### Example (Claude Platform on AWS)

```bash
curl https://aws-external-anthropic.$AWS_REGION.api.aws/v1/compliance/review/cases/$CASE_ID \
    -H 'anthropic-version: 2026-10-21' \
    --aws-sigv4 "aws:amz:$AWS_REGION:aws-external-anthropic" \
    --user "$AWS_ACCESS_KEY_ID:$AWS_SECRET_ACCESS_KEY" \
    -H "x-amz-security-token: $AWS_SESSION_TOKEN" \
    -H "anthropic-workspace-id: $ANTHROPIC_AWS_WORKSPACE_ID"
```

#### Example (Google Cloud, Anthropic managed)

```bash
curl https://claude.googleapis.com/v1/projects/$ANTHROPIC_GOOGLE_CLOUD_PROJECT/locations/global/claudeOrganization/invoke/v1/compliance/review/cases/$CASE_ID \
    -H 'anthropic-version: 2026-10-21' \
    -H "Authorization: Bearer $(gcloud auth application-default print-access-token)"
```

### Respond to Review Case

**POST** `/v1/compliance/review/cases/{case_id}/respond`

Send your conclusion on a review case. A response closes the case, and a closed case can't be reopened.

Only the first response counts. A request is safe to send again: if the closed case has a response with the same field values, in any list order, the API returns 200 and changes nothing. If the closed case has a different response, or none, the API returns a 400 with `case_closed` in `error.details.error_code`.

If your end customer reviews this case instead of you, the API returns a 403 with `case_reviewed_by_end_customer` in `error.details.error_code`.

An Admin API key with the `write:compliance_review_cases` scope can call this endpoint.

#### Path parameters

- `case_id: string`

  The ID of the case (`rvc_...`).

#### Headers

- `"anthropic-version": optional string`

  The version of the Claude API you want to use.

  Read more about versioning and our version history [here](https://platform.claude.com/docs/en/api/versioning?sdk=http).

- `"anthropic-beta": optional array of AnthropicBeta`

  Optional header to specify the beta version(s) you want to use.

  - `string`

  - `"computer-use-2024-10-22"`

  - `"computer-use-2025-01-24"`

  - `"output-128k-2025-02-19"`

  - `"mcp-client-2025-04-04"`

  - `"mcp-client-2025-11-20"`

  - `"dev-full-thinking-2025-05-14"`

  - `"interleaved-thinking-2025-05-14"`

  - `"code-execution-2025-05-22"`

  - `"context-1m-2025-08-07"`

  - `"context-management-2025-06-27"`

  - `"model-context-window-exceeded-2025-08-26"`

  - `"fast-mode-2026-02-01"`

  - `"output-300k-2026-03-24"`

  - `"user-profiles-2026-03-24"`

  - `"user-profiles-2026-08-18"`

  - `"user-profiles-2026-09-04"`

  - `"advisor-tool-2026-03-01"`

  - `"managed-agents-2026-04-01"`

  - `"dreaming-2026-04-21"`

  - `"thinking-token-count-2026-05-13"`

  - `"server-side-fallback-2026-06-01"`

  - `"server-side-fallback-2026-07-01"`

  - `"fallback-credit-2026-06-01"`

  - `"fallback-credit-2026-07-01"`

  - `"agent-memory-2026-07-22"`

  - `"mid-conversation-tool-changes-2026-07-01"`

  - `"compact-2026-01-12"`

  - `"computer-use-2025-11-24"`

  - `"mcp-tunnels-2026-06-22"`

  - `"structured-outputs-2025-11-13"`

  - `"task-budgets-2026-03-13"`

  - `"thinking-display-updates-2026-08-18"`

  - `"mid-conversation-output-config-2026-07-01"`

  - `"thinking-binding-controls-2026-08-01"`

  - `"mid-conversation-system-clear-at-2026-08-21"`

  - `"compact-2026-09-04"`

  - `"inline-tools-2026-09-15"`

  - `"mcp-client-2026-09-15"`

  - `"ce-plugins-2026-09-01"`

  - `"spend-limit-reads-2026-09-26"`

  - `"telemetry-destinations-2026-08-11"`

  - `"webhooks-2026-10-07"`

  - `"admin-user-sign-out-2026-10-08"`

  - `"message-threads-2026-08-12"`

  - `"analytics-usage-cost-2026-08-24"`

  - `"experimental-claude-tag-2026-10-21"`

  - `"admin-ip-allowlist-2026-10-22"`

  - `"ce-claude-code-managed-settings-2026-10-06"`

  - `"ce-connectors-2026-09-16"`

  - `"ce-project-tags-2026-10-09"`

  - `"efs-2026-10-01"`

  - `"google-managed-data-controls-2026-09-01"`

  - `"mcp-client-2026-11-21"`

  - `"platform-efs-attestation-2026-11-05"`

  - `"resumption-2026-10-08"`

  - `"thinking-display-titles-2026-12-01"`

  - `"user-profiles-billing-2026-10-01"`

#### Body parameters

- `determination: BetaComplianceReviewDetermination`

  Your conclusion on the case as a whole. Anthropic doesn't check it against `verdicts`.

  - `"violation"`

    The messages violated a policy.

  - `"no_violation"`

    The messages violated no policy.

- `policy_categories: optional array of BetaComplianceReviewViolatedPolicyCategory`

  The policy categories that you found were violated. Send one to four with `violation`, and none with `no_violation`. They need not match the case's own. Each value is one of `cyber`, `bio`, `chem`, `radnuc` (radiological or nuclear weapons), `cgw` (conventional weapons), `mgw` (military-grade weapons systems), `io` (influence operations), `fraud`, `violent_extremism`, `surveillance`, `human_exploitation`, `self_harm`, `adult_content`, `reasoning_extraction`, `frontier_llm` (use of the model to accelerate frontier AI research and development in restricted ways), `compromised_key` or `other`, and can appear once.

  - `"cyber"`

  - `"bio"`

  - `"chem"`

  - `"radnuc"`

  - `"cgw"`

  - `"mgw"`

  - `"io"`

  - `"fraud"`

  - `"violent_extremism"`

  - `"surveillance"`

  - `"human_exploitation"`

  - `"self_harm"`

  - `"adult_content"`

  - `"reasoning_extraction"`

  - `"frontier_llm"`

  - `"compromised_key"`

  - `"other"`

- `verdicts: optional array of BetaComplianceReviewVerdictParam`

  Your conclusions on individual messages of the case. They need not cover every message, and each `item_id` can appear once.

  - `determination: BetaComplianceReviewDetermination`

    Your conclusion on this message.

  - `item_id: string`

    The `item_id` of one of the case's `transcripts`.

  - `policy_category: optional BetaComplianceReviewViolatedPolicyCategory or null`

    The policy category that this message violated, from the values that the request's `policy_categories` accepts. Optional with `violation`. Leave it out with `no_violation`.

    - `"cyber"`

    - `"bio"`

    - `"chem"`

    - `"radnuc"`

    - `"cgw"`

    - `"mgw"`

    - `"io"`

    - `"fraud"`

    - `"violent_extremism"`

    - `"surveillance"`

    - `"human_exploitation"`

    - `"self_harm"`

    - `"adult_content"`

    - `"reasoning_extraction"`

    - `"frontier_llm"`

    - `"compromised_key"`

    - `"other"`

#### Returns

- `BetaComplianceReviewCase object`

  A record of an organization's messages that Anthropic flagged and sent to the organization to review. It lists the messages by ID and doesn't include their content.

  - `type: "compliance_review_case"`

    The object type, always `compliance_review_case`.

  - `id: string`

    The unique ID of the case (`rvc_...`).

  - `created_at: string`

    When Anthropic sent the case. The time you have to respond starts here.

    format: date-time

  - `enforcement_actions: array of BetaComplianceReviewCaseAction`

    The enforcement actions that Anthropic recorded on the case, oldest first. Anthropic can add actions after sending the case. An action will stay in the list even if Anthropic lifts it.

    - `BetaComplianceReviewRefusalAction object`

      At least one listed message ended in a refusal.

      - `type: "refusal"`

    - `BetaComplianceReviewWarningLetterAction object`

      Anthropic emailed the organization a warning.

      - `type: "warning_letter"`

    - `BetaComplianceReviewOrganizationBannedAction object`

      Anthropic suspended the whole organization.

      - `type: "organization_banned"`

  - `organization_id: string`

    The UUID of the organization that sent the flagged messages, which the case belongs to.

  - `policy_categories: array of BetaComplianceReviewPolicyCategory`

    Anthropic's labels for why the messages were flagged, such as `cyber` or `fraud`. There is at least one. New values can appear, so accept a value that you don't know.

    - `"cyber"`

    - `"bio"`

    - `"chem"`

    - `"radnuc"`

    - `"cgw"`

    - `"mgw"`

    - `"io"`

    - `"fraud"`

    - `"violent_extremism"`

    - `"surveillance"`

    - `"human_exploitation"`

    - `"self_harm"`

    - `"adult_content"`

    - `"reasoning_extraction"`

    - `"frontier_llm"`

    - `"compromised_key"`

    - `"benign"`

    - `"other"`

    - `"undetermined"`

  - `status: BetaComplianceReviewCaseStatus`

    Whether Anthropic is still waiting for a response.

    - `BetaComplianceReviewCaseOpen object`

      Anthropic is waiting for a response to the case.

      - `type: "open"`

    - `BetaComplianceReviewCaseClosed object`

      Anthropic has stopped waiting for a response. A closed case stays closed.

      - `type: "closed"`

      - `reason: BetaComplianceReviewCaseCloseReason`

        Why the case closed. It doesn't change afterwards.

        - `type: "responded" or "window_ended" or "ended_by_anthropic"`

          `responded` means that Anthropic recorded a response. `window_ended` means that the time to respond ended with no response. `ended_by_anthropic` means that Anthropic ended the case before that time was over. New values can appear, so accept a value that you don't know.

          - `"responded"`

          - `"window_ended"`

          - `"ended_by_anthropic"`

  - `transcripts: array of BetaComplianceReviewTranscript`

    The flagged messages. There is at least one, and the list isn't paginated.

    - `item_id: string`

      The ID of the flagged message.

    - `user_profile_id: string or null`

      The ID of the user profile that the message belongs to. Null when the message belongs to none, or when the profile can no longer be looked up.

  - `updated_at: string`

    When the case last changed. It changes when Anthropic sends the case, when the case closes, and when Anthropic sends a notice about the case.

    format: date-time

  - `workspace_id: string or null`

    The ID of the workspace that sent the flagged messages (`wrkspc_...`). Null when the messages have no workspace, and it can be null for the default workspace.

  - `enforcement_action: BetaComplianceReviewEnforcementAction or null`

    **Deprecated**: Use `enforcement_actions` instead. It also lists warnings and bans.

    The case's refusal. Null when no refusal applied to the case. This field never has another type.

    - `BetaComplianceReviewRefusalAction object`

      At least one listed message ended in a refusal.

#### Example

```bash
curl https://api.anthropic.com/v1/compliance/review/cases/$CASE_ID/respond \
    -H 'Content-Type: application/json' \
    -H 'anthropic-version: 2026-10-21' \
    -H "Authorization: Bearer $ANTHROPIC_API_KEY" \
    -d '{
          "determination": "no_violation"
        }'
```

##### Response (200)

```json
{
  "id": "id",
  "created_at": "2019-12-27T18:11:19.117Z",
  "enforcement_action": {
    "type": "refusal"
  },
  "enforcement_actions": [
    {
      "type": "refusal"
    }
  ],
  "organization_id": "organization_id",
  "policy_categories": [
    "cyber"
  ],
  "status": {
    "type": "open"
  },
  "transcripts": [
    {
      "item_id": "item_id",
      "user_profile_id": "user_profile_id"
    }
  ],
  "type": "compliance_review_case",
  "updated_at": "2019-12-27T18:11:19.117Z",
  "workspace_id": "workspace_id"
}
```

#### Example (Claude Platform on AWS)

```bash
curl https://aws-external-anthropic.$AWS_REGION.api.aws/v1/compliance/review/cases/$CASE_ID/respond \
    -H 'Content-Type: application/json' \
    -H 'anthropic-version: 2026-10-21' \
    --aws-sigv4 "aws:amz:$AWS_REGION:aws-external-anthropic" \
    --user "$AWS_ACCESS_KEY_ID:$AWS_SECRET_ACCESS_KEY" \
    -H "x-amz-security-token: $AWS_SESSION_TOKEN" \
    -H "anthropic-workspace-id: $ANTHROPIC_AWS_WORKSPACE_ID" \
    -d '{
          "determination": "no_violation"
        }'
```

#### Example (Google Cloud, Anthropic managed)

```bash
curl https://claude.googleapis.com/v1/projects/$ANTHROPIC_GOOGLE_CLOUD_PROJECT/locations/global/claudeOrganization/invoke/v1/compliance/review/cases/$CASE_ID/respond \
    -H 'Content-Type: application/json' \
    -H 'anthropic-version: 2026-10-21' \
    -H "Authorization: Bearer $(gcloud auth application-default print-access-token)" \
    -d '{
          "determination": "no_violation"
        }'
```

## Review › Notices

### List Review Notices

**GET** `/v1/compliance/review/notices`

List Anthropic's notices to the organizations that the API key can reach, newest first by default. A notice is returned only if the API key can read every case in its `case_ids`.

To poll, store the largest `created_at` you have read, and send it as the at-or-after filter on `created_at`. Read every page, match results by `id`, and store the new largest value after the last page.

An Admin API key with the `read:compliance_review_cases` scope can call this endpoint.

#### Query parameters

- `case_id: optional string`

  Return only notices whose `case_ids` include this case (`rvc_...`). A case that the API key can't read returns an empty list.

- `"created_at[gt]": optional string`

  Return only notices whose `created_at` is after this time.

  format: date-time

- `"created_at[gte]": optional string`

  Return notices whose `created_at` is at or after this time. Notices slightly older than this time are also returned, so that a poll misses no notice.

  format: date-time

- `"created_at[lt]": optional string`

  Return only notices whose `created_at` is before this time.

  format: date-time

- `"created_at[lte]": optional string`

  Return only notices whose `created_at` is at or before this time.

  format: date-time

- `limit: optional number`

  Number of notices to return per page, between 1 and 100. Defaults to 20.

  format: int32

- `order: optional BetaComplianceReviewOrder`

  Sort direction, by `created_at` and then by `id`. Defaults to `desc`.

  - `"asc"`

    Oldest first.

  - `"desc"`

    Newest first.

- `page: optional string`

  Opaque cursor from a previous response's `next_page`. Leave it out to get the first page. A cursor works only with the filters and sort order of the request that returned it.

#### Headers

- `"anthropic-version": optional string`

  The version of the Claude API you want to use.

  Read more about versioning and our version history [here](https://platform.claude.com/docs/en/api/versioning?sdk=http).

- `"anthropic-beta": optional array of AnthropicBeta`

  Optional header to specify the beta version(s) you want to use.

  - `string`

  - `"computer-use-2024-10-22"`

  - `"computer-use-2025-01-24"`

  - `"output-128k-2025-02-19"`

  - `"mcp-client-2025-04-04"`

  - `"mcp-client-2025-11-20"`

  - `"dev-full-thinking-2025-05-14"`

  - `"interleaved-thinking-2025-05-14"`

  - `"code-execution-2025-05-22"`

  - `"context-1m-2025-08-07"`

  - `"context-management-2025-06-27"`

  - `"model-context-window-exceeded-2025-08-26"`

  - `"fast-mode-2026-02-01"`

  - `"output-300k-2026-03-24"`

  - `"user-profiles-2026-03-24"`

  - `"user-profiles-2026-08-18"`

  - `"user-profiles-2026-09-04"`

  - `"advisor-tool-2026-03-01"`

  - `"managed-agents-2026-04-01"`

  - `"dreaming-2026-04-21"`

  - `"thinking-token-count-2026-05-13"`

  - `"server-side-fallback-2026-06-01"`

  - `"server-side-fallback-2026-07-01"`

  - `"fallback-credit-2026-06-01"`

  - `"fallback-credit-2026-07-01"`

  - `"agent-memory-2026-07-22"`

  - `"mid-conversation-tool-changes-2026-07-01"`

  - `"compact-2026-01-12"`

  - `"computer-use-2025-11-24"`

  - `"mcp-tunnels-2026-06-22"`

  - `"structured-outputs-2025-11-13"`

  - `"task-budgets-2026-03-13"`

  - `"thinking-display-updates-2026-08-18"`

  - `"mid-conversation-output-config-2026-07-01"`

  - `"thinking-binding-controls-2026-08-01"`

  - `"mid-conversation-system-clear-at-2026-08-21"`

  - `"compact-2026-09-04"`

  - `"inline-tools-2026-09-15"`

  - `"mcp-client-2026-09-15"`

  - `"ce-plugins-2026-09-01"`

  - `"spend-limit-reads-2026-09-26"`

  - `"telemetry-destinations-2026-08-11"`

  - `"webhooks-2026-10-07"`

  - `"admin-user-sign-out-2026-10-08"`

  - `"message-threads-2026-08-12"`

  - `"analytics-usage-cost-2026-08-24"`

  - `"experimental-claude-tag-2026-10-21"`

  - `"admin-ip-allowlist-2026-10-22"`

  - `"ce-claude-code-managed-settings-2026-10-06"`

  - `"ce-connectors-2026-09-16"`

  - `"ce-project-tags-2026-10-09"`

  - `"efs-2026-10-01"`

  - `"google-managed-data-controls-2026-09-01"`

  - `"mcp-client-2026-11-21"`

  - `"platform-efs-attestation-2026-11-05"`

  - `"resumption-2026-10-08"`

  - `"thinking-display-titles-2026-12-01"`

  - `"user-profiles-billing-2026-10-01"`

#### Returns

- `data: array of BetaComplianceReviewNotice`

  The notices on this page.

  - `type: "compliance_review_notice"`

    The object type, always `compliance_review_notice`.

  - `id: string`

    The unique ID of the notice (`rvn_...`).

  - `case_ids: array of string`

    The IDs of the cases that the notice is about (`rvc_...`). Empty when the notice is about the whole organization.

  - `created_at: string`

    When Anthropic sent the notice.

    format: date-time

  - `kind: BetaComplianceReviewNoticeKind`

    What kind of notice this is.

    - `BetaComplianceReviewNoticeKindResponseRequested object`

      Anthropic asks you to respond to the cases in the notice's `case_ids`.

      - `type: "response_requested"`

    - `BetaComplianceReviewNoticeKindWarning object`

      Anthropic warns the organization. If the notice needs an answer, its `message` explains how to reply.

      - `type: "warning"`

    - `BetaComplianceReviewNoticeKindQuestion object`

      Anthropic asks the organization a question. The notice's `message` explains how to reply.

      - `type: "question"`

    - `BetaComplianceReviewNoticeKindActionTaken object`

      Anthropic took an action, such as a suspension. If the notice needs an answer, its `message` explains how to reply.

      - `type: "action_taken"`

      - `action: BetaComplianceReviewNoticeAction`

        The action that Anthropic took.

        - `BetaComplianceReviewWarningLetterAction object`

          Anthropic emailed the organization a warning.

          - `type: "warning_letter"`

        - `BetaComplianceReviewOrganizationBannedAction object`

          Anthropic suspended the whole organization.

          - `type: "organization_banned"`

        - `BetaComplianceReviewOtherAction object`

          Only the notice's `message` names the action.

          - `type: "other"`

  - `message: string`

    The text of the notice.

  - `organization_id: string`

    The UUID of the organization that the notice is for.

  - `respond_by: string or null`

    The time by which Anthropic asks for an answer. Null when there is no deadline. Missing it changes nothing on a case, and the time to respond to a case can end before it.

    format: date-time

- `next_page: string or null`

  Cursor for the next page. Null on the last page.

#### Example

```bash
curl https://api.anthropic.com/v1/compliance/review/notices \
    -H 'anthropic-version: 2026-10-21' \
    -H "Authorization: Bearer $ANTHROPIC_API_KEY"
```

##### Response (200)

```json
{
  "data": [
    {
      "id": "id",
      "case_ids": [
        "string"
      ],
      "created_at": "2019-12-27T18:11:19.117Z",
      "kind": {
        "type": "response_requested"
      },
      "message": "message",
      "organization_id": "organization_id",
      "respond_by": "2019-12-27T18:11:19.117Z",
      "type": "compliance_review_notice"
    }
  ],
  "next_page": "next_page"
}
```

#### Example (Claude Platform on AWS)

```bash
curl https://aws-external-anthropic.$AWS_REGION.api.aws/v1/compliance/review/notices \
    -H 'anthropic-version: 2026-10-21' \
    --aws-sigv4 "aws:amz:$AWS_REGION:aws-external-anthropic" \
    --user "$AWS_ACCESS_KEY_ID:$AWS_SECRET_ACCESS_KEY" \
    -H "x-amz-security-token: $AWS_SESSION_TOKEN" \
    -H "anthropic-workspace-id: $ANTHROPIC_AWS_WORKSPACE_ID"
```

#### Example (Google Cloud, Anthropic managed)

```bash
curl https://claude.googleapis.com/v1/projects/$ANTHROPIC_GOOGLE_CLOUD_PROJECT/locations/global/claudeOrganization/invoke/v1/compliance/review/notices \
    -H 'anthropic-version: 2026-10-21' \
    -H "Authorization: Bearer $(gcloud auth application-default print-access-token)"
```

### Get Review Notice

**GET** `/v1/compliance/review/notices/{notice_id}`

Read one review notice.

A notice that the API key can't list returns the same 404 as a notice that doesn't exist.

An Admin API key with the `read:compliance_review_cases` scope can call this endpoint.

#### Path parameters

- `notice_id: string`

  The ID of the notice (`rvn_...`).

#### Headers

- `"anthropic-version": optional string`

  The version of the Claude API you want to use.

  Read more about versioning and our version history [here](https://platform.claude.com/docs/en/api/versioning?sdk=http).

- `"anthropic-beta": optional array of AnthropicBeta`

  Optional header to specify the beta version(s) you want to use.

  - `string`

  - `"computer-use-2024-10-22"`

  - `"computer-use-2025-01-24"`

  - `"output-128k-2025-02-19"`

  - `"mcp-client-2025-04-04"`

  - `"mcp-client-2025-11-20"`

  - `"dev-full-thinking-2025-05-14"`

  - `"interleaved-thinking-2025-05-14"`

  - `"code-execution-2025-05-22"`

  - `"context-1m-2025-08-07"`

  - `"context-management-2025-06-27"`

  - `"model-context-window-exceeded-2025-08-26"`

  - `"fast-mode-2026-02-01"`

  - `"output-300k-2026-03-24"`

  - `"user-profiles-2026-03-24"`

  - `"user-profiles-2026-08-18"`

  - `"user-profiles-2026-09-04"`

  - `"advisor-tool-2026-03-01"`

  - `"managed-agents-2026-04-01"`

  - `"dreaming-2026-04-21"`

  - `"thinking-token-count-2026-05-13"`

  - `"server-side-fallback-2026-06-01"`

  - `"server-side-fallback-2026-07-01"`

  - `"fallback-credit-2026-06-01"`

  - `"fallback-credit-2026-07-01"`

  - `"agent-memory-2026-07-22"`

  - `"mid-conversation-tool-changes-2026-07-01"`

  - `"compact-2026-01-12"`

  - `"computer-use-2025-11-24"`

  - `"mcp-tunnels-2026-06-22"`

  - `"structured-outputs-2025-11-13"`

  - `"task-budgets-2026-03-13"`

  - `"thinking-display-updates-2026-08-18"`

  - `"mid-conversation-output-config-2026-07-01"`

  - `"thinking-binding-controls-2026-08-01"`

  - `"mid-conversation-system-clear-at-2026-08-21"`

  - `"compact-2026-09-04"`

  - `"inline-tools-2026-09-15"`

  - `"mcp-client-2026-09-15"`

  - `"ce-plugins-2026-09-01"`

  - `"spend-limit-reads-2026-09-26"`

  - `"telemetry-destinations-2026-08-11"`

  - `"webhooks-2026-10-07"`

  - `"admin-user-sign-out-2026-10-08"`

  - `"message-threads-2026-08-12"`

  - `"analytics-usage-cost-2026-08-24"`

  - `"experimental-claude-tag-2026-10-21"`

  - `"admin-ip-allowlist-2026-10-22"`

  - `"ce-claude-code-managed-settings-2026-10-06"`

  - `"ce-connectors-2026-09-16"`

  - `"ce-project-tags-2026-10-09"`

  - `"efs-2026-10-01"`

  - `"google-managed-data-controls-2026-09-01"`

  - `"mcp-client-2026-11-21"`

  - `"platform-efs-attestation-2026-11-05"`

  - `"resumption-2026-10-08"`

  - `"thinking-display-titles-2026-12-01"`

  - `"user-profiles-billing-2026-10-01"`

#### Returns

- `BetaComplianceReviewNotice object`

  A message from Anthropic to an organization about its review cases or about the organization as a whole, such as a request to respond by a date, a warning, or a question. A notice doesn't change after Anthropic sends it.

  - `type: "compliance_review_notice"`

    The object type, always `compliance_review_notice`.

  - `id: string`

    The unique ID of the notice (`rvn_...`).

  - `case_ids: array of string`

    The IDs of the cases that the notice is about (`rvc_...`). Empty when the notice is about the whole organization.

  - `created_at: string`

    When Anthropic sent the notice.

    format: date-time

  - `kind: BetaComplianceReviewNoticeKind`

    What kind of notice this is.

    - `BetaComplianceReviewNoticeKindResponseRequested object`

      Anthropic asks you to respond to the cases in the notice's `case_ids`.

      - `type: "response_requested"`

    - `BetaComplianceReviewNoticeKindWarning object`

      Anthropic warns the organization. If the notice needs an answer, its `message` explains how to reply.

      - `type: "warning"`

    - `BetaComplianceReviewNoticeKindQuestion object`

      Anthropic asks the organization a question. The notice's `message` explains how to reply.

      - `type: "question"`

    - `BetaComplianceReviewNoticeKindActionTaken object`

      Anthropic took an action, such as a suspension. If the notice needs an answer, its `message` explains how to reply.

      - `type: "action_taken"`

      - `action: BetaComplianceReviewNoticeAction`

        The action that Anthropic took.

        - `BetaComplianceReviewWarningLetterAction object`

          Anthropic emailed the organization a warning.

          - `type: "warning_letter"`

        - `BetaComplianceReviewOrganizationBannedAction object`

          Anthropic suspended the whole organization.

          - `type: "organization_banned"`

        - `BetaComplianceReviewOtherAction object`

          Only the notice's `message` names the action.

          - `type: "other"`

  - `message: string`

    The text of the notice.

  - `organization_id: string`

    The UUID of the organization that the notice is for.

  - `respond_by: string or null`

    The time by which Anthropic asks for an answer. Null when there is no deadline. Missing it changes nothing on a case, and the time to respond to a case can end before it.

    format: date-time

#### Example

```bash
curl https://api.anthropic.com/v1/compliance/review/notices/$NOTICE_ID \
    -H 'anthropic-version: 2026-10-21' \
    -H "Authorization: Bearer $ANTHROPIC_API_KEY"
```

##### Response (200)

```json
{
  "id": "id",
  "case_ids": [
    "string"
  ],
  "created_at": "2019-12-27T18:11:19.117Z",
  "kind": {
    "type": "response_requested"
  },
  "message": "message",
  "organization_id": "organization_id",
  "respond_by": "2019-12-27T18:11:19.117Z",
  "type": "compliance_review_notice"
}
```

## Review › Items

### Get Review Item

**GET** `/v1/compliance/review/items/{item_id}`

Get a message that Anthropic flagged for your organization to review, including its request and response. If the message was recorded with a user profile, send the profile's ID in the `anthropic-user-profile-id` header.

In a Claude Console organization, use an OAuth token with the `flagged_messages:read` scope. The token's user or service account must have the Admin role.

A Compliance Access Key needs the `read:compliance_review_items` scope. A key of a parent organization, or of an organization under one, can use `read:compliance_user_data` or `read:org_audit` instead.

A 404 means the message doesn't exist, isn't flagged or can't be read with your credential. Flagged messages may also return a 404 if they're outside your credential's organization or belong to your end customer's user profile or Workspace.

A 400 may include one of these codes in `error.details.error_code`:

- `cmek_key_disabled`, `storage_bucket_unreadable` or `customer_storage_refusal_unattributed` means access to your encryption key or storage bucket was refused.
- `api_key_not_restricted_to_organization` means your API key covers all organizations under a parent that has the Compliance API turned off. Create a new key in the organization where your current key was created, which has the Compliance API on. Choose "Only this organization" if you see that option.

#### Path parameters

- `item_id: string`

  The ID of the item. For a message, its ID as the client received it or as a review case lists it, such as `msg_...`.

#### Headers

- `"anthropic-version": optional string`

  The version of the Claude API you want to use.

  Read more about versioning and our version history [here](https://platform.claude.com/docs/en/api/versioning?sdk=http).

- `"anthropic-beta": optional array of AnthropicBeta`

  Optional header to specify the beta version(s) you want to use.

  - `string`

  - `"computer-use-2024-10-22"`

  - `"computer-use-2025-01-24"`

  - `"output-128k-2025-02-19"`

  - `"mcp-client-2025-04-04"`

  - `"mcp-client-2025-11-20"`

  - `"dev-full-thinking-2025-05-14"`

  - `"interleaved-thinking-2025-05-14"`

  - `"code-execution-2025-05-22"`

  - `"context-1m-2025-08-07"`

  - `"context-management-2025-06-27"`

  - `"model-context-window-exceeded-2025-08-26"`

  - `"fast-mode-2026-02-01"`

  - `"output-300k-2026-03-24"`

  - `"user-profiles-2026-03-24"`

  - `"user-profiles-2026-08-18"`

  - `"user-profiles-2026-09-04"`

  - `"advisor-tool-2026-03-01"`

  - `"managed-agents-2026-04-01"`

  - `"dreaming-2026-04-21"`

  - `"thinking-token-count-2026-05-13"`

  - `"server-side-fallback-2026-06-01"`

  - `"server-side-fallback-2026-07-01"`

  - `"fallback-credit-2026-06-01"`

  - `"fallback-credit-2026-07-01"`

  - `"agent-memory-2026-07-22"`

  - `"mid-conversation-tool-changes-2026-07-01"`

  - `"compact-2026-01-12"`

  - `"computer-use-2025-11-24"`

  - `"mcp-tunnels-2026-06-22"`

  - `"structured-outputs-2025-11-13"`

  - `"task-budgets-2026-03-13"`

  - `"thinking-display-updates-2026-08-18"`

  - `"mid-conversation-output-config-2026-07-01"`

  - `"thinking-binding-controls-2026-08-01"`

  - `"mid-conversation-system-clear-at-2026-08-21"`

  - `"compact-2026-09-04"`

  - `"inline-tools-2026-09-15"`

  - `"mcp-client-2026-09-15"`

  - `"ce-plugins-2026-09-01"`

  - `"spend-limit-reads-2026-09-26"`

  - `"telemetry-destinations-2026-08-11"`

  - `"webhooks-2026-10-07"`

  - `"admin-user-sign-out-2026-10-08"`

  - `"message-threads-2026-08-12"`

  - `"analytics-usage-cost-2026-08-24"`

  - `"experimental-claude-tag-2026-10-21"`

  - `"admin-ip-allowlist-2026-10-22"`

  - `"ce-claude-code-managed-settings-2026-10-06"`

  - `"ce-connectors-2026-09-16"`

  - `"ce-project-tags-2026-10-09"`

  - `"efs-2026-10-01"`

  - `"google-managed-data-controls-2026-09-01"`

  - `"mcp-client-2026-11-21"`

  - `"platform-efs-attestation-2026-11-05"`

  - `"resumption-2026-10-08"`

  - `"thinking-display-titles-2026-12-01"`

  - `"user-profiles-billing-2026-10-01"`

- `"anthropic-user-profile-id": optional string`

  The ID of the user profile that the message was recorded with (`uprof_...`). Send it for a message recorded with a user profile, and leave it out for a message recorded with none.

#### Returns

- `BetaComplianceReviewItem object`

  One stored item that the organization it belongs to can read for review.

  - `type: "compliance_review_item"`

    The object type, always `compliance_review_item`.

  - `actor: BetaComplianceReviewActor or null`

    For a message, who it is attributed to. Null when no sender was recorded. New types can appear, so accept a type that you don't know.

    - `BetaComplianceReviewUserActor object`

      A user: the signed-in user who sent the message, the user that the sending API key is linked to, or the creator of a key in a Claude Code Workspace.

      - `type: "user_actor"`

      - `email_address: string or null`

        The user's email address. Set only for a current member of an organization that the API key can read.

      - `user_id: string`

        The ID of the user (`user_...`).

    - `BetaComplianceReviewAPIActor object`

      An API key, when the message is attributed to no user or service account.

      - `type: "api_actor"`

      - `api_key_id: string`

        The ID of the API key (`apikey_...`).

    - `BetaComplianceReviewServiceAccountActor object`

      A service account.

      - `type: "service_account_actor"`

      - `service_account_id: string`

        The ID of the service account (`svac_...`).

    - `BetaComplianceReviewFederatedActor object`

      The cloud identity that sent the message through Claude Models on Google Cloud (Anthropic managed) or Claude Platform on AWS.

      - `type: "federated_actor"`

      - `provider: BetaComplianceReviewFederatedActorProvider`

        The cloud account that the identity called from. New types can appear, so accept a type that you don't know.

        - `BetaComplianceReviewAWSProvider object`

          An AWS account.

          - `type: "aws"`

          - `account_id: string`

            The ID of the AWS account.

          - `signed_principal: string`

            The ARN of the caller's IAM principal, which AWS signed.

        - `BetaComplianceReviewGCPProvider object`

          A Google Cloud project.

          - `type: "gcp"`

          - `project_number: string`

            The number of the Google Cloud project.

      - `subject: string`

        The identity, as its cloud names it. On AWS, the ARN of the caller's session, or of its IAM principal when there is none. The last part of a role session's ARN is the session name, which the caller may have chosen. AWS signed `provider.signed_principal`.

  - `content_expires_at: string`

    Read the item, and save any copy you need, by this time. The item can stop being readable sooner.

    format: date-time

  - `created_at: string`

    For a message, when Anthropic received the call.

    format: date-time

  - `details: BetaComplianceReviewItemDetails`

    What is particular to this kind of item. New types can appear, so accept a type that you don't know.

    - `BetaComplianceReviewMessageDetails object`

      A message sent to Claude.

      - `type: "message"`

      - `content: BetaComplianceReviewMessageContent or null`

        The stored request and response. Null when `content_unavailable_reason` is set. New types can appear, so accept a type that you don't know.

        - `BetaComplianceReviewCreateMessageContent object`

          A request to create a message, and its response.

          - `type: "create_message"`

          - `request: map[unknown]`

            The `POST /v1/messages` request body, without thinking blocks or unpublished fields. For a user's message from an Anthropic app, such as Claude Code, `system` is a placeholder.

          - `response: BetaMessage or null`

            The model's `Message`, without thinking blocks or unpublished fields. Null when no response was stored, for example because the client disconnected.

            - `type: "message"`

              Object type.

              For Messages, this is always `"message"`.

              default: message

            - `id: string`

              Unique object identifier.

              The format and length of IDs may change over time.

            - `container: BetaContainer or null`

              Information about the container used in this request.

              This will be non-null if a container tool (e.g. code execution) was used.

              - `id: string`

                Identifier for the container used in this request

              - `expires_at: string`

                The time at which the container will expire.

                format: date-time

              - `skills: array of BetaContainerSkill or null`

                Skills loaded in the container

                - `type: "anthropic" or "custom"`

                  Type of skill - either 'anthropic' (built-in) or 'custom' (user-defined)

                  - `"anthropic"`

                  - `"custom"`

                - `skill_id: string`

                  Skill ID

                  minLength: 1, maxLength: 64

                - `version: string`

                  The resolved version: a skill version ID for custom skills.

                  minLength: 1, maxLength: 64

            - `content: array of BetaContentBlock`

              Content generated by the model.

              This is an array of content blocks, each of which has a `type` that determines its shape.

              Example:

              ```json
              [{"type": "text", "text": "Hi, I'm Claude."}]
              ```

              If the request input `messages` ended with an `assistant` turn, then the response `content` will continue directly from that last turn. You can use this to constrain the model's output.

              For example, if the input `messages` were:

              ```json
              [
                {"role": "user", "content": "What's the Greek name for Sun? (A) Sol (B) Helios (C) Sun"},
                {"role": "assistant", "content": "The best answer is ("}
              ]
              ```

              Then the response `content` might be:

              ```json
              [{"type": "text", "text": "B)"}]
              ```

              - `BetaTextBlock object`

                - `type: "text"`

                  default: text

                - `citations: array of BetaTextCitation or null`

                  Citations supporting the text block.

                  The type of citation returned will depend on the type of document being cited. Citing a PDF results in `page_location`, plain text results in `char_location`, and content document results in `content_block_location`.

                  - `BetaCitationCharLocation object`

                    - `type: "char_location"`

                      default: char_location

                    - `cited_text: string`

                    - `document_index: number`

                      minimum: 0

                    - `document_title: string or null`

                    - `end_char_index: number`

                    - `file_id: string or null`

                    - `start_char_index: number`

                      minimum: 0

                  - `BetaCitationPageLocation object`

                    - `type: "page_location"`

                      default: page_location

                    - `cited_text: string`

                    - `document_index: number`

                      minimum: 0

                    - `document_title: string or null`

                    - `end_page_number: number`

                    - `file_id: string or null`

                    - `start_page_number: number`

                      minimum: 1

                  - `BetaCitationContentBlockLocation object`

                    - `type: "content_block_location"`

                      default: content_block_location

                    - `cited_text: string`

                      The full text of the cited block range, concatenated.

                      Always equals the contents of `content[start_block_index:end_block_index]` joined together. The text block is the minimal citable unit; this field is never a substring of a single block. Not counted toward output tokens, and not counted toward input tokens when sent back in subsequent turns.

                    - `document_index: number`

                      minimum: 0

                    - `document_title: string or null`

                    - `end_block_index: number`

                      Exclusive 0-based end index of the cited block range in the source's `content` array.

                      Always greater than `start_block_index`; a single-block citation has `end_block_index = start_block_index + 1`.

                    - `file_id: string or null`

                    - `start_block_index: number`

                      0-based index of the first cited block in the source's `content` array.

                      minimum: 0

                  - `BetaCitationsWebSearchResultLocation object`

                    - `type: "web_search_result_location"`

                      default: web_search_result_location

                    - `cited_text: string`

                    - `encrypted_index: string`

                    - `title: string or null`

                      maxLength: 512

                    - `url: string`

                  - `BetaCitationSearchResultLocation object`

                    - `type: "search_result_location"`

                      default: search_result_location

                    - `cited_text: string`

                      The full text of the cited block range, concatenated.

                      Always equals the contents of `content[start_block_index:end_block_index]` joined together. The text block is the minimal citable unit; this field is never a substring of a single block. Not counted toward output tokens, and not counted toward input tokens when sent back in subsequent turns.

                    - `end_block_index: number`

                      Exclusive 0-based end index of the cited block range in the source's `content` array.

                      Always greater than `start_block_index`; a single-block citation has `end_block_index = start_block_index + 1`.

                    - `search_result_index: number`

                      0-based index of the cited search result among all `search_result` content blocks in the request, in the order they appear across messages and tool results.

                      Counted separately from `document_index`; server-side web search results are not included in this count.

                      minimum: 0

                    - `source: string`

                    - `start_block_index: number`

                      0-based index of the first cited block in the source's `content` array.

                      minimum: 0

                    - `title: string or null`

                - `text: string`

              - `BetaThinkingBlock object`

                - `type: "thinking"`

                  default: thinking

                - `signature: string`

                  A value used to verify that this thinking block was generated by Claude when it is passed back to the API.

                  This is an opaque field and should not be interpreted or parsed. When passing thinking blocks back to the API (required when using tools with extended thinking), pass them back exactly as received, with this field intact.

                  See [extended thinking](https://platform.claude.com/docs/en/build-with-claude/extended-thinking?sdk=http) for details.

                - `thinking: string`

                  The text of Claude's thinking process for this block.

              - `BetaRedactedThinkingBlock object`

                - `type: "redacted_thinking"`

                  default: redacted_thinking

                - `data: string`

                  The contents of this redacted thinking block, returned when portions of the model's thinking were safety-redacted. This field is opaque and encrypted, with no readable content.

                  Pass `redacted_thinking` blocks back to the API unchanged when continuing a multi-turn conversation.

                  See [extended thinking](https://platform.claude.com/docs/en/build-with-claude/extended-thinking?sdk=http#redacted-thinking-blocks) for details.

              - `BetaToolUseBlock object`

                - `type: "tool_use"`

                  default: tool_use

                - `id: string`

                  pattern: ^[a-zA-Z0-9_-]+$

                - `input: map[unknown]`

                - `name: string`

                  minLength: 1

                - `caller: optional BetaDirectCaller or BetaServerToolCaller or BetaServerToolCaller20260120`

                  - `BetaDirectCaller object`

                    Tool invocation directly from the model.

                    - `type: "direct"`

                  - `BetaServerToolCaller object`

                    Tool invocation generated by a server-side tool.

                    - `type: "code_execution_20250825"`

                    - `tool_id: string`

                      pattern: ^srvtoolu_[a-zA-Z0-9_]+$

                  - `BetaServerToolCaller20260120 object`

                    - `type: "code_execution_20260120"`

                    - `tool_id: string`

                      pattern: ^srvtoolu_[a-zA-Z0-9_]+$

                - `toolset_name: optional string or null`

                  For a toolset member tool_use, the toolset family.

                  minLength: 1, maxLength: 64, pattern: ^[a-zA-Z0-9_-]+$

              - `BetaServerToolUseBlock object`

                - `type: "server_tool_use"`

                  default: server_tool_use

                - `id: string`

                  pattern: ^srvtoolu_[a-zA-Z0-9_]+$

                - `input: map[unknown]`

                - `name: "advisor" or "web_search" or "web_fetch" or 5 more`

                  - `"advisor"`

                  - `"web_search"`

                  - `"web_fetch"`

                  - `"code_execution"`

                  - `"bash_code_execution"`

                  - `"text_editor_code_execution"`

                  - `"tool_search_tool_regex"`

                  - `"tool_search_tool_bm25"`

                - `caller: optional BetaDirectCaller or BetaServerToolCaller or BetaServerToolCaller20260120`

                  - `BetaDirectCaller object`

                    Tool invocation directly from the model.

                  - `BetaServerToolCaller object`

                    Tool invocation generated by a server-side tool.

                  - `BetaServerToolCaller20260120 object`

              - `BetaWebSearchToolResultBlock object`

                - `type: "web_search_tool_result"`

                  default: web_search_tool_result

                - `content: BetaWebSearchToolResultBlockContent`

                  - `BetaWebSearchToolResultErrorObject object`

                    - `type: "web_search_tool_result_error"`

                      default: web_search_tool_result_error

                    - `error_code: BetaWebSearchToolResultErrorCode`

                      - `"invalid_tool_input"`

                      - `"unavailable"`

                      - `"max_uses_exceeded"`

                      - `"too_many_requests"`

                      - `"query_too_long"`

                      - `"request_too_large"`

                  - `array of BetaWebSearchResultBlock`

                    - `type: "web_search_result"`

                      default: web_search_result

                    - `encrypted_content: string`

                    - `page_age: string or null`

                    - `title: string`

                    - `url: string`

                - `tool_use_id: string`

                  pattern: ^srvtoolu_[a-zA-Z0-9_]+$

                - `caller: optional BetaDirectCaller or BetaServerToolCaller or BetaServerToolCaller20260120`

                  - `BetaDirectCaller object`

                    Tool invocation directly from the model.

                  - `BetaServerToolCaller object`

                    Tool invocation generated by a server-side tool.

                  - `BetaServerToolCaller20260120 object`

              - `BetaWebFetchToolResultBlock object`

                - `type: "web_fetch_tool_result"`

                  default: web_fetch_tool_result

                - `content: BetaWebFetchToolResultErrorBlock or BetaWebFetchBlock`

                  - `BetaWebFetchToolResultErrorBlock object`

                    - `type: "web_fetch_tool_result_error"`

                      default: web_fetch_tool_result_error

                    - `error_code: BetaWebFetchToolResultErrorCode`

                      - `"invalid_tool_input"`

                      - `"url_too_long"`

                      - `"url_not_allowed"`

                      - `"url_not_in_prior_context"`

                      - `"url_not_accessible"`

                      - `"unsupported_content_type"`

                      - `"too_many_requests"`

                      - `"max_uses_exceeded"`

                      - `"unavailable"`

                      - `"content_too_large"`

                  - `BetaWebFetchBlock object`

                    - `type: "web_fetch_result"`

                      default: web_fetch_result

                    - `content: BetaDocumentBlock`

                      - `type: "document"`

                        default: document

                      - `citations: BetaCitationConfig or null`

                        Citation configuration for the document

                        - `enabled: boolean`

                          default: false

                      - `source: BetaBase64PDFSource or BetaPlainTextSource`

                        - `BetaBase64PDFSource object`

                          - `type: "base64"`

                          - `data: string`

                            format: byte

                          - `media_type: "application/pdf"`

                        - `BetaPlainTextSource object`

                          - `type: "text"`

                          - `data: string`

                          - `media_type: "text/plain"`

                      - `title: string or null`

                        The title of the document

                    - `retrieved_at: string or null`

                      ISO 8601 timestamp when the content was retrieved

                    - `url: string`

                      Fetched content URL

                - `tool_use_id: string`

                  pattern: ^srvtoolu_[a-zA-Z0-9_]+$

                - `caller: optional BetaDirectCaller or BetaServerToolCaller or BetaServerToolCaller20260120`

                  - `BetaDirectCaller object`

                    Tool invocation directly from the model.

                  - `BetaServerToolCaller object`

                    Tool invocation generated by a server-side tool.

                  - `BetaServerToolCaller20260120 object`

              - `BetaAdvisorToolResultBlock object`

                - `type: "advisor_tool_result"`

                  default: advisor_tool_result

                - `content: BetaAdvisorToolResultErrorObject or BetaAdvisorResultBlock or BetaAdvisorRedactedResultBlock`

                  - `BetaAdvisorToolResultErrorObject object`

                    - `type: "advisor_tool_result_error"`

                      default: advisor_tool_result_error

                    - `error_code: "max_uses_exceeded" or "prompt_too_long" or "too_many_requests" or 4 more`

                      - `"max_uses_exceeded"`

                      - `"prompt_too_long"`

                      - `"too_many_requests"`

                      - `"overloaded"`

                      - `"unavailable"`

                      - `"execution_time_exceeded"`

                      - `"model_not_found"`

                  - `BetaAdvisorResultBlock object`

                    - `type: "advisor_result"`

                      default: advisor_result

                    - `stop_reason: string or null`

                      The advisor sub-inference's stop reason (same values as the top-level message `stop_reason`). `max_tokens` indicates the advisor's output was truncated at the tool's `max_tokens` value or the advisor model's policy cap.

                    - `text: string`

                  - `BetaAdvisorRedactedResultBlock object`

                    - `type: "advisor_redacted_result"`

                      default: advisor_redacted_result

                    - `encrypted_content: string`

                      Opaque blob containing the advisor's output. Round-trip verbatim; do not inspect or modify.

                    - `stop_reason: string or null`

                      The advisor sub-inference's stop reason (same values as the top-level message `stop_reason`).

                - `tool_use_id: string`

                  pattern: ^srvtoolu_[a-zA-Z0-9_]+$

              - `BetaCodeExecutionToolResultBlock object`

                - `type: "code_execution_tool_result"`

                  default: code_execution_tool_result

                - `content: BetaCodeExecutionToolResultBlockContent`

                  - `BetaCodeExecutionToolResultErrorObject object`

                    - `type: "code_execution_tool_result_error"`

                      default: code_execution_tool_result_error

                    - `error_code: BetaCodeExecutionToolResultErrorCode`

                      - `"invalid_tool_input"`

                      - `"unavailable"`

                      - `"too_many_requests"`

                      - `"execution_time_exceeded"`

                  - `BetaCodeExecutionResultBlock object`

                    - `type: "code_execution_result"`

                      default: code_execution_result

                    - `content: array of BetaCodeExecutionOutputBlock`

                      - `type: "code_execution_output"`

                        default: code_execution_output

                      - `file_id: string`

                    - `return_code: number`

                    - `stderr: string`

                    - `stdout: string`

                  - `BetaEncryptedCodeExecutionResultBlock object`

                    The output and exit code of Python code that Claude ran with the code execution tool, with standard output in encrypted form.

                    The API returns this block in place of `code_execution_result` when the code called the web search tool.

                    See the [programmatic tool calling guide](https://platform.claude.com/docs/en/agents-and-tools/tool-use/programmatic-tool-calling?sdk=http) to learn more about programmatic tool calling.

                    - `type: "encrypted_code_execution_result"`

                      default: encrypted_code_execution_result

                    - `content: array of BetaCodeExecutionOutputBlock`

                      - `type: "code_execution_output"`

                        default: code_execution_output

                      - `file_id: string`

                    - `encrypted_stdout: string`

                    - `return_code: number`

                    - `stderr: string`

                - `tool_use_id: string`

                  pattern: ^srvtoolu_[a-zA-Z0-9_]+$

              - `BetaBashCodeExecutionToolResultBlock object`

                - `type: "bash_code_execution_tool_result"`

                  default: bash_code_execution_tool_result

                - `content: BetaBashCodeExecutionToolResultErrorObject or BetaBashCodeExecutionResultBlock`

                  - `BetaBashCodeExecutionToolResultErrorObject object`

                    - `type: "bash_code_execution_tool_result_error"`

                      default: bash_code_execution_tool_result_error

                    - `error_code: "invalid_tool_input" or "unavailable" or "too_many_requests" or 2 more`

                      - `"invalid_tool_input"`

                      - `"unavailable"`

                      - `"too_many_requests"`

                      - `"execution_time_exceeded"`

                      - `"output_file_too_large"`

                  - `BetaBashCodeExecutionResultBlock object`

                    - `type: "bash_code_execution_result"`

                      default: bash_code_execution_result

                    - `content: array of BetaBashCodeExecutionOutputBlock`

                      - `type: "bash_code_execution_output"`

                        default: bash_code_execution_output

                      - `file_id: string`

                    - `return_code: number`

                    - `stderr: string`

                    - `stdout: string`

                - `tool_use_id: string`

                  pattern: ^srvtoolu_[a-zA-Z0-9_]+$

              - `BetaTextEditorCodeExecutionToolResultBlock object`

                - `type: "text_editor_code_execution_tool_result"`

                  default: text_editor_code_execution_tool_result

                - `content: BetaTextEditorCodeExecutionToolResultErrorObject or BetaTextEditorCodeExecutionViewResultBlock or BetaTextEditorCodeExecutionCreateResultBlock or BetaTextEditorCodeExecutionStrReplaceResultBlock`

                  - `BetaTextEditorCodeExecutionToolResultErrorObject object`

                    - `type: "text_editor_code_execution_tool_result_error"`

                      default: text_editor_code_execution_tool_result_error

                    - `error_code: "invalid_tool_input" or "unavailable" or "too_many_requests" or 2 more`

                      - `"invalid_tool_input"`

                      - `"unavailable"`

                      - `"too_many_requests"`

                      - `"execution_time_exceeded"`

                      - `"file_not_found"`

                    - `error_message: string or null`

                  - `BetaTextEditorCodeExecutionViewResultBlock object`

                    - `type: "text_editor_code_execution_view_result"`

                      default: text_editor_code_execution_view_result

                    - `content: string`

                    - `file_type: "text" or "image" or "pdf"`

                      - `"text"`

                      - `"image"`

                      - `"pdf"`

                    - `num_lines: number or null`

                    - `start_line: number or null`

                    - `total_lines: number or null`

                  - `BetaTextEditorCodeExecutionCreateResultBlock object`

                    - `type: "text_editor_code_execution_create_result"`

                      default: text_editor_code_execution_create_result

                    - `is_file_update: boolean`

                  - `BetaTextEditorCodeExecutionStrReplaceResultBlock object`

                    - `type: "text_editor_code_execution_str_replace_result"`

                      default: text_editor_code_execution_str_replace_result

                    - `lines: array of string or null`

                    - `new_lines: number or null`

                    - `new_start: number or null`

                    - `old_lines: number or null`

                    - `old_start: number or null`

                - `tool_use_id: string`

                  pattern: ^srvtoolu_[a-zA-Z0-9_]+$

              - `BetaToolSearchToolResultBlock object`

                - `type: "tool_search_tool_result"`

                  default: tool_search_tool_result

                - `content: BetaToolSearchToolResultErrorObject or BetaToolSearchToolSearchResultBlock`

                  - `BetaToolSearchToolResultErrorObject object`

                    - `type: "tool_search_tool_result_error"`

                      default: tool_search_tool_result_error

                    - `error_code: "invalid_tool_input" or "unavailable" or "too_many_requests" or "execution_time_exceeded"`

                      - `"invalid_tool_input"`

                      - `"unavailable"`

                      - `"too_many_requests"`

                      - `"execution_time_exceeded"`

                    - `error_message: string or null`

                  - `BetaToolSearchToolSearchResultBlock object`

                    - `type: "tool_search_tool_search_result"`

                      default: tool_search_tool_search_result

                    - `tool_references: array of BetaToolReferenceBlock`

                      - `type: "tool_reference"`

                        default: tool_reference

                      - `tool_name: string`

                        minLength: 1, maxLength: 256, pattern: ^[a-zA-Z0-9_-]{1,256}$

                - `tool_use_id: string`

                  pattern: ^srvtoolu_[a-zA-Z0-9_]+$

              - `BetaMCPToolUseBlock object`

                - `type: "mcp_tool_use"`

                  default: mcp_tool_use

                - `id: string`

                  pattern: ^[a-zA-Z0-9_-]+$

                - `input: map[unknown]`

                - `name: string`

                  The name of the MCP tool

                - `server_name: string`

                  The name of the MCP server

              - `BetaMCPToolResultBlock object`

                - `type: "mcp_tool_result"`

                  default: mcp_tool_result

                - `content: string or array of BetaMCPToolResultContent`

                  - `string`

                  - `BetaMCPToolResultBlockContent = array of BetaMCPToolResultContent`

                    - `BetaTextBlock object`

                    - `BetaMCPToolResultImageBlock object`

                      An image that an MCP tool returned. A `text` block takes the place of an image that is left out.

                      - `type: "image"`

                        default: image

                      - `source: BetaBase64ImageSource`

                        The image's media type and base64 data.

                        - `BetaBase64ImageSource object`

                          - `type: "base64"`

                          - `data: string`

                            format: byte

                          - `media_type: "image/jpeg" or "image/png" or "image/gif" or "image/webp"`

                            - `"image/jpeg"`

                            - `"image/png"`

                            - `"image/gif"`

                            - `"image/webp"`

                - `is_error: boolean`

                  default: false

                - `tool_use_id: string`

                  pattern: ^[a-zA-Z0-9_-]+$

              - `BetaContainerUploadBlock object`

                Response model for a file uploaded to the container.

                - `type: "container_upload"`

                  default: container_upload

                - `file_id: string`

              - `BetaCompactionBlock object`

                A summary that stands in for the messages it summarizes.

                A block that carries a `signature` (the compact-2026-09-04 beta) never has
                null content. A block without a `signature` has null content when no
                summary was produced. A block with null content can be sent back as
                returned, and the server ignores it.

                - `type: "compaction"`

                  default: compaction

                - `content: string or null`

                  The summary text, or null when no summary was produced. Never null on a block that carries a `signature`.

                - `encrypted_content: string or null`

                  Opaque metadata from prior compaction, to be round-tripped verbatim

                - `signature: optional string or null`

                  Signature over the summary, to be sent back with the block verbatim

                - `tool_changes: optional array of BetaResponseToolAdditionBlock or BetaResponseToolRemovalBlock or null`

                  Under compact-2026-09-04, the `tool_addition` and `tool_removal` blocks that take the request's `tools` to the tool set in effect when the summarized messages end. Absent, never `[]`, when those messages held no tool block or the server did not record the changes. The request's `tools` then apply after the summary, and a caller that still needs the changes sends them itself in a `role: "system"` message after the block. Send the block back unchanged. `null` and `[]` sent back mean absent.

                  - `BetaResponseToolAdditionBlock object`

                    An entry of a `compaction` block's `tool_changes`: a tool the
                    compacted range made available, as a reference to a `tools` entry or
                    MCP toolset, or as the tool definition in effect at the end of the
                    range, by value. Send it back unchanged.

                    - `type: "tool_addition"`

                      default: tool_addition

                    - `tool: BetaResponseToolChangeToolReference or BetaResponseToolChangeMCPToolReference or BetaResponseToolChangeMCPToolsetReference or BetaToolChangeToolDefinition`

                      The tool made available: a reference to a `tools` entry or MCP toolset, or a `tool_definition` carrying the definition by value.

                      - `BetaResponseToolChangeToolReference object`

                        Reference to a single tool, by the name the model uses to call it, as
                        a `compaction` block's `tool_changes` entry reports it: a tool
                        declared in `tools` or defined by an earlier `tool_addition` block.
                        Send it back unchanged with the block.

                        - `type: "tool_reference"`

                          default: tool_reference

                        - `name: string`

                      - `BetaResponseToolChangeMCPToolReference object`

                        Reference to a single MCP tool, by its server and its name on that
                        server, as a `compaction` block's `tool_changes` entry reports it.
                        Send it back unchanged with the block.

                        - `type: "mcp_tool_reference"`

                          default: mcp_tool_reference

                        - `name: string`

                        - `server_name: string`

                      - `BetaResponseToolChangeMCPToolsetReference object`

                        Reference to every tool in the named MCP server's toolset, as a
                        `compaction` block's `tool_changes` entry reports it. Send it back
                        unchanged with the block.

                        - `type: "mcp_toolset_reference"`

                          default: mcp_toolset_reference

                        - `server_name: string`

                      - `BetaToolChangeToolDefinition object`

                        A tool defined by value, as a `compaction` block's `tool_changes` entry
                        reports it: `definition` is the tool's definition as it was sent, in the
                        form of a `tools` entry, without `cache_control`. Send it back unchanged
                        with the block.

                        - `type: "tool_definition"`

                          default: tool_definition

                        - `definition: BetaResponseToolUnion`

                          - `BetaResponseTool object`

                            A custom tool definition, as sent.

                            - `type: optional "custom" or null`

                            - `input_schema: BetaResponseToolInputSchema`

                              [JSON schema](https://json-schema.org/draft/2020-12) for this tool's input.

                              This defines the shape of the `input` that your tool accepts and that the model will produce.

                              - `type: "object"`

                              - `properties: optional map[unknown] or null`

                              - `required: optional array of string or null`

                            - `name: string`

                              Name of the tool.

                              This is how the tool will be called by the model and in `tool_use` blocks.

                              minLength: 1, maxLength: 128, pattern: ^[a-zA-Z0-9_-]{1,128}$

                            - `allowed_callers: optional array of "direct" or "code_execution_20250825" or "code_execution_20260120" or "code_execution_20260521"`

                              - `"direct"`

                              - `"code_execution_20250825"`

                              - `"code_execution_20260120"`

                              - `"code_execution_20260521"`

                            - `defer_loading: optional boolean`

                              If true, tool will not be included in initial system prompt. Only loaded when returned via tool_reference from tool search.

                            - `description: optional string`

                              Description of what this tool does.

                              Tool descriptions should be as detailed as possible. The more information that the model has about what the tool is and how to use it, the better it will perform. You can use natural language descriptions to reinforce important aspects of the tool input JSON schema.

                            - `eager_input_streaming: optional boolean or null`

                              Enable eager input streaming for this tool. When true, tool input parameters will be streamed incrementally as they are generated, and types will be inferred on-the-fly rather than buffering the full JSON output. When false, streaming is disabled for this tool even if the fine-grained-tool-streaming beta is active. When null (default), uses the default behavior based on beta headers.

                            - `input_examples: optional array of map[unknown]`

                            - `strict: optional boolean`

                              When true, guarantees schema validation on tool names and inputs

                          - `BetaToolBash20241022 object`

                            - `type: "bash_20241022"`

                            - `name: "bash"`

                              Name of the tool.

                              This is how the tool will be called by the model and in `tool_use` blocks.

                            - `allowed_callers: optional array of "direct" or "code_execution_20250825" or "code_execution_20260120" or "code_execution_20260521"`

                              - `"direct"`

                              - `"code_execution_20250825"`

                              - `"code_execution_20260120"`

                              - `"code_execution_20260521"`

                            - `cache_control: optional BetaCacheControlEphemeral or null`

                              Create a cache control breakpoint at this content block.

                              - `type: "ephemeral"`

                              - `ttl: optional "5m" or "1h"`

                                The time-to-live for the cache control breakpoint.

                                This may be one the following values:

                                - `5m`: 5 minutes
                                - `1h`: 1 hour

                                Defaults to `5m`. See [prompt caching pricing](https://platform.claude.com/docs/en/build-with-claude/prompt-caching?sdk=http) for details.

                                - `"5m"`

                                - `"1h"`

                            - `defer_loading: optional boolean`

                              If true, tool will not be included in initial system prompt. Only loaded when returned via tool_reference from tool search.

                            - `input_examples: optional array of map[unknown]`

                            - `strict: optional boolean`

                              When true, guarantees schema validation on tool names and inputs

                          - `BetaToolBash20250124 object`

                            - `type: "bash_20250124"`

                            - `name: "bash"`

                              Name of the tool.

                              This is how the tool will be called by the model and in `tool_use` blocks.

                            - `allowed_callers: optional array of "direct" or "code_execution_20250825" or "code_execution_20260120" or "code_execution_20260521"`

                              - `"direct"`

                              - `"code_execution_20250825"`

                              - `"code_execution_20260120"`

                              - `"code_execution_20260521"`

                            - `cache_control: optional BetaCacheControlEphemeral or null`

                              Create a cache control breakpoint at this content block.

                            - `defer_loading: optional boolean`

                              If true, tool will not be included in initial system prompt. Only loaded when returned via tool_reference from tool search.

                            - `input_examples: optional array of map[unknown]`

                            - `strict: optional boolean`

                              When true, guarantees schema validation on tool names and inputs

                          - `BetaCodeExecutionTool20250522 object`

                            - `type: "code_execution_20250522"`

                            - `name: "code_execution"`

                              Name of the tool.

                              This is how the tool will be called by the model and in `tool_use` blocks.

                            - `allowed_callers: optional array of "direct" or "code_execution_20250825" or "code_execution_20260120" or "code_execution_20260521"`

                              - `"direct"`

                              - `"code_execution_20250825"`

                              - `"code_execution_20260120"`

                              - `"code_execution_20260521"`

                            - `cache_control: optional BetaCacheControlEphemeral or null`

                              Create a cache control breakpoint at this content block.

                            - `defer_loading: optional boolean`

                              If true, tool will not be included in initial system prompt. Only loaded when returned via tool_reference from tool search.

                            - `strict: optional boolean`

                              When true, guarantees schema validation on tool names and inputs

                          - `BetaCodeExecutionTool20250825 object`

                            - `type: "code_execution_20250825"`

                            - `name: "code_execution"`

                              Name of the tool.

                              This is how the tool will be called by the model and in `tool_use` blocks.

                            - `allowed_callers: optional array of "direct" or "code_execution_20250825" or "code_execution_20260120" or "code_execution_20260521"`

                              - `"direct"`

                              - `"code_execution_20250825"`

                              - `"code_execution_20260120"`

                              - `"code_execution_20260521"`

                            - `cache_control: optional BetaCacheControlEphemeral or null`

                              Create a cache control breakpoint at this content block.

                            - `defer_loading: optional boolean`

                              If true, tool will not be included in initial system prompt. Only loaded when returned via tool_reference from tool search.

                            - `strict: optional boolean`

                              When true, guarantees schema validation on tool names and inputs

                          - `BetaCodeExecutionTool20260120 object`

                            A `tools` entry for the code execution tool, version `code_execution_20260120`. It adds REPL state persistence to version `code_execution_20250825`.

                            REPL state persistence applies with programmatic tool calling. With it, the Python interpreter state, such as variable bindings, persists across requests that reuse the container.

                            See the [code execution tool guide](https://platform.claude.com/docs/en/agents-and-tools/tool-use/code-execution-tool?sdk=http#tool-versions) to learn what each tool version adds.

                            - `type: "code_execution_20260120"`

                            - `name: "code_execution"`

                              Name of the tool.

                              This is how the tool will be called by the model and in `tool_use` blocks.

                            - `allowed_callers: optional array of "direct" or "code_execution_20250825" or "code_execution_20260120" or "code_execution_20260521"`

                              - `"direct"`

                              - `"code_execution_20250825"`

                              - `"code_execution_20260120"`

                              - `"code_execution_20260521"`

                            - `cache_control: optional BetaCacheControlEphemeral or null`

                              Create a cache control breakpoint at this content block.

                            - `defer_loading: optional boolean`

                              If true, tool will not be included in initial system prompt. Only loaded when returned via tool_reference from tool search.

                            - `strict: optional boolean`

                              When true, guarantees schema validation on tool names and inputs

                          - `BetaCodeExecutionTool20260521 object`

                            Code execution tool with REPL state persistence.

                            - `type: "code_execution_20260521"`

                            - `name: "code_execution"`

                              Name of the tool.

                              This is how the tool will be called by the model and in `tool_use` blocks.

                            - `allowed_callers: optional array of "direct" or "code_execution_20250825" or "code_execution_20260120" or "code_execution_20260521"`

                              - `"direct"`

                              - `"code_execution_20250825"`

                              - `"code_execution_20260120"`

                              - `"code_execution_20260521"`

                            - `cache_control: optional BetaCacheControlEphemeral or null`

                              Create a cache control breakpoint at this content block.

                            - `defer_loading: optional boolean`

                              If true, tool will not be included in initial system prompt. Only loaded when returned via tool_reference from tool search.

                            - `strict: optional boolean`

                              When true, guarantees schema validation on tool names and inputs

                          - `BetaBrowserToolset20260801 object`

                            The browser toolset: a single `tools[]` entry (carrying no
                            `name`) that declares the browser tool family. The model is served
                            the family's tool with any members disabled via `configs` removed
                            from its schema.

                            - `type: "browser_toolset_20260801"`

                            - `cache_control: optional BetaCacheControlEphemeral or null`

                              Create a cache control breakpoint at this content block.

                            - `configs: optional BetaBrowserToolsetConfigs or null`

                              Sparse per-member overrides, keyed by member name. Absent, null, and {} are equivalent; a member's defaults apply wherever its key is absent.

                              - `type: optional BetaBrowserTypeConfig or null`

                                `type`'s config overrides.

                                - `defer_loading: optional boolean or null`

                                  Defer loading for this member. Must resolve to the same value on every enabled member of the toolset.

                                - `enabled: optional boolean or null`

                                  Whether this member is offered to the model. Default is per member, per the toolset's documentation. A member whose enabled resolves false is withheld from the served schema.

                              - `close_tab: optional BetaBrowserCloseTabConfig or null`

                                `close_tab`'s config overrides.

                                - `defer_loading: optional boolean or null`

                                  Defer loading for this member. Must resolve to the same value on every enabled member of the toolset.

                                - `enabled: optional boolean or null`

                                  Whether this member is offered to the model. Default is per member, per the toolset's documentation. A member whose enabled resolves false is withheld from the served schema.

                              - `double_click: optional BetaBrowserDoubleClickConfig or null`

                                `double_click`'s config overrides.

                                - `defer_loading: optional boolean or null`

                                  Defer loading for this member. Must resolve to the same value on every enabled member of the toolset.

                                - `enabled: optional boolean or null`

                                  Whether this member is offered to the model. Default is per member, per the toolset's documentation. A member whose enabled resolves false is withheld from the served schema.

                              - `file_upload: optional BetaBrowserFileUploadConfig or null`

                                `file_upload`'s config overrides.

                                - `defer_loading: optional boolean or null`

                                  Defer loading for this member. Must resolve to the same value on every enabled member of the toolset.

                                - `enabled: optional boolean or null`

                                  Whether this member is offered to the model. Default is per member, per the toolset's documentation. A member whose enabled resolves false is withheld from the served schema.

                              - `find: optional BetaBrowserFindConfig or null`

                                `find`'s config overrides.

                                - `defer_loading: optional boolean or null`

                                  Defer loading for this member. Must resolve to the same value on every enabled member of the toolset.

                                - `enabled: optional boolean or null`

                                  Whether this member is offered to the model. Default is per member, per the toolset's documentation. A member whose enabled resolves false is withheld from the served schema.

                              - `form_input: optional BetaBrowserFormInputConfig or null`

                                `form_input`'s config overrides.

                                - `defer_loading: optional boolean or null`

                                  Defer loading for this member. Must resolve to the same value on every enabled member of the toolset.

                                - `enabled: optional boolean or null`

                                  Whether this member is offered to the model. Default is per member, per the toolset's documentation. A member whose enabled resolves false is withheld from the served schema.

                              - `get_page_text: optional BetaBrowserGetPageTextConfig or null`

                                `get_page_text`'s config overrides.

                                - `defer_loading: optional boolean or null`

                                  Defer loading for this member. Must resolve to the same value on every enabled member of the toolset.

                                - `enabled: optional boolean or null`

                                  Whether this member is offered to the model. Default is per member, per the toolset's documentation. A member whose enabled resolves false is withheld from the served schema.

                              - `hold_key: optional BetaBrowserHoldKeyConfig or null`

                                `hold_key`'s config overrides.

                                - `defer_loading: optional boolean or null`

                                  Defer loading for this member. Must resolve to the same value on every enabled member of the toolset.

                                - `enabled: optional boolean or null`

                                  Whether this member is offered to the model. Default is per member, per the toolset's documentation. A member whose enabled resolves false is withheld from the served schema.

                              - `hover: optional BetaBrowserHoverConfig or null`

                                `hover`'s config overrides.

                                - `defer_loading: optional boolean or null`

                                  Defer loading for this member. Must resolve to the same value on every enabled member of the toolset.

                                - `enabled: optional boolean or null`

                                  Whether this member is offered to the model. Default is per member, per the toolset's documentation. A member whose enabled resolves false is withheld from the served schema.

                              - `javascript_exec: optional BetaBrowserJavaScriptExecConfig or null`

                                `javascript_exec`'s config overrides.

                                - `defer_loading: optional boolean or null`

                                  Defer loading for this member. Must resolve to the same value on every enabled member of the toolset.

                                - `enabled: optional boolean or null`

                                  Whether this member is offered to the model. Default is per member, per the toolset's documentation. A member whose enabled resolves false is withheld from the served schema.

                              - `key: optional BetaBrowserKeyConfig or null`

                                `key`'s config overrides.

                                - `defer_loading: optional boolean or null`

                                  Defer loading for this member. Must resolve to the same value on every enabled member of the toolset.

                                - `enabled: optional boolean or null`

                                  Whether this member is offered to the model. Default is per member, per the toolset's documentation. A member whose enabled resolves false is withheld from the served schema.

                              - `left_click: optional BetaBrowserLeftClickConfig or null`

                                `left_click`'s config overrides.

                                - `defer_loading: optional boolean or null`

                                  Defer loading for this member. Must resolve to the same value on every enabled member of the toolset.

                                - `enabled: optional boolean or null`

                                  Whether this member is offered to the model. Default is per member, per the toolset's documentation. A member whose enabled resolves false is withheld from the served schema.

                              - `left_click_drag: optional BetaBrowserLeftClickDragConfig or null`

                                `left_click_drag`'s config overrides.

                                - `defer_loading: optional boolean or null`

                                  Defer loading for this member. Must resolve to the same value on every enabled member of the toolset.

                                - `enabled: optional boolean or null`

                                  Whether this member is offered to the model. Default is per member, per the toolset's documentation. A member whose enabled resolves false is withheld from the served schema.

                              - `left_mouse_down: optional BetaBrowserLeftMouseDownConfig or null`

                                `left_mouse_down`'s config overrides.

                                - `defer_loading: optional boolean or null`

                                  Defer loading for this member. Must resolve to the same value on every enabled member of the toolset.

                                - `enabled: optional boolean or null`

                                  Whether this member is offered to the model. Default is per member, per the toolset's documentation. A member whose enabled resolves false is withheld from the served schema.

                              - `left_mouse_up: optional BetaBrowserLeftMouseUpConfig or null`

                                `left_mouse_up`'s config overrides.

                                - `defer_loading: optional boolean or null`

                                  Defer loading for this member. Must resolve to the same value on every enabled member of the toolset.

                                - `enabled: optional boolean or null`

                                  Whether this member is offered to the model. Default is per member, per the toolset's documentation. A member whose enabled resolves false is withheld from the served schema.

                              - `list_tabs: optional BetaBrowserListTabsConfig or null`

                                `list_tabs`'s config overrides.

                                - `defer_loading: optional boolean or null`

                                  Defer loading for this member. Must resolve to the same value on every enabled member of the toolset.

                                - `enabled: optional boolean or null`

                                  Whether this member is offered to the model. Default is per member, per the toolset's documentation. A member whose enabled resolves false is withheld from the served schema.

                              - `middle_click: optional BetaBrowserMiddleClickConfig or null`

                                `middle_click`'s config overrides.

                                - `defer_loading: optional boolean or null`

                                  Defer loading for this member. Must resolve to the same value on every enabled member of the toolset.

                                - `enabled: optional boolean or null`

                                  Whether this member is offered to the model. Default is per member, per the toolset's documentation. A member whose enabled resolves false is withheld from the served schema.

                              - `mouse_move: optional BetaBrowserMouseMoveConfig or null`

                                `mouse_move`'s config overrides.

                                - `defer_loading: optional boolean or null`

                                  Defer loading for this member. Must resolve to the same value on every enabled member of the toolset.

                                - `enabled: optional boolean or null`

                                  Whether this member is offered to the model. Default is per member, per the toolset's documentation. A member whose enabled resolves false is withheld from the served schema.

                              - `navigate: optional BetaBrowserNavigateConfig or null`

                                `navigate`'s config overrides.

                                - `defer_loading: optional boolean or null`

                                  Defer loading for this member. Must resolve to the same value on every enabled member of the toolset.

                                - `enabled: optional boolean or null`

                                  Whether this member is offered to the model. Default is per member, per the toolset's documentation. A member whose enabled resolves false is withheld from the served schema.

                              - `new_tab: optional BetaBrowserNewTabConfig or null`

                                `new_tab`'s config overrides.

                                - `defer_loading: optional boolean or null`

                                  Defer loading for this member. Must resolve to the same value on every enabled member of the toolset.

                                - `enabled: optional boolean or null`

                                  Whether this member is offered to the model. Default is per member, per the toolset's documentation. A member whose enabled resolves false is withheld from the served schema.

                              - `read_console: optional BetaBrowserReadConsoleConfig or null`

                                `read_console`'s config overrides.

                                - `defer_loading: optional boolean or null`

                                  Defer loading for this member. Must resolve to the same value on every enabled member of the toolset.

                                - `enabled: optional boolean or null`

                                  Whether this member is offered to the model. Default is per member, per the toolset's documentation. A member whose enabled resolves false is withheld from the served schema.

                              - `read_network: optional BetaBrowserReadNetworkConfig or null`

                                `read_network`'s config overrides.

                                - `defer_loading: optional boolean or null`

                                  Defer loading for this member. Must resolve to the same value on every enabled member of the toolset.

                                - `enabled: optional boolean or null`

                                  Whether this member is offered to the model. Default is per member, per the toolset's documentation. A member whose enabled resolves false is withheld from the served schema.

                              - `read_page: optional BetaBrowserReadPageConfig or null`

                                `read_page`'s config overrides.

                                - `defer_loading: optional boolean or null`

                                  Defer loading for this member. Must resolve to the same value on every enabled member of the toolset.

                                - `enabled: optional boolean or null`

                                  Whether this member is offered to the model. Default is per member, per the toolset's documentation. A member whose enabled resolves false is withheld from the served schema.

                              - `right_click: optional BetaBrowserRightClickConfig or null`

                                `right_click`'s config overrides.

                                - `defer_loading: optional boolean or null`

                                  Defer loading for this member. Must resolve to the same value on every enabled member of the toolset.

                                - `enabled: optional boolean or null`

                                  Whether this member is offered to the model. Default is per member, per the toolset's documentation. A member whose enabled resolves false is withheld from the served schema.

                              - `screenshot: optional BetaBrowserScreenshotConfig or null`

                                `screenshot`'s config overrides.

                                - `defer_loading: optional boolean or null`

                                  Defer loading for this member. Must resolve to the same value on every enabled member of the toolset.

                                - `enabled: optional boolean or null`

                                  Whether this member is offered to the model. Default is per member, per the toolset's documentation. A member whose enabled resolves false is withheld from the served schema.

                              - `scroll: optional BetaBrowserScrollConfig or null`

                                `scroll`'s config overrides.

                                - `defer_loading: optional boolean or null`

                                  Defer loading for this member. Must resolve to the same value on every enabled member of the toolset.

                                - `enabled: optional boolean or null`

                                  Whether this member is offered to the model. Default is per member, per the toolset's documentation. A member whose enabled resolves false is withheld from the served schema.

                              - `scroll_to: optional BetaBrowserScrollToConfig or null`

                                `scroll_to`'s config overrides.

                                - `defer_loading: optional boolean or null`

                                  Defer loading for this member. Must resolve to the same value on every enabled member of the toolset.

                                - `enabled: optional boolean or null`

                                  Whether this member is offered to the model. Default is per member, per the toolset's documentation. A member whose enabled resolves false is withheld from the served schema.

                              - `switch_tab: optional BetaBrowserSwitchTabConfig or null`

                                `switch_tab`'s config overrides.

                                - `defer_loading: optional boolean or null`

                                  Defer loading for this member. Must resolve to the same value on every enabled member of the toolset.

                                - `enabled: optional boolean or null`

                                  Whether this member is offered to the model. Default is per member, per the toolset's documentation. A member whose enabled resolves false is withheld from the served schema.

                              - `triple_click: optional BetaBrowserTripleClickConfig or null`

                                `triple_click`'s config overrides.

                                - `defer_loading: optional boolean or null`

                                  Defer loading for this member. Must resolve to the same value on every enabled member of the toolset.

                                - `enabled: optional boolean or null`

                                  Whether this member is offered to the model. Default is per member, per the toolset's documentation. A member whose enabled resolves false is withheld from the served schema.

                              - `wait: optional BetaBrowserWaitConfig or null`

                                `wait`'s config overrides.

                                - `defer_loading: optional boolean or null`

                                  Defer loading for this member. Must resolve to the same value on every enabled member of the toolset.

                                - `enabled: optional boolean or null`

                                  Whether this member is offered to the model. Default is per member, per the toolset's documentation. A member whose enabled resolves false is withheld from the served schema.

                              - `zoom: optional BetaBrowserZoomConfig or null`

                                `zoom`'s config overrides.

                                - `defer_loading: optional boolean or null`

                                  Defer loading for this member. Must resolve to the same value on every enabled member of the toolset.

                                - `enabled: optional boolean or null`

                                  Whether this member is offered to the model. Default is per member, per the toolset's documentation. A member whose enabled resolves false is withheld from the served schema.

                          - `BetaToolComputerUse20241022 object`

                            - `type: "computer_20241022"`

                            - `display_height_px: number`

                              The height of the display in pixels.

                              minimum: 1

                            - `display_width_px: number`

                              The width of the display in pixels.

                              minimum: 1

                            - `name: "computer"`

                              Name of the tool.

                              This is how the tool will be called by the model and in `tool_use` blocks.

                            - `allowed_callers: optional array of "direct" or "code_execution_20250825" or "code_execution_20260120" or "code_execution_20260521"`

                              - `"direct"`

                              - `"code_execution_20250825"`

                              - `"code_execution_20260120"`

                              - `"code_execution_20260521"`

                            - `cache_control: optional BetaCacheControlEphemeral or null`

                              Create a cache control breakpoint at this content block.

                            - `defer_loading: optional boolean`

                              If true, tool will not be included in initial system prompt. Only loaded when returned via tool_reference from tool search.

                            - `display_number: optional number or null`

                              The X11 display number (e.g. 0, 1) for the display.

                              minimum: 0

                            - `input_examples: optional array of map[unknown]`

                            - `strict: optional boolean`

                              When true, guarantees schema validation on tool names and inputs

                          - `BetaMemoryTool20250818 object`

                            - `type: "memory_20250818"`

                            - `name: "memory"`

                              Name of the tool.

                              This is how the tool will be called by the model and in `tool_use` blocks.

                            - `allowed_callers: optional array of "direct" or "code_execution_20250825" or "code_execution_20260120" or "code_execution_20260521"`

                              - `"direct"`

                              - `"code_execution_20250825"`

                              - `"code_execution_20260120"`

                              - `"code_execution_20260521"`

                            - `cache_control: optional BetaCacheControlEphemeral or null`

                              Create a cache control breakpoint at this content block.

                            - `defer_loading: optional boolean`

                              If true, tool will not be included in initial system prompt. Only loaded when returned via tool_reference from tool search.

                            - `input_examples: optional array of map[unknown]`

                            - `strict: optional boolean`

                              When true, guarantees schema validation on tool names and inputs

                          - `BetaToolComputerUse20250124 object`

                            - `type: "computer_20250124"`

                            - `display_height_px: number`

                              The height of the display in pixels.

                              minimum: 1

                            - `display_width_px: number`

                              The width of the display in pixels.

                              minimum: 1

                            - `name: "computer"`

                              Name of the tool.

                              This is how the tool will be called by the model and in `tool_use` blocks.

                            - `allowed_callers: optional array of "direct" or "code_execution_20250825" or "code_execution_20260120" or "code_execution_20260521"`

                              - `"direct"`

                              - `"code_execution_20250825"`

                              - `"code_execution_20260120"`

                              - `"code_execution_20260521"`

                            - `cache_control: optional BetaCacheControlEphemeral or null`

                              Create a cache control breakpoint at this content block.

                            - `defer_loading: optional boolean`

                              If true, tool will not be included in initial system prompt. Only loaded when returned via tool_reference from tool search.

                            - `display_number: optional number or null`

                              The X11 display number (e.g. 0, 1) for the display.

                              minimum: 0

                            - `input_examples: optional array of map[unknown]`

                            - `strict: optional boolean`

                              When true, guarantees schema validation on tool names and inputs

                          - `BetaToolTextEditor20241022 object`

                            - `type: "text_editor_20241022"`

                            - `name: "str_replace_editor"`

                              Name of the tool.

                              This is how the tool will be called by the model and in `tool_use` blocks.

                            - `allowed_callers: optional array of "direct" or "code_execution_20250825" or "code_execution_20260120" or "code_execution_20260521"`

                              - `"direct"`

                              - `"code_execution_20250825"`

                              - `"code_execution_20260120"`

                              - `"code_execution_20260521"`

                            - `cache_control: optional BetaCacheControlEphemeral or null`

                              Create a cache control breakpoint at this content block.

                            - `defer_loading: optional boolean`

                              If true, tool will not be included in initial system prompt. Only loaded when returned via tool_reference from tool search.

                            - `input_examples: optional array of map[unknown]`

                            - `strict: optional boolean`

                              When true, guarantees schema validation on tool names and inputs

                          - `BetaToolComputerUse20251124 object`

                            - `type: "computer_20251124"`

                            - `display_height_px: number`

                              The height of the display in pixels.

                              minimum: 1

                            - `display_width_px: number`

                              The width of the display in pixels.

                              minimum: 1

                            - `name: "computer"`

                              Name of the tool.

                              This is how the tool will be called by the model and in `tool_use` blocks.

                            - `allowed_callers: optional array of "direct" or "code_execution_20250825" or "code_execution_20260120" or "code_execution_20260521"`

                              - `"direct"`

                              - `"code_execution_20250825"`

                              - `"code_execution_20260120"`

                              - `"code_execution_20260521"`

                            - `cache_control: optional BetaCacheControlEphemeral or null`

                              Create a cache control breakpoint at this content block.

                            - `defer_loading: optional boolean`

                              If true, tool will not be included in initial system prompt. Only loaded when returned via tool_reference from tool search.

                            - `display_number: optional number or null`

                              The X11 display number (e.g. 0, 1) for the display.

                              minimum: 0

                            - `enable_zoom: optional boolean`

                              Whether to enable an action to take a zoomed-in screenshot of the screen.

                            - `input_examples: optional array of map[unknown]`

                            - `strict: optional boolean`

                              When true, guarantees schema validation on tool names and inputs

                          - `BetaComputerToolset20260801 object`

                            The computer toolset: a single `tools[]` entry (carrying no
                            `name`) that declares the computer tool family. The model is
                            served the family's tool with any members disabled via `configs`
                            removed from its schema. Every member is enabled by default, zoom
                            included. The single-tool options `display_number` and
                            `enable_zoom` are not fields of a toolset entry — it carries only
                            `type`, `configs`, and `cache_control`; zoom is controlled
                            via `configs.zoom.enabled`.

                            - `type: "computer_toolset_20260801"`

                            - `cache_control: optional BetaCacheControlEphemeral or null`

                              Create a cache control breakpoint at this content block.

                            - `configs: optional BetaComputerToolsetConfigs or null`

                              Sparse per-member overrides, keyed by member name. Absent, null, and {} are equivalent; a member's defaults apply wherever its key is absent.

                              - `type: optional BetaComputerTypeConfig or null`

                                `type`'s config overrides.

                                - `defer_loading: optional boolean or null`

                                  Defer loading for this member. Must resolve to the same value on every enabled member of the toolset.

                                - `enabled: optional boolean or null`

                                  Whether this member is offered to the model. Default is per member, per the toolset's documentation. A member whose enabled resolves false is withheld from the served schema.

                              - `cursor_position: optional BetaComputerCursorPositionConfig or null`

                                `cursor_position`'s config overrides.

                                - `defer_loading: optional boolean or null`

                                  Defer loading for this member. Must resolve to the same value on every enabled member of the toolset.

                                - `enabled: optional boolean or null`

                                  Whether this member is offered to the model. Default is per member, per the toolset's documentation. A member whose enabled resolves false is withheld from the served schema.

                              - `double_click: optional BetaComputerDoubleClickConfig or null`

                                `double_click`'s config overrides.

                                - `defer_loading: optional boolean or null`

                                  Defer loading for this member. Must resolve to the same value on every enabled member of the toolset.

                                - `enabled: optional boolean or null`

                                  Whether this member is offered to the model. Default is per member, per the toolset's documentation. A member whose enabled resolves false is withheld from the served schema.

                              - `hold_key: optional BetaComputerHoldKeyConfig or null`

                                `hold_key`'s config overrides.

                                - `defer_loading: optional boolean or null`

                                  Defer loading for this member. Must resolve to the same value on every enabled member of the toolset.

                                - `enabled: optional boolean or null`

                                  Whether this member is offered to the model. Default is per member, per the toolset's documentation. A member whose enabled resolves false is withheld from the served schema.

                              - `key: optional BetaComputerKeyConfig or null`

                                `key`'s config overrides.

                                - `defer_loading: optional boolean or null`

                                  Defer loading for this member. Must resolve to the same value on every enabled member of the toolset.

                                - `enabled: optional boolean or null`

                                  Whether this member is offered to the model. Default is per member, per the toolset's documentation. A member whose enabled resolves false is withheld from the served schema.

                              - `left_click: optional BetaComputerLeftClickConfig or null`

                                `left_click`'s config overrides.

                                - `defer_loading: optional boolean or null`

                                  Defer loading for this member. Must resolve to the same value on every enabled member of the toolset.

                                - `enabled: optional boolean or null`

                                  Whether this member is offered to the model. Default is per member, per the toolset's documentation. A member whose enabled resolves false is withheld from the served schema.

                              - `left_click_drag: optional BetaComputerLeftClickDragConfig or null`

                                `left_click_drag`'s config overrides.

                                - `defer_loading: optional boolean or null`

                                  Defer loading for this member. Must resolve to the same value on every enabled member of the toolset.

                                - `enabled: optional boolean or null`

                                  Whether this member is offered to the model. Default is per member, per the toolset's documentation. A member whose enabled resolves false is withheld from the served schema.

                              - `left_mouse_down: optional BetaComputerLeftMouseDownConfig or null`

                                `left_mouse_down`'s config overrides.

                                - `defer_loading: optional boolean or null`

                                  Defer loading for this member. Must resolve to the same value on every enabled member of the toolset.

                                - `enabled: optional boolean or null`

                                  Whether this member is offered to the model. Default is per member, per the toolset's documentation. A member whose enabled resolves false is withheld from the served schema.

                              - `left_mouse_up: optional BetaComputerLeftMouseUpConfig or null`

                                `left_mouse_up`'s config overrides.

                                - `defer_loading: optional boolean or null`

                                  Defer loading for this member. Must resolve to the same value on every enabled member of the toolset.

                                - `enabled: optional boolean or null`

                                  Whether this member is offered to the model. Default is per member, per the toolset's documentation. A member whose enabled resolves false is withheld from the served schema.

                              - `middle_click: optional BetaComputerMiddleClickConfig or null`

                                `middle_click`'s config overrides.

                                - `defer_loading: optional boolean or null`

                                  Defer loading for this member. Must resolve to the same value on every enabled member of the toolset.

                                - `enabled: optional boolean or null`

                                  Whether this member is offered to the model. Default is per member, per the toolset's documentation. A member whose enabled resolves false is withheld from the served schema.

                              - `mouse_move: optional BetaComputerMouseMoveConfig or null`

                                `mouse_move`'s config overrides.

                                - `defer_loading: optional boolean or null`

                                  Defer loading for this member. Must resolve to the same value on every enabled member of the toolset.

                                - `enabled: optional boolean or null`

                                  Whether this member is offered to the model. Default is per member, per the toolset's documentation. A member whose enabled resolves false is withheld from the served schema.

                              - `right_click: optional BetaComputerRightClickConfig or null`

                                `right_click`'s config overrides.

                                - `defer_loading: optional boolean or null`

                                  Defer loading for this member. Must resolve to the same value on every enabled member of the toolset.

                                - `enabled: optional boolean or null`

                                  Whether this member is offered to the model. Default is per member, per the toolset's documentation. A member whose enabled resolves false is withheld from the served schema.

                              - `screenshot: optional BetaComputerScreenshotConfig or null`

                                `screenshot`'s config overrides.

                                - `defer_loading: optional boolean or null`

                                  Defer loading for this member. Must resolve to the same value on every enabled member of the toolset.

                                - `enabled: optional boolean or null`

                                  Whether this member is offered to the model. Default is per member, per the toolset's documentation. A member whose enabled resolves false is withheld from the served schema.

                              - `scroll: optional BetaComputerScrollConfig or null`

                                `scroll`'s config overrides.

                                - `defer_loading: optional boolean or null`

                                  Defer loading for this member. Must resolve to the same value on every enabled member of the toolset.

                                - `enabled: optional boolean or null`

                                  Whether this member is offered to the model. Default is per member, per the toolset's documentation. A member whose enabled resolves false is withheld from the served schema.

                              - `triple_click: optional BetaComputerTripleClickConfig or null`

                                `triple_click`'s config overrides.

                                - `defer_loading: optional boolean or null`

                                  Defer loading for this member. Must resolve to the same value on every enabled member of the toolset.

                                - `enabled: optional boolean or null`

                                  Whether this member is offered to the model. Default is per member, per the toolset's documentation. A member whose enabled resolves false is withheld from the served schema.

                              - `wait: optional BetaComputerWaitConfig or null`

                                `wait`'s config overrides.

                                - `defer_loading: optional boolean or null`

                                  Defer loading for this member. Must resolve to the same value on every enabled member of the toolset.

                                - `enabled: optional boolean or null`

                                  Whether this member is offered to the model. Default is per member, per the toolset's documentation. A member whose enabled resolves false is withheld from the served schema.

                              - `zoom: optional BetaComputerZoomConfig or null`

                                `zoom`'s config overrides.

                                - `defer_loading: optional boolean or null`

                                  Defer loading for this member. Must resolve to the same value on every enabled member of the toolset.

                                - `enabled: optional boolean or null`

                                  Whether this member is offered to the model. Default is per member, per the toolset's documentation. A member whose enabled resolves false is withheld from the served schema.

                          - `BetaToolTextEditor20250124 object`

                            - `type: "text_editor_20250124"`

                            - `name: "str_replace_editor"`

                              Name of the tool.

                              This is how the tool will be called by the model and in `tool_use` blocks.

                            - `allowed_callers: optional array of "direct" or "code_execution_20250825" or "code_execution_20260120" or "code_execution_20260521"`

                              - `"direct"`

                              - `"code_execution_20250825"`

                              - `"code_execution_20260120"`

                              - `"code_execution_20260521"`

                            - `cache_control: optional BetaCacheControlEphemeral or null`

                              Create a cache control breakpoint at this content block.

                            - `defer_loading: optional boolean`

                              If true, tool will not be included in initial system prompt. Only loaded when returned via tool_reference from tool search.

                            - `input_examples: optional array of map[unknown]`

                            - `strict: optional boolean`

                              When true, guarantees schema validation on tool names and inputs

                          - `BetaToolTextEditor20250429 object`

                            - `type: "text_editor_20250429"`

                            - `name: "str_replace_based_edit_tool"`

                              Name of the tool.

                              This is how the tool will be called by the model and in `tool_use` blocks.

                            - `allowed_callers: optional array of "direct" or "code_execution_20250825" or "code_execution_20260120" or "code_execution_20260521"`

                              - `"direct"`

                              - `"code_execution_20250825"`

                              - `"code_execution_20260120"`

                              - `"code_execution_20260521"`

                            - `cache_control: optional BetaCacheControlEphemeral or null`

                              Create a cache control breakpoint at this content block.

                            - `defer_loading: optional boolean`

                              If true, tool will not be included in initial system prompt. Only loaded when returned via tool_reference from tool search.

                            - `input_examples: optional array of map[unknown]`

                            - `strict: optional boolean`

                              When true, guarantees schema validation on tool names and inputs

                          - `BetaToolTextEditor20250728 object`

                            - `type: "text_editor_20250728"`

                            - `name: "str_replace_based_edit_tool"`

                              Name of the tool.

                              This is how the tool will be called by the model and in `tool_use` blocks.

                            - `allowed_callers: optional array of "direct" or "code_execution_20250825" or "code_execution_20260120" or "code_execution_20260521"`

                              - `"direct"`

                              - `"code_execution_20250825"`

                              - `"code_execution_20260120"`

                              - `"code_execution_20260521"`

                            - `cache_control: optional BetaCacheControlEphemeral or null`

                              Create a cache control breakpoint at this content block.

                            - `defer_loading: optional boolean`

                              If true, tool will not be included in initial system prompt. Only loaded when returned via tool_reference from tool search.

                            - `input_examples: optional array of map[unknown]`

                            - `max_characters: optional number or null`

                              Maximum number of characters to display when viewing a file. If not specified, defaults to displaying the full file.

                              minimum: 1

                            - `strict: optional boolean`

                              When true, guarantees schema validation on tool names and inputs

                          - `BetaWebSearchTool20250305 object`

                            - `type: "web_search_20250305"`

                            - `name: "web_search"`

                              Name of the tool.

                              This is how the tool will be called by the model and in `tool_use` blocks.

                            - `allowed_callers: optional array of "direct" or "code_execution_20250825" or "code_execution_20260120" or "code_execution_20260521"`

                              - `"direct"`

                              - `"code_execution_20250825"`

                              - `"code_execution_20260120"`

                              - `"code_execution_20260521"`

                            - `allowed_domains: optional array of string or null`

                              If provided, only these domains will be included in results. Cannot be used alongside `blocked_domains`.

                            - `blocked_domains: optional array of string or null`

                              If provided, these domains will never appear in results. Cannot be used alongside `allowed_domains`.

                            - `cache_control: optional BetaCacheControlEphemeral or null`

                              Create a cache control breakpoint at this content block.

                            - `defer_loading: optional boolean`

                              If true, tool will not be included in initial system prompt. Only loaded when returned via tool_reference from tool search.

                            - `max_uses: optional number or null`

                              Maximum number of times the tool can be used in the API request.

                              minimum: 1

                            - `strict: optional boolean`

                              When true, guarantees schema validation on tool names and inputs

                            - `user_location: optional BetaUserLocation or null`

                              Parameters for the user's location. Used to provide more relevant search results.

                              - `type: "approximate"`

                              - `city: optional string or null`

                                The city of the user.

                                minLength: 1, maxLength: 255

                              - `country: optional string or null`

                                The two letter [ISO country code](https://en.wikipedia.org/wiki/ISO_3166-1_alpha-2) of the user.

                                minLength: 2, maxLength: 2

                              - `region: optional string or null`

                                The region of the user.

                                minLength: 1, maxLength: 255

                              - `timezone: optional string or null`

                                The [IANA timezone](https://nodatime.org/TimeZones) of the user.

                                minLength: 1, maxLength: 255

                          - `BetaWebFetchTool20250910 object`

                            - `type: "web_fetch_20250910"`

                            - `name: "web_fetch"`

                              Name of the tool.

                              This is how the tool will be called by the model and in `tool_use` blocks.

                            - `allowed_callers: optional array of "direct" or "code_execution_20250825" or "code_execution_20260120" or "code_execution_20260521"`

                              - `"direct"`

                              - `"code_execution_20250825"`

                              - `"code_execution_20260120"`

                              - `"code_execution_20260521"`

                            - `allowed_domains: optional array of string or null`

                              List of domains to allow fetching from

                            - `blocked_domains: optional array of string or null`

                              List of domains to block fetching from

                            - `cache_control: optional BetaCacheControlEphemeral or null`

                              Create a cache control breakpoint at this content block.

                            - `citations: optional BetaCitationsConfigParam or null`

                              Citations configuration for fetched documents. Citations are disabled by default.

                              - `enabled: optional boolean`

                            - `defer_loading: optional boolean`

                              If true, tool will not be included in initial system prompt. Only loaded when returned via tool_reference from tool search.

                            - `max_content_tokens: optional number or null`

                              Maximum number of tokens used by including web page text content in the context. The limit is approximate and does not apply to binary content such as PDFs.

                              minimum: 1

                            - `max_uses: optional number or null`

                              Maximum number of times the tool can be used in the API request.

                              minimum: 1

                            - `strict: optional boolean`

                              When true, guarantees schema validation on tool names and inputs

                            - `url_sources: optional BetaWebFetchURLSources or null`

                              Which sources contribute to the set of URLs the tool may fetch. Omitted means every source.

                              - `client_tool_results: optional BetaWebFetchURLSourceAll or BetaWebFetchURLSourceNone or BetaWebFetchURLSourceOnly or BetaWebFetchURLSourceExcept`

                                Which client tools' results contribute fetchable URLs: "all", "none", or an only or except list of client tool names from tools[].

                                - `BetaWebFetchURLSourceAll object`

                                  The `url_sources` variant under which a source contributes in
                                  full: every result of the tool filter's source, or all user input.

                                  - `type: "all"`

                                - `BetaWebFetchURLSourceNone object`

                                  The `url_sources` variant under which a source contributes nothing:
                                  no result of the tool filter's source, or no user input.

                                  - `type: "none"`

                                - `BetaWebFetchURLSourceOnly object`

                                  The tool filter variant under which only the named tools' results
                                  contribute.

                                  - `type: "only"`

                                  - `tools: array of BetaWebFetchURLSourceToolReference`

                                    - `type: "tool_reference"`

                                    - `name: string`

                                - `BetaWebFetchURLSourceExcept object`

                                  The tool filter variant under which every result but the named
                                  tools' contributes.

                                  - `type: "except"`

                                  - `tools: array of BetaWebFetchURLSourceToolReference`

                                    - `type: "tool_reference"`

                                    - `name: string`

                              - `server_tool_results: optional BetaWebFetchURLSourceAll or BetaWebFetchURLSourceNone or BetaWebFetchURLSourceOnly or BetaWebFetchURLSourceExcept`

                                Which server tools' results contribute fetchable URLs: "all", "none", or an only or except list of server tool names from tools[]; only web_search and web_fetch results ever contribute.

                                - `BetaWebFetchURLSourceAll object`

                                  The `url_sources` variant under which a source contributes in
                                  full: every result of the tool filter's source, or all user input.

                                - `BetaWebFetchURLSourceNone object`

                                  The `url_sources` variant under which a source contributes nothing:
                                  no result of the tool filter's source, or no user input.

                                - `BetaWebFetchURLSourceOnly object`

                                  The tool filter variant under which only the named tools' results
                                  contribute.

                                - `BetaWebFetchURLSourceExcept object`

                                  The tool filter variant under which every result but the named
                                  tools' contributes.

                              - `user_input: optional BetaWebFetchURLSourceAll or BetaWebFetchURLSourceNone`

                                Whether URLs in user messages are fetchable: "all" or "none".

                                - `BetaWebFetchURLSourceAll object`

                                  The `url_sources` variant under which a source contributes in
                                  full: every result of the tool filter's source, or all user input.

                                - `BetaWebFetchURLSourceNone object`

                                  The `url_sources` variant under which a source contributes nothing:
                                  no result of the tool filter's source, or no user input.

                          - `BetaWebSearchTool20260209 object`

                            - `type: "web_search_20260209"`

                            - `name: "web_search"`

                              Name of the tool.

                              This is how the tool will be called by the model and in `tool_use` blocks.

                            - `allowed_callers: optional array of "direct" or "code_execution_20250825" or "code_execution_20260120" or "code_execution_20260521"`

                              - `"direct"`

                              - `"code_execution_20250825"`

                              - `"code_execution_20260120"`

                              - `"code_execution_20260521"`

                            - `allowed_domains: optional array of string or null`

                              If provided, only these domains will be included in results. Cannot be used alongside `blocked_domains`.

                            - `blocked_domains: optional array of string or null`

                              If provided, these domains will never appear in results. Cannot be used alongside `allowed_domains`.

                            - `cache_control: optional BetaCacheControlEphemeral or null`

                              Create a cache control breakpoint at this content block.

                            - `defer_loading: optional boolean`

                              If true, tool will not be included in initial system prompt. Only loaded when returned via tool_reference from tool search.

                            - `max_uses: optional number or null`

                              Maximum number of times the tool can be used in the API request.

                              minimum: 1

                            - `strict: optional boolean`

                              When true, guarantees schema validation on tool names and inputs

                            - `user_location: optional BetaUserLocation or null`

                              Parameters for the user's location. Used to provide more relevant search results.

                          - `BetaWebFetchTool20260209 object`

                            - `type: "web_fetch_20260209"`

                            - `name: "web_fetch"`

                              Name of the tool.

                              This is how the tool will be called by the model and in `tool_use` blocks.

                            - `allowed_callers: optional array of "direct" or "code_execution_20250825" or "code_execution_20260120" or "code_execution_20260521"`

                              - `"direct"`

                              - `"code_execution_20250825"`

                              - `"code_execution_20260120"`

                              - `"code_execution_20260521"`

                            - `allowed_domains: optional array of string or null`

                              List of domains to allow fetching from

                            - `blocked_domains: optional array of string or null`

                              List of domains to block fetching from

                            - `cache_control: optional BetaCacheControlEphemeral or null`

                              Create a cache control breakpoint at this content block.

                            - `citations: optional BetaCitationsConfigParam or null`

                              Citations configuration for fetched documents. Citations are disabled by default.

                            - `defer_loading: optional boolean`

                              If true, tool will not be included in initial system prompt. Only loaded when returned via tool_reference from tool search.

                            - `max_content_tokens: optional number or null`

                              Maximum number of tokens used by including web page text content in the context. The limit is approximate and does not apply to binary content such as PDFs.

                              minimum: 1

                            - `max_uses: optional number or null`

                              Maximum number of times the tool can be used in the API request.

                              minimum: 1

                            - `strict: optional boolean`

                              When true, guarantees schema validation on tool names and inputs

                            - `url_sources: optional BetaWebFetchURLSources or null`

                              Which sources contribute to the set of URLs the tool may fetch. Omitted means every source.

                          - `BetaWebFetchTool20260309 object`

                            Web fetch tool with use_cache parameter for bypassing cached content.

                            - `type: "web_fetch_20260309"`

                            - `name: "web_fetch"`

                              Name of the tool.

                              This is how the tool will be called by the model and in `tool_use` blocks.

                            - `allowed_callers: optional array of "direct" or "code_execution_20250825" or "code_execution_20260120" or "code_execution_20260521"`

                              - `"direct"`

                              - `"code_execution_20250825"`

                              - `"code_execution_20260120"`

                              - `"code_execution_20260521"`

                            - `allowed_domains: optional array of string or null`

                              List of domains to allow fetching from

                            - `blocked_domains: optional array of string or null`

                              List of domains to block fetching from

                            - `cache_control: optional BetaCacheControlEphemeral or null`

                              Create a cache control breakpoint at this content block.

                            - `citations: optional BetaCitationsConfigParam or null`

                              Citations configuration for fetched documents. Citations are disabled by default.

                            - `defer_loading: optional boolean`

                              If true, tool will not be included in initial system prompt. Only loaded when returned via tool_reference from tool search.

                            - `max_content_tokens: optional number or null`

                              Maximum number of tokens used by including web page text content in the context. The limit is approximate and does not apply to binary content such as PDFs.

                              minimum: 1

                            - `max_uses: optional number or null`

                              Maximum number of times the tool can be used in the API request.

                              minimum: 1

                            - `strict: optional boolean`

                              When true, guarantees schema validation on tool names and inputs

                            - `url_sources: optional BetaWebFetchURLSources or null`

                              Which sources contribute to the set of URLs the tool may fetch. Omitted means every source.

                            - `use_cache: optional boolean`

                              Whether to use cached content. Set to false to bypass the cache and fetch fresh content. Only set to false when the user explicitly requests fresh content or when fetching rapidly-changing sources.

                          - `BetaWebSearchTool20260318 object`

                            - `type: "web_search_20260318"`

                            - `name: "web_search"`

                              Name of the tool.

                              This is how the tool will be called by the model and in `tool_use` blocks.

                            - `allowed_callers: optional array of "direct" or "code_execution_20250825" or "code_execution_20260120" or "code_execution_20260521"`

                              - `"direct"`

                              - `"code_execution_20250825"`

                              - `"code_execution_20260120"`

                              - `"code_execution_20260521"`

                            - `allowed_domains: optional array of string or null`

                              If provided, only these domains will be included in results. Cannot be used alongside `blocked_domains`.

                            - `blocked_domains: optional array of string or null`

                              If provided, these domains will never appear in results. Cannot be used alongside `allowed_domains`.

                            - `cache_control: optional BetaCacheControlEphemeral or null`

                              Create a cache control breakpoint at this content block.

                            - `defer_loading: optional boolean`

                              If true, tool will not be included in initial system prompt. Only loaded when returned via tool_reference from tool search.

                            - `max_uses: optional number or null`

                              Maximum number of times the tool can be used in the API request.

                              minimum: 1

                            - `response_inclusion: optional "full" or "excluded"`

                              How this tool's result blocks appear in the API response when the result was consumed by a completed code_execution call in the same turn. 'full' returns the complete content (default). 'excluded' drops the nested server_tool_use and result block pair entirely. Results from direct calls, or from code_execution calls that paused before completing, are always returned in full so they can be sent back on the next turn.

                              - `"full"`

                              - `"excluded"`

                            - `strict: optional boolean`

                              When true, guarantees schema validation on tool names and inputs

                            - `user_location: optional BetaUserLocation or null`

                              Parameters for the user's location. Used to provide more relevant search results.

                          - `BetaWebFetchTool20260318 object`

                            - `type: "web_fetch_20260318"`

                            - `name: "web_fetch"`

                              Name of the tool.

                              This is how the tool will be called by the model and in `tool_use` blocks.

                            - `allowed_callers: optional array of "direct" or "code_execution_20250825" or "code_execution_20260120" or "code_execution_20260521"`

                              - `"direct"`

                              - `"code_execution_20250825"`

                              - `"code_execution_20260120"`

                              - `"code_execution_20260521"`

                            - `allowed_domains: optional array of string or null`

                              List of domains to allow fetching from

                            - `blocked_domains: optional array of string or null`

                              List of domains to block fetching from

                            - `cache_control: optional BetaCacheControlEphemeral or null`

                              Create a cache control breakpoint at this content block.

                            - `citations: optional BetaCitationsConfigParam or null`

                              Citations configuration for fetched documents. Citations are disabled by default.

                            - `defer_loading: optional boolean`

                              If true, tool will not be included in initial system prompt. Only loaded when returned via tool_reference from tool search.

                            - `max_content_tokens: optional number or null`

                              Maximum number of tokens used by including web page text content in the context. The limit is approximate and does not apply to binary content such as PDFs.

                              minimum: 1

                            - `max_uses: optional number or null`

                              Maximum number of times the tool can be used in the API request.

                              minimum: 1

                            - `response_inclusion: optional "full" or "excluded"`

                              How this tool's result blocks appear in the API response when the result was consumed by a completed code_execution call in the same turn. 'full' returns the complete content (default). 'excluded' drops the nested server_tool_use and result block pair entirely. Results from direct calls, or from code_execution calls that paused before completing, are always returned in full so they can be sent back on the next turn.

                              - `"full"`

                              - `"excluded"`

                            - `strict: optional boolean`

                              When true, guarantees schema validation on tool names and inputs

                            - `url_sources: optional BetaWebFetchURLSources or null`

                              Which sources contribute to the set of URLs the tool may fetch. Omitted means every source.

                            - `use_cache: optional boolean`

                              Whether to use cached content. Set to false to bypass the cache and fetch fresh content. Only set to false when the user explicitly requests fresh content or when fetching rapidly-changing sources.

                          - `BetaAdvisorTool20260301 object`

                            - `type: "advisor_20260301"`

                            - `model: Model`

                              The model that will complete your prompt.

                              See [models](https://docs.anthropic.com/en/docs/models-overview) for additional details and options.

                              - `"claude-opus-5-6"`

                                Powerful intelligence for coding, knowledge work, and long-running agents

                              - `"claude-sonnet-5-6"`

                                Efficient model for coding and agents

                              - `"claude-fable-5-2"`

                                Built for the most ambitious work in coding, enterprise workflows, and the sciences

                              - `"claude-mythos-5-2"`

                                Built for the most demanding cybersecurity and life sciences research, available through verification programs

                              - `"claude-haiku-5-5"`

                                Fastest model for high-volume, real-time tasks

                              - `"claude-sonnet-5-5"`

                                Efficient model for coding and agents

                              - `"claude-fable-5-1"`

                                Frontier intelligence for ambitious tasks across coding, scientific discovery, and enterprise workflows

                              - `"claude-opus-5-5"`

                                Powerful intelligence for coding, knowledge work, and long-running agents

                              - `"claude-mythos-5-1"`

                                Our most capable model for cybersecurity and biology research, available through trusted access programs

                              - `"claude-sonnet-5"`

                                Efficient model for coding and agents

                              - `"claude-fable-5"`

                                Next generation of intelligence for the hardest knowledge work and coding problems

                              - `"claude-mythos-5"`

                                Most capable model for cybersecurity and biology research

                              - `"claude-opus-5"`

                                Powerful intelligence for long-running agents and coding

                              - `"claude-opus-4-8"`

                                Powerful intelligence for long-running agents and coding

                              - `"claude-opus-4-7"`

                                Powerful intelligence for long-running agents and coding

                              - `"claude-opus-4-6"`

                                Powerful intelligence for long-running agents and coding

                              - `"claude-sonnet-4-6"`

                                Best combination of speed and intelligence

                              - `"claude-haiku-4-5"`

                              - `"claude-haiku-4-5-20251001"`

                              - `"claude-opus-4-5"`

                                **Deprecated**: Will reach end-of-life on January 22, 2027. Please migrate to claude-opus-5-5. Visit https://docs.anthropic.com/en/docs/resources/model-deprecations for more information.

                                Powerful intelligence for long-running agents and coding

                              - `"claude-opus-4-5-20251101"`

                                **Deprecated**: Will reach end-of-life on January 22, 2027. Please migrate to claude-opus-5-5. Visit https://docs.anthropic.com/en/docs/resources/model-deprecations for more information.

                                Powerful intelligence for long-running agents and coding

                              - `string`

                            - `name: "advisor"`

                              Name of the tool.

                              This is how the tool will be called by the model and in `tool_use` blocks.

                            - `allowed_callers: optional array of "direct" or "code_execution_20250825" or "code_execution_20260120" or "code_execution_20260521"`

                              - `"direct"`

                              - `"code_execution_20250825"`

                              - `"code_execution_20260120"`

                              - `"code_execution_20260521"`

                            - `cache_control: optional BetaCacheControlEphemeral or null`

                              Create a cache control breakpoint at this content block.

                            - `caching: optional BetaCacheControlEphemeral or null`

                              Caching for the advisor's own prompt. When set, each advisor call writes a cache entry at the given TTL so subsequent calls in the same conversation read the stable prefix. When omitted, the advisor prompt is not cached.

                            - `defer_loading: optional boolean`

                              If true, tool will not be included in initial system prompt. Only loaded when returned via tool_reference from tool search.

                            - `max_tokens: optional number or null`

                              Bounds the advisor's total output (thinking + text) per call. When the advisor hits this cap, the returned advisor_result or advisor_redacted_result block carries stop_reason='max_tokens', and a truncation note is appended to the advice text the worker model sees (inside the encrypted blob in redacted mode). When set, the API also passes the advisor its remaining-token budget, so the advisor shapes its output toward the cap. When omitted, the advisor model's default output cap applies and the API doesn't pass a budget.

                              minimum: 1024

                            - `max_uses: optional number or null`

                              Maximum number of times the tool can be used in the API request.

                              minimum: 1

                            - `strict: optional boolean`

                              When true, guarantees schema validation on tool names and inputs

                          - `BetaToolSearchToolBM25_20251119 object`

                            - `type: "tool_search_tool_bm25_20251119" or "tool_search_tool_bm25"`

                              - `"tool_search_tool_bm25_20251119"`

                              - `"tool_search_tool_bm25"`

                            - `name: "tool_search_tool_bm25"`

                              Name of the tool.

                              This is how the tool will be called by the model and in `tool_use` blocks.

                            - `allowed_callers: optional array of "direct" or "code_execution_20250825" or "code_execution_20260120" or "code_execution_20260521"`

                              - `"direct"`

                              - `"code_execution_20250825"`

                              - `"code_execution_20260120"`

                              - `"code_execution_20260521"`

                            - `cache_control: optional BetaCacheControlEphemeral or null`

                              Create a cache control breakpoint at this content block.

                            - `defer_loading: optional boolean`

                              If true, tool will not be included in initial system prompt. Only loaded when returned via tool_reference from tool search.

                            - `strict: optional boolean`

                              When true, guarantees schema validation on tool names and inputs

                          - `BetaToolSearchToolRegex20251119 object`

                            - `type: "tool_search_tool_regex_20251119" or "tool_search_tool_regex"`

                              - `"tool_search_tool_regex_20251119"`

                              - `"tool_search_tool_regex"`

                            - `name: "tool_search_tool_regex"`

                              Name of the tool.

                              This is how the tool will be called by the model and in `tool_use` blocks.

                            - `allowed_callers: optional array of "direct" or "code_execution_20250825" or "code_execution_20260120" or "code_execution_20260521"`

                              - `"direct"`

                              - `"code_execution_20250825"`

                              - `"code_execution_20260120"`

                              - `"code_execution_20260521"`

                            - `cache_control: optional BetaCacheControlEphemeral or null`

                              Create a cache control breakpoint at this content block.

                            - `defer_loading: optional boolean`

                              If true, tool will not be included in initial system prompt. Only loaded when returned via tool_reference from tool search.

                            - `strict: optional boolean`

                              When true, guarantees schema validation on tool names and inputs

                          - `BetaMCPToolset object`

                            Configuration for a group of tools from an MCP server.

                            Allows configuring enabled status and defer_loading for all tools
                            from an MCP server, with optional per-tool overrides.

                            - `type: "mcp_toolset"`

                            - `mcp_server_name: string`

                              Name of the MCP server to configure tools for

                              minLength: 1, maxLength: 255

                            - `cache_control: optional BetaCacheControlEphemeral or null`

                              Create a cache control breakpoint at this content block.

                            - `configs: optional map[BetaMCPToolConfig] or null`

                              Configuration overrides for specific tools, keyed by tool name

                              - `defer_loading: optional boolean`

                              - `enabled: optional boolean`

                            - `default_config: optional BetaMCPToolDefaultConfig`

                              Default configuration applied to all tools from this server

                              - `defer_loading: optional boolean`

                              - `enabled: optional boolean`

                            - `tools: optional array of BetaMCPToolParam or null`

                              The server's tool listing, pinned: when present, the server is not asked for its tools before sampling and exactly these entries, with `default_config` and `configs` applied, are the toolset's tools. Copy it from the `mcp_tool_listing` block of an earlier response.

                              - `input_schema: map[unknown]`

                                The tool's input schema as the MCP server lists it, verbatim.

                              - `name: string`

                                The tool's name as the MCP server lists it (not prefixed with the server name).

                                minLength: 1

                              - `description: optional string or null`

                                The tool's description as the MCP server lists it.

                          - `BetaWaitTool20261101 object`

                            The tool that the model calls when it has nothing to do until a running
                            tool call has a result.

                            Declare it from the first request of a conversation, so that `tools` does not
                            change midway. A request must declare it once `messages` holds a `tool_result`
                            whose `status` is `running`, or a later result for the same call.

                            The API does not wait. After a `wait` call, send your next request when a
                            result is ready, or when any `timeout_seconds` in the `wait` call's input or
                            your `max_wait_seconds` has passed. In that request, answer the `wait` call
                            with a `tool_result` of its own, and send each ready result as a `tool_result`
                            with the `tool_use_id` of the call that it belongs to.

                            - `type: "wait_20261101"`

                            - `name: "wait"`

                              Name of the tool.

                              This is how the tool will be called by the model and in `tool_use` blocks.

                            - `cache_control: optional BetaCacheControlEphemeral or null`

                              Create a cache control breakpoint at this content block.

                            - `max_wait_seconds: optional number`

                              The longest that one wait may last, in seconds. The model is told this limit. The API does not enforce it, so your code must end the wait.

                              minimum: 1, maximum: 86400

                  - `BetaResponseToolRemovalBlock object`

                    An entry of a `compaction` block's `tool_changes`: a tool of the
                    request's `tools` (or an MCP tool or toolset) that the compacted range
                    withdrew. Send it back unchanged.

                    - `type: "tool_removal"`

                      default: tool_removal

                    - `tool: BetaResponseToolChangeToolReference or BetaResponseToolChangeMCPToolReference or BetaResponseToolChangeMCPToolsetReference`

                      A reference to the withdrawn `tools` entry, MCP tool or MCP toolset.

                      - `BetaResponseToolChangeToolReference object`

                        Reference to a single tool, by the name the model uses to call it, as
                        a `compaction` block's `tool_changes` entry reports it: a tool
                        declared in `tools` or defined by an earlier `tool_addition` block.
                        Send it back unchanged with the block.

                      - `BetaResponseToolChangeMCPToolReference object`

                        Reference to a single MCP tool, by its server and its name on that
                        server, as a `compaction` block's `tool_changes` entry reports it.
                        Send it back unchanged with the block.

                      - `BetaResponseToolChangeMCPToolsetReference object`

                        Reference to every tool in the named MCP server's toolset, as a
                        `compaction` block's `tool_changes` entry reports it. Send it back
                        unchanged with the block.

              - `BetaFallbackBlock object`

                Marks the point in `content` where one model's output gives way to the next.

                One block appears per hop where a preceding model actually ran this turn and
                declined. A turn where no preceding model ran and declined has no such
                boundary and carries no block — the signal for whether a fallback model
                served the response is the presence of a `fallback_message` entry in
                `usage.iterations`, not this block.

                The block is treated like a server-tool content block for streaming: it
                arrives via the standard `content_block_start` / `content_block_stop`
                pair and carries no deltas.

                - `type: "fallback"`

                  default: fallback

                - `from: BetaFallbackInfo`

                  The model whose output ends at this point — the model that declined at this hop. When the declining hop is the requested model, its `model` echoes the top-level `model` string the caller sent (alias or canonical); when the declining hop is a fallback model, its `model` is that model's canonical id.

                  - `model: Model`

                    The model that will complete your prompt.

                    See [models](https://docs.anthropic.com/en/docs/models-overview) for additional details and options.

                - `to: BetaFallbackInfo`

                  The fallback model producing the content that follows this block. Its `model` is always the canonical id.

                - `trigger: BetaFallbackRefusalTrigger`

                  What caused the `from` model to hand over at this hop.

                  - `type: "refusal"`

                    default: refusal

                  - `category: "cyber" or "bio" or "frontier_llm" or 3 more or null`

                    The policy category that triggered the `from` model's refusal at this hop. `null` when the refusal doesn't map to a named category. Same vocabulary as `stop_details.category`.

                    - `"cyber"`

                      The request could enable cyber harm, such as malware or exploit development. Benign cybersecurity work can also trigger this category.

                    - `"bio"`

                      The request could enable biological harm, such as dangerous lab methods. Beneficial life sciences work can also trigger this category.

                    - `"frontier_llm"`

                      The request may involve work that could speed up frontier AI development. Adjacent AI research work can also trigger this category.

                    - `"reasoning_extraction"`

                      The request asks the model to reproduce its internal reasoning in the response text. To get reasoning in a structured form instead, use [adaptive thinking](https://platform.claude.com/docs/en/build-with-claude/adaptive-thinking?sdk=http).

                    - `"general_harms"`

                      The request could be related to an area that was determined as harmful. Benign work might sometimes trigger this category.

                    - `"cryptanalysis"`

                      The request could help with research aimed at breaking widely used cryptography deployed in real-world systems, including legacy or deprecated schemes, or at solving the math problems that this cryptography relies on. Benign math and cybersecurity work can also trigger this category.

              - `BetaMCPToolListingBlock object`

                The tool listing the server fetched from an MCP server while producing
                this response. Send the assistant message back unchanged, this block
                included, so later requests use this listing instead of asking the MCP
                server again.

                - `type: "mcp_tool_listing"`

                  default: mcp_tool_listing

                - `mcp_server_name: string`

                - `tools: array of BetaMCPTool`

                  - `input_schema: map[unknown]`

                  - `name: string`

                  - `description: optional string`

            - `context_management: BetaContextManagementResponse or null`

              Context management response.

              Information about context management strategies applied during the request.

              - `applied_edits: array of BetaClearToolUses20250919EditResponse or BetaClearThinking20251015EditResponse`

                List of context management edits that were applied.

                - `BetaClearToolUses20250919EditResponse object`

                  - `type: "clear_tool_uses_20250919"`

                    The type of context management edit applied.

                    default: clear_tool_uses_20250919

                  - `cleared_input_tokens: number`

                    Number of input tokens cleared by this edit.

                    minimum: 0

                  - `cleared_tool_uses: number`

                    Number of tool uses that were cleared.

                    minimum: 0

                - `BetaClearThinking20251015EditResponse object`

                  - `type: "clear_thinking_20251015"`

                    The type of context management edit applied.

                    default: clear_thinking_20251015

                  - `cleared_input_tokens: number`

                    Number of input tokens cleared by this edit.

                    minimum: 0

                  - `cleared_thinking_turns: number`

                    Number of thinking turns that were cleared.

                    minimum: 0

            - `diagnostics: BetaDiagnostics or null`

              Request-level diagnostics. `null` when the request did not supply `diagnostics`, or when it did and no prompt-cache divergence was detected.

              - `cache_miss_reason: BetaCacheMissReason or null`

                Explains why the prompt cache could not fully reuse the prefix from the request identified by `diagnostics.previous_message_id`. `null` means diagnosis is still pending — the response was serialized before the background comparison completed.

                - `BetaCacheMissModelChanged object`

                  A `cache_miss_reason` for a request whose `model` or `speed` differs from the previous request's.

                  See the [cache diagnostics guide](https://platform.claude.com/docs/en/build-with-claude/cache-diagnostics?sdk=http#cache-miss-reason-types) to learn what to change for each reason.

                  - `type: "model_changed"`

                    default: model_changed

                  - `cache_missed_input_tokens: number`

                    Approximate number of input tokens that would have been read from cache had the prefix matched the previous request.

                - `BetaCacheMissSystemChanged object`

                  A `cache_miss_reason` for a request whose `system` differs from the previous request's.

                  See the [cache diagnostics guide](https://platform.claude.com/docs/en/build-with-claude/cache-diagnostics?sdk=http#cache-miss-reason-types) to learn what to change for each reason.

                  - `type: "system_changed"`

                    default: system_changed

                  - `cache_missed_input_tokens: number`

                    Approximate number of input tokens that would have been read from cache had the prefix matched the previous request.

                - `BetaCacheMissToolsChanged object`

                  A `cache_miss_reason` for a request whose `tools` differ from the previous request's, for example because tools were added, removed, or reordered.

                  See the [cache diagnostics guide](https://platform.claude.com/docs/en/build-with-claude/cache-diagnostics?sdk=http#cache-miss-reason-types) to learn what to change for each reason.

                  - `type: "tools_changed"`

                    default: tools_changed

                  - `cache_missed_input_tokens: number`

                    Approximate number of input tokens that would have been read from cache had the prefix matched the previous request.

                - `BetaCacheMissMessagesChanged object`

                  A `cache_miss_reason` for a request whose `messages` differ from the previous request's in an earlier entry, instead of only having entries appended. The `model`, `system`, and `tools` match.

                  See the [cache diagnostics guide](https://platform.claude.com/docs/en/build-with-claude/cache-diagnostics?sdk=http#cache-miss-reason-types) to learn what to change for each reason.

                  - `type: "messages_changed"`

                    default: messages_changed

                  - `cache_missed_input_tokens: number`

                    Approximate number of input tokens that would have been read from cache had the prefix matched the previous request.

                - `BetaCacheMissPreviousMessageNotFound object`

                  A `cache_miss_reason` for when the API doesn't have a stored record of the request that `diagnostics.previous_message_id` references.

                  This doesn't mean that this request changed.

                  See the [cache diagnostics guide](https://platform.claude.com/docs/en/build-with-claude/cache-diagnostics?sdk=http#cache-miss-reason-types) to learn what to change for each reason.

                  - `type: "previous_message_not_found"`

                    default: previous_message_not_found

                - `BetaCacheMissUnavailable object`

                  A `cache_miss_reason` for when the API can't give a diagnosis. The request itself was processed normally.

                  This includes a request whose `model`, `system`, and `tools` match the previous request's but whose other prompt-affecting parameters, such as `thinking` or `tool_choice`, differ.

                  See the [cache diagnostics guide](https://platform.claude.com/docs/en/build-with-claude/cache-diagnostics?sdk=http#cache-miss-reason-types) to learn what to change for each reason.

                  - `type: "unavailable"`

                    default: unavailable

            - `model: Model`

              The model that will complete your prompt.

              See [models](https://docs.anthropic.com/en/docs/models-overview) for additional details and options.

            - `role: "assistant"`

              Conversational role of the generated message.

              This will always be `"assistant"`.

              default: assistant

            - `stop_details: BetaStopDetails or null`

              Structured information about why model output stopped.

              This is `null` when the `stop_reason` has no additional detail to report.

              - `BetaRefusalStopDetails object`

                Structured information about a refusal.

                - `type: "refusal"`

                  default: refusal

                - `category: "cyber" or "bio" or "frontier_llm" or 3 more or null`

                  The policy category that triggered the refusal.

                  `null` when the refusal doesn't map to a named category.

                  - `"cyber"`

                    The request could enable cyber harm, such as malware or exploit development. Benign cybersecurity work can also trigger this category.

                  - `"bio"`

                    The request could enable biological harm, such as dangerous lab methods. Beneficial life sciences work can also trigger this category.

                  - `"frontier_llm"`

                    The request may involve work that could speed up frontier AI development. Adjacent AI research work can also trigger this category.

                  - `"reasoning_extraction"`

                    The request asks the model to reproduce its internal reasoning in the response text. To get reasoning in a structured form instead, use [adaptive thinking](https://platform.claude.com/docs/en/build-with-claude/adaptive-thinking?sdk=http).

                  - `"general_harms"`

                    The request could be related to an area that was determined as harmful. Benign work might sometimes trigger this category.

                  - `"cryptanalysis"`

                    The request could help with research aimed at breaking widely used cryptography deployed in real-world systems, including legacy or deprecated schemes, or at solving the math problems that this cryptography relies on. Benign math and cybersecurity work can also trigger this category.

                - `explanation: string or null`

                  Human-readable explanation of the refusal.

                  This text is not guaranteed to be stable. `null` when no explanation is available for the category.

                - `fallback_credit_token: string or null`

                  Opaque code that refunds the cache-miss cost when retrying this refused
                  request on the fallback model. Pass it as `fallback_credit_token` on the
                  retry request. Expires 5 minutes after the refusal.

                  The retry is sent either with the same request body (`system`, `messages`,
                  `tools`, and other render-shaping fields), or with the same body plus one
                  appended `assistant` message whose content is the partial text (with any
                  trailing whitespace stripped from the final text block) and paired
                  server-tool blocks from this refusal — which also authorizes that
                  appended turn as an assistant-prefill continuation on models that otherwise
                  disallow prefill. A token minted mid-server-tool-loop whose partial content
                  was continuable may only be redeemed the second way — if a same-body retry
                  is rejected with a 400 saying the token must be redeemed by continuing the
                  partial response, retry the second way instead. Either way: same workspace,
                  same platform; a mismatch is a 400. Resending a token for an already-warm
                  prefix is permitted but yields no additional credit.

                  `null` when the refused model isn't eligible for a fallback credit.

                - `fallback_has_prefill_claim: boolean or null`

                  Whether the accompanying `fallback_credit_token` may be redeemed with the
                  appended-assistant retry form. Only set when `fallback_credit_token` is
                  present.

                  `true`: retry by resending the same request body plus one appended
                  `assistant` message whose content is this response's `content` with any
                  trailing whitespace stripped from the final text block and unpaired
                  `tool_use` blocks omitted (the same appended-turn shape described on
                  `fallback_credit_token`), with the token attached. `false`: retry by
                  resending the original request body unchanged, with the token attached —
                  the appended-assistant form is not available for this refusal (no
                  continuable partial content, or the request uses `output_format` or a
                  `tool_choice` that forces tool use). One exception: when the request used
                  `output_format` or a forced `tool_choice` and the refusal arrived after
                  server tools (including MCP connector tools) had already executed, the
                  token may not be redeemable by either retry form; if the exact-body retry
                  is then rejected with a 400 saying the token must be redeemed by
                  continuing the partial response, discard the token and retry without it.

                  Advisory: if an appended-assistant retry is rejected with a 400 despite
                  `true`, fall back to resending the original request body with the token.

                - `recommended_model: string or null`

                  The server's suggested retry target for this refusal. Populated when a fallback attempt could not be made (the fallback model's rate limit was exhausted, or it was overloaded); names the fallback model the caller can retry directly. Null otherwise.

                - `resumption: BetaRefusalStopDetailsResumption or null`

                  Whether another model can take over the turn with a token. `null` when the request does not enable `resumption`. When it is set, `fallback_credit_token` and `fallback_has_prefill_claim` are `null`.

                  - `BetaResumptionAvailableOnOtherModel object`

                    This refusal has a token for another model.

                    - `type: "available_on_other_model"`

                      default: available_on_other_model

                    - `token: string`

                      Opaque token that lets another model take over the turn. Send the request again with `model` set to a permitted fallback target of the model that refused, without `fallbacks`, and with `resumption` set to `{"type": "enabled", "token": "..."}`, using this value as the token. To continue the turn, end `messages` in all of the complete blocks of the turn. To start again, send none of them. The token expires 5 minutes after the refusal.

                  - `BetaResumptionUnavailable object`

                    This stop has no token.

                    - `type: "unavailable"`

                      default: unavailable

              - `BetaPauseStopDetails object`

                The server paused the turn. The caller continues it by sending the request again with the response's content at the end of `messages` in an `assistant` message. That request also sends the token, or disables `resumption`.

                - `type: "pause_turn"`

                  default: pause_turn

                - `resumption: BetaStopDetailsResumption`

                  Whether this stop has a token.

                  - `BetaResumptionAvailable object`

                    This stop has a token.

                    - `type: "available"`

                      default: available

                    - `token: string`

                      Opaque token that continues the turn. Send the request again with the response's content at the end of `messages` in an `assistant` message, and `resumption` set to `{"type": "enabled", "token": "..."}`, using this value as the token.

                      Store the token and send it back unchanged, within 24 hours. It can be far larger than the rest of the response, and its size and encoding can change.

                  - `BetaResumptionUnavailable object`

                    This stop has no token.

              - `BetaMaxTokensStopDetails object`

                The response reached `max_tokens`.

                - `type: "max_tokens"`

                  default: max_tokens

                - `resumption: BetaStopDetailsResumption`

                  Whether this stop has a token.

              - `BetaServerTimeoutStopDetails object`

                The response reached the server timeout.

                - `type: "server_timeout"`

                  default: server_timeout

                - `resumption: BetaStopDetailsResumption`

                  Whether this stop has a token.

              - `BetaEndTurnStopDetails object`

                The model reached a natural stopping point.

                - `type: "end_turn"`

                  default: end_turn

              - `BetaToolUseStopDetails object`

                The model called one or more tools.

                - `type: "tool_use"`

                  default: tool_use

              - `BetaStopSequenceStopDetails object`

                The model wrote a stop sequence.

                - `type: "stop_sequence"`

                  default: stop_sequence

              - `BetaCompactionStopDetails object`

                The server compacted the conversation.

                - `type: "compaction"`

                  default: compaction

              - `BetaModelContextWindowExceededStopDetails object`

                The turn filled the model's context window.

                - `type: "model_context_window_exceeded"`

                  default: model_context_window_exceeded

              - `BetaSchemaEnforcementFailedStopDetails object`

                The model's output didn't match your schema.

                - `type: "schema_enforcement_failed"`

                  default: schema_enforcement_failed

            - `stop_reason: BetaStopReason or null`

              The reason the response stopped.

              Possible values:

              * `"end_turn"`: The model reached a natural stopping point.
              * `"max_tokens"`: The response reached your `max_tokens` limit or the model's maximum.
              * `"stop_sequence"`: The model generated one of your `stop_sequences`.
              * `"tool_use"`: The model called one or more tools.
              * `"pause_turn"`: The API paused a long-running turn. To continue, send the response back as-is in another request.
              * `"refusal"`: Streaming classifiers intervened to handle a possible policy violation.
              * `"model_context_window_exceeded"`: The model reached its context window limit.
              * `"schema_enforcement_failed"`: The model's output didn't match the schema of your output format or strict tool. Discard the response, and don't run its tool calls.

              This value is null only in the `message_start` event of a streaming response.

              - `"end_turn"`

              - `"max_tokens"`

              - `"stop_sequence"`

              - `"tool_use"`

              - `"pause_turn"`

              - `"server_timeout"`

              - `"compaction"`

              - `"refusal"`

              - `"model_context_window_exceeded"`

              - `"schema_enforcement_failed"`

            - `stop_sequence: string or null`

              Which custom stop sequence was generated, if any.

              This value will be a non-null string if one of your custom stop sequences was generated.

            - `usage: BetaUsage`

              Billing and rate-limit usage.

              Anthropic's API bills and rate-limits by token counts, as tokens represent the underlying cost to our systems.

              Under the hood, the API transforms requests into a format suitable for the model. The model's output then goes through a parsing stage before becoming an API response. As a result, the token counts in `usage` will not match one-to-one with the exact visible content of an API request or response.

              For example, `output_tokens` will be non-zero, even for an empty string response from Claude.

              Total input tokens in a request is the summation of `input_tokens`, `cache_creation_input_tokens`, and `cache_read_input_tokens`.

              - `cache_creation: BetaCacheCreation or null`

                Breakdown of cached tokens by TTL

                - `ephemeral_1h_input_tokens: number`

                  The number of input tokens used to create the 1 hour cache entry.

                  default: 0, minimum: 0

                - `ephemeral_5m_input_tokens: number`

                  The number of input tokens used to create the 5 minute cache entry.

                  default: 0, minimum: 0

              - `cache_creation_input_tokens: number or null`

                The number of input tokens used to create the cache entry.

                minimum: 0

              - `cache_read_input_tokens: number or null`

                The number of input tokens read from the cache.

                minimum: 0

              - `fallback_credit: BetaFallbackCreditUsage or null`

                Outcome of the `fallback_credit_token` presented on this request.

                Present on every response to a non-batch request that carried a
                `fallback_credit_token`, in either redemption mode; absent otherwise (batch
                items accept and ignore the token and carry no outcome object).

                - `status: BetaFallbackCreditRedeemed or BetaFallbackCreditNotApplied`

                  Whether the fallback-credit reprice was applied to this response's billing.

                  A union discriminated on `type`. `redeemed`: the retry is billed as if
                  the conversation had been on the retry model all along — including when the
                  resulting shift is zero because there was nothing to move. `not_applied`:
                  no reprice was applied; the arm's `reason` says why.

                  - `BetaFallbackCreditRedeemed object`

                    The reprice was applied: the retry is billed as if the conversation
                    had been on the retry model all along.

                    - `type: "redeemed"`

                      default: redeemed

                  - `BetaFallbackCreditNotApplied object`

                    No reprice was applied; `reason` says why.

                    - `type: "not_applied"`

                      default: not_applied

                    - `reason: "body_mismatch" or "continuation_excluded" or "continuation_only" or 9 more`

                      Why the reprice was not applied.

                      A closed enum; additions to the redemption-check vocabulary arrive as
                      deliberate schema updates.

                      - `"body_mismatch"`

                      - `"continuation_excluded"`

                      - `"continuation_only"`

                      - `"expired"`

                      - `"invalid_target_model"`

                      - `"not_enabled"`

                      - `"reprice_unavailable"`

                      - `"temporarily_unavailable"`

                      - `"variant_fields_present"`

                      - `"wrong_organization"`

                      - `"wrong_platform"`

                      - `"wrong_workspace"`

                    - `remove_to_redeem: optional array of string or null`

                      Request fields to remove before retrying, so the retry can redeem this
                      token.

                      Present exactly when `reason` is `variant_fields_present` — never null,
                      never an empty array; absent otherwise. Fields are named only from your own request, and only after
                      the sealed variant hash matched. A served best-effort retry has already
                      been billed at normal price; nothing redeems retroactively, but a corrected
                      re-send inside the token's five-minute window can still redeem.

              - `inference_geo: string or null`

                The geographic region where inference was performed for this request.

              - `input_tokens: number`

                The number of input tokens which were used.

                minimum: 0

              - `iterations: BetaIterationsUsage or null`

                Per-iteration token usage breakdown.

                Each entry represents one sampling iteration, with its own input/output token counts and cache statistics, discriminated by `type`. For `message` entries (model sampling iterations, such as the turns of a server-side tool use loop), this allows you to:

                - Calculate the context window size from the last `message` entry
                - Understand token accumulation across server-side tool use loops

                A `compaction` entry reports the token usage of the compaction operation itself — the server-side request that summarizes the context being closed — NOT the size of the context that was compacted away, and its token counts can be much smaller than that closed context (for example, a compaction that closes a ~200k-token context can report only a few thousand tokens). Do not derive the context window size from a `compaction` entry, even when it is the last entry. A `compaction` entry's tokens are not included in the top-level `usage` fields. When an input-token trigger is in effect (the default — 150,000 tokens unless configured otherwise), each `compaction` entry closes a context that had reached at least that threshold, though the context can exceed it by the final iteration's output and tool results.

                - `BetaMessageIterationUsage object`

                  Token usage for a sampling iteration.

                  - `type: "message"`

                    Usage for a sampling iteration

                    default: message

                  - `cache_creation: BetaCacheCreation or null`

                    Breakdown of cached tokens by TTL

                  - `cache_creation_input_tokens: number`

                    The number of input tokens used to create the cache entry.

                    default: 0, minimum: 0

                  - `cache_read_input_tokens: number`

                    The number of input tokens read from the cache.

                    default: 0, minimum: 0

                  - `input_tokens: number`

                    The number of input tokens which were used.

                    minimum: 0

                  - `model: Model or null`

                    The model that will complete your prompt.

                    See [models](https://docs.anthropic.com/en/docs/models-overview) for additional details and options.

                  - `output_tokens: number`

                    The number of output tokens which were used.

                    minimum: 0

                - `BetaCompactionIterationUsage object`

                  Token usage for a compaction iteration.

                  - `type: "compaction"`

                    Usage for a compaction iteration

                    default: compaction

                  - `cache_creation: BetaCacheCreation or null`

                    Breakdown of cached tokens by TTL

                  - `cache_creation_input_tokens: number`

                    The number of input tokens used to create the cache entry.

                    default: 0, minimum: 0

                  - `cache_read_input_tokens: number`

                    The number of input tokens read from the cache.

                    default: 0, minimum: 0

                  - `input_tokens: number`

                    The number of input tokens which were used.

                    minimum: 0

                  - `output_tokens: number`

                    The number of output tokens which were used.

                    minimum: 0

                - `BetaAdvisorMessageIterationUsage object`

                  Token usage for an advisor sub-inference iteration.

                  - `type: "advisor_message"`

                    Usage for an advisor sub-inference iteration

                    default: advisor_message

                  - `cache_creation: BetaCacheCreation or null`

                    Breakdown of cached tokens by TTL

                  - `cache_creation_input_tokens: number`

                    The number of input tokens used to create the cache entry.

                    default: 0, minimum: 0

                  - `cache_read_input_tokens: number`

                    The number of input tokens read from the cache.

                    default: 0, minimum: 0

                  - `input_tokens: number`

                    The number of input tokens which were used.

                    minimum: 0

                  - `model: Model`

                    The model that will complete your prompt.

                    See [models](https://docs.anthropic.com/en/docs/models-overview) for additional details and options.

                  - `output_tokens: number`

                    The number of output tokens which were used.

                    minimum: 0

                - `BetaFallbackMessageIterationUsage object`

                  Token usage for the fallback-model attempt of a server-side fallback request.

                  The terminal entry of a fallback-served turn: when a fallback hop's
                  output is the returned message, the entry for the iteration that
                  completed it carries this type in place of `message`. A declined hop
                  and the serving hop's earlier tool-loop iterations produce `message`
                  entries. Whether a fallback model served the response is signalled by
                  the presence of this entry in `usage.iterations`.

                  - `type: "fallback_message"`

                    Usage for the fallback-model attempt that served the response

                    default: fallback_message

                  - `cache_creation: BetaCacheCreation or null`

                    Breakdown of cached tokens by TTL

                  - `cache_creation_input_tokens: number`

                    The number of input tokens used to create the cache entry.

                    default: 0, minimum: 0

                  - `cache_read_input_tokens: number`

                    The number of input tokens read from the cache.

                    default: 0, minimum: 0

                  - `input_tokens: number`

                    The number of input tokens which were used.

                    minimum: 0

                  - `model: Model`

                    The model that will complete your prompt.

                    See [models](https://docs.anthropic.com/en/docs/models-overview) for additional details and options.

                  - `output_tokens: number`

                    The number of output tokens which were used.

                    minimum: 0

              - `output_tokens: number`

                The number of output tokens which were used.

                minimum: 0

              - `output_tokens_details: BetaOutputTokensDetails or null`

                Breakdown of output tokens by category.

                `output_tokens` remains the inclusive, authoritative total used for billing.
                This object provides a read-only decomposition for observability — for example,
                how many of the billed output tokens were spent on internal reasoning that may
                have been summarized before being returned to you.

                - `thinking_tokens: number`

                  Number of output tokens the model generated as internal reasoning, including
                  the thinking-block delimiter tokens.

                  Reflects the raw reasoning the model produced, not the (possibly shorter)
                  summarized thinking text returned in the response body. It may differ from the model's exact
                  generation count by a small number of tokens. Always ≤ `output_tokens`;
                  `output_tokens - thinking_tokens` approximates the non-reasoning output.

                  default: 0, minimum: 0

              - `server_tool_use: BetaServerToolUsage or null`

                The number of server tool requests.

                - `web_fetch_requests: number`

                  The number of web fetch tool requests.

                  default: 0, minimum: 0

                - `web_search_requests: number`

                  The number of web search tool requests.

                  default: 0, minimum: 0

              - `service_tier: "standard" or "priority" or "batch" or null`

                If the request used the priority, standard, or batch tier.

                - `"standard"`

                - `"priority"`

                - `"batch"`

              - `speed: "standard" or "fast" or null`

                The inference speed mode used for this request.

                - `"standard"`

                - `"fast"`

            - `incomplete_content: optional array of BetaIncompleteContentBlock`

              The block that was left out of `content` because the response stopped before the block finished. `[]` when no block was left out or the block is not shown, and in `message_start`: a streaming client builds the list from the block that closes with `incomplete: true`. Do not send an item back in a request.

              - `BetaIncompleteTextBlock object`

                - `type: "incomplete_text"`

                  default: incomplete_text

                - `citations: array of BetaTextCitation or null`

                  - `BetaCitationCharLocation object`

                  - `BetaCitationPageLocation object`

                  - `BetaCitationContentBlockLocation object`

                  - `BetaCitationsWebSearchResultLocation object`

                  - `BetaCitationSearchResultLocation object`

                - `text: string`

              - `BetaIncompleteThinkingBlock object`

                - `type: "incomplete_thinking"`

                  default: incomplete_thinking

                - `thinking: string`

              - `BetaIncompleteToolUseBlock object`

                - `type: "incomplete_tool_use"`

                  default: incomplete_tool_use

                - `name: string`

                - `partial_json: string`

                  The input so far. It can be empty, and it can be invalid JSON.

                - `tool_use_id: string`

                - `toolset_name: string or null`

                - `caller: optional BetaToolUseCaller`

                  Which party invoked the tool call: the model directly, or a server tool on its behalf.

                  - `BetaDirectCaller object`

                    Tool invocation directly from the model.

                  - `BetaServerToolCaller object`

                    Tool invocation generated by a server-side tool.

                  - `BetaServerToolCaller20260120 object`

              - `BetaIncompleteServerToolUseBlock object`

                - `type: "incomplete_server_tool_use"`

                  default: incomplete_server_tool_use

                - `name: string`

                - `partial_json: string`

                  The input so far. It can be empty, and it can be invalid JSON.

                - `tool_use_id: string`

                - `caller: optional BetaToolUseCaller`

                  Which party invoked the tool call: the model directly, or a server tool on its behalf.

              - `BetaIncompleteMCPToolUseBlock object`

                - `type: "incomplete_mcp_tool_use"`

                  default: incomplete_mcp_tool_use

                - `name: string`

                - `partial_json: string`

                  The input so far. It can be empty, and it can be invalid JSON.

                - `server_name: string`

                - `tool_use_id: string`

            - `input_transformations: optional array of BetaInputTransformation or null`

              Changes the API made to the request's input before showing it to the model,
              and blocks that failed a binding check but were left unchanged: one entry per
              block, in request order. Two entry types today. `thinking_dropped` — a
              `thinking`, `redacted_thinking` or `connector_text` block from the request's
              `messages` that was removed from the prompt instead of being shown to the
              model because it failed a binding check. `thinking_mismatch_allowed` — a
              `thinking` or `redacted_thinking` block that failed the conversation check
              (the conversation before it differs from the one it was created in, or it
              carries no record of one on a model that requires it) and was shown to the
              model all the same, because that check is not enforced for this request.
              More entry types may be added over time; ignore types you do not recognize.

              Requires `anthropic-beta: thinking-binding-controls-2026-08-01`. With this
              header, models that support extended thinking always return this array, even
              if it's empty (`[]`). Without the header, the API can still remove blocks but
              won't report them. Removed blocks don't count toward `usage.input_tokens`;
              blocks left in place do. When streaming, the array arrives in `message_start`.
              If a `message_delta` event sends the array again, use the last copy. After a
              mid-stream server-side model fallback, that copy lists the entries for the
              model that served the response.

              - `BetaThinkingDroppedInputTransformation object`

                - `type: "thinking_dropped"`

                  Always `thinking_dropped` for this entry type.

                  default: thinking_dropped

                - `path: string`

                  Where the removed block was in your request, as `messages.{i}.content.{j}`:
                  `i` indexes the `messages` array you sent and `j` that message's `content`
                  array — the same form error messages use.

                - `reason: "model_binding_mismatch" or "prefix_binding_mismatch" or "organization_binding_mismatch" or "end_user_binding_mismatch"`

                  Which binding check removed the block: `model_binding_mismatch` — it was
                  created by a model whose reasoning the requested model may not read;
                  `prefix_binding_mismatch` — the conversation before it differs from the
                  conversation it was created in (the rest of that turn's consecutive thinking
                  blocks are removed with it, each with this reason);
                  `organization_binding_mismatch` — it was created under a different
                  organization (an Anthropic organization, AWS account or Google Cloud project)
                  and this organization is not one of its additional organizations;
                  `end_user_binding_mismatch` — it was created for a different end user, or
                  was removed by the consumer-organization binding. A block that would fail
                  several checks reports one reason, in this order of precedence:
                  `organization_binding_mismatch`, `end_user_binding_mismatch`,
                  `model_binding_mismatch`, `prefix_binding_mismatch`.

                  - `"model_binding_mismatch"`

                  - `"prefix_binding_mismatch"`

                  - `"organization_binding_mismatch"`

                  - `"end_user_binding_mismatch"`

              - `BetaThinkingMismatchAllowedInputTransformation object`

                - `type: "thinking_mismatch_allowed"`

                  Always `thinking_mismatch_allowed` for this entry type.

                  default: thinking_mismatch_allowed

                - `path: string`

                  Where the block is in your request, as `messages.{i}.content.{j}`:
                  `i` indexes the `messages` array you sent and `j` that message's `content`
                  array — the same form error messages use.

                - `reason: "model_binding_mismatch" or "prefix_binding_mismatch" or "organization_binding_mismatch" or "end_user_binding_mismatch"`

                  Which binding check the block failed; the block was shown to the model all
                  the same. Always `prefix_binding_mismatch` today — the conversation before
                  the block differs from the conversation it was created in, or the block
                  carries no record of one on a model that requires it. Were the check
                  enforced for this request, the block would have been removed or the request
                  rejected (`thinking.block_binding.prefix_mismatch_behavior`). A removal also
                  takes the rest of that turn's consecutive thinking blocks, whereas here each
                  block is checked on its own, so `thinking_mismatch_allowed` entries are a
                  lower bound on what enforcement would remove.

                  - `"model_binding_mismatch"`

                  - `"prefix_binding_mismatch"`

                  - `"organization_binding_mismatch"`

                  - `"end_user_binding_mismatch"`

      - `content_unavailable_reason: BetaComplianceReviewContentUnavailableReason or null`

        Why `content` is null. Null when `content` is set. New types can appear, so accept a type that you don't know.

        - `BetaComplianceReviewContentNotCaptured object`

          No copy of the message was stored.

          - `type: "not_captured"`

        - `BetaComplianceReviewStoredCopyUnavailable object`

          A copy of the message was stored and can't be returned.

          - `type: "stored_copy_unavailable"`

      - `message_id: string`

        The ID of the message, such as `msg_...`.

      - `model: string or null`

        The model that the call named. Null when none was recorded.

  - `item_id: string`

    The ID of the item. For a message, its own ID, such as `msg_...`.

  - `organization_id: string`

    The UUID of the organization that the item belongs to. For a message, the organization that sent it.

  - `read_reason: BetaComplianceReviewReadReason`

    Why the item is readable. New types can appear, so accept a type that you don't know.

    - `BetaComplianceReviewSafeguardsReason object`

      Anthropic flagged the item for your organization to review.

      - `type: "safeguards_review"`

  - `user_profile_id: string or null`

    The ID of the user profile that the item was attributed to (`uprof_...`). Null when none was recorded.

  - `workspace_id: string or null`

    The ID of the workspace (`wrkspc_...`). Null when the item isn't attributed to a workspace.

#### Example

```bash
curl https://api.anthropic.com/v1/compliance/review/items/$ITEM_ID \
    -H 'anthropic-version: 2026-10-21' \
    -H "Authorization: Bearer $ANTHROPIC_API_KEY"
```

##### Response (200)

```json
{
  "actor": {
    "email_address": "email_address",
    "type": "user_actor",
    "user_id": "user_id"
  },
  "content_expires_at": "2019-12-27T18:11:19.117Z",
  "created_at": "2019-12-27T18:11:19.117Z",
  "details": {
    "content": {
      "request": {
        "foo": "bar"
      },
      "response": {
        "id": "msg_013Zva2CMHLNnXjNJJKqJ2EF",
        "container": {
          "id": "container_011CpZohnwH4vuy7gazohgSP",
          "expires_at": "2019-12-27T18:11:19.117Z",
          "skills": [
            {
              "skill_id": "pdf",
              "type": "anthropic",
              "version": "latest"
            }
          ]
        },
        "content": [
          {
            "citations": null,
            "text": "Hi! My name is Claude.",
            "type": "text"
          }
        ],
        "context_management": {
          "applied_edits": [
            {
              "cleared_input_tokens": 0,
              "cleared_tool_uses": 0,
              "type": "clear_tool_uses_20250919"
            }
          ]
        },
        "diagnostics": null,
        "model": "claude-opus-5-5",
        "role": "assistant",
        "stop_details": null,
        "stop_reason": "end_turn",
        "stop_sequence": null,
        "type": "message",
        "usage": {
          "cache_creation": {
            "ephemeral_1h_input_tokens": 0,
            "ephemeral_5m_input_tokens": 0
          },
          "cache_creation_input_tokens": 2051,
          "cache_read_input_tokens": 2051,
          "fallback_credit": {
            "status": {
              "type": "redeemed"
            }
          },
          "inference_geo": "global",
          "input_tokens": 2095,
          "iterations": [
            {
              "cache_creation": {
                "ephemeral_1h_input_tokens": 0,
                "ephemeral_5m_input_tokens": 0
              },
              "cache_creation_input_tokens": 0,
              "cache_read_input_tokens": 0,
              "input_tokens": 0,
              "model": "claude-opus-5-6",
              "output_tokens": 0,
              "type": "message"
            }
          ],
          "output_tokens": 503,
          "output_tokens_details": {
            "thinking_tokens": 0
          },
          "server_tool_use": {
            "web_fetch_requests": 2,
            "web_search_requests": 0
          },
          "service_tier": "standard",
          "speed": "standard"
        },
        "incomplete_content": [
          {
            "citations": [
              {
                "cited_text": "The grass is green. The sky is blue.",
                "document_index": 0,
                "document_title": "My Document",
                "end_char_index": 36,
                "file_id": "file_011CNha8iCJcU1wXNR6q4V8w",
                "start_char_index": 0,
                "type": "char_location"
              }
            ],
            "text": "text",
            "type": "incomplete_text"
          }
        ],
        "input_transformations": []
      },
      "type": "create_message"
    },
    "content_unavailable_reason": {
      "type": "not_captured"
    },
    "message_id": "message_id",
    "model": "model",
    "type": "message"
  },
  "item_id": "item_id",
  "organization_id": "organization_id",
  "read_reason": {
    "type": "safeguards_review"
  },
  "type": "compliance_review_item",
  "user_profile_id": "user_profile_id",
  "workspace_id": "workspace_id"
}
```

#### Example (Claude Platform on AWS)

```bash
curl https://aws-external-anthropic.$AWS_REGION.api.aws/v1/compliance/review/items/$ITEM_ID \
    -H 'anthropic-version: 2026-10-21' \
    --aws-sigv4 "aws:amz:$AWS_REGION:aws-external-anthropic" \
    --user "$AWS_ACCESS_KEY_ID:$AWS_SECRET_ACCESS_KEY" \
    -H "x-amz-security-token: $AWS_SESSION_TOKEN" \
    -H "anthropic-workspace-id: $ANTHROPIC_AWS_WORKSPACE_ID"
```

#### Example (Google Cloud, Anthropic managed)

```bash
curl https://claude.googleapis.com/v1/projects/$ANTHROPIC_GOOGLE_CLOUD_PROJECT/locations/global/claudeOrganization/invoke/v1/compliance/review/items/$ITEM_ID \
    -H 'anthropic-version: 2026-10-21' \
    -H "Authorization: Bearer $(gcloud auth application-default print-access-token)"
```