---
title: Revoke API Key
url: https://platform.claude.com/docs/en/api/beta/organization/api_keys/revoke
---

# Revoke API Key

**POST** `/v1/organizations/api_keys/{api_key_id}/revoke`

Turn an API key off for good. This can't be undone.

Its `status` becomes `archived`, and requests that use it are refused. If this
returns a 5xx error, the API key might still work, so send the request again.

## Path parameters

- `api_key_id: string`

  ID of the API key.

## Headers

- `"anthropic-version": optional string`

  The version of the Claude API you want to use.

  Read more about versioning and our version history [here](https://platform.claude.com/docs/en/api/versioning?sdk=http).

## Returns

- `BetaAPIKey object`

  - `type: "api_key"`

    Object type.

    For API Keys, this is always `"api_key"`.

    default: api_key

  - `id: string`

    ID of the API key.

  - `created_at: string`

    RFC 3339 datetime string indicating when the API Key was created.

    format: date-time

  - `created_by: BetaAPIKeyCreatedBy or null`

    The ID and type of the actor that created the API key, or `null` when the
    creator is not recorded (legacy, workload-identity-federated, or
    system-created keys).

    - `type: "service_account" or "user"`

      Type of the actor that created the object.

      - `"service_account"`

      - `"user"`

    - `id: string`

      ID of the actor that created the object.

  - `expires_at: string or null`

    RFC 3339 datetime string indicating when the API Key expires, or `null` if it never expires.

    format: date-time

  - `key_type: BetaAPIKeyType`

    Type of the API key.

    - `"user"` or `"service_account"`: acts as the user or service account in `principal`.
    - `"legacy_workspace"`: has a Workspace and no `principal`.
    - `"legacy_admin"`: an Admin API key, which has no Workspace and no `principal`.

    No type will ever need more data, because `principal` and `scope` hold it.

    - `"legacy_admin"`

    - `"legacy_workspace"`

    - `"service_account"`

    - `"user"`

  - `name: string`

    Name of the API key.

  - `partial_key_hint: string or null`

    Partially redacted hint for the API key.

  - `principal: BetaAPIKeyUserActor or BetaAPIKeyServiceAccountActor or null`

    The principal the API key acts as (a User or a Service Account), or `null` if the API key is not bound to a principal.

    - `BetaAPIKeyUserActor object`

      - `type: "user_actor"`

        Principal type. Always `"user_actor"` for a User.

        default: user_actor

      - `user_id: string`

        ID of the User the API key acts as.

    - `BetaAPIKeyServiceAccountActor object`

      - `type: "service_account_actor"`

        Principal type. Always `"service_account_actor"` for a Service Account.

        default: service_account_actor

      - `service_account_id: string`

        ID of the Service Account the API key acts as.

  - `scope: BetaAPIKeyOrganizationScope or BetaAPIKeyWorkspaceScope`

    Where the API key belongs: its Workspace (`{"type": "workspace", "workspace_id": "wrkspc_..."}`, with the Workspace's real ID even when it is the organization's default Workspace), or the organization (`{"type": "organization"}`) for an Admin API key or a principal-bound API key that has no Workspace.

    - `BetaAPIKeyOrganizationScope object`

      - `type: "organization"`

        Scope type. Always `"organization"`: the API key has no Workspace. Only a principal-bound API key or an Admin API key can have this scope.

        default: organization

    - `BetaAPIKeyWorkspaceScope object`

      - `type: "workspace"`

        Scope type. Always `"workspace"`: the API key belongs to one Workspace.

        default: workspace

      - `workspace_id: string`

        ID of the Workspace the API key belongs to, including when it is the organization's default Workspace.

  - `status: "active" or "archived" or "expired" or "inactive"`

    Status of the API key.

    - `"active"`

    - `"archived"`

    - `"expired"`

    - `"inactive"`

## Errors

Any method can also return the general [HTTP errors](https://platform.claude.com/docs/en/api/errors?sdk=http).

Each code below is the value of `error.details.error_code` in the response body.

- `api_key_requester_unconfirmed` (HTTP status 403)

  The API could not confirm that this request came from your organization, so it refused a change to an API key. If you were updating an API key, the key did not change. If you were archiving a service account, it is archived, but some of its API keys are not. If you were removing a user, they are still a member, but they may be signed out and some of their API keys may be turned off. It is safe to send the same request again. If the error continues, contact Anthropic support and give them the `request_id` from this response.

- `sandbox_egress_restricted` (HTTP status 403)

  The request came from a Claude sandbox with restricted network access, which is not allowed to make this request. Send it from outside the sandbox, or from a sandbox with unrestricted network access.

## Example

```bash
curl https://api.anthropic.com/v1/organizations/api_keys/$API_KEY_ID/revoke \
    -X POST \
    -H 'Content-Length: 0' \
    -H 'anthropic-version: 2026-10-21' \
    -H "Authorization: Bearer $ANTHROPIC_API_KEY"
```

### Response (200)

```json
{
  "id": "apikey_01BcDeFgHjKmNpQrStUvWxYz",
  "created_at": "2024-10-30T23:58:27.427722Z",
  "created_by": {
    "id": "user_01WxYzAbCdEfGhJkMnPqRsTu",
    "type": "user"
  },
  "expires_at": "2024-10-30T23:58:27.427722Z",
  "key_type": "user",
  "name": "Developer Key",
  "partial_key_hint": "sk-ant-api03-R2D...igAA",
  "principal": {
    "type": "user_actor",
    "user_id": "user_01WxYzAbCdEfGhJkMnPqRsTu"
  },
  "scope": {
    "type": "workspace",
    "workspace_id": "wrkspc_01AbCdEfGhJkLmNpQrStUvWx"
  },
  "status": "active",
  "type": "api_key"
}
```