---
title: Rotate Tunnel Token
url: https://platform.claude.com/docs/en/api/beta/tunnels/rotate_token
---

# Rotate Tunnel Token

**POST** `/v1/tunnels/{tunnel_id}/rotate_token`

The Tunnels API is in research preview. It requires the `anthropic-beta: mcp-tunnels-2026-06-22` header and may change without a deprecation period. It supersedes the Admin API endpoints at `/v1/organizations/tunnels`, which remain available during a migration window.

Rotates a tunnel's connector token. Rotation invalidates the current token for new connections and returns a fresh value; established connections are not severed. A connector restarted after rotation must use the new value.

## Path parameters

- `tunnel_id: string`

  ID of the tunnel (`tnl_...`).

## Headers

- `"anthropic-version": optional string`

  The version of the Claude API you want to use.

  Read more about versioning and our version history [here](https://platform.claude.com/docs/en/api/versioning?sdk=http).

- `"anthropic-beta": optional array of AnthropicBeta`

  This endpoint is in beta: requests must send `mcp-tunnels-2026-06-22` in this header.

  - `string`

  - `"computer-use-2024-10-22"`

  - `"computer-use-2025-01-24"`

  - `"output-128k-2025-02-19"`

  - `"mcp-client-2025-04-04"`

  - `"mcp-client-2025-11-20"`

  - `"dev-full-thinking-2025-05-14"`

  - `"interleaved-thinking-2025-05-14"`

  - `"code-execution-2025-05-22"`

  - `"context-1m-2025-08-07"`

  - `"context-management-2025-06-27"`

  - `"model-context-window-exceeded-2025-08-26"`

  - `"fast-mode-2026-02-01"`

  - `"output-300k-2026-03-24"`

  - `"user-profiles-2026-03-24"`

  - `"user-profiles-2026-08-18"`

  - `"user-profiles-2026-09-04"`

  - `"advisor-tool-2026-03-01"`

  - `"managed-agents-2026-04-01"`

  - `"dreaming-2026-04-21"`

  - `"thinking-token-count-2026-05-13"`

  - `"server-side-fallback-2026-06-01"`

  - `"server-side-fallback-2026-07-01"`

  - `"fallback-credit-2026-06-01"`

  - `"fallback-credit-2026-07-01"`

  - `"agent-memory-2026-07-22"`

  - `"mid-conversation-tool-changes-2026-07-01"`

  - `"compact-2026-01-12"`

  - `"computer-use-2025-11-24"`

  - `"mcp-tunnels-2026-06-22"`

  - `"structured-outputs-2025-11-13"`

  - `"task-budgets-2026-03-13"`

  - `"thinking-display-updates-2026-08-18"`

  - `"mid-conversation-output-config-2026-07-01"`

  - `"thinking-binding-controls-2026-08-01"`

  - `"mid-conversation-system-clear-at-2026-08-21"`

  - `"compact-2026-09-04"`

  - `"inline-tools-2026-09-15"`

  - `"mcp-client-2026-09-15"`

  - `"ce-plugins-2026-09-01"`

  - `"spend-limit-reads-2026-09-26"`

  - `"telemetry-destinations-2026-08-11"`

  - `"webhooks-2026-10-07"`

  - `"admin-user-sign-out-2026-10-08"`

  - `"message-threads-2026-08-12"`

  - `"analytics-usage-cost-2026-08-24"`

  - `"experimental-claude-tag-2026-10-21"`

  - `"admin-ip-allowlist-2026-10-22"`

  - `"ce-claude-code-managed-settings-2026-10-06"`

  - `"ce-connectors-2026-09-16"`

  - `"ce-project-tags-2026-10-09"`

  - `"efs-2026-10-01"`

  - `"google-managed-data-controls-2026-09-01"`

  - `"mcp-client-2026-11-21"`

  - `"platform-efs-attestation-2026-11-05"`

  - `"resumption-2026-10-08"`

  - `"thinking-display-titles-2026-12-01"`

  - `"user-profiles-billing-2026-10-01"`

- `"anthropic-workspace-id": optional string`

  Optional header to select the Workspace for this request. The value is a Workspace ID (for example, `wrkspc_011CZkZaBF1tNoB5wlCeusgy`).

  Only needed for credentials that can act on more than one Workspace. A credential that belongs to a specific Workspace may omit it; if sent, it must match that Workspace.

## Body parameters

- `reason: optional string or null`

  Optional free-text reason for the rotation, recorded for audit.

  maxLength: 1024

## Returns

- `BetaTunnelToken object`

  A tunnel's connector token.

  - `type: "tunnel_token"`

  - `id: string`

    Stable identifier for the current token value. Changes when the token is rotated.

  - `tunnel_token: string`

    The connector token used to run the tunnel. Treat as a credential.

## Example

```bash
curl https://api.anthropic.com/v1/tunnels/$TUNNEL_ID/rotate_token \
    -H 'Content-Type: application/json' \
    -H 'anthropic-version: 2026-10-21' \
    -H 'anthropic-beta: mcp-tunnels-2026-06-22' \
    -H "Authorization: Bearer $ANTHROPIC_API_KEY" \
    -d '{}'
```

### Response (200)

```json
{
  "id": "id",
  "tunnel_token": "tunnel_token",
  "type": "tunnel_token"
}
```