---
title: Rotate Tunnel Token
url: https://platform.claude.com/docs/en/api/beta/organization/mcp_tunnels/rotate_token
---

# Rotate Tunnel Token

**POST** `/v1/organizations/tunnels/{tunnel_id}/rotate_token`

**Deprecated**

**Deprecated.** This Admin API endpoint is superseded by `/v1/tunnels` on the Claude API and will be removed after a migration window. New integrations should use [`/v1/tunnels`](https://platform.claude.com/docs/en/api/beta/tunnels?sdk=http) with the `anthropic-beta: mcp-tunnels-2026-06-22` header and a WIF token carrying the `workspace:manage_tunnels` scope. Existing integrations continue to work with the `mcp-tunnels-2026-05-19` header and `org:manage_tunnels` scope during the migration window.

Invalidate the tunnel's current token for new connections and return a fresh value.

Established connections are not severed by rotation; a connector
restarted after rotation must use the new value. An optional
`reason` is captured for operational context.

## Path parameters

- `tunnel_id: string`

  ID of the Tunnel.

## Headers

- `"anthropic-version": optional string`

  The version of the Claude API you want to use.

  Read more about versioning and our version history [here](https://platform.claude.com/docs/en/api/versioning?sdk=http).

- `"anthropic-beta": array of AnthropicBeta`

  This endpoint is in beta: requests must send `mcp-tunnels-2026-05-19` in this header.

  - `string`

  - `"computer-use-2024-10-22"`

  - `"computer-use-2025-01-24"`

  - `"output-128k-2025-02-19"`

  - `"mcp-client-2025-04-04"`

  - `"mcp-client-2025-11-20"`

  - `"dev-full-thinking-2025-05-14"`

  - `"interleaved-thinking-2025-05-14"`

  - `"code-execution-2025-05-22"`

  - `"context-1m-2025-08-07"`

  - `"context-management-2025-06-27"`

  - `"model-context-window-exceeded-2025-08-26"`

  - `"fast-mode-2026-02-01"`

  - `"output-300k-2026-03-24"`

  - `"user-profiles-2026-03-24"`

  - `"user-profiles-2026-08-18"`

  - `"user-profiles-2026-09-04"`

  - `"advisor-tool-2026-03-01"`

  - `"managed-agents-2026-04-01"`

  - `"dreaming-2026-04-21"`

  - `"thinking-token-count-2026-05-13"`

  - `"server-side-fallback-2026-06-01"`

  - `"server-side-fallback-2026-07-01"`

  - `"fallback-credit-2026-06-01"`

  - `"fallback-credit-2026-07-01"`

  - `"agent-memory-2026-07-22"`

  - `"mid-conversation-tool-changes-2026-07-01"`

  - `"compact-2026-01-12"`

  - `"computer-use-2025-11-24"`

  - `"mcp-tunnels-2026-06-22"`

  - `"structured-outputs-2025-11-13"`

  - `"task-budgets-2026-03-13"`

  - `"thinking-display-updates-2026-08-18"`

  - `"mid-conversation-output-config-2026-07-01"`

  - `"thinking-binding-controls-2026-08-01"`

  - `"mid-conversation-system-clear-at-2026-08-21"`

  - `"compact-2026-09-04"`

  - `"inline-tools-2026-09-15"`

  - `"mcp-client-2026-09-15"`

  - `"ce-plugins-2026-09-01"`

  - `"spend-limit-reads-2026-09-26"`

  - `"telemetry-destinations-2026-08-11"`

  - `"webhooks-2026-10-07"`

  - `"admin-user-sign-out-2026-10-08"`

  - `"message-threads-2026-08-12"`

  - `"analytics-usage-cost-2026-08-24"`

  - `"experimental-claude-tag-2026-10-21"`

  - `"admin-ip-allowlist-2026-10-22"`

  - `"ce-claude-code-managed-settings-2026-10-06"`

  - `"ce-connectors-2026-09-16"`

  - `"ce-project-tags-2026-10-09"`

  - `"efs-2026-10-01"`

  - `"google-managed-data-controls-2026-09-01"`

  - `"mcp-client-2026-11-21"`

  - `"platform-efs-attestation-2026-11-05"`

  - `"resumption-2026-10-08"`

  - `"thinking-display-titles-2026-12-01"`

  - `"user-profiles-billing-2026-10-01"`

## Body parameters

- `reason: optional string or null`

  Optional free-text reason for the rotation, recorded for audit.

  maxLength: 1024

## Returns

- `BetaOrganizationTunnelToken object`

  - `type: "tunnel_token"`

    Object type. Always `tunnel_token` for Tunnel Tokens.

    default: tunnel_token

  - `id: string`

    Stable identifier for the current token value. Changes when the token is
    rotated.

  - `tunnel_token: string`

    The tunnel's connection token.

## Errors

Any method can also return the general [HTTP errors](https://platform.claude.com/docs/en/api/errors?sdk=http).

Each code below is the value of `error.details.error_code` in the response body.

- `sandbox_egress_restricted` (HTTP status 403)

  The request came from a Claude sandbox with restricted network access, which is not allowed to make this request. Send it from outside the sandbox, or from a sandbox with unrestricted network access.

## Example

```bash
curl https://api.anthropic.com/v1/organizations/tunnels/$TUNNEL_ID/rotate_token \
    -X POST \
    -H 'anthropic-version: 2026-10-21' \
    -H 'anthropic-beta: mcp-tunnels-2026-05-19' \
    -H "Authorization: Bearer $ANTHROPIC_API_KEY"
```

### Response (200)

```json
{
  "id": "ttkn_bb97000eaec162831399ca9b6684a4fdf5be49ace5683057b017aab5c87e19e0",
  "tunnel_token": "eyJhIjoiRVhBTVBMRSIsInQiOiJFWEFNUExFIiwicyI6IkVYQU1QTEUifQ==",
  "type": "tunnel_token"
}
```