---
title: Rules
url: https://platform.claude.com/docs/en/api/beta/organization/federation/rules
---

# Rules

## Create Federation Rule

**POST** `/v1/organizations/federation_rules`

**Requires an OAuth access token with the `org:admin` scope**, from `ant auth login --scope org:admin` or a workload identity federation rule; Admin API keys are not accepted. See [Manage WIF with the Admin API](https://platform.claude.com/docs/en/manage-claude/wif-admin-api?sdk=http).

Create a federation rule owned by your organization.

The referenced issuer and the target service account must already exist
in the same organization; invalid references are rejected with a 400
error. The workspace reference is validated. Membership is not checked
at rule creation: token exchange resolves a single enabled workspace per
call and is rejected unless the target service account is a member of
that workspace (it is implicitly a member of the default workspace).
Rules on well-known shared issuers (GitHub Actions, GitLab, Buildkite,
Terraform Cloud, Google) must constrain tenant identity via an
identity-bearing claim, a tenant-pinning subject prefix (such as
`repo:YOUR_ORG/...`), or a CEL condition referencing one of those
identity claims (e.g. `claims.repository_owner`). With an OAuth token, you can
manage rules whose `oauth_scope` is `workspace:developer` or
`workspace:inference`. For other scopes, you may need a Console session. See
[Permissions and
constraints](https://platform.claude.com/docs/en/manage-claude/wif-admin-api?sdk=http#permissions-and-constraints).

### Headers

- `"anthropic-version": optional string`

  The version of the Claude API you want to use.

  Read more about versioning and our version history [here](https://platform.claude.com/docs/en/api/versioning?sdk=http).

- `"anthropic-beta": optional array of AnthropicBeta`

  Optional header to specify the beta version(s) you want to use.

  - `string`

  - `"computer-use-2024-10-22"`

  - `"computer-use-2025-01-24"`

  - `"output-128k-2025-02-19"`

  - `"mcp-client-2025-04-04"`

  - `"mcp-client-2025-11-20"`

  - `"dev-full-thinking-2025-05-14"`

  - `"interleaved-thinking-2025-05-14"`

  - `"code-execution-2025-05-22"`

  - `"context-1m-2025-08-07"`

  - `"context-management-2025-06-27"`

  - `"model-context-window-exceeded-2025-08-26"`

  - `"fast-mode-2026-02-01"`

  - `"output-300k-2026-03-24"`

  - `"user-profiles-2026-03-24"`

  - `"user-profiles-2026-08-18"`

  - `"user-profiles-2026-09-04"`

  - `"advisor-tool-2026-03-01"`

  - `"managed-agents-2026-04-01"`

  - `"dreaming-2026-04-21"`

  - `"thinking-token-count-2026-05-13"`

  - `"server-side-fallback-2026-06-01"`

  - `"server-side-fallback-2026-07-01"`

  - `"fallback-credit-2026-06-01"`

  - `"fallback-credit-2026-07-01"`

  - `"agent-memory-2026-07-22"`

  - `"mid-conversation-tool-changes-2026-07-01"`

  - `"compact-2026-01-12"`

  - `"computer-use-2025-11-24"`

  - `"mcp-tunnels-2026-06-22"`

  - `"structured-outputs-2025-11-13"`

  - `"task-budgets-2026-03-13"`

  - `"thinking-display-updates-2026-08-18"`

  - `"mid-conversation-output-config-2026-07-01"`

  - `"thinking-binding-controls-2026-08-01"`

  - `"mid-conversation-system-clear-at-2026-08-21"`

  - `"compact-2026-09-04"`

  - `"inline-tools-2026-09-15"`

  - `"mcp-client-2026-09-15"`

  - `"ce-plugins-2026-09-01"`

  - `"spend-limit-reads-2026-09-26"`

  - `"telemetry-destinations-2026-08-11"`

  - `"webhooks-2026-10-07"`

  - `"admin-user-sign-out-2026-10-08"`

  - `"message-threads-2026-08-12"`

  - `"analytics-usage-cost-2026-08-24"`

  - `"experimental-claude-tag-2026-10-21"`

  - `"admin-ip-allowlist-2026-10-22"`

  - `"ce-claude-code-managed-settings-2026-10-06"`

  - `"ce-connectors-2026-09-16"`

  - `"ce-project-tags-2026-10-09"`

  - `"efs-2026-10-01"`

  - `"google-managed-data-controls-2026-09-01"`

  - `"mcp-client-2026-11-21"`

  - `"platform-efs-attestation-2026-11-05"`

  - `"resumption-2026-10-08"`

  - `"thinking-display-titles-2026-12-01"`

  - `"user-profiles-billing-2026-10-01"`

### Body parameters

- `issuer_id: string`

  Tagged ID of the federation issuer.

- `match: BetaFederationRuleMatch`

  Conditions the verified JWT must satisfy for this rule to apply. At least one of `subject_prefix` (other than a wildcard-only value like `*`), `claims`, or `condition` is required; `audience` alone is not sufficient, and neither is an `iss` entry in `claims` that equals the issuer's own `issuer_url`.

  - `audience: optional string or null`

    Exact match against the `aud` claim (any element if array). When omitted, the JWT's `aud` must still equal Anthropic's expected audience for the issuer; setting this field overrides that default.

    maxLength: 1024

  - `claims: optional map[string] or null`

    Exact-match `{claim: value}` pairs against top-level claims. Only string-valued claims can be matched; use `condition` for non-string claims.

  - `condition: optional string or null`

    CEL expression over claims for logic the structural fields can't express. Must evaluate to a boolean and may reference only the `claims` variable; a constant-true expression (such as `true`) is rejected with 400.

    maxLength: 4096

  - `subject_prefix: optional string or null`

    Match the verified JWT `sub` claim. Exact match unless the value ends with `*`, in which case it is a prefix match. Example: `repo:my-org/my-repo:ref:refs/heads/main`.

    maxLength: 1024

- `name: string`

  Slug identifier (lowercase, digits, hyphens). Unique within the organization; a duplicate name returns 409.

  minLength: 1, maxLength: 255

- `oauth_scope: string`

  Space-separated OAuth scopes. With an OAuth token, you can set `workspace:developer` or `workspace:inference`. To set other scopes, such as `org:admin`, you may need a Console session. See [Permissions and constraints](https://platform.claude.com/docs/en/manage-claude/wif-admin-api?sdk=http#permissions-and-constraints).

  minLength: 1

- `target: BetaServiceAccountTarget`

  Identity that tokens minted via this rule act as. Currently always a `service_account` target.

  - `type: "service_account"`

  - `service_account_id: string`

    Tagged ID of the service account to mint tokens for.

  - `service_account_name: optional string or null`

    Service account's display name at read time. Ignored on writes.

- `applies_to_all_workspaces: optional boolean`

  When true, enable this rule for every workspace in the org (including workspaces created later).

- `attributes: optional map[string] or null`

  CEL expressions `{name: expr}` extracting named values from claims. Not yet supported; any non-empty value is rejected with 400.

- `description: optional string or null`

  Optional free-text description.

  maxLength: 2000

- `token_lifetime_seconds: optional number`

  Lifetime in seconds for access tokens minted via this rule (60-86400). Defaults to 3600 (1h). Minted tokens are capped at `max(60, min(this value, 2 × remaining assertion validity))` seconds.

  minimum: 60, maximum: 86400

- `workspace_id: optional string or null`

  Tagged ID of the workspace to enable this rule for. Required unless `applies_to_all_workspaces` is true. Additional workspaces can be added via the `/federation_rules/{federation_rule_id}/workspaces` sub-resource.

### Returns

- `BetaFederationRule object`

  Authorization rule binding an external OIDC identity to Anthropic.

  Evaluates the match conditions and mints an OAuth access token for the
  resolved target, scoped to a single workspace where the rule is enabled
  (chosen by the caller at exchange time when the rule is enabled for more
  than one). For rules enabled via `workspace_ids` or
  `applies_to_all_workspaces`, the target service account must be a member
  of that workspace (it is implicitly a member of the default workspace);
  rules carrying only the legacy `workspace_id` binding do not enforce
  this.

  - `type: "federation_rule"`

    default: federation_rule

  - `id: string`

    Tagged ID of the federation rule.

  - `applies_to_all_workspaces: boolean`

    When true, this rule is enabled for every workspace in the org (including ones created after the rule). `workspace_ids` is ignored at exchange time.

  - `archived_at: string or null`

    If set, this rule is archived and rejects token exchange.

    format: date-time

  - `archived_by_actor_id: string or null`

    Tagged ID (`user_`/`svac_`) of the actor that archived this rule.

  - `attributes: map[string] or null`

    CEL expressions extracting named values from claims. Not yet supported; always null.

  - `created_at: string`

    When this rule was created.

    format: date-time

  - `created_by_actor_id: string or null`

    Tagged ID (`user_`/`svac_`) of the actor that created this rule.

  - `description: string or null`

    Optional free-text description.

  - `issuer_id: string`

    Tagged ID of the issuer whose tokens this rule accepts.

  - `issuer_name: string or null`

    Issuer's display name at read time.

  - `match: BetaFederationRuleMatch`

    Conditions the verified JWT must satisfy for this rule to apply. All populated matcher fields must pass.

    - `audience: optional string or null`

      Exact match against the `aud` claim (any element if array). When omitted, the JWT's `aud` must still equal Anthropic's expected audience for the issuer; setting this field overrides that default.

      maxLength: 1024

    - `claims: optional map[string] or null`

      Exact-match `{claim: value}` pairs against top-level claims. Only string-valued claims can be matched; use `condition` for non-string claims.

    - `condition: optional string or null`

      CEL expression over claims for logic the structural fields can't express. Must evaluate to a boolean and may reference only the `claims` variable; a constant-true expression (such as `true`) is rejected with 400.

      maxLength: 4096

    - `subject_prefix: optional string or null`

      Match the verified JWT `sub` claim. Exact match unless the value ends with `*`, in which case it is a prefix match. Example: `repo:my-org/my-repo:ref:refs/heads/main`.

      maxLength: 1024

  - `name: string`

    Admin-chosen slug identifier.

  - `oauth_scope: string`

    Space-separated OAuth scopes granted on the minted token.

  - `target: BetaServiceAccountTarget`

    What this rule targets. Check `type` before reading the other fields. Tokens minted via a rule whose target `type` is `service_account` act as that service account.

    - `type: "service_account"`

    - `service_account_id: string`

      Tagged ID of the service account to mint tokens for.

    - `service_account_name: optional string or null`

      Service account's display name at read time. Ignored on writes.

  - `token_lifetime_seconds: number`

    Lifetime in seconds of access tokens minted via this rule. Minted tokens are capped at `max(60, min(this value, 2 × remaining assertion validity))` seconds.

  - `updated_at: string`

    When this rule was last updated.

    format: date-time

  - `updated_by_actor_id: string or null`

    Tagged ID (`user_`/`svac_`) of the actor that last updated this rule.

  - `workspace_id: string or null`

    Legacy single-workspace binding. Prefer `workspace_ids` and the `/federation_rules/{federation_rule_id}/workspaces` sub-resource for managing workspace enablement.

  - `workspace_ids: array of string`

    Tagged IDs of the workspaces this rule is enabled for. May be empty for older rules that only carry the legacy `workspace_id` binding. Ignored at exchange time when `applies_to_all_workspaces` is true (the list may still be non-empty).

### Errors

Any method can also return the general [HTTP errors](https://platform.claude.com/docs/en/api/errors?sdk=http).

Each code below is the value of `error.details.error_code` in the response body.

- `sandbox_egress_restricted` (HTTP status 403)

  The request came from a Claude sandbox with restricted network access, which is not allowed to make this request. Send it from outside the sandbox, or from a sandbox with unrestricted network access.

### Example

```bash
curl https://api.anthropic.com/v1/organizations/federation_rules \
    -H 'Content-Type: application/json' \
    -H 'anthropic-version: 2026-10-21' \
    -H "Authorization: Bearer $ANTHROPIC_API_KEY" \
    -d '{
          "issuer_id": "fdis_01SDCCSbTxrXDpWc1phhtcfK",
          "match": {
            "claims": {
              "event_name": "push",
              "ref": "refs/heads/main",
              "repository_id": "123456789",
              "repository_owner_id": "987654321"
            }
          },
          "name": "prod-deploy-pipeline",
          "oauth_scope": "workspace:developer",
          "target": {
            "service_account_id": "svac_01SDCCSbTxrXDpWc1phhtcfK",
            "type": "service_account"
          },
          "workspace_id": "wrkspc_01AbCdEfGhJkLmNpQrStUvWx"
        }'
```

#### Response (200)

```json
{
  "id": "fdrl_01SDCCSbTxrXDpWc1phhtcfK",
  "applies_to_all_workspaces": true,
  "archived_at": "2019-12-27T18:11:19.117Z",
  "archived_by_actor_id": "archived_by_actor_id",
  "attributes": {
    "foo": "string"
  },
  "created_at": "2024-10-30T23:58:27.427722Z",
  "created_by_actor_id": "created_by_actor_id",
  "description": "description",
  "issuer_id": "issuer_id",
  "issuer_name": "issuer_name",
  "match": {
    "audience": "audience",
    "claims": {
      "foo": "string"
    },
    "condition": "condition",
    "subject_prefix": "subject_prefix"
  },
  "name": "prod-deploy-pipeline",
  "oauth_scope": "oauth_scope",
  "target": {
    "service_account_id": "svac_01SDCCSbTxrXDpWc1phhtcfK",
    "type": "service_account",
    "service_account_name": "service_account_name"
  },
  "token_lifetime_seconds": 0,
  "type": "federation_rule",
  "updated_at": "2024-10-30T23:58:27.427722Z",
  "updated_by_actor_id": "updated_by_actor_id",
  "workspace_id": "workspace_id",
  "workspace_ids": [
    "string"
  ]
}
```

## List Federation Rules

**GET** `/v1/organizations/federation_rules`

**Requires an OAuth access token with the `org:admin` scope**, from `ant auth login --scope org:admin` or a workload identity federation rule; Admin API keys are not accepted. See [Manage WIF with the Admin API](https://platform.claude.com/docs/en/manage-claude/wif-admin-api?sdk=http).

List federation rules in your organization.

Optionally filter by issuer with `issuer_id`. Archived rules are excluded
unless `include_archived=true`.

### Query parameters

- `include_archived: optional boolean`

  Include archived resources. Defaults to false.

  default: false

- `issuer_id: optional string`

  Filter to rules referencing this federation issuer.

- `limit: optional number`

  Number of results per page.

  default: 20, minimum: 1, maximum: 100

- `page: optional string`

  Opaque cursor from a previous response's `next_page`.

### Headers

- `"anthropic-version": optional string`

  The version of the Claude API you want to use.

  Read more about versioning and our version history [here](https://platform.claude.com/docs/en/api/versioning?sdk=http).

- `"anthropic-beta": optional array of AnthropicBeta`

  Optional header to specify the beta version(s) you want to use.

  - `string`

  - `"computer-use-2024-10-22"`

  - `"computer-use-2025-01-24"`

  - `"output-128k-2025-02-19"`

  - `"mcp-client-2025-04-04"`

  - `"mcp-client-2025-11-20"`

  - `"dev-full-thinking-2025-05-14"`

  - `"interleaved-thinking-2025-05-14"`

  - `"code-execution-2025-05-22"`

  - `"context-1m-2025-08-07"`

  - `"context-management-2025-06-27"`

  - `"model-context-window-exceeded-2025-08-26"`

  - `"fast-mode-2026-02-01"`

  - `"output-300k-2026-03-24"`

  - `"user-profiles-2026-03-24"`

  - `"user-profiles-2026-08-18"`

  - `"user-profiles-2026-09-04"`

  - `"advisor-tool-2026-03-01"`

  - `"managed-agents-2026-04-01"`

  - `"dreaming-2026-04-21"`

  - `"thinking-token-count-2026-05-13"`

  - `"server-side-fallback-2026-06-01"`

  - `"server-side-fallback-2026-07-01"`

  - `"fallback-credit-2026-06-01"`

  - `"fallback-credit-2026-07-01"`

  - `"agent-memory-2026-07-22"`

  - `"mid-conversation-tool-changes-2026-07-01"`

  - `"compact-2026-01-12"`

  - `"computer-use-2025-11-24"`

  - `"mcp-tunnels-2026-06-22"`

  - `"structured-outputs-2025-11-13"`

  - `"task-budgets-2026-03-13"`

  - `"thinking-display-updates-2026-08-18"`

  - `"mid-conversation-output-config-2026-07-01"`

  - `"thinking-binding-controls-2026-08-01"`

  - `"mid-conversation-system-clear-at-2026-08-21"`

  - `"compact-2026-09-04"`

  - `"inline-tools-2026-09-15"`

  - `"mcp-client-2026-09-15"`

  - `"ce-plugins-2026-09-01"`

  - `"spend-limit-reads-2026-09-26"`

  - `"telemetry-destinations-2026-08-11"`

  - `"webhooks-2026-10-07"`

  - `"admin-user-sign-out-2026-10-08"`

  - `"message-threads-2026-08-12"`

  - `"analytics-usage-cost-2026-08-24"`

  - `"experimental-claude-tag-2026-10-21"`

  - `"admin-ip-allowlist-2026-10-22"`

  - `"ce-claude-code-managed-settings-2026-10-06"`

  - `"ce-connectors-2026-09-16"`

  - `"ce-project-tags-2026-10-09"`

  - `"efs-2026-10-01"`

  - `"google-managed-data-controls-2026-09-01"`

  - `"mcp-client-2026-11-21"`

  - `"platform-efs-attestation-2026-11-05"`

  - `"resumption-2026-10-08"`

  - `"thinking-display-titles-2026-12-01"`

  - `"user-profiles-billing-2026-10-01"`

### Returns

- `data: array of BetaFederationRule`

  - `type: "federation_rule"`

    default: federation_rule

  - `id: string`

    Tagged ID of the federation rule.

  - `applies_to_all_workspaces: boolean`

    When true, this rule is enabled for every workspace in the org (including ones created after the rule). `workspace_ids` is ignored at exchange time.

  - `archived_at: string or null`

    If set, this rule is archived and rejects token exchange.

    format: date-time

  - `archived_by_actor_id: string or null`

    Tagged ID (`user_`/`svac_`) of the actor that archived this rule.

  - `attributes: map[string] or null`

    CEL expressions extracting named values from claims. Not yet supported; always null.

  - `created_at: string`

    When this rule was created.

    format: date-time

  - `created_by_actor_id: string or null`

    Tagged ID (`user_`/`svac_`) of the actor that created this rule.

  - `description: string or null`

    Optional free-text description.

  - `issuer_id: string`

    Tagged ID of the issuer whose tokens this rule accepts.

  - `issuer_name: string or null`

    Issuer's display name at read time.

  - `match: BetaFederationRuleMatch`

    Conditions the verified JWT must satisfy for this rule to apply. All populated matcher fields must pass.

    - `audience: optional string or null`

      Exact match against the `aud` claim (any element if array). When omitted, the JWT's `aud` must still equal Anthropic's expected audience for the issuer; setting this field overrides that default.

      maxLength: 1024

    - `claims: optional map[string] or null`

      Exact-match `{claim: value}` pairs against top-level claims. Only string-valued claims can be matched; use `condition` for non-string claims.

    - `condition: optional string or null`

      CEL expression over claims for logic the structural fields can't express. Must evaluate to a boolean and may reference only the `claims` variable; a constant-true expression (such as `true`) is rejected with 400.

      maxLength: 4096

    - `subject_prefix: optional string or null`

      Match the verified JWT `sub` claim. Exact match unless the value ends with `*`, in which case it is a prefix match. Example: `repo:my-org/my-repo:ref:refs/heads/main`.

      maxLength: 1024

  - `name: string`

    Admin-chosen slug identifier.

  - `oauth_scope: string`

    Space-separated OAuth scopes granted on the minted token.

  - `target: BetaServiceAccountTarget`

    What this rule targets. Check `type` before reading the other fields. Tokens minted via a rule whose target `type` is `service_account` act as that service account.

    - `type: "service_account"`

    - `service_account_id: string`

      Tagged ID of the service account to mint tokens for.

    - `service_account_name: optional string or null`

      Service account's display name at read time. Ignored on writes.

  - `token_lifetime_seconds: number`

    Lifetime in seconds of access tokens minted via this rule. Minted tokens are capped at `max(60, min(this value, 2 × remaining assertion validity))` seconds.

  - `updated_at: string`

    When this rule was last updated.

    format: date-time

  - `updated_by_actor_id: string or null`

    Tagged ID (`user_`/`svac_`) of the actor that last updated this rule.

  - `workspace_id: string or null`

    Legacy single-workspace binding. Prefer `workspace_ids` and the `/federation_rules/{federation_rule_id}/workspaces` sub-resource for managing workspace enablement.

  - `workspace_ids: array of string`

    Tagged IDs of the workspaces this rule is enabled for. May be empty for older rules that only carry the legacy `workspace_id` binding. Ignored at exchange time when `applies_to_all_workspaces` is true (the list may still be non-empty).

- `next_page: string or null`

  Opaque cursor for the next page, or null if no more results.

### Example

```bash
curl https://api.anthropic.com/v1/organizations/federation_rules \
    -H 'anthropic-version: 2026-10-21' \
    -H "Authorization: Bearer $ANTHROPIC_API_KEY"
```

#### Response (200)

```json
{
  "data": [
    {
      "id": "fdrl_01SDCCSbTxrXDpWc1phhtcfK",
      "applies_to_all_workspaces": true,
      "archived_at": "2019-12-27T18:11:19.117Z",
      "archived_by_actor_id": "archived_by_actor_id",
      "attributes": {
        "foo": "string"
      },
      "created_at": "2024-10-30T23:58:27.427722Z",
      "created_by_actor_id": "created_by_actor_id",
      "description": "description",
      "issuer_id": "issuer_id",
      "issuer_name": "issuer_name",
      "match": {
        "audience": "audience",
        "claims": {
          "foo": "string"
        },
        "condition": "condition",
        "subject_prefix": "subject_prefix"
      },
      "name": "prod-deploy-pipeline",
      "oauth_scope": "oauth_scope",
      "target": {
        "service_account_id": "svac_01SDCCSbTxrXDpWc1phhtcfK",
        "type": "service_account",
        "service_account_name": "service_account_name"
      },
      "token_lifetime_seconds": 0,
      "type": "federation_rule",
      "updated_at": "2024-10-30T23:58:27.427722Z",
      "updated_by_actor_id": "updated_by_actor_id",
      "workspace_id": "workspace_id",
      "workspace_ids": [
        "string"
      ]
    }
  ],
  "next_page": "next_page"
}
```

## Get Federation Rule

**GET** `/v1/organizations/federation_rules/{federation_rule_id}`

**Requires an OAuth access token with the `org:admin` scope**, from `ant auth login --scope org:admin` or a workload identity federation rule; Admin API keys are not accepted. See [Manage WIF with the Admin API](https://platform.claude.com/docs/en/manage-claude/wif-admin-api?sdk=http).

Retrieve a federation rule by its ID (`fdrl_...`).

### Path parameters

- `federation_rule_id: string`

  ID of the federation rule.

### Headers

- `"anthropic-version": optional string`

  The version of the Claude API you want to use.

  Read more about versioning and our version history [here](https://platform.claude.com/docs/en/api/versioning?sdk=http).

- `"anthropic-beta": optional array of AnthropicBeta`

  Optional header to specify the beta version(s) you want to use.

  - `string`

  - `"computer-use-2024-10-22"`

  - `"computer-use-2025-01-24"`

  - `"output-128k-2025-02-19"`

  - `"mcp-client-2025-04-04"`

  - `"mcp-client-2025-11-20"`

  - `"dev-full-thinking-2025-05-14"`

  - `"interleaved-thinking-2025-05-14"`

  - `"code-execution-2025-05-22"`

  - `"context-1m-2025-08-07"`

  - `"context-management-2025-06-27"`

  - `"model-context-window-exceeded-2025-08-26"`

  - `"fast-mode-2026-02-01"`

  - `"output-300k-2026-03-24"`

  - `"user-profiles-2026-03-24"`

  - `"user-profiles-2026-08-18"`

  - `"user-profiles-2026-09-04"`

  - `"advisor-tool-2026-03-01"`

  - `"managed-agents-2026-04-01"`

  - `"dreaming-2026-04-21"`

  - `"thinking-token-count-2026-05-13"`

  - `"server-side-fallback-2026-06-01"`

  - `"server-side-fallback-2026-07-01"`

  - `"fallback-credit-2026-06-01"`

  - `"fallback-credit-2026-07-01"`

  - `"agent-memory-2026-07-22"`

  - `"mid-conversation-tool-changes-2026-07-01"`

  - `"compact-2026-01-12"`

  - `"computer-use-2025-11-24"`

  - `"mcp-tunnels-2026-06-22"`

  - `"structured-outputs-2025-11-13"`

  - `"task-budgets-2026-03-13"`

  - `"thinking-display-updates-2026-08-18"`

  - `"mid-conversation-output-config-2026-07-01"`

  - `"thinking-binding-controls-2026-08-01"`

  - `"mid-conversation-system-clear-at-2026-08-21"`

  - `"compact-2026-09-04"`

  - `"inline-tools-2026-09-15"`

  - `"mcp-client-2026-09-15"`

  - `"ce-plugins-2026-09-01"`

  - `"spend-limit-reads-2026-09-26"`

  - `"telemetry-destinations-2026-08-11"`

  - `"webhooks-2026-10-07"`

  - `"admin-user-sign-out-2026-10-08"`

  - `"message-threads-2026-08-12"`

  - `"analytics-usage-cost-2026-08-24"`

  - `"experimental-claude-tag-2026-10-21"`

  - `"admin-ip-allowlist-2026-10-22"`

  - `"ce-claude-code-managed-settings-2026-10-06"`

  - `"ce-connectors-2026-09-16"`

  - `"ce-project-tags-2026-10-09"`

  - `"efs-2026-10-01"`

  - `"google-managed-data-controls-2026-09-01"`

  - `"mcp-client-2026-11-21"`

  - `"platform-efs-attestation-2026-11-05"`

  - `"resumption-2026-10-08"`

  - `"thinking-display-titles-2026-12-01"`

  - `"user-profiles-billing-2026-10-01"`

### Returns

- `BetaFederationRule object`

  Authorization rule binding an external OIDC identity to Anthropic.

  Evaluates the match conditions and mints an OAuth access token for the
  resolved target, scoped to a single workspace where the rule is enabled
  (chosen by the caller at exchange time when the rule is enabled for more
  than one). For rules enabled via `workspace_ids` or
  `applies_to_all_workspaces`, the target service account must be a member
  of that workspace (it is implicitly a member of the default workspace);
  rules carrying only the legacy `workspace_id` binding do not enforce
  this.

  - `type: "federation_rule"`

    default: federation_rule

  - `id: string`

    Tagged ID of the federation rule.

  - `applies_to_all_workspaces: boolean`

    When true, this rule is enabled for every workspace in the org (including ones created after the rule). `workspace_ids` is ignored at exchange time.

  - `archived_at: string or null`

    If set, this rule is archived and rejects token exchange.

    format: date-time

  - `archived_by_actor_id: string or null`

    Tagged ID (`user_`/`svac_`) of the actor that archived this rule.

  - `attributes: map[string] or null`

    CEL expressions extracting named values from claims. Not yet supported; always null.

  - `created_at: string`

    When this rule was created.

    format: date-time

  - `created_by_actor_id: string or null`

    Tagged ID (`user_`/`svac_`) of the actor that created this rule.

  - `description: string or null`

    Optional free-text description.

  - `issuer_id: string`

    Tagged ID of the issuer whose tokens this rule accepts.

  - `issuer_name: string or null`

    Issuer's display name at read time.

  - `match: BetaFederationRuleMatch`

    Conditions the verified JWT must satisfy for this rule to apply. All populated matcher fields must pass.

    - `audience: optional string or null`

      Exact match against the `aud` claim (any element if array). When omitted, the JWT's `aud` must still equal Anthropic's expected audience for the issuer; setting this field overrides that default.

      maxLength: 1024

    - `claims: optional map[string] or null`

      Exact-match `{claim: value}` pairs against top-level claims. Only string-valued claims can be matched; use `condition` for non-string claims.

    - `condition: optional string or null`

      CEL expression over claims for logic the structural fields can't express. Must evaluate to a boolean and may reference only the `claims` variable; a constant-true expression (such as `true`) is rejected with 400.

      maxLength: 4096

    - `subject_prefix: optional string or null`

      Match the verified JWT `sub` claim. Exact match unless the value ends with `*`, in which case it is a prefix match. Example: `repo:my-org/my-repo:ref:refs/heads/main`.

      maxLength: 1024

  - `name: string`

    Admin-chosen slug identifier.

  - `oauth_scope: string`

    Space-separated OAuth scopes granted on the minted token.

  - `target: BetaServiceAccountTarget`

    What this rule targets. Check `type` before reading the other fields. Tokens minted via a rule whose target `type` is `service_account` act as that service account.

    - `type: "service_account"`

    - `service_account_id: string`

      Tagged ID of the service account to mint tokens for.

    - `service_account_name: optional string or null`

      Service account's display name at read time. Ignored on writes.

  - `token_lifetime_seconds: number`

    Lifetime in seconds of access tokens minted via this rule. Minted tokens are capped at `max(60, min(this value, 2 × remaining assertion validity))` seconds.

  - `updated_at: string`

    When this rule was last updated.

    format: date-time

  - `updated_by_actor_id: string or null`

    Tagged ID (`user_`/`svac_`) of the actor that last updated this rule.

  - `workspace_id: string or null`

    Legacy single-workspace binding. Prefer `workspace_ids` and the `/federation_rules/{federation_rule_id}/workspaces` sub-resource for managing workspace enablement.

  - `workspace_ids: array of string`

    Tagged IDs of the workspaces this rule is enabled for. May be empty for older rules that only carry the legacy `workspace_id` binding. Ignored at exchange time when `applies_to_all_workspaces` is true (the list may still be non-empty).

### Example

```bash
curl https://api.anthropic.com/v1/organizations/federation_rules/$FEDERATION_RULE_ID \
    -H 'anthropic-version: 2026-10-21' \
    -H "Authorization: Bearer $ANTHROPIC_API_KEY"
```

#### Response (200)

```json
{
  "id": "fdrl_01SDCCSbTxrXDpWc1phhtcfK",
  "applies_to_all_workspaces": true,
  "archived_at": "2019-12-27T18:11:19.117Z",
  "archived_by_actor_id": "archived_by_actor_id",
  "attributes": {
    "foo": "string"
  },
  "created_at": "2024-10-30T23:58:27.427722Z",
  "created_by_actor_id": "created_by_actor_id",
  "description": "description",
  "issuer_id": "issuer_id",
  "issuer_name": "issuer_name",
  "match": {
    "audience": "audience",
    "claims": {
      "foo": "string"
    },
    "condition": "condition",
    "subject_prefix": "subject_prefix"
  },
  "name": "prod-deploy-pipeline",
  "oauth_scope": "oauth_scope",
  "target": {
    "service_account_id": "svac_01SDCCSbTxrXDpWc1phhtcfK",
    "type": "service_account",
    "service_account_name": "service_account_name"
  },
  "token_lifetime_seconds": 0,
  "type": "federation_rule",
  "updated_at": "2024-10-30T23:58:27.427722Z",
  "updated_by_actor_id": "updated_by_actor_id",
  "workspace_id": "workspace_id",
  "workspace_ids": [
    "string"
  ]
}
```

## Update Federation Rule

**POST** `/v1/organizations/federation_rules/{federation_rule_id}`

**Requires an OAuth access token with the `org:admin` scope**, from `ant auth login --scope org:admin` or a workload identity federation rule; Admin API keys are not accepted. See [Manage WIF with the Admin API](https://platform.claude.com/docs/en/manage-claude/wif-admin-api?sdk=http).

Partially update a federation rule.

`issuer_id` is immutable. `match` and `target` are replaced as whole
objects when set. Referenced service accounts and workspaces must exist
in your organization; invalid references are rejected with a 400 error.
Archived rules cannot be updated; this returns 400. Create a new rule
instead. Rules on well-known shared issuers (GitHub Actions, GitLab,
Buildkite, Terraform Cloud, Google) must constrain tenant identity via
an identity-bearing claim, a tenant-pinning subject prefix (such as
`repo:YOUR_ORG/...`), or a CEL condition referencing one of those
identity claims (e.g. `claims.repository_owner`). On these issuers the
requirement is re-checked on every update; if an existing rule's stored
match does not yet constrain tenant identity, any update (even a rename
or description change) must also supply a conforming `match` in the same
request. With an OAuth token, you can
manage rules whose `oauth_scope` is `workspace:developer` or
`workspace:inference`. For other scopes, you may need a Console session. See
[Permissions and
constraints](https://platform.claude.com/docs/en/manage-claude/wif-admin-api?sdk=http#permissions-and-constraints).

### Path parameters

- `federation_rule_id: string`

  ID of the federation rule to update.

### Headers

- `"anthropic-version": optional string`

  The version of the Claude API you want to use.

  Read more about versioning and our version history [here](https://platform.claude.com/docs/en/api/versioning?sdk=http).

- `"anthropic-beta": optional array of AnthropicBeta`

  Optional header to specify the beta version(s) you want to use.

  - `string`

  - `"computer-use-2024-10-22"`

  - `"computer-use-2025-01-24"`

  - `"output-128k-2025-02-19"`

  - `"mcp-client-2025-04-04"`

  - `"mcp-client-2025-11-20"`

  - `"dev-full-thinking-2025-05-14"`

  - `"interleaved-thinking-2025-05-14"`

  - `"code-execution-2025-05-22"`

  - `"context-1m-2025-08-07"`

  - `"context-management-2025-06-27"`

  - `"model-context-window-exceeded-2025-08-26"`

  - `"fast-mode-2026-02-01"`

  - `"output-300k-2026-03-24"`

  - `"user-profiles-2026-03-24"`

  - `"user-profiles-2026-08-18"`

  - `"user-profiles-2026-09-04"`

  - `"advisor-tool-2026-03-01"`

  - `"managed-agents-2026-04-01"`

  - `"dreaming-2026-04-21"`

  - `"thinking-token-count-2026-05-13"`

  - `"server-side-fallback-2026-06-01"`

  - `"server-side-fallback-2026-07-01"`

  - `"fallback-credit-2026-06-01"`

  - `"fallback-credit-2026-07-01"`

  - `"agent-memory-2026-07-22"`

  - `"mid-conversation-tool-changes-2026-07-01"`

  - `"compact-2026-01-12"`

  - `"computer-use-2025-11-24"`

  - `"mcp-tunnels-2026-06-22"`

  - `"structured-outputs-2025-11-13"`

  - `"task-budgets-2026-03-13"`

  - `"thinking-display-updates-2026-08-18"`

  - `"mid-conversation-output-config-2026-07-01"`

  - `"thinking-binding-controls-2026-08-01"`

  - `"mid-conversation-system-clear-at-2026-08-21"`

  - `"compact-2026-09-04"`

  - `"inline-tools-2026-09-15"`

  - `"mcp-client-2026-09-15"`

  - `"ce-plugins-2026-09-01"`

  - `"spend-limit-reads-2026-09-26"`

  - `"telemetry-destinations-2026-08-11"`

  - `"webhooks-2026-10-07"`

  - `"admin-user-sign-out-2026-10-08"`

  - `"message-threads-2026-08-12"`

  - `"analytics-usage-cost-2026-08-24"`

  - `"experimental-claude-tag-2026-10-21"`

  - `"admin-ip-allowlist-2026-10-22"`

  - `"ce-claude-code-managed-settings-2026-10-06"`

  - `"ce-connectors-2026-09-16"`

  - `"ce-project-tags-2026-10-09"`

  - `"efs-2026-10-01"`

  - `"google-managed-data-controls-2026-09-01"`

  - `"mcp-client-2026-11-21"`

  - `"platform-efs-attestation-2026-11-05"`

  - `"resumption-2026-10-08"`

  - `"thinking-display-titles-2026-12-01"`

  - `"user-profiles-billing-2026-10-01"`

### Body parameters

- `applies_to_all_workspaces: optional boolean or null`

  When true, enables this rule for every workspace in the org (including workspaces created later). Setting `false` is rejected with 400 if no workspace would remain enabled; a rule with only a legacy `workspace_id` binding continues to mint.

- `attributes: optional map[string] or null`

  Replaces the CEL expressions `{name: expr}` extracting named values from claims. Send null to clear them. Not yet supported; any non-empty value is rejected with 400.

- `description: optional string or null`

  Replaces the description. Omit to leave unchanged; send `null` to clear (the field is stored as an empty string).

  maxLength: 2000

- `match: optional BetaFederationRuleMatch or null`

  Replaces the entire match object. All populated matcher fields must pass.

  - `audience: optional string or null`

    Exact match against the `aud` claim (any element if array). When omitted, the JWT's `aud` must still equal Anthropic's expected audience for the issuer; setting this field overrides that default.

    maxLength: 1024

  - `claims: optional map[string] or null`

    Exact-match `{claim: value}` pairs against top-level claims. Only string-valued claims can be matched; use `condition` for non-string claims.

  - `condition: optional string or null`

    CEL expression over claims for logic the structural fields can't express. Must evaluate to a boolean and may reference only the `claims` variable; a constant-true expression (such as `true`) is rejected with 400.

    maxLength: 4096

  - `subject_prefix: optional string or null`

    Match the verified JWT `sub` claim. Exact match unless the value ends with `*`, in which case it is a prefix match. Example: `repo:my-org/my-repo:ref:refs/heads/main`.

    maxLength: 1024

- `name: optional string or null`

  Replaces the slug identifier (lowercase, digits, hyphens). Unique within the organization; a duplicate name returns 409.

  minLength: 1, maxLength: 255

- `oauth_scope: optional string or null`

  Replaces the space-separated OAuth scopes granted on minted tokens. With an OAuth token, you can set `workspace:developer` or `workspace:inference`. To set other scopes, such as `org:admin`, you may need a Console session. See [Permissions and constraints](https://platform.claude.com/docs/en/manage-claude/wif-admin-api?sdk=http#permissions-and-constraints).

  minLength: 1

- `target: optional BetaServiceAccountTarget or null`

  Replaces the entire target object. Currently always a `service_account` target.

  - `type: "service_account"`

  - `service_account_id: string`

    Tagged ID of the service account to mint tokens for.

  - `service_account_name: optional string or null`

    Service account's display name at read time. Ignored on writes.

- `token_lifetime_seconds: optional number or null`

  Replaces the lifetime in seconds for access tokens minted via this rule (60-86400). Minted tokens are capped at `max(60, min(this value, 2 × remaining assertion validity))` seconds.

  minimum: 60, maximum: 86400

- `workspace_id: optional string or null`

  Replaces the existing single workspace enablement (the previous one is removed). Rejected with 400 if the rule is enabled for more than one workspace; use the `/federation_rules/{federation_rule_id}/workspaces` sub-resource instead.

### Returns

- `BetaFederationRule object`

  Authorization rule binding an external OIDC identity to Anthropic.

  Evaluates the match conditions and mints an OAuth access token for the
  resolved target, scoped to a single workspace where the rule is enabled
  (chosen by the caller at exchange time when the rule is enabled for more
  than one). For rules enabled via `workspace_ids` or
  `applies_to_all_workspaces`, the target service account must be a member
  of that workspace (it is implicitly a member of the default workspace);
  rules carrying only the legacy `workspace_id` binding do not enforce
  this.

  - `type: "federation_rule"`

    default: federation_rule

  - `id: string`

    Tagged ID of the federation rule.

  - `applies_to_all_workspaces: boolean`

    When true, this rule is enabled for every workspace in the org (including ones created after the rule). `workspace_ids` is ignored at exchange time.

  - `archived_at: string or null`

    If set, this rule is archived and rejects token exchange.

    format: date-time

  - `archived_by_actor_id: string or null`

    Tagged ID (`user_`/`svac_`) of the actor that archived this rule.

  - `attributes: map[string] or null`

    CEL expressions extracting named values from claims. Not yet supported; always null.

  - `created_at: string`

    When this rule was created.

    format: date-time

  - `created_by_actor_id: string or null`

    Tagged ID (`user_`/`svac_`) of the actor that created this rule.

  - `description: string or null`

    Optional free-text description.

  - `issuer_id: string`

    Tagged ID of the issuer whose tokens this rule accepts.

  - `issuer_name: string or null`

    Issuer's display name at read time.

  - `match: BetaFederationRuleMatch`

    Conditions the verified JWT must satisfy for this rule to apply. All populated matcher fields must pass.

    - `audience: optional string or null`

      Exact match against the `aud` claim (any element if array). When omitted, the JWT's `aud` must still equal Anthropic's expected audience for the issuer; setting this field overrides that default.

      maxLength: 1024

    - `claims: optional map[string] or null`

      Exact-match `{claim: value}` pairs against top-level claims. Only string-valued claims can be matched; use `condition` for non-string claims.

    - `condition: optional string or null`

      CEL expression over claims for logic the structural fields can't express. Must evaluate to a boolean and may reference only the `claims` variable; a constant-true expression (such as `true`) is rejected with 400.

      maxLength: 4096

    - `subject_prefix: optional string or null`

      Match the verified JWT `sub` claim. Exact match unless the value ends with `*`, in which case it is a prefix match. Example: `repo:my-org/my-repo:ref:refs/heads/main`.

      maxLength: 1024

  - `name: string`

    Admin-chosen slug identifier.

  - `oauth_scope: string`

    Space-separated OAuth scopes granted on the minted token.

  - `target: BetaServiceAccountTarget`

    What this rule targets. Check `type` before reading the other fields. Tokens minted via a rule whose target `type` is `service_account` act as that service account.

    - `type: "service_account"`

    - `service_account_id: string`

      Tagged ID of the service account to mint tokens for.

    - `service_account_name: optional string or null`

      Service account's display name at read time. Ignored on writes.

  - `token_lifetime_seconds: number`

    Lifetime in seconds of access tokens minted via this rule. Minted tokens are capped at `max(60, min(this value, 2 × remaining assertion validity))` seconds.

  - `updated_at: string`

    When this rule was last updated.

    format: date-time

  - `updated_by_actor_id: string or null`

    Tagged ID (`user_`/`svac_`) of the actor that last updated this rule.

  - `workspace_id: string or null`

    Legacy single-workspace binding. Prefer `workspace_ids` and the `/federation_rules/{federation_rule_id}/workspaces` sub-resource for managing workspace enablement.

  - `workspace_ids: array of string`

    Tagged IDs of the workspaces this rule is enabled for. May be empty for older rules that only carry the legacy `workspace_id` binding. Ignored at exchange time when `applies_to_all_workspaces` is true (the list may still be non-empty).

### Errors

Any method can also return the general [HTTP errors](https://platform.claude.com/docs/en/api/errors?sdk=http).

Each code below is the value of `error.details.error_code` in the response body.

- `sandbox_egress_restricted` (HTTP status 403)

  The request came from a Claude sandbox with restricted network access, which is not allowed to make this request. Send it from outside the sandbox, or from a sandbox with unrestricted network access.

### Example

```bash
curl https://api.anthropic.com/v1/organizations/federation_rules/$FEDERATION_RULE_ID \
    -H 'Content-Type: application/json' \
    -H 'anthropic-version: 2026-10-21' \
    -H "Authorization: Bearer $ANTHROPIC_API_KEY" \
    -d '{}'
```

#### Response (200)

```json
{
  "id": "fdrl_01SDCCSbTxrXDpWc1phhtcfK",
  "applies_to_all_workspaces": true,
  "archived_at": "2019-12-27T18:11:19.117Z",
  "archived_by_actor_id": "archived_by_actor_id",
  "attributes": {
    "foo": "string"
  },
  "created_at": "2024-10-30T23:58:27.427722Z",
  "created_by_actor_id": "created_by_actor_id",
  "description": "description",
  "issuer_id": "issuer_id",
  "issuer_name": "issuer_name",
  "match": {
    "audience": "audience",
    "claims": {
      "foo": "string"
    },
    "condition": "condition",
    "subject_prefix": "subject_prefix"
  },
  "name": "prod-deploy-pipeline",
  "oauth_scope": "oauth_scope",
  "target": {
    "service_account_id": "svac_01SDCCSbTxrXDpWc1phhtcfK",
    "type": "service_account",
    "service_account_name": "service_account_name"
  },
  "token_lifetime_seconds": 0,
  "type": "federation_rule",
  "updated_at": "2024-10-30T23:58:27.427722Z",
  "updated_by_actor_id": "updated_by_actor_id",
  "workspace_id": "workspace_id",
  "workspace_ids": [
    "string"
  ]
}
```

## Archive Federation Rule

**POST** `/v1/organizations/federation_rules/{federation_rule_id}/archive`

**Requires an OAuth access token with the `org:admin` scope**, from `ant auth login --scope org:admin` or a workload identity federation rule; Admin API keys are not accepted. See [Manage WIF with the Admin API](https://platform.claude.com/docs/en/manage-claude/wif-admin-api?sdk=http).

Archive a federation rule.

Token exchange through this rule stops immediately. Idempotent;
re-archiving returns the rule with its original `archived_at`. Archiving
clears the rule's workspace targeting (`workspace_id` and
`workspace_ids` are emptied). Tokens already minted before archive
remain valid until they expire. With an OAuth token, you can
manage rules whose `oauth_scope` is `workspace:developer` or
`workspace:inference`. For other scopes, you may need a Console session. See
[Permissions and
constraints](https://platform.claude.com/docs/en/manage-claude/wif-admin-api?sdk=http#permissions-and-constraints).

### Path parameters

- `federation_rule_id: string`

  ID of the federation rule to archive.

### Headers

- `"anthropic-version": optional string`

  The version of the Claude API you want to use.

  Read more about versioning and our version history [here](https://platform.claude.com/docs/en/api/versioning?sdk=http).

- `"anthropic-beta": optional array of AnthropicBeta`

  Optional header to specify the beta version(s) you want to use.

  - `string`

  - `"computer-use-2024-10-22"`

  - `"computer-use-2025-01-24"`

  - `"output-128k-2025-02-19"`

  - `"mcp-client-2025-04-04"`

  - `"mcp-client-2025-11-20"`

  - `"dev-full-thinking-2025-05-14"`

  - `"interleaved-thinking-2025-05-14"`

  - `"code-execution-2025-05-22"`

  - `"context-1m-2025-08-07"`

  - `"context-management-2025-06-27"`

  - `"model-context-window-exceeded-2025-08-26"`

  - `"fast-mode-2026-02-01"`

  - `"output-300k-2026-03-24"`

  - `"user-profiles-2026-03-24"`

  - `"user-profiles-2026-08-18"`

  - `"user-profiles-2026-09-04"`

  - `"advisor-tool-2026-03-01"`

  - `"managed-agents-2026-04-01"`

  - `"dreaming-2026-04-21"`

  - `"thinking-token-count-2026-05-13"`

  - `"server-side-fallback-2026-06-01"`

  - `"server-side-fallback-2026-07-01"`

  - `"fallback-credit-2026-06-01"`

  - `"fallback-credit-2026-07-01"`

  - `"agent-memory-2026-07-22"`

  - `"mid-conversation-tool-changes-2026-07-01"`

  - `"compact-2026-01-12"`

  - `"computer-use-2025-11-24"`

  - `"mcp-tunnels-2026-06-22"`

  - `"structured-outputs-2025-11-13"`

  - `"task-budgets-2026-03-13"`

  - `"thinking-display-updates-2026-08-18"`

  - `"mid-conversation-output-config-2026-07-01"`

  - `"thinking-binding-controls-2026-08-01"`

  - `"mid-conversation-system-clear-at-2026-08-21"`

  - `"compact-2026-09-04"`

  - `"inline-tools-2026-09-15"`

  - `"mcp-client-2026-09-15"`

  - `"ce-plugins-2026-09-01"`

  - `"spend-limit-reads-2026-09-26"`

  - `"telemetry-destinations-2026-08-11"`

  - `"webhooks-2026-10-07"`

  - `"admin-user-sign-out-2026-10-08"`

  - `"message-threads-2026-08-12"`

  - `"analytics-usage-cost-2026-08-24"`

  - `"experimental-claude-tag-2026-10-21"`

  - `"admin-ip-allowlist-2026-10-22"`

  - `"ce-claude-code-managed-settings-2026-10-06"`

  - `"ce-connectors-2026-09-16"`

  - `"ce-project-tags-2026-10-09"`

  - `"efs-2026-10-01"`

  - `"google-managed-data-controls-2026-09-01"`

  - `"mcp-client-2026-11-21"`

  - `"platform-efs-attestation-2026-11-05"`

  - `"resumption-2026-10-08"`

  - `"thinking-display-titles-2026-12-01"`

  - `"user-profiles-billing-2026-10-01"`

### Returns

- `BetaFederationRule object`

  Authorization rule binding an external OIDC identity to Anthropic.

  Evaluates the match conditions and mints an OAuth access token for the
  resolved target, scoped to a single workspace where the rule is enabled
  (chosen by the caller at exchange time when the rule is enabled for more
  than one). For rules enabled via `workspace_ids` or
  `applies_to_all_workspaces`, the target service account must be a member
  of that workspace (it is implicitly a member of the default workspace);
  rules carrying only the legacy `workspace_id` binding do not enforce
  this.

  - `type: "federation_rule"`

    default: federation_rule

  - `id: string`

    Tagged ID of the federation rule.

  - `applies_to_all_workspaces: boolean`

    When true, this rule is enabled for every workspace in the org (including ones created after the rule). `workspace_ids` is ignored at exchange time.

  - `archived_at: string or null`

    If set, this rule is archived and rejects token exchange.

    format: date-time

  - `archived_by_actor_id: string or null`

    Tagged ID (`user_`/`svac_`) of the actor that archived this rule.

  - `attributes: map[string] or null`

    CEL expressions extracting named values from claims. Not yet supported; always null.

  - `created_at: string`

    When this rule was created.

    format: date-time

  - `created_by_actor_id: string or null`

    Tagged ID (`user_`/`svac_`) of the actor that created this rule.

  - `description: string or null`

    Optional free-text description.

  - `issuer_id: string`

    Tagged ID of the issuer whose tokens this rule accepts.

  - `issuer_name: string or null`

    Issuer's display name at read time.

  - `match: BetaFederationRuleMatch`

    Conditions the verified JWT must satisfy for this rule to apply. All populated matcher fields must pass.

    - `audience: optional string or null`

      Exact match against the `aud` claim (any element if array). When omitted, the JWT's `aud` must still equal Anthropic's expected audience for the issuer; setting this field overrides that default.

      maxLength: 1024

    - `claims: optional map[string] or null`

      Exact-match `{claim: value}` pairs against top-level claims. Only string-valued claims can be matched; use `condition` for non-string claims.

    - `condition: optional string or null`

      CEL expression over claims for logic the structural fields can't express. Must evaluate to a boolean and may reference only the `claims` variable; a constant-true expression (such as `true`) is rejected with 400.

      maxLength: 4096

    - `subject_prefix: optional string or null`

      Match the verified JWT `sub` claim. Exact match unless the value ends with `*`, in which case it is a prefix match. Example: `repo:my-org/my-repo:ref:refs/heads/main`.

      maxLength: 1024

  - `name: string`

    Admin-chosen slug identifier.

  - `oauth_scope: string`

    Space-separated OAuth scopes granted on the minted token.

  - `target: BetaServiceAccountTarget`

    What this rule targets. Check `type` before reading the other fields. Tokens minted via a rule whose target `type` is `service_account` act as that service account.

    - `type: "service_account"`

    - `service_account_id: string`

      Tagged ID of the service account to mint tokens for.

    - `service_account_name: optional string or null`

      Service account's display name at read time. Ignored on writes.

  - `token_lifetime_seconds: number`

    Lifetime in seconds of access tokens minted via this rule. Minted tokens are capped at `max(60, min(this value, 2 × remaining assertion validity))` seconds.

  - `updated_at: string`

    When this rule was last updated.

    format: date-time

  - `updated_by_actor_id: string or null`

    Tagged ID (`user_`/`svac_`) of the actor that last updated this rule.

  - `workspace_id: string or null`

    Legacy single-workspace binding. Prefer `workspace_ids` and the `/federation_rules/{federation_rule_id}/workspaces` sub-resource for managing workspace enablement.

  - `workspace_ids: array of string`

    Tagged IDs of the workspaces this rule is enabled for. May be empty for older rules that only carry the legacy `workspace_id` binding. Ignored at exchange time when `applies_to_all_workspaces` is true (the list may still be non-empty).

### Errors

Any method can also return the general [HTTP errors](https://platform.claude.com/docs/en/api/errors?sdk=http).

Each code below is the value of `error.details.error_code` in the response body.

- `sandbox_egress_restricted` (HTTP status 403)

  The request came from a Claude sandbox with restricted network access, which is not allowed to make this request. Send it from outside the sandbox, or from a sandbox with unrestricted network access.

### Example

```bash
curl https://api.anthropic.com/v1/organizations/federation_rules/$FEDERATION_RULE_ID/archive \
    -X POST \
    -H 'Content-Length: 0' \
    -H 'anthropic-version: 2026-10-21' \
    -H "Authorization: Bearer $ANTHROPIC_API_KEY"
```

#### Response (200)

```json
{
  "id": "fdrl_01SDCCSbTxrXDpWc1phhtcfK",
  "applies_to_all_workspaces": true,
  "archived_at": "2019-12-27T18:11:19.117Z",
  "archived_by_actor_id": "archived_by_actor_id",
  "attributes": {
    "foo": "string"
  },
  "created_at": "2024-10-30T23:58:27.427722Z",
  "created_by_actor_id": "created_by_actor_id",
  "description": "description",
  "issuer_id": "issuer_id",
  "issuer_name": "issuer_name",
  "match": {
    "audience": "audience",
    "claims": {
      "foo": "string"
    },
    "condition": "condition",
    "subject_prefix": "subject_prefix"
  },
  "name": "prod-deploy-pipeline",
  "oauth_scope": "oauth_scope",
  "target": {
    "service_account_id": "svac_01SDCCSbTxrXDpWc1phhtcfK",
    "type": "service_account",
    "service_account_name": "service_account_name"
  },
  "token_lifetime_seconds": 0,
  "type": "federation_rule",
  "updated_at": "2024-10-30T23:58:27.427722Z",
  "updated_by_actor_id": "updated_by_actor_id",
  "workspace_id": "workspace_id",
  "workspace_ids": [
    "string"
  ]
}
```

## Domain types

### Beta Federation Rule

- `BetaFederationRule object`

  Authorization rule binding an external OIDC identity to Anthropic.

  Evaluates the match conditions and mints an OAuth access token for the
  resolved target, scoped to a single workspace where the rule is enabled
  (chosen by the caller at exchange time when the rule is enabled for more
  than one). For rules enabled via `workspace_ids` or
  `applies_to_all_workspaces`, the target service account must be a member
  of that workspace (it is implicitly a member of the default workspace);
  rules carrying only the legacy `workspace_id` binding do not enforce
  this.

  - `type: "federation_rule"`

    default: federation_rule

  - `id: string`

    Tagged ID of the federation rule.

  - `applies_to_all_workspaces: boolean`

    When true, this rule is enabled for every workspace in the org (including ones created after the rule). `workspace_ids` is ignored at exchange time.

  - `archived_at: string or null`

    If set, this rule is archived and rejects token exchange.

    format: date-time

  - `archived_by_actor_id: string or null`

    Tagged ID (`user_`/`svac_`) of the actor that archived this rule.

  - `attributes: map[string] or null`

    CEL expressions extracting named values from claims. Not yet supported; always null.

  - `created_at: string`

    When this rule was created.

    format: date-time

  - `created_by_actor_id: string or null`

    Tagged ID (`user_`/`svac_`) of the actor that created this rule.

  - `description: string or null`

    Optional free-text description.

  - `issuer_id: string`

    Tagged ID of the issuer whose tokens this rule accepts.

  - `issuer_name: string or null`

    Issuer's display name at read time.

  - `match: BetaFederationRuleMatch`

    Conditions the verified JWT must satisfy for this rule to apply. All populated matcher fields must pass.

    - `audience: optional string or null`

      Exact match against the `aud` claim (any element if array). When omitted, the JWT's `aud` must still equal Anthropic's expected audience for the issuer; setting this field overrides that default.

      maxLength: 1024

    - `claims: optional map[string] or null`

      Exact-match `{claim: value}` pairs against top-level claims. Only string-valued claims can be matched; use `condition` for non-string claims.

    - `condition: optional string or null`

      CEL expression over claims for logic the structural fields can't express. Must evaluate to a boolean and may reference only the `claims` variable; a constant-true expression (such as `true`) is rejected with 400.

      maxLength: 4096

    - `subject_prefix: optional string or null`

      Match the verified JWT `sub` claim. Exact match unless the value ends with `*`, in which case it is a prefix match. Example: `repo:my-org/my-repo:ref:refs/heads/main`.

      maxLength: 1024

  - `name: string`

    Admin-chosen slug identifier.

  - `oauth_scope: string`

    Space-separated OAuth scopes granted on the minted token.

  - `target: BetaServiceAccountTarget`

    What this rule targets. Check `type` before reading the other fields. Tokens minted via a rule whose target `type` is `service_account` act as that service account.

    - `type: "service_account"`

    - `service_account_id: string`

      Tagged ID of the service account to mint tokens for.

    - `service_account_name: optional string or null`

      Service account's display name at read time. Ignored on writes.

  - `token_lifetime_seconds: number`

    Lifetime in seconds of access tokens minted via this rule. Minted tokens are capped at `max(60, min(this value, 2 × remaining assertion validity))` seconds.

  - `updated_at: string`

    When this rule was last updated.

    format: date-time

  - `updated_by_actor_id: string or null`

    Tagged ID (`user_`/`svac_`) of the actor that last updated this rule.

  - `workspace_id: string or null`

    Legacy single-workspace binding. Prefer `workspace_ids` and the `/federation_rules/{federation_rule_id}/workspaces` sub-resource for managing workspace enablement.

  - `workspace_ids: array of string`

    Tagged IDs of the workspaces this rule is enabled for. May be empty for older rules that only carry the legacy `workspace_id` binding. Ignored at exchange time when `applies_to_all_workspaces` is true (the list may still be non-empty).

### Beta Federation Rule Match

- `BetaFederationRuleMatch object`

  Does the incoming JWT qualify?

  All populated fields must pass; omitted fields are skipped. At least one
  of `subject_prefix` (other than a wildcard-only value like `*`), `claims`,
  or `condition` is required; `audience` alone is not sufficient, and neither
  is an `iss` entry in `claims` that equals the issuer's own `issuer_url`,
  which narrows nothing.

  - `audience: optional string or null`

    Exact match against the `aud` claim (any element if array). When omitted, the JWT's `aud` must still equal Anthropic's expected audience for the issuer; setting this field overrides that default.

    maxLength: 1024

  - `claims: optional map[string] or null`

    Exact-match `{claim: value}` pairs against top-level claims. Only string-valued claims can be matched; use `condition` for non-string claims.

  - `condition: optional string or null`

    CEL expression over claims for logic the structural fields can't express. Must evaluate to a boolean and may reference only the `claims` variable; a constant-true expression (such as `true`) is rejected with 400.

    maxLength: 4096

  - `subject_prefix: optional string or null`

    Match the verified JWT `sub` claim. Exact match unless the value ends with `*`, in which case it is a prefix match. Example: `repo:my-org/my-repo:ref:refs/heads/main`.

    maxLength: 1024

### Beta Federation Rule Workspace

- `BetaFederationRuleWorkspace object`

  - `type: "federation_rule_workspace"`

    default: federation_rule_workspace

  - `created_at: string`

    When this workspace was enabled for the rule.

    format: date-time

  - `created_by_actor_id: string or null`

    Tagged ID (`user_...` or `svac_...`) of the actor that enabled this workspace for the rule, if known.

  - `federation_rule_id: string`

    Tagged ID of the federation rule.

  - `workspace_id: string`

    Tagged ID of the workspace this rule is enabled for.

  - `workspace_name: string or null`

    Workspace display name. Populated when listing; null in the enable response.

### Beta Service Account Target

- `BetaServiceAccountTarget object`

  Bind to a fixed service account by ID.

  - `type: "service_account"`

  - `service_account_id: string`

    Tagged ID of the service account to mint tokens for.

  - `service_account_name: optional string or null`

    Service account's display name at read time. Ignored on writes.

## Rules › Workspaces

### Add Federation Rule Workspace

**POST** `/v1/organizations/federation_rules/{federation_rule_id}/workspaces`

**Requires an OAuth access token with the `org:admin` scope**, from `ant auth login --scope org:admin` or a workload identity federation rule; Admin API keys are not accepted. See [Manage WIF with the Admin API](https://platform.claude.com/docs/en/manage-claude/wif-admin-api?sdk=http).

Enable a federation rule for a workspace.

Idempotent; re-enabling returns the existing enablement. The rule and
workspace must both belong to your organization. Membership of the
rule's target service account in this workspace is not checked at
enablement: token exchange into this workspace is rejected unless the
target is a member (it is implicitly a member of the default workspace).
Archived rules are rejected with 400. With an OAuth token, you can
manage rules whose `oauth_scope` is `workspace:developer` or
`workspace:inference`. For other scopes, you may need a Console session. See
[Permissions and
constraints](https://platform.claude.com/docs/en/manage-claude/wif-admin-api?sdk=http#permissions-and-constraints).

#### Path parameters

- `federation_rule_id: string`

  ID of the federation rule.

#### Headers

- `"anthropic-version": optional string`

  The version of the Claude API you want to use.

  Read more about versioning and our version history [here](https://platform.claude.com/docs/en/api/versioning?sdk=http).

- `"anthropic-beta": optional array of AnthropicBeta`

  Optional header to specify the beta version(s) you want to use.

  - `string`

  - `"computer-use-2024-10-22"`

  - `"computer-use-2025-01-24"`

  - `"output-128k-2025-02-19"`

  - `"mcp-client-2025-04-04"`

  - `"mcp-client-2025-11-20"`

  - `"dev-full-thinking-2025-05-14"`

  - `"interleaved-thinking-2025-05-14"`

  - `"code-execution-2025-05-22"`

  - `"context-1m-2025-08-07"`

  - `"context-management-2025-06-27"`

  - `"model-context-window-exceeded-2025-08-26"`

  - `"fast-mode-2026-02-01"`

  - `"output-300k-2026-03-24"`

  - `"user-profiles-2026-03-24"`

  - `"user-profiles-2026-08-18"`

  - `"user-profiles-2026-09-04"`

  - `"advisor-tool-2026-03-01"`

  - `"managed-agents-2026-04-01"`

  - `"dreaming-2026-04-21"`

  - `"thinking-token-count-2026-05-13"`

  - `"server-side-fallback-2026-06-01"`

  - `"server-side-fallback-2026-07-01"`

  - `"fallback-credit-2026-06-01"`

  - `"fallback-credit-2026-07-01"`

  - `"agent-memory-2026-07-22"`

  - `"mid-conversation-tool-changes-2026-07-01"`

  - `"compact-2026-01-12"`

  - `"computer-use-2025-11-24"`

  - `"mcp-tunnels-2026-06-22"`

  - `"structured-outputs-2025-11-13"`

  - `"task-budgets-2026-03-13"`

  - `"thinking-display-updates-2026-08-18"`

  - `"mid-conversation-output-config-2026-07-01"`

  - `"thinking-binding-controls-2026-08-01"`

  - `"mid-conversation-system-clear-at-2026-08-21"`

  - `"compact-2026-09-04"`

  - `"inline-tools-2026-09-15"`

  - `"mcp-client-2026-09-15"`

  - `"ce-plugins-2026-09-01"`

  - `"spend-limit-reads-2026-09-26"`

  - `"telemetry-destinations-2026-08-11"`

  - `"webhooks-2026-10-07"`

  - `"admin-user-sign-out-2026-10-08"`

  - `"message-threads-2026-08-12"`

  - `"analytics-usage-cost-2026-08-24"`

  - `"experimental-claude-tag-2026-10-21"`

  - `"admin-ip-allowlist-2026-10-22"`

  - `"ce-claude-code-managed-settings-2026-10-06"`

  - `"ce-connectors-2026-09-16"`

  - `"ce-project-tags-2026-10-09"`

  - `"efs-2026-10-01"`

  - `"google-managed-data-controls-2026-09-01"`

  - `"mcp-client-2026-11-21"`

  - `"platform-efs-attestation-2026-11-05"`

  - `"resumption-2026-10-08"`

  - `"thinking-display-titles-2026-12-01"`

  - `"user-profiles-billing-2026-10-01"`

#### Body parameters

- `workspace_id: string`

  Tagged ID of the workspace to enable this rule for.

#### Returns

- `BetaFederationRuleWorkspace object`

  - `type: "federation_rule_workspace"`

    default: federation_rule_workspace

  - `created_at: string`

    When this workspace was enabled for the rule.

    format: date-time

  - `created_by_actor_id: string or null`

    Tagged ID (`user_...` or `svac_...`) of the actor that enabled this workspace for the rule, if known.

  - `federation_rule_id: string`

    Tagged ID of the federation rule.

  - `workspace_id: string`

    Tagged ID of the workspace this rule is enabled for.

  - `workspace_name: string or null`

    Workspace display name. Populated when listing; null in the enable response.

#### Errors

Any method can also return the general [HTTP errors](https://platform.claude.com/docs/en/api/errors?sdk=http).

Each code below is the value of `error.details.error_code` in the response body.

- `sandbox_egress_restricted` (HTTP status 403)

  The request came from a Claude sandbox with restricted network access, which is not allowed to make this request. Send it from outside the sandbox, or from a sandbox with unrestricted network access.

#### Example

```bash
curl https://api.anthropic.com/v1/organizations/federation_rules/$FEDERATION_RULE_ID/workspaces \
    -H 'Content-Type: application/json' \
    -H 'anthropic-version: 2026-10-21' \
    -H "Authorization: Bearer $ANTHROPIC_API_KEY" \
    -d '{
          "workspace_id": "wrkspc_01AbCdEfGhJkLmNpQrStUvWx"
        }'
```

##### Response (200)

```json
{
  "created_at": "2024-10-30T23:58:27.427722Z",
  "created_by_actor_id": "created_by_actor_id",
  "federation_rule_id": "federation_rule_id",
  "type": "federation_rule_workspace",
  "workspace_id": "workspace_id",
  "workspace_name": "workspace_name"
}
```

### List Federation Rule Workspaces

**GET** `/v1/organizations/federation_rules/{federation_rule_id}/workspaces`

**Requires an OAuth access token with the `org:admin` scope**, from `ant auth login --scope org:admin` or a workload identity federation rule; Admin API keys are not accepted. See [Manage WIF with the Admin API](https://platform.claude.com/docs/en/manage-claude/wif-admin-api?sdk=http).

List workspaces where this federation rule is enabled.

Returns all workspace enablements in a single response; the `limit` and
`page` parameters are accepted but have no effect, and `next_page` is
always `null`. Returns explicit per-workspace enablements only; for
rules with `applies_to_all_workspaces` or a legacy single
`workspace_id`, check those fields on the rule itself.

#### Path parameters

- `federation_rule_id: string`

  ID of the federation rule.

#### Query parameters

- `limit: optional number`

  Number of results per page.

  default: 20, minimum: 1, maximum: 100

- `page: optional string`

  Opaque cursor from a previous response's `next_page`.

#### Headers

- `"anthropic-version": optional string`

  The version of the Claude API you want to use.

  Read more about versioning and our version history [here](https://platform.claude.com/docs/en/api/versioning?sdk=http).

- `"anthropic-beta": optional array of AnthropicBeta`

  Optional header to specify the beta version(s) you want to use.

  - `string`

  - `"computer-use-2024-10-22"`

  - `"computer-use-2025-01-24"`

  - `"output-128k-2025-02-19"`

  - `"mcp-client-2025-04-04"`

  - `"mcp-client-2025-11-20"`

  - `"dev-full-thinking-2025-05-14"`

  - `"interleaved-thinking-2025-05-14"`

  - `"code-execution-2025-05-22"`

  - `"context-1m-2025-08-07"`

  - `"context-management-2025-06-27"`

  - `"model-context-window-exceeded-2025-08-26"`

  - `"fast-mode-2026-02-01"`

  - `"output-300k-2026-03-24"`

  - `"user-profiles-2026-03-24"`

  - `"user-profiles-2026-08-18"`

  - `"user-profiles-2026-09-04"`

  - `"advisor-tool-2026-03-01"`

  - `"managed-agents-2026-04-01"`

  - `"dreaming-2026-04-21"`

  - `"thinking-token-count-2026-05-13"`

  - `"server-side-fallback-2026-06-01"`

  - `"server-side-fallback-2026-07-01"`

  - `"fallback-credit-2026-06-01"`

  - `"fallback-credit-2026-07-01"`

  - `"agent-memory-2026-07-22"`

  - `"mid-conversation-tool-changes-2026-07-01"`

  - `"compact-2026-01-12"`

  - `"computer-use-2025-11-24"`

  - `"mcp-tunnels-2026-06-22"`

  - `"structured-outputs-2025-11-13"`

  - `"task-budgets-2026-03-13"`

  - `"thinking-display-updates-2026-08-18"`

  - `"mid-conversation-output-config-2026-07-01"`

  - `"thinking-binding-controls-2026-08-01"`

  - `"mid-conversation-system-clear-at-2026-08-21"`

  - `"compact-2026-09-04"`

  - `"inline-tools-2026-09-15"`

  - `"mcp-client-2026-09-15"`

  - `"ce-plugins-2026-09-01"`

  - `"spend-limit-reads-2026-09-26"`

  - `"telemetry-destinations-2026-08-11"`

  - `"webhooks-2026-10-07"`

  - `"admin-user-sign-out-2026-10-08"`

  - `"message-threads-2026-08-12"`

  - `"analytics-usage-cost-2026-08-24"`

  - `"experimental-claude-tag-2026-10-21"`

  - `"admin-ip-allowlist-2026-10-22"`

  - `"ce-claude-code-managed-settings-2026-10-06"`

  - `"ce-connectors-2026-09-16"`

  - `"ce-project-tags-2026-10-09"`

  - `"efs-2026-10-01"`

  - `"google-managed-data-controls-2026-09-01"`

  - `"mcp-client-2026-11-21"`

  - `"platform-efs-attestation-2026-11-05"`

  - `"resumption-2026-10-08"`

  - `"thinking-display-titles-2026-12-01"`

  - `"user-profiles-billing-2026-10-01"`

#### Returns

- `data: array of BetaFederationRuleWorkspace`

  - `type: "federation_rule_workspace"`

    default: federation_rule_workspace

  - `created_at: string`

    When this workspace was enabled for the rule.

    format: date-time

  - `created_by_actor_id: string or null`

    Tagged ID (`user_...` or `svac_...`) of the actor that enabled this workspace for the rule, if known.

  - `federation_rule_id: string`

    Tagged ID of the federation rule.

  - `workspace_id: string`

    Tagged ID of the workspace this rule is enabled for.

  - `workspace_name: string or null`

    Workspace display name. Populated when listing; null in the enable response.

- `next_page: string or null`

  Opaque cursor for the next page; null when there are no more results.

#### Example

```bash
curl https://api.anthropic.com/v1/organizations/federation_rules/$FEDERATION_RULE_ID/workspaces \
    -H 'anthropic-version: 2026-10-21' \
    -H "Authorization: Bearer $ANTHROPIC_API_KEY"
```

##### Response (200)

```json
{
  "data": [
    {
      "created_at": "2024-10-30T23:58:27.427722Z",
      "created_by_actor_id": "created_by_actor_id",
      "federation_rule_id": "federation_rule_id",
      "type": "federation_rule_workspace",
      "workspace_id": "workspace_id",
      "workspace_name": "workspace_name"
    }
  ],
  "next_page": "next_page"
}
```

### Remove Federation Rule Workspace

**DELETE** `/v1/organizations/federation_rules/{federation_rule_id}/workspaces/{workspace_id}`

**Requires an OAuth access token with the `org:admin` scope**, from `ant auth login --scope org:admin` or a workload identity federation rule; Admin API keys are not accepted. See [Manage WIF with the Admin API](https://platform.claude.com/docs/en/manage-claude/wif-admin-api?sdk=http).

Disable a federation rule for a workspace.

Idempotent; succeeds even if the enablement was already removed. With an
OAuth token, you can manage rules whose `oauth_scope` is
`workspace:developer` or `workspace:inference`. For other scopes, you may
need a Console session. See [Permissions and
constraints](https://platform.claude.com/docs/en/manage-claude/wif-admin-api?sdk=http#permissions-and-constraints).

#### Path parameters

- `federation_rule_id: string`

  ID of the federation rule.

- `workspace_id: string`

  ID of the workspace to disable for.

#### Headers

- `"anthropic-version": optional string`

  The version of the Claude API you want to use.

  Read more about versioning and our version history [here](https://platform.claude.com/docs/en/api/versioning?sdk=http).

- `"anthropic-beta": optional array of AnthropicBeta`

  Optional header to specify the beta version(s) you want to use.

  - `string`

  - `"computer-use-2024-10-22"`

  - `"computer-use-2025-01-24"`

  - `"output-128k-2025-02-19"`

  - `"mcp-client-2025-04-04"`

  - `"mcp-client-2025-11-20"`

  - `"dev-full-thinking-2025-05-14"`

  - `"interleaved-thinking-2025-05-14"`

  - `"code-execution-2025-05-22"`

  - `"context-1m-2025-08-07"`

  - `"context-management-2025-06-27"`

  - `"model-context-window-exceeded-2025-08-26"`

  - `"fast-mode-2026-02-01"`

  - `"output-300k-2026-03-24"`

  - `"user-profiles-2026-03-24"`

  - `"user-profiles-2026-08-18"`

  - `"user-profiles-2026-09-04"`

  - `"advisor-tool-2026-03-01"`

  - `"managed-agents-2026-04-01"`

  - `"dreaming-2026-04-21"`

  - `"thinking-token-count-2026-05-13"`

  - `"server-side-fallback-2026-06-01"`

  - `"server-side-fallback-2026-07-01"`

  - `"fallback-credit-2026-06-01"`

  - `"fallback-credit-2026-07-01"`

  - `"agent-memory-2026-07-22"`

  - `"mid-conversation-tool-changes-2026-07-01"`

  - `"compact-2026-01-12"`

  - `"computer-use-2025-11-24"`

  - `"mcp-tunnels-2026-06-22"`

  - `"structured-outputs-2025-11-13"`

  - `"task-budgets-2026-03-13"`

  - `"thinking-display-updates-2026-08-18"`

  - `"mid-conversation-output-config-2026-07-01"`

  - `"thinking-binding-controls-2026-08-01"`

  - `"mid-conversation-system-clear-at-2026-08-21"`

  - `"compact-2026-09-04"`

  - `"inline-tools-2026-09-15"`

  - `"mcp-client-2026-09-15"`

  - `"ce-plugins-2026-09-01"`

  - `"spend-limit-reads-2026-09-26"`

  - `"telemetry-destinations-2026-08-11"`

  - `"webhooks-2026-10-07"`

  - `"admin-user-sign-out-2026-10-08"`

  - `"message-threads-2026-08-12"`

  - `"analytics-usage-cost-2026-08-24"`

  - `"experimental-claude-tag-2026-10-21"`

  - `"admin-ip-allowlist-2026-10-22"`

  - `"ce-claude-code-managed-settings-2026-10-06"`

  - `"ce-connectors-2026-09-16"`

  - `"ce-project-tags-2026-10-09"`

  - `"efs-2026-10-01"`

  - `"google-managed-data-controls-2026-09-01"`

  - `"mcp-client-2026-11-21"`

  - `"platform-efs-attestation-2026-11-05"`

  - `"resumption-2026-10-08"`

  - `"thinking-display-titles-2026-12-01"`

  - `"user-profiles-billing-2026-10-01"`

#### Returns

- `type: "federation_rule_workspace_deleted"`

  default: federation_rule_workspace_deleted

- `federation_rule_id: string`

  Tagged ID of the federation rule.

- `workspace_id: string`

  Tagged ID of the workspace named in the delete request. Removal is idempotent.

#### Errors

Any method can also return the general [HTTP errors](https://platform.claude.com/docs/en/api/errors?sdk=http).

Each code below is the value of `error.details.error_code` in the response body.

- `sandbox_egress_restricted` (HTTP status 403)

  The request came from a Claude sandbox with restricted network access, which is not allowed to make this request. Send it from outside the sandbox, or from a sandbox with unrestricted network access.

#### Example

```bash
curl https://api.anthropic.com/v1/organizations/federation_rules/$FEDERATION_RULE_ID/workspaces/$WORKSPACE_ID \
    -X DELETE \
    -H 'anthropic-version: 2026-10-21' \
    -H "Authorization: Bearer $ANTHROPIC_API_KEY"
```

##### Response (200)

```json
{
  "federation_rule_id": "federation_rule_id",
  "type": "federation_rule_workspace_deleted",
  "workspace_id": "workspace_id"
}
```