---
title: Run Deployment Now
url: https://platform.claude.com/docs/en/api/beta/deployments/run
---

# Run Deployment Now

**POST** `/v1/deployments/{deployment_id}/run`

Run Deployment Now

## Path parameters

- `deployment_id: string`

  Unique identifier of the deployment to run.

## Headers

- `"anthropic-version": optional string`

  The version of the Claude API you want to use.

  Read more about versioning and our version history [here](https://platform.claude.com/docs/en/api/versioning?sdk=http).

- `"anthropic-beta": optional array of AnthropicBeta`

  This endpoint is in beta: requests must send `managed-agents-2026-04-01` in this header.

  - `string`

  - `"computer-use-2024-10-22"`

  - `"computer-use-2025-01-24"`

  - `"output-128k-2025-02-19"`

  - `"mcp-client-2025-04-04"`

  - `"mcp-client-2025-11-20"`

  - `"dev-full-thinking-2025-05-14"`

  - `"interleaved-thinking-2025-05-14"`

  - `"code-execution-2025-05-22"`

  - `"context-1m-2025-08-07"`

  - `"context-management-2025-06-27"`

  - `"model-context-window-exceeded-2025-08-26"`

  - `"fast-mode-2026-02-01"`

  - `"output-300k-2026-03-24"`

  - `"user-profiles-2026-03-24"`

  - `"user-profiles-2026-08-18"`

  - `"user-profiles-2026-09-04"`

  - `"advisor-tool-2026-03-01"`

  - `"managed-agents-2026-04-01"`

  - `"dreaming-2026-04-21"`

  - `"thinking-token-count-2026-05-13"`

  - `"server-side-fallback-2026-06-01"`

  - `"server-side-fallback-2026-07-01"`

  - `"fallback-credit-2026-06-01"`

  - `"fallback-credit-2026-07-01"`

  - `"agent-memory-2026-07-22"`

  - `"mid-conversation-tool-changes-2026-07-01"`

  - `"compact-2026-01-12"`

  - `"computer-use-2025-11-24"`

  - `"mcp-tunnels-2026-06-22"`

  - `"structured-outputs-2025-11-13"`

  - `"task-budgets-2026-03-13"`

  - `"thinking-display-updates-2026-08-18"`

  - `"mid-conversation-output-config-2026-07-01"`

  - `"thinking-binding-controls-2026-08-01"`

  - `"mid-conversation-system-clear-at-2026-08-21"`

  - `"compact-2026-09-04"`

  - `"inline-tools-2026-09-15"`

  - `"mcp-client-2026-09-15"`

  - `"ce-plugins-2026-09-01"`

  - `"spend-limit-reads-2026-09-26"`

  - `"telemetry-destinations-2026-08-11"`

  - `"webhooks-2026-10-07"`

  - `"admin-user-sign-out-2026-10-08"`

  - `"message-threads-2026-08-12"`

  - `"analytics-usage-cost-2026-08-24"`

  - `"experimental-claude-tag-2026-10-21"`

  - `"admin-ip-allowlist-2026-10-22"`

  - `"ce-claude-code-managed-settings-2026-10-06"`

  - `"ce-connectors-2026-09-16"`

  - `"ce-project-tags-2026-10-09"`

  - `"efs-2026-10-01"`

  - `"google-managed-data-controls-2026-09-01"`

  - `"mcp-client-2026-11-21"`

  - `"platform-efs-attestation-2026-11-05"`

  - `"resumption-2026-10-08"`

  - `"thinking-display-titles-2026-12-01"`

  - `"user-profiles-billing-2026-10-01"`

- `"anthropic-workspace-id": optional string`

  Optional header to select the Workspace for this request. The value is a Workspace ID (for example, `wrkspc_011CZkZaBF1tNoB5wlCeusgy`).

  Only needed for credentials that can act on more than one Workspace. A credential that belongs to a specific Workspace may omit it; if sent, it must match that Workspace.

## Returns

- `BetaManagedAgentsDeploymentRun object`

  A persistent, append-only record of a single deployment execution. Records session creation success or failure — no session lifecycle tracking.

  - `type: "deployment_run"`

  - `id: string`

    Unique identifier for this run (`drun_...`).

  - `agent: BetaManagedAgentsAgentReference`

    Snapshot of the agent at fire time. Always fully resolved — deployments pin agent + version.

    - `type: "agent"`

    - `id: string`

    - `version: number`

      format: int32

  - `created_at: string`

    Time this run record was persisted.

    format: date-time

  - `deployment_id: string`

    ID of the deployment that produced this run.

  - `error: BetaManagedAgentsEnvironmentArchivedRunErrorObject or BetaManagedAgentsAgentArchivedRunErrorObject or BetaManagedAgentsEnvironmentNotFoundRunErrorObject or 13 more or null`

    Populated on creation failure. Null on success. Exactly one of `session_id` or `error` is non-null.

    - `BetaManagedAgentsEnvironmentArchivedRunErrorObject object`

      The deployment's environment was archived.

      - `type: "environment_archived_error"`

      - `message: string`

        Human-readable error description.

    - `BetaManagedAgentsAgentArchivedRunErrorObject object`

      The deployment's agent was archived.

      - `type: "agent_archived_error"`

      - `message: string`

        Human-readable error description.

    - `BetaManagedAgentsEnvironmentNotFoundRunErrorObject object`

      The deployment's environment no longer exists.

      - `type: "environment_not_found_error"`

      - `message: string`

        Human-readable error description.

    - `BetaManagedAgentsVaultNotFoundRunErrorObject object`

      A vault referenced by the deployment no longer exists.

      - `type: "vault_not_found_error"`

      - `message: string`

        Human-readable error description.

    - `BetaManagedAgentsVaultArchivedRunErrorObject object`

      A vault referenced by the deployment is archived.

      - `type: "vault_archived_error"`

      - `message: string`

        Human-readable error description.

    - `BetaManagedAgentsFileNotFoundRunErrorObject object`

      A file resource referenced by the deployment no longer exists.

      - `type: "file_not_found_error"`

      - `message: string`

        Human-readable error description.

    - `BetaManagedAgentsMemoryStoreArchivedRunErrorObject object`

      A memory store referenced by the deployment is archived.

      - `type: "memory_store_archived_error"`

      - `message: string`

        Human-readable error description.

    - `BetaManagedAgentsSkillNotFoundRunErrorObject object`

      A skill referenced by the deployment's agent no longer exists.

      - `type: "skill_not_found_error"`

      - `message: string`

        Human-readable error description.

    - `BetaManagedAgentsSessionResourceNotFoundRunErrorObject object`

      A referenced resource no longer exists and its kind was not reported.

      - `type: "session_resource_not_found_error"`

      - `message: string`

        Human-readable error description.

    - `BetaManagedAgentsWorkspaceArchivedRunErrorObject object`

      The deployment's workspace was archived.

      - `type: "workspace_archived_error"`

      - `message: string`

        Human-readable error description.

    - `BetaManagedAgentsOrganizationDisabledRunErrorObject object`

      The deployment's organization is disabled.

      - `type: "organization_disabled_error"`

      - `message: string`

        Human-readable error description.

    - `BetaManagedAgentsSessionRateLimitedRunErrorObject object`

      Session creation was rejected due to rate limiting. The schedule keeps firing; subsequent runs may succeed.

      - `type: "session_rate_limited_error"`

      - `message: string`

        Human-readable error description.

    - `BetaManagedAgentsSessionCreationRejectedRunErrorObject object`

      The session create request was rejected with a non-retryable validation error.

      - `type: "session_creation_rejected_error"`

      - `message: string`

        Human-readable error description.

    - `BetaManagedAgentsUnknownRunErrorObject object`

      An unknown or unexpected error caused the run to fail. A fallback variant; clients that do not recognize a new error type can match on message alone.

      - `type: "unknown_error"`

      - `message: string`

        Human-readable error description.

    - `BetaManagedAgentsSelfHostedResourcesUnsupportedRunErrorObject object`

      The deployment configures resources, but its environment is self-hosted and cannot mount them.

      - `type: "self_hosted_resources_unsupported_error"`

      - `message: string`

        Human-readable error description.

    - `BetaManagedAgentsMCPEgressBlockedRunErrorObject object`

      An MCP server host used by the deployment's agent is blocked by the environment's network policy.

      - `type: "mcp_egress_blocked_error"`

      - `message: string`

        Human-readable error description.

  - `session_id: string or null`

    Populated on success. Null on creation failure. Exactly one of `session_id` or `error` is non-null.

  - `trigger_context: BetaManagedAgentsTriggerContext`

    What triggered this run and trigger-specific metadata.

    - `BetaManagedAgentsScheduleTriggerContext object`

      The run was fired by the deployment's cron schedule.

      - `type: "schedule"`

      - `scheduled_at: string`

        The UTC instant at which the cron expression matched in the configured timezone, before jitter is applied. At most one run is recorded per (`deployment_id`, `scheduled_at`) pair.

        format: date-time

    - `BetaManagedAgentsManualTriggerContext object`

      The run was started manually by creating a session directly against the deployment.

      - `type: "manual"`

## Example

```bash
curl https://api.anthropic.com/v1/deployments/$DEPLOYMENT_ID/run \
    -X POST \
    -H 'Content-Length: 0' \
    -H 'anthropic-version: 2026-10-21' \
    -H 'anthropic-beta: managed-agents-2026-04-01' \
    -H "Authorization: Bearer $ANTHROPIC_API_KEY"
```

### Response (200)

```json
{
  "id": "id",
  "agent": {
    "id": "agent_011CZkYqphY8vELVzwCUpqiQ",
    "type": "agent",
    "version": 1
  },
  "created_at": "2019-12-27T18:11:19.117Z",
  "deployment_id": "deployment_id",
  "error": {
    "message": "message",
    "type": "environment_archived_error"
  },
  "session_id": "session_id",
  "trigger_context": {
    "scheduled_at": "2019-12-27T18:11:19.117Z",
    "type": "schedule"
  },
  "type": "deployment_run"
}
```

## Example (Claude Platform on AWS)

```bash
curl https://aws-external-anthropic.$AWS_REGION.api.aws/v1/deployments/$DEPLOYMENT_ID/run \
    -X POST \
    -H 'anthropic-version: 2026-10-21' \
    -H 'anthropic-beta: managed-agents-2026-04-01' \
    --aws-sigv4 "aws:amz:$AWS_REGION:aws-external-anthropic" \
    --user "$AWS_ACCESS_KEY_ID:$AWS_SECRET_ACCESS_KEY" \
    -H "x-amz-security-token: $AWS_SESSION_TOKEN" \
    -H "anthropic-workspace-id: $ANTHROPIC_AWS_WORKSPACE_ID"
```

## Example (Google Cloud, Anthropic managed)

```bash
curl https://claude.googleapis.com/v1/projects/$ANTHROPIC_GOOGLE_CLOUD_PROJECT/locations/global/workspaces/$ANTHROPIC_GOOGLE_CLOUD_WORKSPACE_ID/invoke/v1/deployments/$DEPLOYMENT_ID/run \
    -X POST \
    -H 'Content-Length: 0' \
    -H 'anthropic-version: 2026-10-21' \
    -H 'anthropic-beta: managed-agents-2026-04-01' \
    -H "Authorization: Bearer $(gcloud auth application-default print-access-token)"
```