---
title: Send Events (Amazon Bedrock)
url: https://platform.claude.com/docs/en/api/beta/bedrock/sessions/events/send
---

# Send Events (Amazon Bedrock)

**POST** `/anthropic/v1/sessions/{session_id}/events`

Sends events to the session. Unless it holds only `user.interrupt` events, the request tries to start the session's sandbox if none is running. In a session that has an `s3_mount` or `s3_object` resource, the request does not wait for the sandbox: if the sandbox does not start, the request still succeeds. In such a session, `session.error` events report a failed mount or copy, or a `working_directory` that cannot be created, and can report other causes. Messages the session accepted are kept if the sandbox does not start, so do not send them again. In a session with no S3 resource and no S3 skills folder, the request can wait for the sandbox and fail if it does not start.

## Path parameters

- `session_id: string`

  Session ID to send events to.

## Headers

- `"anthropic-version": optional string`

  The version of the Claude API you want to use.

  Read more about versioning and our version history [here](https://platform.claude.com/docs/en/api/versioning?sdk=http).

- `"anthropic-beta": optional array of AnthropicBeta`

  This endpoint is in beta: requests must send `managed-agents-2026-04-01` in this header.

  - `string`

  - `"computer-use-2024-10-22"`

  - `"computer-use-2025-01-24"`

  - `"output-128k-2025-02-19"`

  - `"mcp-client-2025-04-04"`

  - `"mcp-client-2025-11-20"`

  - `"dev-full-thinking-2025-05-14"`

  - `"interleaved-thinking-2025-05-14"`

  - `"code-execution-2025-05-22"`

  - `"context-1m-2025-08-07"`

  - `"context-management-2025-06-27"`

  - `"model-context-window-exceeded-2025-08-26"`

  - `"fast-mode-2026-02-01"`

  - `"output-300k-2026-03-24"`

  - `"user-profiles-2026-03-24"`

  - `"user-profiles-2026-08-18"`

  - `"user-profiles-2026-09-04"`

  - `"advisor-tool-2026-03-01"`

  - `"managed-agents-2026-04-01"`

  - `"dreaming-2026-04-21"`

  - `"thinking-token-count-2026-05-13"`

  - `"server-side-fallback-2026-06-01"`

  - `"server-side-fallback-2026-07-01"`

  - `"fallback-credit-2026-06-01"`

  - `"fallback-credit-2026-07-01"`

  - `"agent-memory-2026-07-22"`

  - `"mid-conversation-tool-changes-2026-07-01"`

  - `"compact-2026-01-12"`

  - `"computer-use-2025-11-24"`

  - `"mcp-tunnels-2026-06-22"`

  - `"structured-outputs-2025-11-13"`

  - `"task-budgets-2026-03-13"`

  - `"thinking-display-updates-2026-08-18"`

  - `"mid-conversation-output-config-2026-07-01"`

  - `"thinking-binding-controls-2026-08-01"`

  - `"mid-conversation-system-clear-at-2026-08-21"`

  - `"compact-2026-09-04"`

  - `"inline-tools-2026-09-15"`

  - `"mcp-client-2026-09-15"`

  - `"ce-plugins-2026-09-01"`

  - `"spend-limit-reads-2026-09-26"`

  - `"telemetry-destinations-2026-08-11"`

  - `"webhooks-2026-10-07"`

  - `"admin-user-sign-out-2026-10-08"`

  - `"message-threads-2026-08-12"`

  - `"analytics-usage-cost-2026-08-24"`

  - `"experimental-claude-tag-2026-10-21"`

  - `"admin-ip-allowlist-2026-10-22"`

  - `"ce-claude-code-managed-settings-2026-10-06"`

  - `"ce-connectors-2026-09-16"`

  - `"ce-project-tags-2026-10-09"`

  - `"efs-2026-10-01"`

  - `"google-managed-data-controls-2026-09-01"`

  - `"mcp-client-2026-11-21"`

  - `"platform-efs-attestation-2026-11-05"`

  - `"resumption-2026-10-08"`

  - `"thinking-display-titles-2026-12-01"`

  - `"user-profiles-billing-2026-10-01"`

## Body parameters

- `events: array of BetaManagedAgentsBedrockEventParams`

  Events to send to the `session`, applied in order. Maximum 1000 events.

  - `BetaManagedAgentsBedrockUserMessageEventParams object`

    Parameters for sending a user message to the session.

    - `type: "user.message"`

    - `content: array of BetaManagedAgentsBedrockUserContentBlock`

      Array of content blocks for the user message.

      - `BetaManagedAgentsTextBlock object`

        Regular text content.

        - `type: "text"`

        - `text: string`

          The text content.

          minLength: 1

      - `BetaManagedAgentsBedrockImageBlock object`

        Image content, specified directly as base64 data. Amazon Bedrock does not take an image by URL or by file ID.

        - `type: "image"`

        - `source: BetaManagedAgentsBedrockImageSource`

          The source of the image data.

          - `BetaManagedAgentsBase64ImageSource object`

            Base64-encoded image data.

            - `type: "base64"`

            - `data: string`

              Base64-encoded image data.

              minLength: 1

            - `media_type: string`

              MIME type of the image (e.g., "image/png", "image/jpeg", "image/gif", "image/webp").

              minLength: 1

      - `BetaManagedAgentsBedrockDocumentBlock object`

        Document content, specified directly as base64 data or as text. Amazon Bedrock does not take a document by URL or by file ID. A base64 document must be a PDF, with `media_type` set to `application/pdf`.

        - `type: "document"`

        - `source: BetaManagedAgentsBedrockDocumentSource`

          The source of the document data.

          - `BetaManagedAgentsBase64DocumentSource object`

            Base64-encoded document data.

            - `type: "base64"`

            - `data: string`

              Base64-encoded document data.

              minLength: 1

            - `media_type: string`

              MIME type of the document (e.g., "application/pdf").

              minLength: 1

          - `BetaManagedAgentsPlainTextDocumentSource object`

            Plain text document content.

            - `type: "text"`

            - `data: string`

              The plain text content.

              minLength: 1

            - `media_type: "text/plain"`

              MIME type of the text content. Must be "text/plain".

        - `context: optional string or null`

          Additional context about the document for the model.

        - `title: optional string or null`

          The title of the document.

  - `BetaManagedAgentsUserInterruptEventParams object`

    Parameters for sending an interrupt to pause the agent.

    - `type: "user.interrupt"`

    - `session_thread_id: optional string or null`

      If absent, interrupts every non-archived thread in a multiagent session (or the primary alone in a single-agent session). If present, interrupts only the named thread.

  - `BetaManagedAgentsUserToolConfirmationEventParams object`

    Parameters for confirming or denying a tool execution request.

    - `type: "user.tool_confirmation"`

    - `result: "allow" or "deny"`

      The confirmation result: 'allow' or 'deny'.

      - `"allow"`

      - `"deny"`

    - `tool_use_id: string`

      The id of the `agent.tool_use`, `agent.mcp_tool_use` or `agent.custom_tool_use` event this confirmation answers. That event has `evaluated_permission` `ask`. Answer as soon as it arrives. A `session.status_idle` [event's](https://platform.claude.com/docs/en/api/beta/sessions/events/list?sdk=http#beta_managed_agents_session_requires_action.event_ids) `stop_reason.event_ids` field can also list the id, but that event can come much later, or never.

      minLength: 1, maxLength: 128

    - `deny_message: optional string or null`

      Optional message providing context for a 'deny' decision. Only allowed when result is 'deny'.

      maxLength: 10000

  - `BetaManagedAgentsUserCustomToolResultEventParams object`

    Parameters for providing the result of a custom tool execution.

    - `type: "user.custom_tool_result"`

    - `custom_tool_use_id: string`

      The id of the `agent.custom_tool_use` event this result corresponds to. A `session.status_idle` [event's](https://platform.claude.com/docs/en/api/beta/sessions/events/list?sdk=http#beta_managed_agents_session_requires_action.event_ids) `stop_reason.event_ids` field can also list the id, but that event can come much later, or never.

      minLength: 1, maxLength: 128

    - `content: optional array of BetaManagedAgentsTextBlock or BetaManagedAgentsImageBlock or BetaManagedAgentsDocumentBlock or BetaManagedAgentsSearchResultBlock`

      The result content returned by the tool.

      - `BetaManagedAgentsTextBlock object`

        Regular text content.

      - `BetaManagedAgentsImageBlock object`

        Image content specified directly as base64 data or as a reference via a URL.

        - `type: "image"`

        - `source: BetaManagedAgentsBase64ImageSource or BetaManagedAgentsURLImageSource or BetaManagedAgentsFileImageSource`

          The source of the image data.

          - `BetaManagedAgentsBase64ImageSource object`

            Base64-encoded image data.

          - `BetaManagedAgentsURLImageSource object`

            Image referenced by URL.

            - `type: "url"`

            - `url: string`

              URL of the image to fetch.

              minLength: 1

          - `BetaManagedAgentsFileImageSource object`

            Image referenced by file ID.

            - `type: "file"`

            - `file_id: string`

              ID of a previously uploaded file.

              minLength: 1

      - `BetaManagedAgentsDocumentBlock object`

        Document content, either specified directly as base64 data, as text, or as a reference via a URL.

        - `type: "document"`

        - `source: BetaManagedAgentsBase64DocumentSource or BetaManagedAgentsPlainTextDocumentSource or BetaManagedAgentsURLDocumentSource or BetaManagedAgentsFileDocumentSource`

          The source of the document data.

          - `BetaManagedAgentsBase64DocumentSource object`

            Base64-encoded document data.

          - `BetaManagedAgentsPlainTextDocumentSource object`

            Plain text document content.

          - `BetaManagedAgentsURLDocumentSource object`

            Document referenced by URL.

            - `type: "url"`

            - `url: string`

              URL of the document to fetch.

              minLength: 1

          - `BetaManagedAgentsFileDocumentSource object`

            Document referenced by file ID.

            - `type: "file"`

            - `file_id: string`

              ID of a previously uploaded file.

              minLength: 1

        - `context: optional string or null`

          Additional context about the document for the model.

        - `title: optional string or null`

          The title of the document.

      - `BetaManagedAgentsSearchResultBlock object`

        A block containing a web search result.

        - `type: "search_result"`

        - `citations: BetaManagedAgentsSearchResultCitations`

          Citation settings for this search result.

          - `enabled: boolean`

            Whether citations are enabled for this search result.

        - `content: array of BetaManagedAgentsSearchResultContent`

          Array of text content blocks from the search result.

          - `type: "text"`

          - `text: string`

            The text content.

            minLength: 1

        - `source: string`

          The URL source of the search result.

          minLength: 1

        - `title: string`

          The title of the search result.

          minLength: 1

    - `is_error: optional boolean or null`

      Whether the tool execution resulted in an error.

  - `BetaManagedAgentsSystemMessageEventParams object`

    Privileged context for the accompanying turn and all subsequent turns, appended to the session's system context as a `role: "system"` turn rather than replacing the top-level system prompt. At most one per request: it must be the final event and immediately follow the `user.message`, `user.tool_result`, or `user.custom_tool_result` it accompanies. Only supported on models that accept mid-conversation system messages.

    - `type: "system.message"`

    - `content: array of BetaManagedAgentsSystemContentBlock`

      System content blocks to append. Text-only.

      - `type: "text"`

      - `text: string`

        The text content.

        minLength: 1

  - `BetaManagedAgentsBedrockUserMCPElicitationResponseEventParams object`

    Parameters for answering an `agent.mcp_elicitation` event. Your application must send it while signed in as the person who created the session. Signing in at the link does not complete a consent: after it, the browser returns to your application, and your application reports that return on a route that AWS defines, with the credentials of whoever is signed in to your application in that browser.

    Send `accept` after that step, or in the other cases that `accept` lists. Amazon Bedrock can also send `accept` after that step, as the person. A second answer has no effect, so your application can always send its own. Send `decline` if the person says no, and `cancel` if the person leaves without choosing. An answer, an interrupt, an archive or a delete does not disable the link or take back a consent.

    The service applies only the first answer. A 200 response does not show that the service applied your answer. On a session that accepts events, a repeated answer gets a 200 response, and so does an answer after the call has ended. To find the applied answer, look in the session's event list, not a child thread's, for an event with this `mcp_elicitation_id`. If there is none, the elicitation still waits only if its id is in `stop_reason.event_ids` of the latest status event of a thread that is not `terminated`.

    A send-events request that holds this event can also hold other `user.mcp_elicitation_response` events and `user.interrupt` events, and fails with a 400 error if it holds any other type. Events apply in the order sent, so an `accept` followed by a `user.interrupt` that reaches the thread makes no tool call. If the service does not support MCP elicitation, a request that holds this event fails with a 400 error.

    - `type: "user.mcp_elicitation_response"`

    - `mcp_elicitation_id: string`

      The id of the `agent.mcp_elicitation` event to answer. 1-128 characters, starting with `sevt_`. An id that matches no such event in the session fails with a 400 error. When the error has details, `error.details.error_code` is `mcp_elicitation_not_found`.

      minLength: 1, maxLength: 128, pattern: ^sevt_

    - `response: BetaManagedAgentsBedrockMCPElicitationResponse`

      The answer, as an object with `type` set to `accept`, `decline` or `cancel`, for example `{"type": "accept"}`.

      - `BetaManagedAgentsBedrockMCPElicitationAccept object`

        Send this in any of three cases: your application has completed the consent (see the parameters of `user.mcp_elicitation_response`), the person has already given the same consent at a different link, or the person needs a new link. The service then makes the tool call again with the same input, and writes no second `agent.mcp_tool_use` event. If the tool is by then removed or disabled, or the `mcp_servers` entry of that name has changed, the service does not make the call, and the tool call ends with an error result. If the first call already changed something, that change can happen twice. `accept` does not show that the consent succeeded: only the MCP server knows that, and it can ask again with a new `agent.mcp_elicitation`.

        - `type: "accept"`

      - `BetaManagedAgentsBedrockMCPElicitationDecline object`

        The person said no. The tool call ends with an error result.

        - `type: "decline"`

      - `BetaManagedAgentsBedrockMCPElicitationCancel object`

        The person left without choosing. The tool call ends with an error result.

        - `type: "cancel"`

## Returns

- `BetaManagedAgentsSendBedrockSessionEvents object`

  Events that were successfully sent to the session.

  - `data: array of BetaManagedAgentsBedrockInputEvent`

    Sent events

    - `BetaManagedAgentsBedrockUserMessageEvent object`

      A user message event in the session conversation.

      - `type: "user.message"`

      - `id: string`

        Unique identifier for this event.

        pattern: ^sevt_(local_)?01[1-9A-HJ-NP-Za-km-z]{22}$

      - `content: array of BetaManagedAgentsTextBlock or BetaManagedAgentsImageBlock or BetaManagedAgentsDocumentBlock or BetaManagedAgentsRedactedBlock`

        Array of content blocks comprising the user message.

        - `BetaManagedAgentsTextBlock object`

          Regular text content.

          - `type: "text"`

          - `text: string`

            The text content.

            minLength: 1

        - `BetaManagedAgentsImageBlock object`

          Image content specified directly as base64 data or as a reference via a URL.

          - `type: "image"`

          - `source: BetaManagedAgentsBase64ImageSource or BetaManagedAgentsURLImageSource or BetaManagedAgentsFileImageSource`

            The source of the image data.

            - `BetaManagedAgentsBase64ImageSource object`

              Base64-encoded image data.

              - `type: "base64"`

              - `data: string`

                Base64-encoded image data.

                minLength: 1

              - `media_type: string`

                MIME type of the image (e.g., "image/png", "image/jpeg", "image/gif", "image/webp").

                minLength: 1

            - `BetaManagedAgentsURLImageSource object`

              Image referenced by URL.

              - `type: "url"`

              - `url: string`

                URL of the image to fetch.

                minLength: 1

            - `BetaManagedAgentsFileImageSource object`

              Image referenced by file ID.

              - `type: "file"`

              - `file_id: string`

                ID of a previously uploaded file.

                minLength: 1

        - `BetaManagedAgentsDocumentBlock object`

          Document content, either specified directly as base64 data, as text, or as a reference via a URL.

          - `type: "document"`

          - `source: BetaManagedAgentsBase64DocumentSource or BetaManagedAgentsPlainTextDocumentSource or BetaManagedAgentsURLDocumentSource or BetaManagedAgentsFileDocumentSource`

            The source of the document data.

            - `BetaManagedAgentsBase64DocumentSource object`

              Base64-encoded document data.

              - `type: "base64"`

              - `data: string`

                Base64-encoded document data.

                minLength: 1

              - `media_type: string`

                MIME type of the document (e.g., "application/pdf").

                minLength: 1

            - `BetaManagedAgentsPlainTextDocumentSource object`

              Plain text document content.

              - `type: "text"`

              - `data: string`

                The plain text content.

                minLength: 1

              - `media_type: "text/plain"`

                MIME type of the text content. Must be "text/plain".

            - `BetaManagedAgentsURLDocumentSource object`

              Document referenced by URL.

              - `type: "url"`

              - `url: string`

                URL of the document to fetch.

                minLength: 1

            - `BetaManagedAgentsFileDocumentSource object`

              Document referenced by file ID.

              - `type: "file"`

              - `file_id: string`

                ID of a previously uploaded file.

                minLength: 1

          - `context: optional string or null`

            Additional context about the document for the model.

          - `title: optional string or null`

            The title of the document.

        - `BetaManagedAgentsRedactedBlock object`

          Placeholder for content withheld by Anthropic model policy.

          - `type: "redacted"`

      - `sent_by: BetaManagedAgentsCallerIdentity or null`

        The caller that sent this event. Null when no sender was recorded.

        - `BetaManagedAgentsPersonActor object`

          A person who signed in through an identity provider.

          - `type: "person_actor"`

          - `issuer: string`

            The person's identity provider.

            maxLength: 512

          - `subject: string`

            The person's subject at that identity provider.

            maxLength: 1024

        - `BetaManagedAgentsRoleActor object`

          An IAM role.

          - `type: "role_actor"`

          - `arn: string`

            The IAM role's ARN.

            maxLength: 768

          - `role_id: string`

            The IAM role's unique ID.

            maxLength: 128

        - `BetaManagedAgentsIAMUserActor object`

          An IAM user.

          - `type: "iam_user_actor"`

          - `arn: string`

            The IAM user's ARN at the time of the request. Renaming the user changes its ARN and not its ID.

            maxLength: 768

          - `iam_user_id: string`

            The IAM user's unique ID.

            maxLength: 128

        - `BetaManagedAgentsRootUserActor object`

          The root user of an AWS account.

          - `type: "root_user_actor"`

          - `arn: string`

            The root user's ARN.

            maxLength: 768

      - `processed_at: optional string`

        Timestamp when the agent finished processing this message. Omitted while the event is queued.

        format: date-time

    - `BetaManagedAgentsBedrockUserInterruptEvent object`

      An interrupt event that pauses agent execution and returns control to the user.

      - `type: "user.interrupt"`

      - `id: string`

        Unique identifier for this event.

        pattern: ^sevt_(local_)?01[1-9A-HJ-NP-Za-km-z]{22}$

      - `sent_by: BetaManagedAgentsCallerIdentity or null`

        The caller that sent this event. Null when no sender was recorded.

      - `processed_at: optional string`

        Timestamp when the interrupt was processed. Omitted while the event is queued.

        format: date-time

      - `session_thread_id: optional string`

        If absent, interrupts every non-archived thread in a multiagent session (or the primary alone in a single-agent session). If present, interrupts only the named thread.

        pattern: ^sthr_(local_)?01[1-9A-HJ-NP-Za-km-z]{22}$

    - `BetaManagedAgentsBedrockUserToolConfirmationEvent object`

      A tool confirmation event that approves or denies a pending tool execution.

      - `type: "user.tool_confirmation"`

      - `id: string`

        Unique identifier for this event.

        pattern: ^sevt_(local_)?01[1-9A-HJ-NP-Za-km-z]{22}$

      - `result: "allow" or "deny"`

        The confirmation result: 'allow' or 'deny'.

        - `"allow"`

        - `"deny"`

      - `sent_by: BetaManagedAgentsCallerIdentity or null`

        The caller that sent this event. Null when no sender was recorded.

      - `tool_use_id: string`

        The id of the `agent.tool_use`, `agent.mcp_tool_use` or `agent.custom_tool_use` event this confirmation answers. That event has `evaluated_permission` `ask`. A `session.status_idle` event's `stop_reason.event_ids` field can also list the id, but that event can come much later, or never.

        pattern: ^(sevt_|toolu_)[A-Za-z0-9_-]+$

      - `deny_message: optional string`

        Message providing context for a 'deny' decision.

      - `processed_at: optional string`

        Timestamp when the confirmation was processed. Omitted while the event is queued.

        format: date-time

      - `session_thread_id: optional string`

        Set by the server to the subagent thread this confirmation was routed to. Omitted when it was routed to the primary thread.

        pattern: ^sthr_(local_)?01[1-9A-HJ-NP-Za-km-z]{22}$

    - `BetaManagedAgentsBedrockUserCustomToolResultEvent object`

      Event sent by the client providing the result of a custom tool execution.

      - `type: "user.custom_tool_result"`

      - `id: string`

        Unique identifier for this event.

        pattern: ^sevt_(local_)?01[1-9A-HJ-NP-Za-km-z]{22}$

      - `custom_tool_use_id: string`

        The id of the `agent.custom_tool_use` event this result corresponds to. A `session.status_idle` event's `stop_reason.event_ids` field can also list the id, but that event can come much later, or never.

      - `sent_by: BetaManagedAgentsCallerIdentity or null`

        The caller that sent this event. Null when no sender was recorded.

      - `content: optional array of BetaManagedAgentsTextBlock or BetaManagedAgentsImageBlock or BetaManagedAgentsDocumentBlock or BetaManagedAgentsSearchResultBlock`

        The result content returned by the tool.

        - `BetaManagedAgentsTextBlock object`

          Regular text content.

        - `BetaManagedAgentsImageBlock object`

          Image content specified directly as base64 data or as a reference via a URL.

        - `BetaManagedAgentsDocumentBlock object`

          Document content, either specified directly as base64 data, as text, or as a reference via a URL.

        - `BetaManagedAgentsSearchResultBlock object`

          A block containing a web search result.

          - `type: "search_result"`

          - `citations: BetaManagedAgentsSearchResultCitations`

            Citation settings for this search result.

            - `enabled: boolean`

              Whether citations are enabled for this search result.

          - `content: array of BetaManagedAgentsSearchResultContent`

            Array of text content blocks from the search result.

            - `type: "text"`

            - `text: string`

              The text content.

              minLength: 1

          - `source: string`

            The URL source of the search result.

            minLength: 1

          - `title: string`

            The title of the search result.

            minLength: 1

      - `is_error: optional boolean`

        Whether the tool execution resulted in an error.

      - `processed_at: optional string`

        Timestamp when this result was processed. Omitted while the event is queued.

        format: date-time

      - `session_thread_id: optional string`

        Set by the server to the subagent thread this result was routed to. Omitted when it was routed to the primary thread.

        pattern: ^sthr_(local_)?01[1-9A-HJ-NP-Za-km-z]{22}$

    - `BetaManagedAgentsBedrockSystemMessageEvent object`

      A mid-conversation system message event. Carries system-role content that is appended to the session as a `role: "system"` turn.

      - `type: "system.message"`

      - `id: string`

        Unique identifier for this event.

        pattern: ^sevt_(local_)?01[1-9A-HJ-NP-Za-km-z]{22}$

      - `content: array of BetaManagedAgentsSystemContentBlock`

        System content blocks. Text-only.

        - `type: "text"`

        - `text: string`

          The text content.

          minLength: 1

      - `sent_by: BetaManagedAgentsCallerIdentity or null`

        The caller that sent this event. Null when no sender was recorded.

      - `processed_at: optional string`

        Timestamp when this system message was processed. Omitted while the event is queued.

        format: date-time

    - `BetaManagedAgentsBedrockUserMCPElicitationResponseEvent object`

      An answer to an `agent.mcp_elicitation`, as the service returns it. The event list holds only the answer that the service applied. The response to your send-events request holds this event for every answer, even for an answer that the service did not apply.

      - `type: "user.mcp_elicitation_response"`

      - `id: string`

        Unique identifier for this event.

        pattern: ^sevt_(local_)?01[1-9A-HJ-NP-Za-km-z]{22}$

      - `mcp_elicitation_id: string`

        The id of the `agent.mcp_elicitation` event that this answers.

        pattern: ^sevt_(local_)?01[1-9A-HJ-NP-Za-km-z]{22}$

      - `processed_at: string or null`

        Timestamp when the service applied the answer. Null until then, so it is always null in the response to your send-events request.

        format: date-time

      - `response: BetaManagedAgentsBedrockMCPElicitationResponse`

        The answer. More types can be added: if you read a type that you do not recognize, treat the elicitation as answered.

        - `BetaManagedAgentsBedrockMCPElicitationAccept object`

          Send this in any of three cases: your application has completed the consent (see the parameters of `user.mcp_elicitation_response`), the person has already given the same consent at a different link, or the person needs a new link. The service then makes the tool call again with the same input, and writes no second `agent.mcp_tool_use` event. If the tool is by then removed or disabled, or the `mcp_servers` entry of that name has changed, the service does not make the call, and the tool call ends with an error result. If the first call already changed something, that change can happen twice. `accept` does not show that the consent succeeded: only the MCP server knows that, and it can ask again with a new `agent.mcp_elicitation`.

          - `type: "accept"`

        - `BetaManagedAgentsBedrockMCPElicitationDecline object`

          The person said no. The tool call ends with an error result.

          - `type: "decline"`

        - `BetaManagedAgentsBedrockMCPElicitationCancel object`

          The person left without choosing. The tool call ends with an error result.

          - `type: "cancel"`

      - `sent_by: BetaManagedAgentsCallerIdentity or null`

        The caller that sent this event. Null when no sender was recorded.

      - `session_thread_id: string or null`

        The id of the child thread that waited. Null if the primary thread made the call. It can also be null in the response to your send-events request, for an answer that the service did not apply. This event is in the primary thread's stream.

        pattern: ^sthr_(local_)?01[1-9A-HJ-NP-Za-km-z]{22}$

## Example

```bash
curl https://bedrock.$AWS_REGION.amazonaws.com/anthropic/v1/sessions/$SESSION_ID/events \
    -H 'Content-Type: application/json' \
    -H 'anthropic-version: 2026-10-21' \
    -H 'anthropic-beta: managed-agents-2026-04-01' \
    --aws-sigv4 "aws:amz:$AWS_REGION:bedrock" \
    --user "$AWS_ACCESS_KEY_ID:$AWS_SECRET_ACCESS_KEY" \
    -H "x-amz-security-token: $AWS_SESSION_TOKEN" \
    -d '{
          "events": [
            {
              "content": [
                {
                  "text": "Summarize claim 2291.",
                  "type": "text"
                }
              ],
              "type": "user.message"
            }
          ]
        }'
```

### Response (200)

```json
{
  "data": [
    {
      "id": "sevt_011CZkZGPp1iBcp4kaQSihUm",
      "content": [
        {
          "text": "Summarize claim 2291.",
          "type": "text"
        }
      ],
      "sent_by": {
        "arn": "arn:aws:iam::111122223333:role/ExampleRole",
        "role_id": "AROAEXAMPLEID",
        "type": "role_actor"
      },
      "type": "user.message",
      "processed_at": "2026-03-15T10:00:00Z"
    }
  ]
}
```