---
title: Send Events
url: https://platform.claude.com/docs/en/api/beta/sessions/events/send
---

# Send Events

See the [Amazon Bedrock version](/docs/en/api/http/beta/bedrock/sessions/events/send.md) of this page.

**POST** `/v1/sessions/{session_id}/events`

Send Events

## Path parameters

- `session_id: string`

## Headers

- `"anthropic-version": optional string`

  The version of the Claude API you want to use.

  Read more about versioning and our version history [here](https://platform.claude.com/docs/en/api/versioning?sdk=http).

- `"anthropic-beta": optional array of AnthropicBeta`

  This endpoint is in beta: requests must send `managed-agents-2026-04-01` in this header.

  - `string`

  - `"computer-use-2024-10-22"`

  - `"computer-use-2025-01-24"`

  - `"output-128k-2025-02-19"`

  - `"mcp-client-2025-04-04"`

  - `"mcp-client-2025-11-20"`

  - `"dev-full-thinking-2025-05-14"`

  - `"interleaved-thinking-2025-05-14"`

  - `"code-execution-2025-05-22"`

  - `"context-1m-2025-08-07"`

  - `"context-management-2025-06-27"`

  - `"model-context-window-exceeded-2025-08-26"`

  - `"fast-mode-2026-02-01"`

  - `"output-300k-2026-03-24"`

  - `"user-profiles-2026-03-24"`

  - `"user-profiles-2026-08-18"`

  - `"user-profiles-2026-09-04"`

  - `"advisor-tool-2026-03-01"`

  - `"managed-agents-2026-04-01"`

  - `"dreaming-2026-04-21"`

  - `"thinking-token-count-2026-05-13"`

  - `"server-side-fallback-2026-06-01"`

  - `"server-side-fallback-2026-07-01"`

  - `"fallback-credit-2026-06-01"`

  - `"fallback-credit-2026-07-01"`

  - `"agent-memory-2026-07-22"`

  - `"mid-conversation-tool-changes-2026-07-01"`

  - `"compact-2026-01-12"`

  - `"computer-use-2025-11-24"`

  - `"mcp-tunnels-2026-06-22"`

  - `"structured-outputs-2025-11-13"`

  - `"task-budgets-2026-03-13"`

  - `"thinking-display-updates-2026-08-18"`

  - `"mid-conversation-output-config-2026-07-01"`

  - `"thinking-binding-controls-2026-08-01"`

  - `"mid-conversation-system-clear-at-2026-08-21"`

  - `"compact-2026-09-04"`

  - `"inline-tools-2026-09-15"`

  - `"mcp-client-2026-09-15"`

  - `"ce-plugins-2026-09-01"`

  - `"spend-limit-reads-2026-09-26"`

  - `"telemetry-destinations-2026-08-11"`

  - `"webhooks-2026-10-07"`

  - `"admin-user-sign-out-2026-10-08"`

  - `"message-threads-2026-08-12"`

  - `"analytics-usage-cost-2026-08-24"`

  - `"experimental-claude-tag-2026-10-21"`

  - `"admin-ip-allowlist-2026-10-22"`

  - `"ce-claude-code-managed-settings-2026-10-06"`

  - `"ce-connectors-2026-09-16"`

  - `"ce-project-tags-2026-10-09"`

  - `"efs-2026-10-01"`

  - `"google-managed-data-controls-2026-09-01"`

  - `"mcp-client-2026-11-21"`

  - `"platform-efs-attestation-2026-11-05"`

  - `"resumption-2026-10-08"`

  - `"thinking-display-titles-2026-12-01"`

  - `"user-profiles-billing-2026-10-01"`

- `"anthropic-workspace-id": optional string`

  Optional header to select the Workspace for this request. The value is a Workspace ID (for example, `wrkspc_011CZkZaBF1tNoB5wlCeusgy`).

  Only needed for credentials that can act on more than one Workspace. A credential that belongs to a specific Workspace may omit it; if sent, it must match that Workspace.

## Body parameters

- `events: array of BetaManagedAgentsEventParams`

  Events to send to the `session`.

  - `BetaManagedAgentsUserMessageEventParams object`

    Parameters for sending a user message to the session.

    - `type: "user.message"`

    - `content: array of BetaManagedAgentsTextBlock or BetaManagedAgentsImageBlock or BetaManagedAgentsDocumentBlock or BetaManagedAgentsRedactedBlock`

      Array of content blocks for the user message.

      - `BetaManagedAgentsTextBlock object`

        Regular text content.

        - `type: "text"`

        - `text: string`

          The text content.

          minLength: 1

      - `BetaManagedAgentsImageBlock object`

        Image content specified directly as base64 data or as a reference via a URL.

        - `type: "image"`

        - `source: BetaManagedAgentsBase64ImageSource or BetaManagedAgentsURLImageSource or BetaManagedAgentsFileImageSource`

          The source of the image data.

          - `BetaManagedAgentsBase64ImageSource object`

            Base64-encoded image data.

            - `type: "base64"`

            - `data: string`

              Base64-encoded image data.

              minLength: 1

            - `media_type: string`

              MIME type of the image (e.g., "image/png", "image/jpeg", "image/gif", "image/webp").

              minLength: 1

          - `BetaManagedAgentsURLImageSource object`

            Image referenced by URL.

            - `type: "url"`

            - `url: string`

              URL of the image to fetch.

              minLength: 1

          - `BetaManagedAgentsFileImageSource object`

            Image referenced by file ID.

            - `type: "file"`

            - `file_id: string`

              ID of a previously uploaded file.

              minLength: 1

      - `BetaManagedAgentsDocumentBlock object`

        Document content, either specified directly as base64 data, as text, or as a reference via a URL.

        - `type: "document"`

        - `source: BetaManagedAgentsBase64DocumentSource or BetaManagedAgentsPlainTextDocumentSource or BetaManagedAgentsURLDocumentSource or BetaManagedAgentsFileDocumentSource`

          The source of the document data.

          - `BetaManagedAgentsBase64DocumentSource object`

            Base64-encoded document data.

            - `type: "base64"`

            - `data: string`

              Base64-encoded document data.

              minLength: 1

            - `media_type: string`

              MIME type of the document (e.g., "application/pdf").

              minLength: 1

          - `BetaManagedAgentsPlainTextDocumentSource object`

            Plain text document content.

            - `type: "text"`

            - `data: string`

              The plain text content.

              minLength: 1

            - `media_type: "text/plain"`

              MIME type of the text content. Must be "text/plain".

          - `BetaManagedAgentsURLDocumentSource object`

            Document referenced by URL.

            - `type: "url"`

            - `url: string`

              URL of the document to fetch.

              minLength: 1

          - `BetaManagedAgentsFileDocumentSource object`

            Document referenced by file ID.

            - `type: "file"`

            - `file_id: string`

              ID of a previously uploaded file.

              minLength: 1

        - `context: optional string or null`

          Additional context about the document for the model.

        - `title: optional string or null`

          The title of the document.

      - `BetaManagedAgentsRedactedBlock object`

        Placeholder for content withheld by Anthropic model policy.

        - `type: "redacted"`

  - `BetaManagedAgentsUserInterruptEventParams object`

    Parameters for sending an interrupt to pause the agent.

    - `type: "user.interrupt"`

    - `session_thread_id: optional string or null`

      If absent, interrupts every non-archived thread in a multiagent session (or the primary alone in a single-agent session). If present, interrupts only the named thread.

  - `BetaManagedAgentsUserToolConfirmationEventParams object`

    Parameters for confirming or denying a tool execution request.

    - `type: "user.tool_confirmation"`

    - `result: "allow" or "deny"`

      The confirmation result: 'allow' or 'deny'.

      - `"allow"`

      - `"deny"`

    - `tool_use_id: string`

      The id of the `agent.tool_use`, `agent.mcp_tool_use` or `agent.custom_tool_use` event this confirmation answers. That event has `evaluated_permission` `ask`. Answer as soon as it arrives. A `session.status_idle` [event's](https://platform.claude.com/docs/en/api/beta/sessions/events/list?sdk=http#beta_managed_agents_session_requires_action.event_ids) `stop_reason.event_ids` field can also list the id, but that event can come much later, or never.

      minLength: 1, maxLength: 128

    - `deny_message: optional string or null`

      Optional message providing context for a 'deny' decision. Only allowed when result is 'deny'.

      maxLength: 10000

  - `BetaManagedAgentsUserCustomToolResultEventParams object`

    Parameters for providing the result of a custom tool execution.

    - `type: "user.custom_tool_result"`

    - `custom_tool_use_id: string`

      The id of the `agent.custom_tool_use` event this result corresponds to. A `session.status_idle` [event's](https://platform.claude.com/docs/en/api/beta/sessions/events/list?sdk=http#beta_managed_agents_session_requires_action.event_ids) `stop_reason.event_ids` field can also list the id, but that event can come much later, or never.

      minLength: 1, maxLength: 128

    - `content: optional array of BetaManagedAgentsTextBlock or BetaManagedAgentsImageBlock or BetaManagedAgentsDocumentBlock or BetaManagedAgentsSearchResultBlock`

      The result content returned by the tool.

      - `BetaManagedAgentsTextBlock object`

        Regular text content.

      - `BetaManagedAgentsImageBlock object`

        Image content specified directly as base64 data or as a reference via a URL.

      - `BetaManagedAgentsDocumentBlock object`

        Document content, either specified directly as base64 data, as text, or as a reference via a URL.

      - `BetaManagedAgentsSearchResultBlock object`

        A block containing a web search result.

        - `type: "search_result"`

        - `citations: BetaManagedAgentsSearchResultCitations`

          Citation settings for this search result.

          - `enabled: boolean`

            Whether citations are enabled for this search result.

        - `content: array of BetaManagedAgentsSearchResultContent`

          Array of text content blocks from the search result.

          - `type: "text"`

          - `text: string`

            The text content.

            minLength: 1

        - `source: string`

          The URL source of the search result.

          minLength: 1

        - `title: string`

          The title of the search result.

          minLength: 1

    - `is_error: optional boolean or null`

      Whether the tool execution resulted in an error.

  - `BetaManagedAgentsUserDefineOutcomeEventParams object`

    Parameters for defining an outcome the agent should work toward. The agent begins work on receipt.

    - `type: "user.define_outcome"`

    - `description: string`

      What the agent should produce. This is the task specification.

    - `rubric: BetaManagedAgentsFileRubricParams or BetaManagedAgentsTextRubricParams`

      How to grade the outcome. Text or file reference.

      - `BetaManagedAgentsFileRubricParams object`

        Rubric referenced by a file uploaded via the Files API.

        - `type: "file"`

        - `file_id: string`

          ID of the rubric file.

      - `BetaManagedAgentsTextRubricParams object`

        Rubric content provided inline as text.

        - `type: "text"`

        - `content: string`

          Rubric content. Plain text or markdown — the grader treats it as freeform text. Maximum 262144 characters.

          maxLength: 262144

    - `max_iterations: optional number or null`

      Eval→revision cycles before giving up. Default 3, max 20.

      format: int32

  - `BetaManagedAgentsUserToolResultEventParams object`

    Parameters for providing the result of an agent-toolset tool execution. Only valid on `self_hosted` environments, where sandbox-routed tools are executed by the client rather than the server.

    - `type: "user.tool_result"`

    - `tool_use_id: string`

      The id of the `agent.tool_use` event this result corresponds to, which can be found in the last `session.status_idle` [event's](https://platform.claude.com/docs/en/api/beta/sessions/events/list?sdk=http#beta_managed_agents_session_requires_action.event_ids) `stop_reason.event_ids` field. If the session has `async_tools` enabled, the session may never enter the idle state, so watch for `agent.tool_use` events and not session status. Run a call only if its `evaluated_permission` is `allow`, or after a `user.tool_confirmation` allows it.

      minLength: 1, maxLength: 128

    - `content: optional array of BetaManagedAgentsTextBlock or BetaManagedAgentsImageBlock or BetaManagedAgentsDocumentBlock or BetaManagedAgentsSearchResultBlock`

      The result content returned by the tool.

      - `BetaManagedAgentsTextBlock object`

        Regular text content.

      - `BetaManagedAgentsImageBlock object`

        Image content specified directly as base64 data or as a reference via a URL.

      - `BetaManagedAgentsDocumentBlock object`

        Document content, either specified directly as base64 data, as text, or as a reference via a URL.

      - `BetaManagedAgentsSearchResultBlock object`

        A block containing a web search result.

    - `is_error: optional boolean or null`

      Whether the tool execution resulted in an error.

  - `BetaManagedAgentsSystemMessageEventParams object`

    Privileged context for the accompanying turn and all subsequent turns, appended to the session's system context as a `role: "system"` turn rather than replacing the top-level system prompt. At most one per request: it must be the final event and immediately follow the `user.message`, `user.tool_result`, or `user.custom_tool_result` it accompanies. Only supported on models that accept mid-conversation system messages.

    - `type: "system.message"`

    - `content: array of BetaManagedAgentsSystemContentBlock`

      System content blocks to append. Text-only.

      - `type: "text"`

      - `text: string`

        The text content.

        minLength: 1

## Returns

- `BetaManagedAgentsSendSessionEvents object`

  Events that were successfully sent to the session.

  - `data: optional array of BetaManagedAgentsUserMessageEvent or BetaManagedAgentsUserInterruptEvent or BetaManagedAgentsUserToolConfirmationEvent or 4 more`

    Sent events

    - `BetaManagedAgentsUserMessageEvent object`

      A user message event in the session conversation.

      - `type: "user.message"`

      - `id: string`

        Unique identifier for this event.

      - `content: array of BetaManagedAgentsTextBlock or BetaManagedAgentsImageBlock or BetaManagedAgentsDocumentBlock or BetaManagedAgentsRedactedBlock`

        Array of content blocks comprising the user message.

        - `BetaManagedAgentsTextBlock object`

          Regular text content.

          - `type: "text"`

          - `text: string`

            The text content.

            minLength: 1

        - `BetaManagedAgentsImageBlock object`

          Image content specified directly as base64 data or as a reference via a URL.

          - `type: "image"`

          - `source: BetaManagedAgentsBase64ImageSource or BetaManagedAgentsURLImageSource or BetaManagedAgentsFileImageSource`

            The source of the image data.

            - `BetaManagedAgentsBase64ImageSource object`

              Base64-encoded image data.

              - `type: "base64"`

              - `data: string`

                Base64-encoded image data.

                minLength: 1

              - `media_type: string`

                MIME type of the image (e.g., "image/png", "image/jpeg", "image/gif", "image/webp").

                minLength: 1

            - `BetaManagedAgentsURLImageSource object`

              Image referenced by URL.

              - `type: "url"`

              - `url: string`

                URL of the image to fetch.

                minLength: 1

            - `BetaManagedAgentsFileImageSource object`

              Image referenced by file ID.

              - `type: "file"`

              - `file_id: string`

                ID of a previously uploaded file.

                minLength: 1

        - `BetaManagedAgentsDocumentBlock object`

          Document content, either specified directly as base64 data, as text, or as a reference via a URL.

          - `type: "document"`

          - `source: BetaManagedAgentsBase64DocumentSource or BetaManagedAgentsPlainTextDocumentSource or BetaManagedAgentsURLDocumentSource or BetaManagedAgentsFileDocumentSource`

            The source of the document data.

            - `BetaManagedAgentsBase64DocumentSource object`

              Base64-encoded document data.

              - `type: "base64"`

              - `data: string`

                Base64-encoded document data.

                minLength: 1

              - `media_type: string`

                MIME type of the document (e.g., "application/pdf").

                minLength: 1

            - `BetaManagedAgentsPlainTextDocumentSource object`

              Plain text document content.

              - `type: "text"`

              - `data: string`

                The plain text content.

                minLength: 1

              - `media_type: "text/plain"`

                MIME type of the text content. Must be "text/plain".

            - `BetaManagedAgentsURLDocumentSource object`

              Document referenced by URL.

              - `type: "url"`

              - `url: string`

                URL of the document to fetch.

                minLength: 1

            - `BetaManagedAgentsFileDocumentSource object`

              Document referenced by file ID.

              - `type: "file"`

              - `file_id: string`

                ID of a previously uploaded file.

                minLength: 1

          - `context: optional string or null`

            Additional context about the document for the model.

          - `title: optional string or null`

            The title of the document.

        - `BetaManagedAgentsRedactedBlock object`

          Placeholder for content withheld by Anthropic model policy.

          - `type: "redacted"`

      - `processed_at: optional string or null`

        Timestamp when the agent finished processing this message.

        format: date-time

    - `BetaManagedAgentsUserInterruptEvent object`

      An interrupt event that pauses agent execution and returns control to the user.

      - `type: "user.interrupt"`

      - `id: string`

        Unique identifier for this event.

      - `processed_at: optional string or null`

        Timestamp when the interrupt was processed.

        format: date-time

      - `session_thread_id: optional string or null`

        If absent, interrupts every non-archived thread in a multiagent session (or the primary alone in a single-agent session). If present, interrupts only the named thread.

    - `BetaManagedAgentsUserToolConfirmationEvent object`

      A tool confirmation event that approves or denies a pending tool execution.

      - `type: "user.tool_confirmation"`

      - `id: string`

        Unique identifier for this event.

      - `result: "allow" or "deny"`

        The confirmation result: 'allow' or 'deny'.

        - `"allow"`

        - `"deny"`

      - `tool_use_id: string`

        The id of the `agent.tool_use`, `agent.mcp_tool_use` or `agent.custom_tool_use` event this confirmation answers. That event has `evaluated_permission` `ask`. A `session.status_idle` [event's](https://platform.claude.com/docs/en/api/beta/sessions/events/list?sdk=http#beta_managed_agents_session_requires_action.event_ids) `stop_reason.event_ids` field can also list the id, but that event can come much later, or never.

      - `deny_message: optional string or null`

        Optional message providing context for a 'deny' decision. Only allowed when result is 'deny'.

        maxLength: 10000

      - `processed_at: optional string or null`

        Timestamp when the confirmation was processed.

        format: date-time

      - `session_thread_id: optional string or null`

        Set by the server to the subagent thread this confirmation was routed to. Omitted when it was routed to the primary thread.

    - `BetaManagedAgentsUserCustomToolResultEvent object`

      Event sent by the client providing the result of a custom tool execution.

      - `type: "user.custom_tool_result"`

      - `id: string`

        Unique identifier for this event.

      - `custom_tool_use_id: string`

        The id of the `agent.custom_tool_use` event this result corresponds to. A `session.status_idle` [event's](https://platform.claude.com/docs/en/api/beta/sessions/events/list?sdk=http#beta_managed_agents_session_requires_action.event_ids) `stop_reason.event_ids` field can also list the id, but that event can come much later, or never.

      - `content: optional array of BetaManagedAgentsTextBlock or BetaManagedAgentsImageBlock or BetaManagedAgentsDocumentBlock or BetaManagedAgentsSearchResultBlock`

        The result content returned by the tool.

        - `BetaManagedAgentsTextBlock object`

          Regular text content.

        - `BetaManagedAgentsImageBlock object`

          Image content specified directly as base64 data or as a reference via a URL.

        - `BetaManagedAgentsDocumentBlock object`

          Document content, either specified directly as base64 data, as text, or as a reference via a URL.

        - `BetaManagedAgentsSearchResultBlock object`

          A block containing a web search result.

          - `type: "search_result"`

          - `citations: BetaManagedAgentsSearchResultCitations`

            Citation settings for this search result.

            - `enabled: boolean`

              Whether citations are enabled for this search result.

          - `content: array of BetaManagedAgentsSearchResultContent`

            Array of text content blocks from the search result.

            - `type: "text"`

            - `text: string`

              The text content.

              minLength: 1

          - `source: string`

            The URL source of the search result.

            minLength: 1

          - `title: string`

            The title of the search result.

            minLength: 1

      - `is_error: optional boolean or null`

        Whether the tool execution resulted in an error.

      - `processed_at: optional string or null`

        Timestamp when this result was processed.

        format: date-time

      - `session_thread_id: optional string or null`

        Set by the server to the subagent thread this result was routed to. Omitted when it was routed to the primary thread.

    - `BetaManagedAgentsUserDefineOutcomeEvent object`

      Echo of a `user.define_outcome` input event. Carries the server-generated `outcome_id` that subsequent `span.outcome_evaluation_*` events reference.

      - `type: "user.define_outcome"`

      - `id: string`

        Unique identifier for this event.

      - `description: string`

        What the agent should produce. Copied from the input event.

      - `max_iterations: number or null`

        Evaluate-then-revise cycles before giving up. Default 3, max 20.

        format: int32

      - `outcome_id: string`

        Server-generated `outc_` ID for this outcome. Referenced by `span.outcome_evaluation_*` events and the session's `outcome_evaluations` list.

      - `processed_at: string`

        Timestamp when the outcome was accepted.

        format: date-time

      - `rubric: BetaManagedAgentsFileRubric or BetaManagedAgentsTextRubric`

        How to grade the outcome. File rubrics are currently resolved to their text content; clients should handle both variants.

        - `BetaManagedAgentsFileRubric object`

          Rubric referenced by a file uploaded via the Files API.

          - `type: "file"`

          - `file_id: string`

            ID of the rubric file.

        - `BetaManagedAgentsTextRubric object`

          Rubric content provided inline as text.

          - `type: "text"`

          - `content: string`

            Rubric content. Plain text or markdown — the grader treats it as freeform text.

    - `BetaManagedAgentsUserToolResultEvent object`

      Event sent by the client providing the result of an agent-toolset tool execution. Only valid on `self_hosted` environments, where sandbox-routed tools are executed by the client rather than the server.

      - `type: "user.tool_result"`

      - `id: string`

        Unique identifier for this event.

      - `tool_use_id: string`

        The id of the `agent.tool_use` event this result corresponds to, which can be found in the last `session.status_idle` [event's](https://platform.claude.com/docs/en/api/beta/sessions/events/list?sdk=http#beta_managed_agents_session_requires_action.event_ids) `stop_reason.event_ids` field. If the session has `async_tools` enabled, the session may never enter the idle state, so watch for `agent.tool_use` events and not session status. Run a call only if its `evaluated_permission` is `allow`, or after a `user.tool_confirmation` allows it.

      - `content: optional array of BetaManagedAgentsTextBlock or BetaManagedAgentsImageBlock or BetaManagedAgentsDocumentBlock or BetaManagedAgentsSearchResultBlock`

        The result content returned by the tool.

        - `BetaManagedAgentsTextBlock object`

          Regular text content.

        - `BetaManagedAgentsImageBlock object`

          Image content specified directly as base64 data or as a reference via a URL.

        - `BetaManagedAgentsDocumentBlock object`

          Document content, either specified directly as base64 data, as text, or as a reference via a URL.

        - `BetaManagedAgentsSearchResultBlock object`

          A block containing a web search result.

      - `is_error: optional boolean or null`

        Whether the tool execution resulted in an error.

      - `processed_at: optional string or null`

        Timestamp when this result was processed.

        format: date-time

      - `session_thread_id: optional string or null`

        Set by the server to the subagent thread this result was routed to. Omitted when it was routed to the primary thread.

    - `BetaManagedAgentsSystemMessageEvent object`

      A mid-conversation system message event. Carries system-role content that is appended to the session as a `role: "system"` turn.

      - `type: "system.message"`

      - `id: string`

        Unique identifier for this event.

      - `content: array of BetaManagedAgentsSystemContentBlock`

        System content blocks. Text-only.

        - `type: "text"`

        - `text: string`

          The text content.

          minLength: 1

      - `processed_at: optional string or null`

        Timestamp when this system message was processed.

        format: date-time

## Example

```bash
curl https://api.anthropic.com/v1/sessions/$SESSION_ID/events \
    -H 'Content-Type: application/json' \
    -H 'anthropic-version: 2026-10-21' \
    -H 'anthropic-beta: managed-agents-2026-04-01' \
    -H "Authorization: Bearer $ANTHROPIC_API_KEY" \
    -d '{
          "events": [
            {
              "content": [
                {
                  "text": "Where is my order #1234?",
                  "type": "text"
                }
              ],
              "type": "user.message"
            }
          ]
        }'
```

### Response (200)

```json
{
  "data": [
    {
      "id": "sevt_011CZkZGPp1iBcp4kaQSihUm",
      "content": [
        {
          "text": "Where is my order #1234?",
          "type": "text"
        }
      ],
      "type": "user.message",
      "processed_at": "2026-03-15T10:00:00Z"
    }
  ]
}
```

## Example (Claude Platform on AWS)

```bash
curl https://aws-external-anthropic.$AWS_REGION.api.aws/v1/sessions/$SESSION_ID/events \
    -H 'Content-Type: application/json' \
    -H 'anthropic-version: 2026-10-21' \
    -H 'anthropic-beta: managed-agents-2026-04-01' \
    --aws-sigv4 "aws:amz:$AWS_REGION:aws-external-anthropic" \
    --user "$AWS_ACCESS_KEY_ID:$AWS_SECRET_ACCESS_KEY" \
    -H "x-amz-security-token: $AWS_SESSION_TOKEN" \
    -H "anthropic-workspace-id: $ANTHROPIC_AWS_WORKSPACE_ID" \
    -d '{
          "events": [
            {
              "content": [
                {
                  "text": "Where is my order #1234?",
                  "type": "text"
                }
              ],
              "type": "user.message"
            }
          ]
        }'
```

## Example (Google Cloud, Anthropic managed)

```bash
curl https://claude.googleapis.com/v1/projects/$ANTHROPIC_GOOGLE_CLOUD_PROJECT/locations/global/workspaces/$ANTHROPIC_GOOGLE_CLOUD_WORKSPACE_ID/invoke/v1/sessions/$SESSION_ID/events \
    -H 'Content-Type: application/json' \
    -H 'anthropic-version: 2026-10-21' \
    -H 'anthropic-beta: managed-agents-2026-04-01' \
    -H "Authorization: Bearer $(gcloud auth application-default print-access-token)" \
    -d '{
          "events": [
            {
              "content": [
                {
                  "text": "Where is my order #1234?",
                  "type": "text"
                }
              ],
              "type": "user.message"
            }
          ]
        }'
```