---
title: Service Accounts
url: https://platform.claude.com/docs/en/api/beta/organization/service_accounts
---

# Service Accounts

## Create Service Account

**POST** `/v1/organizations/service_accounts`

**Requires an OAuth access token with the `org:admin` scope**, from `ant auth login --scope org:admin` or a workload identity federation rule; Admin API keys are not accepted. See [Manage WIF with the Admin API](https://platform.claude.com/docs/en/manage-claude/wif-admin-api?sdk=http).

Create a service account.

A service account is a named workload identity that federation rules
target. `organization_role` is `developer` (default) or `admin`. A token
with `org:admin` scope can do only what the service account's roles allow.
To create an `admin`-role service account, you may need an interactive
credential (a user OAuth token or a Console session). See [Permissions and
constraints](https://platform.claude.com/docs/en/manage-claude/wif-admin-api?sdk=http#permissions-and-constraints).

### Headers

- `"anthropic-version": optional string`

  The version of the Claude API you want to use.

  Read more about versioning and our version history [here](https://platform.claude.com/docs/en/api/versioning?sdk=http).

- `"anthropic-beta": optional array of AnthropicBeta`

  Optional header to specify the beta version(s) you want to use.

  - `string`

  - `"computer-use-2024-10-22"`

  - `"computer-use-2025-01-24"`

  - `"output-128k-2025-02-19"`

  - `"mcp-client-2025-04-04"`

  - `"mcp-client-2025-11-20"`

  - `"dev-full-thinking-2025-05-14"`

  - `"interleaved-thinking-2025-05-14"`

  - `"code-execution-2025-05-22"`

  - `"context-1m-2025-08-07"`

  - `"context-management-2025-06-27"`

  - `"model-context-window-exceeded-2025-08-26"`

  - `"fast-mode-2026-02-01"`

  - `"output-300k-2026-03-24"`

  - `"user-profiles-2026-03-24"`

  - `"user-profiles-2026-08-18"`

  - `"user-profiles-2026-09-04"`

  - `"advisor-tool-2026-03-01"`

  - `"managed-agents-2026-04-01"`

  - `"dreaming-2026-04-21"`

  - `"thinking-token-count-2026-05-13"`

  - `"server-side-fallback-2026-06-01"`

  - `"server-side-fallback-2026-07-01"`

  - `"fallback-credit-2026-06-01"`

  - `"fallback-credit-2026-07-01"`

  - `"agent-memory-2026-07-22"`

  - `"mid-conversation-tool-changes-2026-07-01"`

  - `"compact-2026-01-12"`

  - `"computer-use-2025-11-24"`

  - `"mcp-tunnels-2026-06-22"`

  - `"structured-outputs-2025-11-13"`

  - `"task-budgets-2026-03-13"`

  - `"thinking-display-updates-2026-08-18"`

  - `"mid-conversation-output-config-2026-07-01"`

  - `"thinking-binding-controls-2026-08-01"`

  - `"mid-conversation-system-clear-at-2026-08-21"`

  - `"compact-2026-09-04"`

  - `"inline-tools-2026-09-15"`

  - `"mcp-client-2026-09-15"`

  - `"ce-plugins-2026-09-01"`

  - `"spend-limit-reads-2026-09-26"`

  - `"telemetry-destinations-2026-08-11"`

  - `"webhooks-2026-10-07"`

  - `"admin-user-sign-out-2026-10-08"`

  - `"message-threads-2026-08-12"`

  - `"analytics-usage-cost-2026-08-24"`

  - `"experimental-claude-tag-2026-10-21"`

  - `"admin-ip-allowlist-2026-10-22"`

  - `"ce-claude-code-managed-settings-2026-10-06"`

  - `"ce-connectors-2026-09-16"`

  - `"ce-project-tags-2026-10-09"`

  - `"efs-2026-10-01"`

  - `"google-managed-data-controls-2026-09-01"`

  - `"mcp-client-2026-11-21"`

  - `"platform-efs-attestation-2026-11-05"`

  - `"resumption-2026-10-08"`

  - `"thinking-display-titles-2026-12-01"`

  - `"user-profiles-billing-2026-10-01"`

### Body parameters

- `name: string`

  Slug identifier (lowercase, digits, hyphens). Unique within the organization; a duplicate name returns 409.

  minLength: 1, maxLength: 255

- `description: optional string or null`

  Optional free-text description.

  maxLength: 2000

- `organization_role: optional "admin" or "developer"`

  Org-level role. Defaults to `developer`.

  - `"admin"`

  - `"developer"`

### Returns

- `BetaServiceAccount object`

  Named non-human identity within the caller's organization.

  A service account is a pure identity: name + org. Authorization lives on
  whatever references it (federation rules).

  - `type: "service_account"`

    default: service_account

  - `id: string`

    Tagged ID of the service account.

  - `archived_at: string or null`

    If set, this service account is archived.

    format: date-time

  - `archived_by_actor_id: string or null`

    Tagged ID (`user_`/`svac_`) of the actor that archived this service account.

  - `created_at: string`

    When this service account was created.

    format: date-time

  - `created_by_actor_id: string or null`

    Tagged ID (`user_`/`svac_`) of the actor that created this service account.

  - `description: string or null`

    Optional free-text description.

  - `name: string`

    Admin-chosen slug identifier.

  - `organization_role: "admin" or "developer"`

    Org-level role. A token with `org:admin` scope can do only what the service account's roles allow. Rules granting `org:admin` are managed in the Console.

    - `"admin"`

    - `"developer"`

  - `updated_at: string`

    When this service account was last updated.

    format: date-time

  - `updated_by_actor_id: string or null`

    Tagged ID (`user_`/`svac_`) of the actor that last updated this service account.

### Errors

Any method can also return the general [HTTP errors](https://platform.claude.com/docs/en/api/errors?sdk=http).

Each code below is the value of `error.details.error_code` in the response body.

- `sandbox_egress_restricted` (HTTP status 403)

  The request came from a Claude sandbox with restricted network access, which is not allowed to make this request. Send it from outside the sandbox, or from a sandbox with unrestricted network access.

### Example

```bash
curl https://api.anthropic.com/v1/organizations/service_accounts \
    -H 'Content-Type: application/json' \
    -H 'anthropic-version: 2026-10-21' \
    -H "Authorization: Bearer $ANTHROPIC_API_KEY" \
    -d '{
          "name": "ci-deploy-bot"
        }'
```

#### Response (200)

```json
{
  "id": "svac_01SDCCSbTxrXDpWc1phhtcfK",
  "archived_at": "2019-12-27T18:11:19.117Z",
  "archived_by_actor_id": "archived_by_actor_id",
  "created_at": "2024-10-30T23:58:27.427722Z",
  "created_by_actor_id": "created_by_actor_id",
  "description": "description",
  "name": "ci-deploy-bot",
  "organization_role": "admin",
  "type": "service_account",
  "updated_at": "2024-10-30T23:58:27.427722Z",
  "updated_by_actor_id": "updated_by_actor_id"
}
```

## List Service Accounts

**GET** `/v1/organizations/service_accounts`

**Requires an OAuth access token with the `org:admin` scope**, from `ant auth login --scope org:admin` or a workload identity federation rule; Admin API keys are not accepted. See [Manage WIF with the Admin API](https://platform.claude.com/docs/en/manage-claude/wif-admin-api?sdk=http).

List service accounts in the caller's organization.

Results are ordered by creation time, newest first. Use `limit` and the
`next_page` cursor to paginate; set `include_archived=true` to include
archived service accounts.

### Query parameters

- `include_archived: optional boolean`

  Include archived resources. Defaults to false.

  default: false

- `limit: optional number`

  Number of results per page.

  default: 20, minimum: 1, maximum: 100

- `page: optional string`

  Opaque cursor from a previous response's `next_page`.

### Headers

- `"anthropic-version": optional string`

  The version of the Claude API you want to use.

  Read more about versioning and our version history [here](https://platform.claude.com/docs/en/api/versioning?sdk=http).

- `"anthropic-beta": optional array of AnthropicBeta`

  Optional header to specify the beta version(s) you want to use.

  - `string`

  - `"computer-use-2024-10-22"`

  - `"computer-use-2025-01-24"`

  - `"output-128k-2025-02-19"`

  - `"mcp-client-2025-04-04"`

  - `"mcp-client-2025-11-20"`

  - `"dev-full-thinking-2025-05-14"`

  - `"interleaved-thinking-2025-05-14"`

  - `"code-execution-2025-05-22"`

  - `"context-1m-2025-08-07"`

  - `"context-management-2025-06-27"`

  - `"model-context-window-exceeded-2025-08-26"`

  - `"fast-mode-2026-02-01"`

  - `"output-300k-2026-03-24"`

  - `"user-profiles-2026-03-24"`

  - `"user-profiles-2026-08-18"`

  - `"user-profiles-2026-09-04"`

  - `"advisor-tool-2026-03-01"`

  - `"managed-agents-2026-04-01"`

  - `"dreaming-2026-04-21"`

  - `"thinking-token-count-2026-05-13"`

  - `"server-side-fallback-2026-06-01"`

  - `"server-side-fallback-2026-07-01"`

  - `"fallback-credit-2026-06-01"`

  - `"fallback-credit-2026-07-01"`

  - `"agent-memory-2026-07-22"`

  - `"mid-conversation-tool-changes-2026-07-01"`

  - `"compact-2026-01-12"`

  - `"computer-use-2025-11-24"`

  - `"mcp-tunnels-2026-06-22"`

  - `"structured-outputs-2025-11-13"`

  - `"task-budgets-2026-03-13"`

  - `"thinking-display-updates-2026-08-18"`

  - `"mid-conversation-output-config-2026-07-01"`

  - `"thinking-binding-controls-2026-08-01"`

  - `"mid-conversation-system-clear-at-2026-08-21"`

  - `"compact-2026-09-04"`

  - `"inline-tools-2026-09-15"`

  - `"mcp-client-2026-09-15"`

  - `"ce-plugins-2026-09-01"`

  - `"spend-limit-reads-2026-09-26"`

  - `"telemetry-destinations-2026-08-11"`

  - `"webhooks-2026-10-07"`

  - `"admin-user-sign-out-2026-10-08"`

  - `"message-threads-2026-08-12"`

  - `"analytics-usage-cost-2026-08-24"`

  - `"experimental-claude-tag-2026-10-21"`

  - `"admin-ip-allowlist-2026-10-22"`

  - `"ce-claude-code-managed-settings-2026-10-06"`

  - `"ce-connectors-2026-09-16"`

  - `"ce-project-tags-2026-10-09"`

  - `"efs-2026-10-01"`

  - `"google-managed-data-controls-2026-09-01"`

  - `"mcp-client-2026-11-21"`

  - `"platform-efs-attestation-2026-11-05"`

  - `"resumption-2026-10-08"`

  - `"thinking-display-titles-2026-12-01"`

  - `"user-profiles-billing-2026-10-01"`

### Returns

- `data: array of BetaServiceAccount`

  - `type: "service_account"`

    default: service_account

  - `id: string`

    Tagged ID of the service account.

  - `archived_at: string or null`

    If set, this service account is archived.

    format: date-time

  - `archived_by_actor_id: string or null`

    Tagged ID (`user_`/`svac_`) of the actor that archived this service account.

  - `created_at: string`

    When this service account was created.

    format: date-time

  - `created_by_actor_id: string or null`

    Tagged ID (`user_`/`svac_`) of the actor that created this service account.

  - `description: string or null`

    Optional free-text description.

  - `name: string`

    Admin-chosen slug identifier.

  - `organization_role: "admin" or "developer"`

    Org-level role. A token with `org:admin` scope can do only what the service account's roles allow. Rules granting `org:admin` are managed in the Console.

    - `"admin"`

    - `"developer"`

  - `updated_at: string`

    When this service account was last updated.

    format: date-time

  - `updated_by_actor_id: string or null`

    Tagged ID (`user_`/`svac_`) of the actor that last updated this service account.

- `next_page: string or null`

  Opaque cursor for the next page, or null if no more results.

### Example

```bash
curl https://api.anthropic.com/v1/organizations/service_accounts \
    -H 'anthropic-version: 2026-10-21' \
    -H "Authorization: Bearer $ANTHROPIC_API_KEY"
```

#### Response (200)

```json
{
  "data": [
    {
      "id": "svac_01SDCCSbTxrXDpWc1phhtcfK",
      "archived_at": "2019-12-27T18:11:19.117Z",
      "archived_by_actor_id": "archived_by_actor_id",
      "created_at": "2024-10-30T23:58:27.427722Z",
      "created_by_actor_id": "created_by_actor_id",
      "description": "description",
      "name": "ci-deploy-bot",
      "organization_role": "admin",
      "type": "service_account",
      "updated_at": "2024-10-30T23:58:27.427722Z",
      "updated_by_actor_id": "updated_by_actor_id"
    }
  ],
  "next_page": "next_page"
}
```

## Get Service Account

**GET** `/v1/organizations/service_accounts/{service_account_id}`

**Requires an OAuth access token with the `org:admin` scope**, from `ant auth login --scope org:admin` or a workload identity federation rule; Admin API keys are not accepted. See [Manage WIF with the Admin API](https://platform.claude.com/docs/en/manage-claude/wif-admin-api?sdk=http).

Retrieve a service account by its ID (`svac_...`).

### Path parameters

- `service_account_id: string`

  ID of the service account.

### Headers

- `"anthropic-version": optional string`

  The version of the Claude API you want to use.

  Read more about versioning and our version history [here](https://platform.claude.com/docs/en/api/versioning?sdk=http).

- `"anthropic-beta": optional array of AnthropicBeta`

  Optional header to specify the beta version(s) you want to use.

  - `string`

  - `"computer-use-2024-10-22"`

  - `"computer-use-2025-01-24"`

  - `"output-128k-2025-02-19"`

  - `"mcp-client-2025-04-04"`

  - `"mcp-client-2025-11-20"`

  - `"dev-full-thinking-2025-05-14"`

  - `"interleaved-thinking-2025-05-14"`

  - `"code-execution-2025-05-22"`

  - `"context-1m-2025-08-07"`

  - `"context-management-2025-06-27"`

  - `"model-context-window-exceeded-2025-08-26"`

  - `"fast-mode-2026-02-01"`

  - `"output-300k-2026-03-24"`

  - `"user-profiles-2026-03-24"`

  - `"user-profiles-2026-08-18"`

  - `"user-profiles-2026-09-04"`

  - `"advisor-tool-2026-03-01"`

  - `"managed-agents-2026-04-01"`

  - `"dreaming-2026-04-21"`

  - `"thinking-token-count-2026-05-13"`

  - `"server-side-fallback-2026-06-01"`

  - `"server-side-fallback-2026-07-01"`

  - `"fallback-credit-2026-06-01"`

  - `"fallback-credit-2026-07-01"`

  - `"agent-memory-2026-07-22"`

  - `"mid-conversation-tool-changes-2026-07-01"`

  - `"compact-2026-01-12"`

  - `"computer-use-2025-11-24"`

  - `"mcp-tunnels-2026-06-22"`

  - `"structured-outputs-2025-11-13"`

  - `"task-budgets-2026-03-13"`

  - `"thinking-display-updates-2026-08-18"`

  - `"mid-conversation-output-config-2026-07-01"`

  - `"thinking-binding-controls-2026-08-01"`

  - `"mid-conversation-system-clear-at-2026-08-21"`

  - `"compact-2026-09-04"`

  - `"inline-tools-2026-09-15"`

  - `"mcp-client-2026-09-15"`

  - `"ce-plugins-2026-09-01"`

  - `"spend-limit-reads-2026-09-26"`

  - `"telemetry-destinations-2026-08-11"`

  - `"webhooks-2026-10-07"`

  - `"admin-user-sign-out-2026-10-08"`

  - `"message-threads-2026-08-12"`

  - `"analytics-usage-cost-2026-08-24"`

  - `"experimental-claude-tag-2026-10-21"`

  - `"admin-ip-allowlist-2026-10-22"`

  - `"ce-claude-code-managed-settings-2026-10-06"`

  - `"ce-connectors-2026-09-16"`

  - `"ce-project-tags-2026-10-09"`

  - `"efs-2026-10-01"`

  - `"google-managed-data-controls-2026-09-01"`

  - `"mcp-client-2026-11-21"`

  - `"platform-efs-attestation-2026-11-05"`

  - `"resumption-2026-10-08"`

  - `"thinking-display-titles-2026-12-01"`

  - `"user-profiles-billing-2026-10-01"`

### Returns

- `BetaServiceAccount object`

  Named non-human identity within the caller's organization.

  A service account is a pure identity: name + org. Authorization lives on
  whatever references it (federation rules).

  - `type: "service_account"`

    default: service_account

  - `id: string`

    Tagged ID of the service account.

  - `archived_at: string or null`

    If set, this service account is archived.

    format: date-time

  - `archived_by_actor_id: string or null`

    Tagged ID (`user_`/`svac_`) of the actor that archived this service account.

  - `created_at: string`

    When this service account was created.

    format: date-time

  - `created_by_actor_id: string or null`

    Tagged ID (`user_`/`svac_`) of the actor that created this service account.

  - `description: string or null`

    Optional free-text description.

  - `name: string`

    Admin-chosen slug identifier.

  - `organization_role: "admin" or "developer"`

    Org-level role. A token with `org:admin` scope can do only what the service account's roles allow. Rules granting `org:admin` are managed in the Console.

    - `"admin"`

    - `"developer"`

  - `updated_at: string`

    When this service account was last updated.

    format: date-time

  - `updated_by_actor_id: string or null`

    Tagged ID (`user_`/`svac_`) of the actor that last updated this service account.

### Example

```bash
curl https://api.anthropic.com/v1/organizations/service_accounts/$SERVICE_ACCOUNT_ID \
    -H 'anthropic-version: 2026-10-21' \
    -H "Authorization: Bearer $ANTHROPIC_API_KEY"
```

#### Response (200)

```json
{
  "id": "svac_01SDCCSbTxrXDpWc1phhtcfK",
  "archived_at": "2019-12-27T18:11:19.117Z",
  "archived_by_actor_id": "archived_by_actor_id",
  "created_at": "2024-10-30T23:58:27.427722Z",
  "created_by_actor_id": "created_by_actor_id",
  "description": "description",
  "name": "ci-deploy-bot",
  "organization_role": "admin",
  "type": "service_account",
  "updated_at": "2024-10-30T23:58:27.427722Z",
  "updated_by_actor_id": "updated_by_actor_id"
}
```

## Update Service Account

**POST** `/v1/organizations/service_accounts/{service_account_id}`

**Requires an OAuth access token with the `org:admin` scope**, from `ant auth login --scope org:admin` or a workload identity federation rule; Admin API keys are not accepted. See [Manage WIF with the Admin API](https://platform.claude.com/docs/en/manage-claude/wif-admin-api?sdk=http).

Update a service account.

Only `description` and `organization_role` are mutable; `name` cannot be
changed. Archived service accounts cannot be updated; this returns 400.
To set `organization_role` to `admin` (even when unchanged), you may need an
interactive credential (a user OAuth token or a Console session). See
[Permissions and
constraints](https://platform.claude.com/docs/en/manage-claude/wif-admin-api?sdk=http#permissions-and-constraints).

### Path parameters

- `service_account_id: string`

  ID of the service account to update.

### Headers

- `"anthropic-version": optional string`

  The version of the Claude API you want to use.

  Read more about versioning and our version history [here](https://platform.claude.com/docs/en/api/versioning?sdk=http).

- `"anthropic-beta": optional array of AnthropicBeta`

  Optional header to specify the beta version(s) you want to use.

  - `string`

  - `"computer-use-2024-10-22"`

  - `"computer-use-2025-01-24"`

  - `"output-128k-2025-02-19"`

  - `"mcp-client-2025-04-04"`

  - `"mcp-client-2025-11-20"`

  - `"dev-full-thinking-2025-05-14"`

  - `"interleaved-thinking-2025-05-14"`

  - `"code-execution-2025-05-22"`

  - `"context-1m-2025-08-07"`

  - `"context-management-2025-06-27"`

  - `"model-context-window-exceeded-2025-08-26"`

  - `"fast-mode-2026-02-01"`

  - `"output-300k-2026-03-24"`

  - `"user-profiles-2026-03-24"`

  - `"user-profiles-2026-08-18"`

  - `"user-profiles-2026-09-04"`

  - `"advisor-tool-2026-03-01"`

  - `"managed-agents-2026-04-01"`

  - `"dreaming-2026-04-21"`

  - `"thinking-token-count-2026-05-13"`

  - `"server-side-fallback-2026-06-01"`

  - `"server-side-fallback-2026-07-01"`

  - `"fallback-credit-2026-06-01"`

  - `"fallback-credit-2026-07-01"`

  - `"agent-memory-2026-07-22"`

  - `"mid-conversation-tool-changes-2026-07-01"`

  - `"compact-2026-01-12"`

  - `"computer-use-2025-11-24"`

  - `"mcp-tunnels-2026-06-22"`

  - `"structured-outputs-2025-11-13"`

  - `"task-budgets-2026-03-13"`

  - `"thinking-display-updates-2026-08-18"`

  - `"mid-conversation-output-config-2026-07-01"`

  - `"thinking-binding-controls-2026-08-01"`

  - `"mid-conversation-system-clear-at-2026-08-21"`

  - `"compact-2026-09-04"`

  - `"inline-tools-2026-09-15"`

  - `"mcp-client-2026-09-15"`

  - `"ce-plugins-2026-09-01"`

  - `"spend-limit-reads-2026-09-26"`

  - `"telemetry-destinations-2026-08-11"`

  - `"webhooks-2026-10-07"`

  - `"admin-user-sign-out-2026-10-08"`

  - `"message-threads-2026-08-12"`

  - `"analytics-usage-cost-2026-08-24"`

  - `"experimental-claude-tag-2026-10-21"`

  - `"admin-ip-allowlist-2026-10-22"`

  - `"ce-claude-code-managed-settings-2026-10-06"`

  - `"ce-connectors-2026-09-16"`

  - `"ce-project-tags-2026-10-09"`

  - `"efs-2026-10-01"`

  - `"google-managed-data-controls-2026-09-01"`

  - `"mcp-client-2026-11-21"`

  - `"platform-efs-attestation-2026-11-05"`

  - `"resumption-2026-10-08"`

  - `"thinking-display-titles-2026-12-01"`

  - `"user-profiles-billing-2026-10-01"`

### Body parameters

- `description: optional string or null`

  Replaces the description. Omit to leave unchanged; send `null` to clear (the field is stored as an empty string).

  maxLength: 2000

- `organization_role: optional "admin" or "developer" or null`

  Replaces the org-level role. Omit or send `null` to leave unchanged.

  - `"admin"`

  - `"developer"`

### Returns

- `BetaServiceAccount object`

  Named non-human identity within the caller's organization.

  A service account is a pure identity: name + org. Authorization lives on
  whatever references it (federation rules).

  - `type: "service_account"`

    default: service_account

  - `id: string`

    Tagged ID of the service account.

  - `archived_at: string or null`

    If set, this service account is archived.

    format: date-time

  - `archived_by_actor_id: string or null`

    Tagged ID (`user_`/`svac_`) of the actor that archived this service account.

  - `created_at: string`

    When this service account was created.

    format: date-time

  - `created_by_actor_id: string or null`

    Tagged ID (`user_`/`svac_`) of the actor that created this service account.

  - `description: string or null`

    Optional free-text description.

  - `name: string`

    Admin-chosen slug identifier.

  - `organization_role: "admin" or "developer"`

    Org-level role. A token with `org:admin` scope can do only what the service account's roles allow. Rules granting `org:admin` are managed in the Console.

    - `"admin"`

    - `"developer"`

  - `updated_at: string`

    When this service account was last updated.

    format: date-time

  - `updated_by_actor_id: string or null`

    Tagged ID (`user_`/`svac_`) of the actor that last updated this service account.

### Errors

Any method can also return the general [HTTP errors](https://platform.claude.com/docs/en/api/errors?sdk=http).

Each code below is the value of `error.details.error_code` in the response body.

- `sandbox_egress_restricted` (HTTP status 403)

  The request came from a Claude sandbox with restricted network access, which is not allowed to make this request. Send it from outside the sandbox, or from a sandbox with unrestricted network access.

### Example

```bash
curl https://api.anthropic.com/v1/organizations/service_accounts/$SERVICE_ACCOUNT_ID \
    -H 'Content-Type: application/json' \
    -H 'anthropic-version: 2026-10-21' \
    -H "Authorization: Bearer $ANTHROPIC_API_KEY" \
    -d '{}'
```

#### Response (200)

```json
{
  "id": "svac_01SDCCSbTxrXDpWc1phhtcfK",
  "archived_at": "2019-12-27T18:11:19.117Z",
  "archived_by_actor_id": "archived_by_actor_id",
  "created_at": "2024-10-30T23:58:27.427722Z",
  "created_by_actor_id": "created_by_actor_id",
  "description": "description",
  "name": "ci-deploy-bot",
  "organization_role": "admin",
  "type": "service_account",
  "updated_at": "2024-10-30T23:58:27.427722Z",
  "updated_by_actor_id": "updated_by_actor_id"
}
```

## Archive Service Account

**POST** `/v1/organizations/service_accounts/{service_account_id}/archive`

**Requires an OAuth access token with the `org:admin` scope**, from `ant auth login --scope org:admin` or a workload identity federation rule; Admin API keys are not accepted. See [Manage WIF with the Admin API](https://platform.claude.com/docs/en/manage-claude/wif-admin-api?sdk=http).

Archive a service account.

Idempotent; re-archiving returns the service account with its original
`archived_at`. Rejected with 400 if any live (non-archived) federation
rule still targets this service account, same as issuer archival; archive
those rules first or change their target to another service account.

### Path parameters

- `service_account_id: string`

  ID of the service account to archive.

### Headers

- `"anthropic-version": optional string`

  The version of the Claude API you want to use.

  Read more about versioning and our version history [here](https://platform.claude.com/docs/en/api/versioning?sdk=http).

- `"anthropic-beta": optional array of AnthropicBeta`

  Optional header to specify the beta version(s) you want to use.

  - `string`

  - `"computer-use-2024-10-22"`

  - `"computer-use-2025-01-24"`

  - `"output-128k-2025-02-19"`

  - `"mcp-client-2025-04-04"`

  - `"mcp-client-2025-11-20"`

  - `"dev-full-thinking-2025-05-14"`

  - `"interleaved-thinking-2025-05-14"`

  - `"code-execution-2025-05-22"`

  - `"context-1m-2025-08-07"`

  - `"context-management-2025-06-27"`

  - `"model-context-window-exceeded-2025-08-26"`

  - `"fast-mode-2026-02-01"`

  - `"output-300k-2026-03-24"`

  - `"user-profiles-2026-03-24"`

  - `"user-profiles-2026-08-18"`

  - `"user-profiles-2026-09-04"`

  - `"advisor-tool-2026-03-01"`

  - `"managed-agents-2026-04-01"`

  - `"dreaming-2026-04-21"`

  - `"thinking-token-count-2026-05-13"`

  - `"server-side-fallback-2026-06-01"`

  - `"server-side-fallback-2026-07-01"`

  - `"fallback-credit-2026-06-01"`

  - `"fallback-credit-2026-07-01"`

  - `"agent-memory-2026-07-22"`

  - `"mid-conversation-tool-changes-2026-07-01"`

  - `"compact-2026-01-12"`

  - `"computer-use-2025-11-24"`

  - `"mcp-tunnels-2026-06-22"`

  - `"structured-outputs-2025-11-13"`

  - `"task-budgets-2026-03-13"`

  - `"thinking-display-updates-2026-08-18"`

  - `"mid-conversation-output-config-2026-07-01"`

  - `"thinking-binding-controls-2026-08-01"`

  - `"mid-conversation-system-clear-at-2026-08-21"`

  - `"compact-2026-09-04"`

  - `"inline-tools-2026-09-15"`

  - `"mcp-client-2026-09-15"`

  - `"ce-plugins-2026-09-01"`

  - `"spend-limit-reads-2026-09-26"`

  - `"telemetry-destinations-2026-08-11"`

  - `"webhooks-2026-10-07"`

  - `"admin-user-sign-out-2026-10-08"`

  - `"message-threads-2026-08-12"`

  - `"analytics-usage-cost-2026-08-24"`

  - `"experimental-claude-tag-2026-10-21"`

  - `"admin-ip-allowlist-2026-10-22"`

  - `"ce-claude-code-managed-settings-2026-10-06"`

  - `"ce-connectors-2026-09-16"`

  - `"ce-project-tags-2026-10-09"`

  - `"efs-2026-10-01"`

  - `"google-managed-data-controls-2026-09-01"`

  - `"mcp-client-2026-11-21"`

  - `"platform-efs-attestation-2026-11-05"`

  - `"resumption-2026-10-08"`

  - `"thinking-display-titles-2026-12-01"`

  - `"user-profiles-billing-2026-10-01"`

### Returns

- `BetaServiceAccount object`

  Named non-human identity within the caller's organization.

  A service account is a pure identity: name + org. Authorization lives on
  whatever references it (federation rules).

  - `type: "service_account"`

    default: service_account

  - `id: string`

    Tagged ID of the service account.

  - `archived_at: string or null`

    If set, this service account is archived.

    format: date-time

  - `archived_by_actor_id: string or null`

    Tagged ID (`user_`/`svac_`) of the actor that archived this service account.

  - `created_at: string`

    When this service account was created.

    format: date-time

  - `created_by_actor_id: string or null`

    Tagged ID (`user_`/`svac_`) of the actor that created this service account.

  - `description: string or null`

    Optional free-text description.

  - `name: string`

    Admin-chosen slug identifier.

  - `organization_role: "admin" or "developer"`

    Org-level role. A token with `org:admin` scope can do only what the service account's roles allow. Rules granting `org:admin` are managed in the Console.

    - `"admin"`

    - `"developer"`

  - `updated_at: string`

    When this service account was last updated.

    format: date-time

  - `updated_by_actor_id: string or null`

    Tagged ID (`user_`/`svac_`) of the actor that last updated this service account.

### Errors

Any method can also return the general [HTTP errors](https://platform.claude.com/docs/en/api/errors?sdk=http).

Each code below is the value of `error.details.error_code` in the response body.

- `api_key_requester_unconfirmed` (HTTP status 403)

  The API could not confirm that this request came from your organization, so it refused a change to an API key. If you were updating an API key, the key did not change. If you were archiving a service account, it is archived, but some of its API keys are not. If you were removing a user, they are still a member, but they may be signed out and some of their API keys may be turned off. It is safe to send the same request again. If the error continues, contact Anthropic support and give them the `request_id` from this response.

- `sandbox_egress_restricted` (HTTP status 403)

  The request came from a Claude sandbox with restricted network access, which is not allowed to make this request. Send it from outside the sandbox, or from a sandbox with unrestricted network access.

### Example

```bash
curl https://api.anthropic.com/v1/organizations/service_accounts/$SERVICE_ACCOUNT_ID/archive \
    -X POST \
    -H 'Content-Length: 0' \
    -H 'anthropic-version: 2026-10-21' \
    -H "Authorization: Bearer $ANTHROPIC_API_KEY"
```

#### Response (200)

```json
{
  "id": "svac_01SDCCSbTxrXDpWc1phhtcfK",
  "archived_at": "2019-12-27T18:11:19.117Z",
  "archived_by_actor_id": "archived_by_actor_id",
  "created_at": "2024-10-30T23:58:27.427722Z",
  "created_by_actor_id": "created_by_actor_id",
  "description": "description",
  "name": "ci-deploy-bot",
  "organization_role": "admin",
  "type": "service_account",
  "updated_at": "2024-10-30T23:58:27.427722Z",
  "updated_by_actor_id": "updated_by_actor_id"
}
```

## Domain types

### Beta Service Account

- `BetaServiceAccount object`

  Named non-human identity within the caller's organization.

  A service account is a pure identity: name + org. Authorization lives on
  whatever references it (federation rules).

  - `type: "service_account"`

    default: service_account

  - `id: string`

    Tagged ID of the service account.

  - `archived_at: string or null`

    If set, this service account is archived.

    format: date-time

  - `archived_by_actor_id: string or null`

    Tagged ID (`user_`/`svac_`) of the actor that archived this service account.

  - `created_at: string`

    When this service account was created.

    format: date-time

  - `created_by_actor_id: string or null`

    Tagged ID (`user_`/`svac_`) of the actor that created this service account.

  - `description: string or null`

    Optional free-text description.

  - `name: string`

    Admin-chosen slug identifier.

  - `organization_role: "admin" or "developer"`

    Org-level role. A token with `org:admin` scope can do only what the service account's roles allow. Rules granting `org:admin` are managed in the Console.

    - `"admin"`

    - `"developer"`

  - `updated_at: string`

    When this service account was last updated.

    format: date-time

  - `updated_by_actor_id: string or null`

    Tagged ID (`user_`/`svac_`) of the actor that last updated this service account.

### Beta Service Account Workspace Member

- `BetaServiceAccountWorkspaceMember object`

  - `type: "service_account_workspace_member"`

    default: service_account_workspace_member

  - `created_by_actor_id: string or null`

    Tagged ID (`user_...`/`svac_...`) of the actor who created this membership.

  - `implicit: boolean or null`

    True when this is the implicit default-workspace membership every service account has when no explicit membership exists. Implicit memberships have role `workspace_user` and cannot be removed.

  - `service_account_id: string`

    Tagged service account ID (`svac_...`).

  - `workspace_id: string`

    Tagged workspace ID (`wrkspc_...`).

  - `workspace_role: BetaWorkspaceRole`

    Role of the service account in this workspace. Service accounts cannot hold the `workspace_billing` role.

    - `"workspace_admin"`

    - `"workspace_billing"`

    - `"workspace_developer"`

    - `"workspace_restricted_developer"`

    - `"workspace_user"`

## Service Accounts › Workspaces

### Add Workspace To Service Account

**POST** `/v1/organizations/service_accounts/{service_account_id}/workspaces`

**Requires an OAuth access token with the `org:admin` scope**, from `ant auth login --scope org:admin` or a workload identity federation rule; Admin API keys are not accepted. See [Manage WIF with the Admin API](https://platform.claude.com/docs/en/manage-claude/wif-admin-api?sdk=http).

Add a service account to a workspace with the given `workspace_role`.

Mirror of `POST /workspaces/{workspace_id}/service_accounts`, addressed
from the service-account side; both create the same membership. If the
service account is already an explicit member of the workspace, its
`workspace_role` is replaced with the value supplied here. Archived
workspaces return 400. Archived service accounts cannot be added and are
rejected.

#### Path parameters

- `service_account_id: string`

  ID of the service account.

#### Headers

- `"anthropic-version": optional string`

  The version of the Claude API you want to use.

  Read more about versioning and our version history [here](https://platform.claude.com/docs/en/api/versioning?sdk=http).

- `"anthropic-beta": optional array of AnthropicBeta`

  Optional header to specify the beta version(s) you want to use.

  - `string`

  - `"computer-use-2024-10-22"`

  - `"computer-use-2025-01-24"`

  - `"output-128k-2025-02-19"`

  - `"mcp-client-2025-04-04"`

  - `"mcp-client-2025-11-20"`

  - `"dev-full-thinking-2025-05-14"`

  - `"interleaved-thinking-2025-05-14"`

  - `"code-execution-2025-05-22"`

  - `"context-1m-2025-08-07"`

  - `"context-management-2025-06-27"`

  - `"model-context-window-exceeded-2025-08-26"`

  - `"fast-mode-2026-02-01"`

  - `"output-300k-2026-03-24"`

  - `"user-profiles-2026-03-24"`

  - `"user-profiles-2026-08-18"`

  - `"user-profiles-2026-09-04"`

  - `"advisor-tool-2026-03-01"`

  - `"managed-agents-2026-04-01"`

  - `"dreaming-2026-04-21"`

  - `"thinking-token-count-2026-05-13"`

  - `"server-side-fallback-2026-06-01"`

  - `"server-side-fallback-2026-07-01"`

  - `"fallback-credit-2026-06-01"`

  - `"fallback-credit-2026-07-01"`

  - `"agent-memory-2026-07-22"`

  - `"mid-conversation-tool-changes-2026-07-01"`

  - `"compact-2026-01-12"`

  - `"computer-use-2025-11-24"`

  - `"mcp-tunnels-2026-06-22"`

  - `"structured-outputs-2025-11-13"`

  - `"task-budgets-2026-03-13"`

  - `"thinking-display-updates-2026-08-18"`

  - `"mid-conversation-output-config-2026-07-01"`

  - `"thinking-binding-controls-2026-08-01"`

  - `"mid-conversation-system-clear-at-2026-08-21"`

  - `"compact-2026-09-04"`

  - `"inline-tools-2026-09-15"`

  - `"mcp-client-2026-09-15"`

  - `"ce-plugins-2026-09-01"`

  - `"spend-limit-reads-2026-09-26"`

  - `"telemetry-destinations-2026-08-11"`

  - `"webhooks-2026-10-07"`

  - `"admin-user-sign-out-2026-10-08"`

  - `"message-threads-2026-08-12"`

  - `"analytics-usage-cost-2026-08-24"`

  - `"experimental-claude-tag-2026-10-21"`

  - `"admin-ip-allowlist-2026-10-22"`

  - `"ce-claude-code-managed-settings-2026-10-06"`

  - `"ce-connectors-2026-09-16"`

  - `"ce-project-tags-2026-10-09"`

  - `"efs-2026-10-01"`

  - `"google-managed-data-controls-2026-09-01"`

  - `"mcp-client-2026-11-21"`

  - `"platform-efs-attestation-2026-11-05"`

  - `"resumption-2026-10-08"`

  - `"thinking-display-titles-2026-12-01"`

  - `"user-profiles-billing-2026-10-01"`

#### Body parameters

- `workspace_id: string`

  Tagged workspace ID to add the service account to.

- `workspace_role: BetaNoBillingWorkspaceRole`

  Role to assign to the service account in this workspace.

  - `"workspace_admin"`

  - `"workspace_developer"`

  - `"workspace_restricted_developer"`

  - `"workspace_user"`

#### Returns

- `BetaServiceAccountWorkspaceMember object`

  - `type: "service_account_workspace_member"`

    default: service_account_workspace_member

  - `created_by_actor_id: string or null`

    Tagged ID (`user_...`/`svac_...`) of the actor who created this membership.

  - `implicit: boolean or null`

    True when this is the implicit default-workspace membership every service account has when no explicit membership exists. Implicit memberships have role `workspace_user` and cannot be removed.

  - `service_account_id: string`

    Tagged service account ID (`svac_...`).

  - `workspace_id: string`

    Tagged workspace ID (`wrkspc_...`).

  - `workspace_role: BetaWorkspaceRole`

    Role of the service account in this workspace. Service accounts cannot hold the `workspace_billing` role.

    - `"workspace_admin"`

    - `"workspace_billing"`

    - `"workspace_developer"`

    - `"workspace_restricted_developer"`

    - `"workspace_user"`

#### Errors

Any method can also return the general [HTTP errors](https://platform.claude.com/docs/en/api/errors?sdk=http).

Each code below is the value of `error.details.error_code` in the response body.

- `sandbox_egress_restricted` (HTTP status 403)

  The request came from a Claude sandbox with restricted network access, which is not allowed to make this request. Send it from outside the sandbox, or from a sandbox with unrestricted network access.

#### Example

```bash
curl https://api.anthropic.com/v1/organizations/service_accounts/$SERVICE_ACCOUNT_ID/workspaces \
    -H 'Content-Type: application/json' \
    -H 'anthropic-version: 2026-10-21' \
    -H "Authorization: Bearer $ANTHROPIC_API_KEY" \
    -d '{
          "workspace_id": "workspace_id",
          "workspace_role": "workspace_admin"
        }'
```

##### Response (200)

```json
{
  "created_by_actor_id": "created_by_actor_id",
  "implicit": true,
  "service_account_id": "service_account_id",
  "type": "service_account_workspace_member",
  "workspace_id": "workspace_id",
  "workspace_role": "workspace_admin"
}
```

### List Workspaces For Service Account

**GET** `/v1/organizations/service_accounts/{service_account_id}/workspaces`

**Requires an OAuth access token with the `org:admin` scope**, from `ant auth login --scope org:admin` or a workload identity federation rule; Admin API keys are not accepted. See [Manage WIF with the Admin API](https://platform.claude.com/docs/en/manage-claude/wif-admin-api?sdk=http).

List the workspaces a service account is a member of.

Each entry includes the service account's `workspace_role` in that
workspace. Use `limit` and the `next_page` cursor to paginate. When the
service account has no explicit default-workspace membership, the
implicit (`implicit: true`) membership is returned as the first entry on
the first page; with `limit=1` the first page may return up to 2 entries
(the implicit entry plus one explicit membership) so a pagination cursor
can be derived. Memberships are returned only while
the service account is active. Without a `page` cursor, an archived
service account returns an empty list. A `page` cursor that does not
match an active membership returns a 400 invalid-request error. A cursor
stops matching when the membership is removed, the workspace is deleted,
or the service account is archived. Restart pagination from the first
page to recover.

#### Path parameters

- `service_account_id: string`

  ID of the service account.

#### Query parameters

- `limit: optional number`

  Number of results per page.

  default: 20, minimum: 1, maximum: 100

- `page: optional string`

  Opaque cursor from a previous response's `next_page`.

#### Headers

- `"anthropic-version": optional string`

  The version of the Claude API you want to use.

  Read more about versioning and our version history [here](https://platform.claude.com/docs/en/api/versioning?sdk=http).

- `"anthropic-beta": optional array of AnthropicBeta`

  Optional header to specify the beta version(s) you want to use.

  - `string`

  - `"computer-use-2024-10-22"`

  - `"computer-use-2025-01-24"`

  - `"output-128k-2025-02-19"`

  - `"mcp-client-2025-04-04"`

  - `"mcp-client-2025-11-20"`

  - `"dev-full-thinking-2025-05-14"`

  - `"interleaved-thinking-2025-05-14"`

  - `"code-execution-2025-05-22"`

  - `"context-1m-2025-08-07"`

  - `"context-management-2025-06-27"`

  - `"model-context-window-exceeded-2025-08-26"`

  - `"fast-mode-2026-02-01"`

  - `"output-300k-2026-03-24"`

  - `"user-profiles-2026-03-24"`

  - `"user-profiles-2026-08-18"`

  - `"user-profiles-2026-09-04"`

  - `"advisor-tool-2026-03-01"`

  - `"managed-agents-2026-04-01"`

  - `"dreaming-2026-04-21"`

  - `"thinking-token-count-2026-05-13"`

  - `"server-side-fallback-2026-06-01"`

  - `"server-side-fallback-2026-07-01"`

  - `"fallback-credit-2026-06-01"`

  - `"fallback-credit-2026-07-01"`

  - `"agent-memory-2026-07-22"`

  - `"mid-conversation-tool-changes-2026-07-01"`

  - `"compact-2026-01-12"`

  - `"computer-use-2025-11-24"`

  - `"mcp-tunnels-2026-06-22"`

  - `"structured-outputs-2025-11-13"`

  - `"task-budgets-2026-03-13"`

  - `"thinking-display-updates-2026-08-18"`

  - `"mid-conversation-output-config-2026-07-01"`

  - `"thinking-binding-controls-2026-08-01"`

  - `"mid-conversation-system-clear-at-2026-08-21"`

  - `"compact-2026-09-04"`

  - `"inline-tools-2026-09-15"`

  - `"mcp-client-2026-09-15"`

  - `"ce-plugins-2026-09-01"`

  - `"spend-limit-reads-2026-09-26"`

  - `"telemetry-destinations-2026-08-11"`

  - `"webhooks-2026-10-07"`

  - `"admin-user-sign-out-2026-10-08"`

  - `"message-threads-2026-08-12"`

  - `"analytics-usage-cost-2026-08-24"`

  - `"experimental-claude-tag-2026-10-21"`

  - `"admin-ip-allowlist-2026-10-22"`

  - `"ce-claude-code-managed-settings-2026-10-06"`

  - `"ce-connectors-2026-09-16"`

  - `"ce-project-tags-2026-10-09"`

  - `"efs-2026-10-01"`

  - `"google-managed-data-controls-2026-09-01"`

  - `"mcp-client-2026-11-21"`

  - `"platform-efs-attestation-2026-11-05"`

  - `"resumption-2026-10-08"`

  - `"thinking-display-titles-2026-12-01"`

  - `"user-profiles-billing-2026-10-01"`

#### Returns

- `data: array of BetaServiceAccountWorkspaceMember`

  - `type: "service_account_workspace_member"`

    default: service_account_workspace_member

  - `created_by_actor_id: string or null`

    Tagged ID (`user_...`/`svac_...`) of the actor who created this membership.

  - `implicit: boolean or null`

    True when this is the implicit default-workspace membership every service account has when no explicit membership exists. Implicit memberships have role `workspace_user` and cannot be removed.

  - `service_account_id: string`

    Tagged service account ID (`svac_...`).

  - `workspace_id: string`

    Tagged workspace ID (`wrkspc_...`).

  - `workspace_role: BetaWorkspaceRole`

    Role of the service account in this workspace. Service accounts cannot hold the `workspace_billing` role.

    - `"workspace_admin"`

    - `"workspace_billing"`

    - `"workspace_developer"`

    - `"workspace_restricted_developer"`

    - `"workspace_user"`

- `next_page: string or null`

  Opaque cursor for the next page, or null if no more results.

#### Example

```bash
curl https://api.anthropic.com/v1/organizations/service_accounts/$SERVICE_ACCOUNT_ID/workspaces \
    -H 'anthropic-version: 2026-10-21' \
    -H "Authorization: Bearer $ANTHROPIC_API_KEY"
```

##### Response (200)

```json
{
  "data": [
    {
      "created_by_actor_id": "created_by_actor_id",
      "implicit": true,
      "service_account_id": "service_account_id",
      "type": "service_account_workspace_member",
      "workspace_id": "workspace_id",
      "workspace_role": "workspace_admin"
    }
  ],
  "next_page": "next_page"
}
```

### Remove Workspace From Service Account

**DELETE** `/v1/organizations/service_accounts/{service_account_id}/workspaces/{workspace_id}`

**Requires an OAuth access token with the `org:admin` scope**, from `ant auth login --scope org:admin` or a workload identity federation rule; Admin API keys are not accepted. See [Manage WIF with the Admin API](https://platform.claude.com/docs/en/manage-claude/wif-admin-api?sdk=http).

Remove a service account from a workspace.

Mirror of `DELETE /workspaces/{workspace_id}/service_accounts/{service_account_id}`,
addressed from the service-account side. Removal is idempotent (returns
200 even if the membership was already removed). A DELETE against the
implicit default-workspace membership returns 200 but is a no-op and the
membership persists; deleting an explicit default-workspace row reverts
to the implicit `workspace_user` membership. Archived workspaces return
400.

#### Path parameters

- `service_account_id: string`

  ID of the service account.

- `workspace_id: string`

  ID of the workspace.

#### Headers

- `"anthropic-version": optional string`

  The version of the Claude API you want to use.

  Read more about versioning and our version history [here](https://platform.claude.com/docs/en/api/versioning?sdk=http).

- `"anthropic-beta": optional array of AnthropicBeta`

  Optional header to specify the beta version(s) you want to use.

  - `string`

  - `"computer-use-2024-10-22"`

  - `"computer-use-2025-01-24"`

  - `"output-128k-2025-02-19"`

  - `"mcp-client-2025-04-04"`

  - `"mcp-client-2025-11-20"`

  - `"dev-full-thinking-2025-05-14"`

  - `"interleaved-thinking-2025-05-14"`

  - `"code-execution-2025-05-22"`

  - `"context-1m-2025-08-07"`

  - `"context-management-2025-06-27"`

  - `"model-context-window-exceeded-2025-08-26"`

  - `"fast-mode-2026-02-01"`

  - `"output-300k-2026-03-24"`

  - `"user-profiles-2026-03-24"`

  - `"user-profiles-2026-08-18"`

  - `"user-profiles-2026-09-04"`

  - `"advisor-tool-2026-03-01"`

  - `"managed-agents-2026-04-01"`

  - `"dreaming-2026-04-21"`

  - `"thinking-token-count-2026-05-13"`

  - `"server-side-fallback-2026-06-01"`

  - `"server-side-fallback-2026-07-01"`

  - `"fallback-credit-2026-06-01"`

  - `"fallback-credit-2026-07-01"`

  - `"agent-memory-2026-07-22"`

  - `"mid-conversation-tool-changes-2026-07-01"`

  - `"compact-2026-01-12"`

  - `"computer-use-2025-11-24"`

  - `"mcp-tunnels-2026-06-22"`

  - `"structured-outputs-2025-11-13"`

  - `"task-budgets-2026-03-13"`

  - `"thinking-display-updates-2026-08-18"`

  - `"mid-conversation-output-config-2026-07-01"`

  - `"thinking-binding-controls-2026-08-01"`

  - `"mid-conversation-system-clear-at-2026-08-21"`

  - `"compact-2026-09-04"`

  - `"inline-tools-2026-09-15"`

  - `"mcp-client-2026-09-15"`

  - `"ce-plugins-2026-09-01"`

  - `"spend-limit-reads-2026-09-26"`

  - `"telemetry-destinations-2026-08-11"`

  - `"webhooks-2026-10-07"`

  - `"admin-user-sign-out-2026-10-08"`

  - `"message-threads-2026-08-12"`

  - `"analytics-usage-cost-2026-08-24"`

  - `"experimental-claude-tag-2026-10-21"`

  - `"admin-ip-allowlist-2026-10-22"`

  - `"ce-claude-code-managed-settings-2026-10-06"`

  - `"ce-connectors-2026-09-16"`

  - `"ce-project-tags-2026-10-09"`

  - `"efs-2026-10-01"`

  - `"google-managed-data-controls-2026-09-01"`

  - `"mcp-client-2026-11-21"`

  - `"platform-efs-attestation-2026-11-05"`

  - `"resumption-2026-10-08"`

  - `"thinking-display-titles-2026-12-01"`

  - `"user-profiles-billing-2026-10-01"`

#### Returns

- `type: "service_account_workspace_member_deleted"`

  default: service_account_workspace_member_deleted

- `service_account_id: string`

  Tagged service account ID (`svac_...`) named in the delete request. Removal is idempotent; see the endpoint description for the implicit-membership no-op.

- `workspace_id: string`

  Tagged workspace ID (`wrkspc_...`) named in the delete request.

#### Errors

Any method can also return the general [HTTP errors](https://platform.claude.com/docs/en/api/errors?sdk=http).

Each code below is the value of `error.details.error_code` in the response body.

- `sandbox_egress_restricted` (HTTP status 403)

  The request came from a Claude sandbox with restricted network access, which is not allowed to make this request. Send it from outside the sandbox, or from a sandbox with unrestricted network access.

#### Example

```bash
curl https://api.anthropic.com/v1/organizations/service_accounts/$SERVICE_ACCOUNT_ID/workspaces/$WORKSPACE_ID \
    -X DELETE \
    -H 'anthropic-version: 2026-10-21' \
    -H "Authorization: Bearer $ANTHROPIC_API_KEY"
```

##### Response (200)

```json
{
  "service_account_id": "service_account_id",
  "type": "service_account_workspace_member_deleted",
  "workspace_id": "workspace_id"
}
```