---
title: Service Accounts
url: https://platform.claude.com/docs/en/api/beta/organization/workspaces/service_accounts
---

# Service Accounts

## List Service Account Workspace Members

**GET** `/v1/organizations/workspaces/{workspace_id}/service_accounts`

**Requires an OAuth access token with the `org:admin` scope**, from `ant auth login --scope org:admin` or a workload identity federation rule; Admin API keys are not accepted. See [Manage WIF with the Admin API](https://platform.claude.com/docs/en/manage-claude/wif-admin-api?sdk=http).

List the service accounts that are members of a workspace.

Each entry includes the service account's `workspace_role`. Use `limit`
and the `next_page` cursor to paginate. Archived workspaces return 400;
use `GET /service_accounts/{id}/workspaces` to audit memberships of an
archived workspace. The implicit default-workspace membership is not
included in this list. Memberships of archived service accounts are
omitted from the results.

### Path parameters

- `workspace_id: string`

  ID of the workspace.

### Query parameters

- `limit: optional number`

  Number of results per page.

  default: 20, minimum: 1, maximum: 100

- `page: optional string`

  Opaque cursor from a previous response's `next_page`.

### Headers

- `"anthropic-version": optional string`

  The version of the Claude API you want to use.

  Read more about versioning and our version history [here](https://platform.claude.com/docs/en/api/versioning?sdk=http).

- `"anthropic-beta": optional array of AnthropicBeta`

  Optional header to specify the beta version(s) you want to use.

  - `string`

  - `"computer-use-2024-10-22"`

  - `"computer-use-2025-01-24"`

  - `"output-128k-2025-02-19"`

  - `"mcp-client-2025-04-04"`

  - `"mcp-client-2025-11-20"`

  - `"dev-full-thinking-2025-05-14"`

  - `"interleaved-thinking-2025-05-14"`

  - `"code-execution-2025-05-22"`

  - `"context-1m-2025-08-07"`

  - `"context-management-2025-06-27"`

  - `"model-context-window-exceeded-2025-08-26"`

  - `"fast-mode-2026-02-01"`

  - `"output-300k-2026-03-24"`

  - `"user-profiles-2026-03-24"`

  - `"user-profiles-2026-08-18"`

  - `"user-profiles-2026-09-04"`

  - `"advisor-tool-2026-03-01"`

  - `"managed-agents-2026-04-01"`

  - `"dreaming-2026-04-21"`

  - `"thinking-token-count-2026-05-13"`

  - `"server-side-fallback-2026-06-01"`

  - `"server-side-fallback-2026-07-01"`

  - `"fallback-credit-2026-06-01"`

  - `"fallback-credit-2026-07-01"`

  - `"agent-memory-2026-07-22"`

  - `"mid-conversation-tool-changes-2026-07-01"`

  - `"compact-2026-01-12"`

  - `"computer-use-2025-11-24"`

  - `"mcp-tunnels-2026-06-22"`

  - `"structured-outputs-2025-11-13"`

  - `"task-budgets-2026-03-13"`

  - `"thinking-display-updates-2026-08-18"`

  - `"mid-conversation-output-config-2026-07-01"`

  - `"thinking-binding-controls-2026-08-01"`

  - `"mid-conversation-system-clear-at-2026-08-21"`

  - `"compact-2026-09-04"`

  - `"inline-tools-2026-09-15"`

  - `"mcp-client-2026-09-15"`

  - `"ce-plugins-2026-09-01"`

  - `"spend-limit-reads-2026-09-26"`

  - `"telemetry-destinations-2026-08-11"`

  - `"webhooks-2026-10-07"`

  - `"admin-user-sign-out-2026-10-08"`

  - `"message-threads-2026-08-12"`

  - `"analytics-usage-cost-2026-08-24"`

  - `"experimental-claude-tag-2026-10-21"`

  - `"admin-ip-allowlist-2026-10-22"`

  - `"ce-claude-code-managed-settings-2026-10-06"`

  - `"ce-connectors-2026-09-16"`

  - `"ce-project-tags-2026-10-09"`

  - `"efs-2026-10-01"`

  - `"google-managed-data-controls-2026-09-01"`

  - `"mcp-client-2026-11-21"`

  - `"platform-efs-attestation-2026-11-05"`

  - `"resumption-2026-10-08"`

  - `"thinking-display-titles-2026-12-01"`

  - `"user-profiles-billing-2026-10-01"`

### Returns

- `data: array of BetaServiceAccountWorkspaceMember`

  - `type: "service_account_workspace_member"`

    default: service_account_workspace_member

  - `created_by_actor_id: string or null`

    Tagged ID (`user_...`/`svac_...`) of the actor who created this membership.

  - `implicit: boolean or null`

    True when this is the implicit default-workspace membership every service account has when no explicit membership exists. Implicit memberships have role `workspace_user` and cannot be removed.

  - `service_account_id: string`

    Tagged service account ID (`svac_...`).

  - `workspace_id: string`

    Tagged workspace ID (`wrkspc_...`).

  - `workspace_role: BetaWorkspaceRole`

    Role of the service account in this workspace. Service accounts cannot hold the `workspace_billing` role.

    - `"workspace_admin"`

    - `"workspace_billing"`

    - `"workspace_developer"`

    - `"workspace_restricted_developer"`

    - `"workspace_user"`

- `next_page: string or null`

  Opaque cursor for the next page, or null if no more results.

### Example

```bash
curl https://api.anthropic.com/v1/organizations/workspaces/$WORKSPACE_ID/service_accounts \
    -H 'anthropic-version: 2026-10-21' \
    -H "Authorization: Bearer $ANTHROPIC_API_KEY"
```

#### Response (200)

```json
{
  "data": [
    {
      "created_by_actor_id": "created_by_actor_id",
      "implicit": true,
      "service_account_id": "service_account_id",
      "type": "service_account_workspace_member",
      "workspace_id": "workspace_id",
      "workspace_role": "workspace_admin"
    }
  ],
  "next_page": "next_page"
}
```

## Create Service Account Workspace Member

**POST** `/v1/organizations/workspaces/{workspace_id}/service_accounts`

**Requires an OAuth access token with the `org:admin` scope**, from `ant auth login --scope org:admin` or a workload identity federation rule; Admin API keys are not accepted. See [Manage WIF with the Admin API](https://platform.claude.com/docs/en/manage-claude/wif-admin-api?sdk=http).

Add a service account to a workspace with the given `workspace_role`.

The role determines what the service account can do in the workspace and
which workspace-scoped permissions it can be granted when authenticating
through federation. Every service account is already an implicit
`workspace_user` member of the default workspace; adding it explicitly
assigns a chosen role. If the service account is already an explicit
member of the workspace, its `workspace_role` is replaced with the
value supplied here. Archived workspaces return 400. Archived service
accounts cannot be added and are rejected.

### Path parameters

- `workspace_id: string`

  ID of the workspace.

### Headers

- `"anthropic-version": optional string`

  The version of the Claude API you want to use.

  Read more about versioning and our version history [here](https://platform.claude.com/docs/en/api/versioning?sdk=http).

- `"anthropic-beta": optional array of AnthropicBeta`

  Optional header to specify the beta version(s) you want to use.

  - `string`

  - `"computer-use-2024-10-22"`

  - `"computer-use-2025-01-24"`

  - `"output-128k-2025-02-19"`

  - `"mcp-client-2025-04-04"`

  - `"mcp-client-2025-11-20"`

  - `"dev-full-thinking-2025-05-14"`

  - `"interleaved-thinking-2025-05-14"`

  - `"code-execution-2025-05-22"`

  - `"context-1m-2025-08-07"`

  - `"context-management-2025-06-27"`

  - `"model-context-window-exceeded-2025-08-26"`

  - `"fast-mode-2026-02-01"`

  - `"output-300k-2026-03-24"`

  - `"user-profiles-2026-03-24"`

  - `"user-profiles-2026-08-18"`

  - `"user-profiles-2026-09-04"`

  - `"advisor-tool-2026-03-01"`

  - `"managed-agents-2026-04-01"`

  - `"dreaming-2026-04-21"`

  - `"thinking-token-count-2026-05-13"`

  - `"server-side-fallback-2026-06-01"`

  - `"server-side-fallback-2026-07-01"`

  - `"fallback-credit-2026-06-01"`

  - `"fallback-credit-2026-07-01"`

  - `"agent-memory-2026-07-22"`

  - `"mid-conversation-tool-changes-2026-07-01"`

  - `"compact-2026-01-12"`

  - `"computer-use-2025-11-24"`

  - `"mcp-tunnels-2026-06-22"`

  - `"structured-outputs-2025-11-13"`

  - `"task-budgets-2026-03-13"`

  - `"thinking-display-updates-2026-08-18"`

  - `"mid-conversation-output-config-2026-07-01"`

  - `"thinking-binding-controls-2026-08-01"`

  - `"mid-conversation-system-clear-at-2026-08-21"`

  - `"compact-2026-09-04"`

  - `"inline-tools-2026-09-15"`

  - `"mcp-client-2026-09-15"`

  - `"ce-plugins-2026-09-01"`

  - `"spend-limit-reads-2026-09-26"`

  - `"telemetry-destinations-2026-08-11"`

  - `"webhooks-2026-10-07"`

  - `"admin-user-sign-out-2026-10-08"`

  - `"message-threads-2026-08-12"`

  - `"analytics-usage-cost-2026-08-24"`

  - `"experimental-claude-tag-2026-10-21"`

  - `"admin-ip-allowlist-2026-10-22"`

  - `"ce-claude-code-managed-settings-2026-10-06"`

  - `"ce-connectors-2026-09-16"`

  - `"ce-project-tags-2026-10-09"`

  - `"efs-2026-10-01"`

  - `"google-managed-data-controls-2026-09-01"`

  - `"mcp-client-2026-11-21"`

  - `"platform-efs-attestation-2026-11-05"`

  - `"resumption-2026-10-08"`

  - `"thinking-display-titles-2026-12-01"`

  - `"user-profiles-billing-2026-10-01"`

### Body parameters

- `service_account_id: string`

  Tagged service account ID to add.

- `workspace_role: BetaNoBillingWorkspaceRole`

  Role to assign to the service account in this workspace.

  - `"workspace_admin"`

  - `"workspace_developer"`

  - `"workspace_restricted_developer"`

  - `"workspace_user"`

### Returns

- `BetaServiceAccountWorkspaceMember object`

  - `type: "service_account_workspace_member"`

    default: service_account_workspace_member

  - `created_by_actor_id: string or null`

    Tagged ID (`user_...`/`svac_...`) of the actor who created this membership.

  - `implicit: boolean or null`

    True when this is the implicit default-workspace membership every service account has when no explicit membership exists. Implicit memberships have role `workspace_user` and cannot be removed.

  - `service_account_id: string`

    Tagged service account ID (`svac_...`).

  - `workspace_id: string`

    Tagged workspace ID (`wrkspc_...`).

  - `workspace_role: BetaWorkspaceRole`

    Role of the service account in this workspace. Service accounts cannot hold the `workspace_billing` role.

    - `"workspace_admin"`

    - `"workspace_billing"`

    - `"workspace_developer"`

    - `"workspace_restricted_developer"`

    - `"workspace_user"`

### Errors

Any method can also return the general [HTTP errors](https://platform.claude.com/docs/en/api/errors?sdk=http).

Each code below is the value of `error.details.error_code` in the response body.

- `sandbox_egress_restricted` (HTTP status 403)

  The request came from a Claude sandbox with restricted network access, which is not allowed to make this request. Send it from outside the sandbox, or from a sandbox with unrestricted network access.

### Example

```bash
curl https://api.anthropic.com/v1/organizations/workspaces/$WORKSPACE_ID/service_accounts \
    -H 'Content-Type: application/json' \
    -H 'anthropic-version: 2026-10-21' \
    -H "Authorization: Bearer $ANTHROPIC_API_KEY" \
    -d '{
          "service_account_id": "svac_01SDCCSbTxrXDpWc1phhtcfK",
          "workspace_role": "workspace_admin"
        }'
```

#### Response (200)

```json
{
  "created_by_actor_id": "created_by_actor_id",
  "implicit": true,
  "service_account_id": "service_account_id",
  "type": "service_account_workspace_member",
  "workspace_id": "workspace_id",
  "workspace_role": "workspace_admin"
}
```

## Get Service Account Workspace Member

**GET** `/v1/organizations/workspaces/{workspace_id}/service_accounts/{service_account_id}`

**Requires an OAuth access token with the `org:admin` scope**, from `ant auth login --scope org:admin` or a workload identity federation rule; Admin API keys are not accepted. See [Manage WIF with the Admin API](https://platform.claude.com/docs/en/manage-claude/wif-admin-api?sdk=http).

Retrieve a service account's membership in a workspace.

Returns the membership record, including the service account's
`workspace_role` in this workspace. Archived workspaces return 400. For
the default workspace, returns the implicit (`implicit: true`)
membership when no explicit membership exists; an explicitly added
membership is returned with its assigned role. An archived service
account returns 404.

### Path parameters

- `workspace_id: string`

  ID of the workspace.

- `service_account_id: string`

  ID of the service account.

### Headers

- `"anthropic-version": optional string`

  The version of the Claude API you want to use.

  Read more about versioning and our version history [here](https://platform.claude.com/docs/en/api/versioning?sdk=http).

- `"anthropic-beta": optional array of AnthropicBeta`

  Optional header to specify the beta version(s) you want to use.

  - `string`

  - `"computer-use-2024-10-22"`

  - `"computer-use-2025-01-24"`

  - `"output-128k-2025-02-19"`

  - `"mcp-client-2025-04-04"`

  - `"mcp-client-2025-11-20"`

  - `"dev-full-thinking-2025-05-14"`

  - `"interleaved-thinking-2025-05-14"`

  - `"code-execution-2025-05-22"`

  - `"context-1m-2025-08-07"`

  - `"context-management-2025-06-27"`

  - `"model-context-window-exceeded-2025-08-26"`

  - `"fast-mode-2026-02-01"`

  - `"output-300k-2026-03-24"`

  - `"user-profiles-2026-03-24"`

  - `"user-profiles-2026-08-18"`

  - `"user-profiles-2026-09-04"`

  - `"advisor-tool-2026-03-01"`

  - `"managed-agents-2026-04-01"`

  - `"dreaming-2026-04-21"`

  - `"thinking-token-count-2026-05-13"`

  - `"server-side-fallback-2026-06-01"`

  - `"server-side-fallback-2026-07-01"`

  - `"fallback-credit-2026-06-01"`

  - `"fallback-credit-2026-07-01"`

  - `"agent-memory-2026-07-22"`

  - `"mid-conversation-tool-changes-2026-07-01"`

  - `"compact-2026-01-12"`

  - `"computer-use-2025-11-24"`

  - `"mcp-tunnels-2026-06-22"`

  - `"structured-outputs-2025-11-13"`

  - `"task-budgets-2026-03-13"`

  - `"thinking-display-updates-2026-08-18"`

  - `"mid-conversation-output-config-2026-07-01"`

  - `"thinking-binding-controls-2026-08-01"`

  - `"mid-conversation-system-clear-at-2026-08-21"`

  - `"compact-2026-09-04"`

  - `"inline-tools-2026-09-15"`

  - `"mcp-client-2026-09-15"`

  - `"ce-plugins-2026-09-01"`

  - `"spend-limit-reads-2026-09-26"`

  - `"telemetry-destinations-2026-08-11"`

  - `"webhooks-2026-10-07"`

  - `"admin-user-sign-out-2026-10-08"`

  - `"message-threads-2026-08-12"`

  - `"analytics-usage-cost-2026-08-24"`

  - `"experimental-claude-tag-2026-10-21"`

  - `"admin-ip-allowlist-2026-10-22"`

  - `"ce-claude-code-managed-settings-2026-10-06"`

  - `"ce-connectors-2026-09-16"`

  - `"ce-project-tags-2026-10-09"`

  - `"efs-2026-10-01"`

  - `"google-managed-data-controls-2026-09-01"`

  - `"mcp-client-2026-11-21"`

  - `"platform-efs-attestation-2026-11-05"`

  - `"resumption-2026-10-08"`

  - `"thinking-display-titles-2026-12-01"`

  - `"user-profiles-billing-2026-10-01"`

### Returns

- `BetaServiceAccountWorkspaceMember object`

  - `type: "service_account_workspace_member"`

    default: service_account_workspace_member

  - `created_by_actor_id: string or null`

    Tagged ID (`user_...`/`svac_...`) of the actor who created this membership.

  - `implicit: boolean or null`

    True when this is the implicit default-workspace membership every service account has when no explicit membership exists. Implicit memberships have role `workspace_user` and cannot be removed.

  - `service_account_id: string`

    Tagged service account ID (`svac_...`).

  - `workspace_id: string`

    Tagged workspace ID (`wrkspc_...`).

  - `workspace_role: BetaWorkspaceRole`

    Role of the service account in this workspace. Service accounts cannot hold the `workspace_billing` role.

    - `"workspace_admin"`

    - `"workspace_billing"`

    - `"workspace_developer"`

    - `"workspace_restricted_developer"`

    - `"workspace_user"`

### Example

```bash
curl https://api.anthropic.com/v1/organizations/workspaces/$WORKSPACE_ID/service_accounts/$SERVICE_ACCOUNT_ID \
    -H 'anthropic-version: 2026-10-21' \
    -H "Authorization: Bearer $ANTHROPIC_API_KEY"
```

#### Response (200)

```json
{
  "created_by_actor_id": "created_by_actor_id",
  "implicit": true,
  "service_account_id": "service_account_id",
  "type": "service_account_workspace_member",
  "workspace_id": "workspace_id",
  "workspace_role": "workspace_admin"
}
```

## Update Service Account Workspace Member

**POST** `/v1/organizations/workspaces/{workspace_id}/service_accounts/{service_account_id}`

**Requires an OAuth access token with the `org:admin` scope**, from `ant auth login --scope org:admin` or a workload identity federation rule; Admin API keys are not accepted. See [Manage WIF with the Admin API](https://platform.claude.com/docs/en/manage-claude/wif-admin-api?sdk=http).

Change a service account's role in a workspace.

The new `workspace_role` replaces the current one. Only explicit
memberships can be updated; to set a role on the implicit
default-workspace membership, add the service account explicitly with
`POST /workspaces/{workspace_id}/service_accounts`. Archived workspaces
return 400. Archived service accounts cannot be updated and are
rejected.

### Path parameters

- `workspace_id: string`

  ID of the workspace.

- `service_account_id: string`

  ID of the service account.

### Headers

- `"anthropic-version": optional string`

  The version of the Claude API you want to use.

  Read more about versioning and our version history [here](https://platform.claude.com/docs/en/api/versioning?sdk=http).

- `"anthropic-beta": optional array of AnthropicBeta`

  Optional header to specify the beta version(s) you want to use.

  - `string`

  - `"computer-use-2024-10-22"`

  - `"computer-use-2025-01-24"`

  - `"output-128k-2025-02-19"`

  - `"mcp-client-2025-04-04"`

  - `"mcp-client-2025-11-20"`

  - `"dev-full-thinking-2025-05-14"`

  - `"interleaved-thinking-2025-05-14"`

  - `"code-execution-2025-05-22"`

  - `"context-1m-2025-08-07"`

  - `"context-management-2025-06-27"`

  - `"model-context-window-exceeded-2025-08-26"`

  - `"fast-mode-2026-02-01"`

  - `"output-300k-2026-03-24"`

  - `"user-profiles-2026-03-24"`

  - `"user-profiles-2026-08-18"`

  - `"user-profiles-2026-09-04"`

  - `"advisor-tool-2026-03-01"`

  - `"managed-agents-2026-04-01"`

  - `"dreaming-2026-04-21"`

  - `"thinking-token-count-2026-05-13"`

  - `"server-side-fallback-2026-06-01"`

  - `"server-side-fallback-2026-07-01"`

  - `"fallback-credit-2026-06-01"`

  - `"fallback-credit-2026-07-01"`

  - `"agent-memory-2026-07-22"`

  - `"mid-conversation-tool-changes-2026-07-01"`

  - `"compact-2026-01-12"`

  - `"computer-use-2025-11-24"`

  - `"mcp-tunnels-2026-06-22"`

  - `"structured-outputs-2025-11-13"`

  - `"task-budgets-2026-03-13"`

  - `"thinking-display-updates-2026-08-18"`

  - `"mid-conversation-output-config-2026-07-01"`

  - `"thinking-binding-controls-2026-08-01"`

  - `"mid-conversation-system-clear-at-2026-08-21"`

  - `"compact-2026-09-04"`

  - `"inline-tools-2026-09-15"`

  - `"mcp-client-2026-09-15"`

  - `"ce-plugins-2026-09-01"`

  - `"spend-limit-reads-2026-09-26"`

  - `"telemetry-destinations-2026-08-11"`

  - `"webhooks-2026-10-07"`

  - `"admin-user-sign-out-2026-10-08"`

  - `"message-threads-2026-08-12"`

  - `"analytics-usage-cost-2026-08-24"`

  - `"experimental-claude-tag-2026-10-21"`

  - `"admin-ip-allowlist-2026-10-22"`

  - `"ce-claude-code-managed-settings-2026-10-06"`

  - `"ce-connectors-2026-09-16"`

  - `"ce-project-tags-2026-10-09"`

  - `"efs-2026-10-01"`

  - `"google-managed-data-controls-2026-09-01"`

  - `"mcp-client-2026-11-21"`

  - `"platform-efs-attestation-2026-11-05"`

  - `"resumption-2026-10-08"`

  - `"thinking-display-titles-2026-12-01"`

  - `"user-profiles-billing-2026-10-01"`

### Body parameters

- `workspace_role: BetaNoBillingWorkspaceRole`

  New role for the service account in this workspace.

  - `"workspace_admin"`

  - `"workspace_developer"`

  - `"workspace_restricted_developer"`

  - `"workspace_user"`

### Returns

- `BetaServiceAccountWorkspaceMember object`

  - `type: "service_account_workspace_member"`

    default: service_account_workspace_member

  - `created_by_actor_id: string or null`

    Tagged ID (`user_...`/`svac_...`) of the actor who created this membership.

  - `implicit: boolean or null`

    True when this is the implicit default-workspace membership every service account has when no explicit membership exists. Implicit memberships have role `workspace_user` and cannot be removed.

  - `service_account_id: string`

    Tagged service account ID (`svac_...`).

  - `workspace_id: string`

    Tagged workspace ID (`wrkspc_...`).

  - `workspace_role: BetaWorkspaceRole`

    Role of the service account in this workspace. Service accounts cannot hold the `workspace_billing` role.

    - `"workspace_admin"`

    - `"workspace_billing"`

    - `"workspace_developer"`

    - `"workspace_restricted_developer"`

    - `"workspace_user"`

### Errors

Any method can also return the general [HTTP errors](https://platform.claude.com/docs/en/api/errors?sdk=http).

Each code below is the value of `error.details.error_code` in the response body.

- `sandbox_egress_restricted` (HTTP status 403)

  The request came from a Claude sandbox with restricted network access, which is not allowed to make this request. Send it from outside the sandbox, or from a sandbox with unrestricted network access.

### Example

```bash
curl https://api.anthropic.com/v1/organizations/workspaces/$WORKSPACE_ID/service_accounts/$SERVICE_ACCOUNT_ID \
    -H 'Content-Type: application/json' \
    -H 'anthropic-version: 2026-10-21' \
    -H "Authorization: Bearer $ANTHROPIC_API_KEY" \
    -d '{
          "workspace_role": "workspace_admin"
        }'
```

#### Response (200)

```json
{
  "created_by_actor_id": "created_by_actor_id",
  "implicit": true,
  "service_account_id": "service_account_id",
  "type": "service_account_workspace_member",
  "workspace_id": "workspace_id",
  "workspace_role": "workspace_admin"
}
```

## Delete Service Account Workspace Member

**DELETE** `/v1/organizations/workspaces/{workspace_id}/service_accounts/{service_account_id}`

**Requires an OAuth access token with the `org:admin` scope**, from `ant auth login --scope org:admin` or a workload identity federation rule; Admin API keys are not accepted. See [Manage WIF with the Admin API](https://platform.claude.com/docs/en/manage-claude/wif-admin-api?sdk=http).

Remove a service account from a workspace.

Removal is idempotent (returns 200 even if the membership was already
removed). A DELETE against the implicit default-workspace membership
returns 200 but is a no-op and the membership persists; deleting an
explicit default-workspace row reverts to the implicit `workspace_user`
membership. Archived workspaces return 400.

### Path parameters

- `workspace_id: string`

  ID of the workspace.

- `service_account_id: string`

  ID of the service account.

### Headers

- `"anthropic-version": optional string`

  The version of the Claude API you want to use.

  Read more about versioning and our version history [here](https://platform.claude.com/docs/en/api/versioning?sdk=http).

- `"anthropic-beta": optional array of AnthropicBeta`

  Optional header to specify the beta version(s) you want to use.

  - `string`

  - `"computer-use-2024-10-22"`

  - `"computer-use-2025-01-24"`

  - `"output-128k-2025-02-19"`

  - `"mcp-client-2025-04-04"`

  - `"mcp-client-2025-11-20"`

  - `"dev-full-thinking-2025-05-14"`

  - `"interleaved-thinking-2025-05-14"`

  - `"code-execution-2025-05-22"`

  - `"context-1m-2025-08-07"`

  - `"context-management-2025-06-27"`

  - `"model-context-window-exceeded-2025-08-26"`

  - `"fast-mode-2026-02-01"`

  - `"output-300k-2026-03-24"`

  - `"user-profiles-2026-03-24"`

  - `"user-profiles-2026-08-18"`

  - `"user-profiles-2026-09-04"`

  - `"advisor-tool-2026-03-01"`

  - `"managed-agents-2026-04-01"`

  - `"dreaming-2026-04-21"`

  - `"thinking-token-count-2026-05-13"`

  - `"server-side-fallback-2026-06-01"`

  - `"server-side-fallback-2026-07-01"`

  - `"fallback-credit-2026-06-01"`

  - `"fallback-credit-2026-07-01"`

  - `"agent-memory-2026-07-22"`

  - `"mid-conversation-tool-changes-2026-07-01"`

  - `"compact-2026-01-12"`

  - `"computer-use-2025-11-24"`

  - `"mcp-tunnels-2026-06-22"`

  - `"structured-outputs-2025-11-13"`

  - `"task-budgets-2026-03-13"`

  - `"thinking-display-updates-2026-08-18"`

  - `"mid-conversation-output-config-2026-07-01"`

  - `"thinking-binding-controls-2026-08-01"`

  - `"mid-conversation-system-clear-at-2026-08-21"`

  - `"compact-2026-09-04"`

  - `"inline-tools-2026-09-15"`

  - `"mcp-client-2026-09-15"`

  - `"ce-plugins-2026-09-01"`

  - `"spend-limit-reads-2026-09-26"`

  - `"telemetry-destinations-2026-08-11"`

  - `"webhooks-2026-10-07"`

  - `"admin-user-sign-out-2026-10-08"`

  - `"message-threads-2026-08-12"`

  - `"analytics-usage-cost-2026-08-24"`

  - `"experimental-claude-tag-2026-10-21"`

  - `"admin-ip-allowlist-2026-10-22"`

  - `"ce-claude-code-managed-settings-2026-10-06"`

  - `"ce-connectors-2026-09-16"`

  - `"ce-project-tags-2026-10-09"`

  - `"efs-2026-10-01"`

  - `"google-managed-data-controls-2026-09-01"`

  - `"mcp-client-2026-11-21"`

  - `"platform-efs-attestation-2026-11-05"`

  - `"resumption-2026-10-08"`

  - `"thinking-display-titles-2026-12-01"`

  - `"user-profiles-billing-2026-10-01"`

### Returns

- `type: "service_account_workspace_member_deleted"`

  default: service_account_workspace_member_deleted

- `service_account_id: string`

  Tagged service account ID (`svac_...`) named in the delete request. Removal is idempotent; see the endpoint description for the implicit-membership no-op.

- `workspace_id: string`

  Tagged workspace ID (`wrkspc_...`) named in the delete request.

### Errors

Any method can also return the general [HTTP errors](https://platform.claude.com/docs/en/api/errors?sdk=http).

Each code below is the value of `error.details.error_code` in the response body.

- `sandbox_egress_restricted` (HTTP status 403)

  The request came from a Claude sandbox with restricted network access, which is not allowed to make this request. Send it from outside the sandbox, or from a sandbox with unrestricted network access.

### Example

```bash
curl https://api.anthropic.com/v1/organizations/workspaces/$WORKSPACE_ID/service_accounts/$SERVICE_ACCOUNT_ID \
    -X DELETE \
    -H 'anthropic-version: 2026-10-21' \
    -H "Authorization: Bearer $ANTHROPIC_API_KEY"
```

#### Response (200)

```json
{
  "service_account_id": "service_account_id",
  "type": "service_account_workspace_member_deleted",
  "workspace_id": "workspace_id"
}
```

## Domain types

### Service Account Remove Response

- `ServiceAccountRemoveResponse object`

  - `type: "service_account_workspace_member_deleted"`

    default: service_account_workspace_member_deleted

  - `service_account_id: string`

    Tagged service account ID (`svac_...`) named in the delete request. Removal is idempotent; see the endpoint description for the implicit-membership no-op.

  - `workspace_id: string`

    Tagged workspace ID (`wrkspc_...`) named in the delete request.