---
title: Sessions (Amazon Bedrock)
url: https://platform.claude.com/docs/en/api/beta/bedrock/sessions
---

# Sessions (Amazon Bedrock)

To set up the client, see [Claude Managed Agents for Amazon Bedrock](https://platform.claude.com/docs/en/managed-agents/amazon-bedrock?sdk=http).

## Create Session

**POST** `/anthropic/v1/sessions`

Creates a session. In a session that has an `s3_mount` or `s3_object` resource, a request with `initial_events` tries to start the sandbox and does not wait for it: if the sandbox does not start, the session is still created. In such a session, `session.error` events report a failed mount or copy, or a `working_directory` that cannot be created, and can report other causes. Messages the session accepted in `initial_events` are kept if the sandbox does not start, so do not send them again. In a session with no S3 resource and no S3 skills folder, a request with `initial_events` can wait for the sandbox and fail if it does not start.

### Headers

- `"anthropic-version": optional string`

  The version of the Claude API you want to use.

  Read more about versioning and our version history [here](https://platform.claude.com/docs/en/api/versioning?sdk=http).

- `"anthropic-beta": optional array of AnthropicBeta`

  This endpoint is in beta: requests must send `managed-agents-2026-04-01` in this header.

  - `string`

  - `"computer-use-2024-10-22"`

  - `"computer-use-2025-01-24"`

  - `"output-128k-2025-02-19"`

  - `"mcp-client-2025-04-04"`

  - `"mcp-client-2025-11-20"`

  - `"dev-full-thinking-2025-05-14"`

  - `"interleaved-thinking-2025-05-14"`

  - `"code-execution-2025-05-22"`

  - `"context-1m-2025-08-07"`

  - `"context-management-2025-06-27"`

  - `"model-context-window-exceeded-2025-08-26"`

  - `"fast-mode-2026-02-01"`

  - `"output-300k-2026-03-24"`

  - `"user-profiles-2026-03-24"`

  - `"user-profiles-2026-08-18"`

  - `"user-profiles-2026-09-04"`

  - `"advisor-tool-2026-03-01"`

  - `"managed-agents-2026-04-01"`

  - `"dreaming-2026-04-21"`

  - `"thinking-token-count-2026-05-13"`

  - `"server-side-fallback-2026-06-01"`

  - `"server-side-fallback-2026-07-01"`

  - `"fallback-credit-2026-06-01"`

  - `"fallback-credit-2026-07-01"`

  - `"agent-memory-2026-07-22"`

  - `"mid-conversation-tool-changes-2026-07-01"`

  - `"compact-2026-01-12"`

  - `"computer-use-2025-11-24"`

  - `"mcp-tunnels-2026-06-22"`

  - `"structured-outputs-2025-11-13"`

  - `"task-budgets-2026-03-13"`

  - `"thinking-display-updates-2026-08-18"`

  - `"mid-conversation-output-config-2026-07-01"`

  - `"thinking-binding-controls-2026-08-01"`

  - `"mid-conversation-system-clear-at-2026-08-21"`

  - `"compact-2026-09-04"`

  - `"inline-tools-2026-09-15"`

  - `"mcp-client-2026-09-15"`

  - `"ce-plugins-2026-09-01"`

  - `"spend-limit-reads-2026-09-26"`

  - `"telemetry-destinations-2026-08-11"`

  - `"webhooks-2026-10-07"`

  - `"admin-user-sign-out-2026-10-08"`

  - `"message-threads-2026-08-12"`

  - `"analytics-usage-cost-2026-08-24"`

  - `"experimental-claude-tag-2026-10-21"`

  - `"admin-ip-allowlist-2026-10-22"`

  - `"ce-claude-code-managed-settings-2026-10-06"`

  - `"ce-connectors-2026-09-16"`

  - `"ce-project-tags-2026-10-09"`

  - `"efs-2026-10-01"`

  - `"google-managed-data-controls-2026-09-01"`

  - `"mcp-client-2026-11-21"`

  - `"platform-efs-attestation-2026-11-05"`

  - `"resumption-2026-10-08"`

  - `"thinking-display-titles-2026-12-01"`

  - `"user-profiles-billing-2026-10-01"`

### Body parameters

- `agent: string or BetaManagedAgentsAgentParams or BetaManagedAgentsBedrockAgentWithOverridesParams`

  Agent identifier. Accepts the `agent` ID string, which pins the latest version for the session, or an `agent` object with both id and version specified.

  - `string`

  - `BetaManagedAgentsAgentParams object`

    Specification for an Agent. Provide a specific `version` or use the short-form `agent="agent_id"` for the most recent version

    - `type: "agent"`

    - `id: string`

      The `agent` ID.

      minLength: 1, maxLength: 128

    - `version: optional number`

      The specific `agent` version to use. Omit to use the latest version. Must be at least 1 if specified.

      format: int32

  - `BetaManagedAgentsBedrockAgentWithOverridesParams object`

    Reference to an `agent` plus optional configuration overrides. Each provided field replaces the agent's value for this session; the agent resource is unchanged.

    - `type: "agent_with_overrides"`

    - `id: string`

      The `agent` ID.

    - `mcp_servers: optional array of BetaManagedAgentsGatewayMCPServerParams or null`

      Replacement MCP server list. Full replacement: the provided array becomes the MCP servers. Send an empty array or null to clear; omit to preserve the agent's servers. Maximum 20.

      - `BetaManagedAgentsAWSAgentCoreGatewayMCPServerParams object`

        MCP server connection through an Amazon Bedrock AgentCore gateway.

        - `type: "aws_agentcore_gateway"`

        - `gateway_arn: string`

          ARN of the gateway. Each server of an agent names a different gateway.

          minLength: 1, maxLength: 2048, pattern: ^arn:aws:bedrock-agentcore:[a-z]{2}(-[a-z]+)+-[0-9]:[0-9]{12}:gateway/([0-9a-z]-?){1,48}-[0-9a-z]{10}$

        - `name: string`

          Unique name for this server, referenced by mcp_toolset configurations. 1-255 characters.

          minLength: 1, maxLength: 255

    - `model: optional string or BetaManagedAgentsBedrockModelConfigParams`

      Replacement model. Amazon Bedrock takes an inference profile ID, such as `us.anthropic.claude-sonnet-5-5`. The prefix of the ID, such as `us.`, `eu.` or `global.`, decides where the model runs. Amazon Bedrock refuses these with a 400 error: a Claude model name (`claude-sonnet-5-5`), an ID with no geography prefix (`anthropic.claude-sonnet-5-5`) and an inference profile ARN. Send the inference profile ID as a string, or as `id` in an object. Omit to use the agent's model.

      - `string`

      - `BetaManagedAgentsBedrockModelConfigParams object`

        An object that defines additional configuration control over model use

        - `id: string`

          The inference profile ID of the model, such as `us.anthropic.claude-sonnet-5-5`.

          minLength: 1, maxLength: 256

        - `effort: optional "low" or "medium" or "high" or 2 more or BetaManagedAgentsEffortLow or BetaManagedAgentsEffortMedium or 3 more or null`

          How hard Claude works on each inference call. Accepts a bare level string (`"high"`) or `{"type": "high"}`. When omitted, the model's default level applies, if the model has one. An agent update that omits it and sends the stored model ID keeps the stored level, if the model still accepts that level.

          - `"low"`

            Low effort. Favors latency over reasoning depth.

          - `"medium"`

            Medium effort. Balances latency and reasoning depth.

          - `"high"`

            High effort. Favors reasoning depth.

          - `"xhigh"`

            Extra-high effort. Not all models accept this level.

          - `"max"`

            Maximum effort. Favors reasoning depth over latency.

          - `BetaManagedAgentsEffortLow object`

            Low effort. Favors latency over reasoning depth.

            - `type: "low"`

          - `BetaManagedAgentsEffortMedium object`

            Medium effort. Balances latency and reasoning depth.

            - `type: "medium"`

          - `BetaManagedAgentsEffortHigh object`

            High effort. Favors reasoning depth.

            - `type: "high"`

          - `BetaManagedAgentsEffortXHigh object`

            Extra-high effort. Not all models accept this level.

            - `type: "xhigh"`

          - `BetaManagedAgentsEffortMax object`

            Maximum effort. Favors reasoning depth over latency.

            - `type: "max"`

    - `skills: optional array of BetaManagedAgentsSandboxSkillParams or null`

      Replacement list of skills folders. Full replacement: the provided array becomes the skills. Send an empty array or null to clear; omit to preserve the agent's skills. Maximum 20.

      - `BetaManagedAgentsSandboxPathSkillParams object`

        A folder in the session's sandbox that contains skills. The session's agent must have the `read` tool enabled.

        - `type: "sandbox_path"`

        - `path: string`

          Absolute path of the folder. Up to 1024 printable ASCII characters, with no ".." segment and no template variable. Not `/mnt/memory` or anything under it, because sessions write there.

          minLength: 1, maxLength: 1024, pattern: ^/[\x20-\x7E]*$

      - `BetaManagedAgentsS3MountSkillParams object`

        An S3 folder that contains skills. It is mounted read-only at `mount_path` each time the session's sandbox starts. If S3 folders and files are not turned on for your account, any request that names this entry fails with a 400 error: ask your AWS contact. The session's `environment_id` must name an AgentCore Runtime on platform version V2, or an endpoint of one, and that runtime's image must be able to mount S3 folders (the Claude Managed Agents for Amazon Bedrock guide shows how to build one). Otherwise the create-session request fails with a 400 error, or every start of the sandbox fails with `s3_mount_error`. The session's agent must have the `read` tool enabled. The sandbox's execution role must be able to list and read the folder. That role is not the one in `execution_identity`.

        - `type: "s3_mount"`

        - `mount_path: string`

          Where the folder is mounted in the sandbox: a path under `/mnt/` of letters, digits, `.`, `_`, `-` and `/`, with no empty, "." or ".." segment and no trailing `/`. Up to 1024 characters, and up to 255 characters in each segment. A segment is the text between two `/`, or the text after the last `/`. Not `/mnt/workspace`, `/mnt/memory`, or anything under either.

          maxLength: 1024, pattern: ^/mnt(/[A-Za-z0-9._-]+)+$

        - `region: string`

          AWS Region of the bucket, such as `us-east-1`.

          minLength: 1, maxLength: 32, pattern: ^[a-z]{2}(-[a-z]+)+-[0-9]+$

        - `s3_uri: string`

          The S3 folder, as `s3://bucket/folder/` with one or more folder names. Up to 1024 characters, with any `{session_id}` filled in. The bucket must be a general purpose bucket. Use the bucket's name, not an access point alias. A folder name can be the template variable `{session_id}`. Send those characters as written: the service replaces them with each session's own ID when that session is created.

          maxLength: 1024, pattern: ^s3://[a-z0-9][a-z0-9.-]{1,61}[a-z0-9](/(\{session_id\}|[A-Za-z0-9][A-Za-z0-9._-]{0,254}))+/?$

    - `system: optional string or null`

      Replacement system prompt. Up to 100,000 characters. Set to null to clear the agent's system prompt; omit to preserve it.

      maxLength: 100000

    - `tools: optional array of BetaManagedAgentsBedrockAgentToolParams or null`

      Replacement tool list. Full replacement: the provided array becomes the tool configuration. Send an empty array or null to clear; omit to preserve the agent's tools. Maximum 256. `web_fetch` and `web_search` are not supported on Amazon Bedrock: a `configs` entry that names either fails with a 400 error.

      - `BetaManagedAgentsAgentToolset20260401Params object`

        Configuration for built-in agent tools. Use this to enable or disable groups of tools available to the agent.

        - `type: "agent_toolset_20260401"`

        - `configs: optional array of BetaManagedAgentsAgentToolConfigParams`

          Per-tool configuration overrides.

          - `BetaManagedAgentsBashToolConfigParams object`

            Configuration override for the bash tool.

            - `type: optional "bash"`

            - `name: "bash"`

              Must be "bash".

            - `enabled: optional boolean or null`

              Whether this tool is enabled and available to Claude. Overrides the default_config setting.

            - `permission_policy: optional BetaManagedAgentsAlwaysAllowPolicy or BetaManagedAgentsAlwaysAskPolicy or BetaManagedAgentsAutoPolicy or null`

              Permission policy for this tool. Controls whether tool calls are auto-approved or require confirmation.

              - `BetaManagedAgentsAlwaysAllowPolicy object`

                Tool calls are automatically approved without user confirmation.

                - `type: "always_allow"`

              - `BetaManagedAgentsAlwaysAskPolicy object`

                Tool calls require user confirmation before execution.

                - `type: "always_ask"`

              - `BetaManagedAgentsAutoPolicy object`

                The server decides each tool call individually: it judges, from the tool, its input, and the session content so far, whether the call is safe to execute or high-risk, and evaluates it to allow when judged safe and to deny when judged high-risk. A call the server cannot reach a judgement on evaluates to ask, or for some causes to deny, for example when the organization is out of credits or has reached a spend limit.

                - `type: "auto"`

          - `BetaManagedAgentsEditToolConfigParams object`

            Configuration override for the edit tool.

            - `type: optional "edit"`

            - `name: "edit"`

              Must be "edit".

            - `enabled: optional boolean or null`

              Whether this tool is enabled and available to Claude. Overrides the default_config setting.

            - `permission_policy: optional BetaManagedAgentsAlwaysAllowPolicy or BetaManagedAgentsAlwaysAskPolicy or BetaManagedAgentsAutoPolicy or null`

              Permission policy for this tool. Controls whether tool calls are auto-approved or require confirmation.

              - `BetaManagedAgentsAlwaysAllowPolicy object`

                Tool calls are automatically approved without user confirmation.

              - `BetaManagedAgentsAlwaysAskPolicy object`

                Tool calls require user confirmation before execution.

              - `BetaManagedAgentsAutoPolicy object`

                The server decides each tool call individually: it judges, from the tool, its input, and the session content so far, whether the call is safe to execute or high-risk, and evaluates it to allow when judged safe and to deny when judged high-risk. A call the server cannot reach a judgement on evaluates to ask, or for some causes to deny, for example when the organization is out of credits or has reached a spend limit.

          - `BetaManagedAgentsReadToolConfigParams object`

            Configuration override for the read tool.

            - `type: optional "read"`

            - `name: "read"`

              Must be "read".

            - `enabled: optional boolean or null`

              Whether this tool is enabled and available to Claude. Overrides the default_config setting.

            - `permission_policy: optional BetaManagedAgentsAlwaysAllowPolicy or BetaManagedAgentsAlwaysAskPolicy or BetaManagedAgentsAutoPolicy or null`

              Permission policy for this tool. Controls whether tool calls are auto-approved or require confirmation.

              - `BetaManagedAgentsAlwaysAllowPolicy object`

                Tool calls are automatically approved without user confirmation.

              - `BetaManagedAgentsAlwaysAskPolicy object`

                Tool calls require user confirmation before execution.

              - `BetaManagedAgentsAutoPolicy object`

                The server decides each tool call individually: it judges, from the tool, its input, and the session content so far, whether the call is safe to execute or high-risk, and evaluates it to allow when judged safe and to deny when judged high-risk. A call the server cannot reach a judgement on evaluates to ask, or for some causes to deny, for example when the organization is out of credits or has reached a spend limit.

          - `BetaManagedAgentsWriteToolConfigParams object`

            Configuration override for the write tool.

            - `type: optional "write"`

            - `name: "write"`

              Must be "write".

            - `enabled: optional boolean or null`

              Whether this tool is enabled and available to Claude. Overrides the default_config setting.

            - `permission_policy: optional BetaManagedAgentsAlwaysAllowPolicy or BetaManagedAgentsAlwaysAskPolicy or BetaManagedAgentsAutoPolicy or null`

              Permission policy for this tool. Controls whether tool calls are auto-approved or require confirmation.

              - `BetaManagedAgentsAlwaysAllowPolicy object`

                Tool calls are automatically approved without user confirmation.

              - `BetaManagedAgentsAlwaysAskPolicy object`

                Tool calls require user confirmation before execution.

              - `BetaManagedAgentsAutoPolicy object`

                The server decides each tool call individually: it judges, from the tool, its input, and the session content so far, whether the call is safe to execute or high-risk, and evaluates it to allow when judged safe and to deny when judged high-risk. A call the server cannot reach a judgement on evaluates to ask, or for some causes to deny, for example when the organization is out of credits or has reached a spend limit.

          - `BetaManagedAgentsGlobToolConfigParams object`

            Configuration override for the glob tool.

            - `type: optional "glob"`

            - `name: "glob"`

              Must be "glob".

            - `enabled: optional boolean or null`

              Whether this tool is enabled and available to Claude. Overrides the default_config setting.

            - `permission_policy: optional BetaManagedAgentsAlwaysAllowPolicy or BetaManagedAgentsAlwaysAskPolicy or BetaManagedAgentsAutoPolicy or null`

              Permission policy for this tool. Controls whether tool calls are auto-approved or require confirmation.

              - `BetaManagedAgentsAlwaysAllowPolicy object`

                Tool calls are automatically approved without user confirmation.

              - `BetaManagedAgentsAlwaysAskPolicy object`

                Tool calls require user confirmation before execution.

              - `BetaManagedAgentsAutoPolicy object`

                The server decides each tool call individually: it judges, from the tool, its input, and the session content so far, whether the call is safe to execute or high-risk, and evaluates it to allow when judged safe and to deny when judged high-risk. A call the server cannot reach a judgement on evaluates to ask, or for some causes to deny, for example when the organization is out of credits or has reached a spend limit.

          - `BetaManagedAgentsGrepToolConfigParams object`

            Configuration override for the grep tool.

            - `type: optional "grep"`

            - `name: "grep"`

              Must be "grep".

            - `enabled: optional boolean or null`

              Whether this tool is enabled and available to Claude. Overrides the default_config setting.

            - `permission_policy: optional BetaManagedAgentsAlwaysAllowPolicy or BetaManagedAgentsAlwaysAskPolicy or BetaManagedAgentsAutoPolicy or null`

              Permission policy for this tool. Controls whether tool calls are auto-approved or require confirmation.

              - `BetaManagedAgentsAlwaysAllowPolicy object`

                Tool calls are automatically approved without user confirmation.

              - `BetaManagedAgentsAlwaysAskPolicy object`

                Tool calls require user confirmation before execution.

              - `BetaManagedAgentsAutoPolicy object`

                The server decides each tool call individually: it judges, from the tool, its input, and the session content so far, whether the call is safe to execute or high-risk, and evaluates it to allow when judged safe and to deny when judged high-risk. A call the server cannot reach a judgement on evaluates to ask, or for some causes to deny, for example when the organization is out of credits or has reached a spend limit.

          - `BetaManagedAgentsWebFetchToolConfigParams object`

            Configuration override for the web_fetch tool.

            - `type: optional "web_fetch"`

            - `name: "web_fetch"`

              Must be "web_fetch".

            - `allowed_domains: optional array of string`

              Only fetch URLs whose host is one of these domains or a subdomain of one. Each entry is a plain hostname like "docs.example.com" (no scheme, port, or path). At most 64 entries; an empty list is rejected (omit the field instead). Cannot be combined with blocked_domains.

            - `blocked_domains: optional array of string`

              Never fetch URLs whose host is one of these domains or a subdomain of one. Each entry is a plain hostname like "ads.example.com" (no scheme, port, or path). At most 64 entries; an empty list is rejected (omit the field instead). Cannot be combined with allowed_domains.

            - `enabled: optional boolean or null`

              Whether this tool is enabled and available to Claude. Overrides the default_config setting.

            - `max_content_tokens: optional number or null`

              Maximum number of tokens of fetched text content to include in context per call. Does not apply to binary content such as PDFs.

              format: int32

            - `permission_policy: optional BetaManagedAgentsAlwaysAllowPolicy or BetaManagedAgentsAlwaysAskPolicy or BetaManagedAgentsAutoPolicy or null`

              Permission policy for this tool. Controls whether tool calls are auto-approved or require confirmation.

              - `BetaManagedAgentsAlwaysAllowPolicy object`

                Tool calls are automatically approved without user confirmation.

              - `BetaManagedAgentsAlwaysAskPolicy object`

                Tool calls require user confirmation before execution.

              - `BetaManagedAgentsAutoPolicy object`

                The server decides each tool call individually: it judges, from the tool, its input, and the session content so far, whether the call is safe to execute or high-risk, and evaluates it to allow when judged safe and to deny when judged high-risk. A call the server cannot reach a judgement on evaluates to ask, or for some causes to deny, for example when the organization is out of credits or has reached a spend limit.

            - `url_sources: optional BetaManagedAgentsWebFetchURLSourcesParams or null`

              Which sources contribute URLs the tool may fetch. Omit to allow every source.

              - `client_tool_results: optional BetaManagedAgentsWebFetchURLSourceToolFilterParams or null`

                Which custom tools' results contribute URLs that may be fetched: "all" (the default), "none", or an only or except list. Each name in a list must be a custom tool in the same tools array.

                - `BetaManagedAgentsWebFetchURLSourceShorthand = "all" or "none"`

                  String form of a url_sources value that has no field other than its type: "all" means {"type": "all"} and "none" means {"type": "none"}.

                  - `"all"`

                  - `"none"`

                - `BetaManagedAgentsWebFetchURLSourceToolFilter = BetaManagedAgentsWebFetchURLSourceAll or BetaManagedAgentsWebFetchURLSourceNone or BetaManagedAgentsWebFetchURLSourceOnly or BetaManagedAgentsWebFetchURLSourceExcept`

                  Which tools' results contribute URLs that may be fetched.

                  - `BetaManagedAgentsWebFetchURLSourceAll object`

                    Every URL from this source may be fetched. This is the default.

                    - `type: "all"`

                  - `BetaManagedAgentsWebFetchURLSourceNone object`

                    This source contributes no URLs that may be fetched.

                    - `type: "none"`

                  - `BetaManagedAgentsWebFetchURLSourceOnly object`

                    Only the named tools' results contribute URLs that may be fetched.

                    - `type: "only"`

                    - `tools: array of BetaManagedAgentsWebFetchURLSourceToolReference`

                      The tools whose results contribute. Between 1 and 128 entries, each with a different name. An empty list is rejected; use "none" to allow no tool's results.

                      - `type: "tool_reference"`

                        Must be "tool_reference".

                      - `name: string`

                        Name of the tool. Compared exactly, so upper and lower case letters are different.

                        minLength: 1, maxLength: 128

                  - `BetaManagedAgentsWebFetchURLSourceExcept object`

                    Every tool's results contribute URLs that may be fetched, except the named tools' results.

                    - `type: "except"`

                    - `tools: array of BetaManagedAgentsWebFetchURLSourceToolReference`

                      The tools whose results do not contribute. Between 1 and 128 entries, each with a different name. An empty list is rejected; use "all" to leave out no tool's results.

                      - `type: "tool_reference"`

                        Must be "tool_reference".

                      - `name: string`

                        Name of the tool. Compared exactly, so upper and lower case letters are different.

                        minLength: 1, maxLength: 128

              - `server_tool_results: optional BetaManagedAgentsWebFetchURLSourceToolFilterParams or null`

                Which of the web_search and web_fetch tools' results contribute URLs that may be fetched: "all" (the default), "none", or an only or except list. Each name in a list must be "web_search" or "web_fetch".

              - `user_input: optional BetaManagedAgentsWebFetchURLSourceUserInputParams or null`

                Whether URLs in the text of user messages may be fetched: "all" (the default) or "none".

                - `BetaManagedAgentsWebFetchURLSourceShorthand = "all" or "none"`

                  String form of a url_sources value that has no field other than its type: "all" means {"type": "all"} and "none" means {"type": "none"}.

                - `BetaManagedAgentsWebFetchURLSourceUserInput = BetaManagedAgentsWebFetchURLSourceAll or BetaManagedAgentsWebFetchURLSourceNone`

                  Whether URLs in the text of user messages may be fetched.

                  - `BetaManagedAgentsWebFetchURLSourceAll object`

                    Every URL from this source may be fetched. This is the default.

                  - `BetaManagedAgentsWebFetchURLSourceNone object`

                    This source contributes no URLs that may be fetched.

          - `BetaManagedAgentsWebSearchToolConfigParams object`

            Configuration override for the web_search tool.

            - `type: optional "web_search"`

            - `name: "web_search"`

              Must be "web_search".

            - `allowed_domains: optional array of string`

              Only return search results whose host is one of these domains or a subdomain of one. Each entry is a plain hostname like "docs.example.com" (no scheme or port; an optional path suffix is accepted). At most 64 entries; an empty list is rejected (omit the field instead). Cannot be combined with blocked_domains.

            - `blocked_domains: optional array of string`

              Never return search results whose host is one of these domains or a subdomain of one. Each entry is a plain hostname like "ads.example.com" (no scheme or port; an optional path suffix is accepted). At most 64 entries; an empty list is rejected (omit the field instead). Cannot be combined with allowed_domains.

            - `enabled: optional boolean or null`

              Whether this tool is enabled and available to Claude. Overrides the default_config setting.

            - `permission_policy: optional BetaManagedAgentsAlwaysAllowPolicy or BetaManagedAgentsAlwaysAskPolicy or BetaManagedAgentsAutoPolicy or null`

              Permission policy for this tool. Controls whether tool calls are auto-approved or require confirmation.

              - `BetaManagedAgentsAlwaysAllowPolicy object`

                Tool calls are automatically approved without user confirmation.

              - `BetaManagedAgentsAlwaysAskPolicy object`

                Tool calls require user confirmation before execution.

              - `BetaManagedAgentsAutoPolicy object`

                The server decides each tool call individually: it judges, from the tool, its input, and the session content so far, whether the call is safe to execute or high-risk, and evaluates it to allow when judged safe and to deny when judged high-risk. A call the server cannot reach a judgement on evaluates to ask, or for some causes to deny, for example when the organization is out of credits or has reached a spend limit.

            - `user_location: optional BetaManagedAgentsUserLocation or null`

              Approximate user location for search result localization.

              - `type: "approximate"`

                Location precision. Only "approximate" is supported.

              - `city: optional string or null`

                City name.

                minLength: 1, maxLength: 255

              - `country: optional string or null`

                Two-letter ISO 3166-1 country code, uppercase.

                pattern: ^[A-Z]{2}$

              - `region: optional string or null`

                Region or state name.

                minLength: 1, maxLength: 255

              - `timezone: optional string or null`

                IANA timezone identifier, e.g. "America/Los_Angeles".

                minLength: 1, maxLength: 255

        - `default_config: optional BetaManagedAgentsAgentToolsetDefaultConfigParams or null`

          Default configuration applied to all tools in this set.

          - `enabled: optional boolean or null`

            Whether tools are enabled and available to Claude by default. Defaults to true if not specified.

          - `permission_policy: optional BetaManagedAgentsAlwaysAllowPolicy or BetaManagedAgentsAlwaysAskPolicy or BetaManagedAgentsAutoPolicy or null`

            Default permission policy for tools. Controls whether tool calls are auto-approved or require confirmation.

            - `BetaManagedAgentsAlwaysAllowPolicy object`

              Tool calls are automatically approved without user confirmation.

            - `BetaManagedAgentsAlwaysAskPolicy object`

              Tool calls require user confirmation before execution.

            - `BetaManagedAgentsAutoPolicy object`

              The server decides each tool call individually: it judges, from the tool, its input, and the session content so far, whether the call is safe to execute or high-risk, and evaluates it to allow when judged safe and to deny when judged high-risk. A call the server cannot reach a judgement on evaluates to ask, or for some causes to deny, for example when the organization is out of credits or has reached a spend limit.

      - `BetaManagedAgentsMCPToolsetParams object`

        Configuration for tools from an MCP server defined in `mcp_servers`.

        - `type: "mcp_toolset"`

        - `mcp_server_name: string`

          Name of the MCP server. Must match a server name from the mcp_servers array. 1-255 characters.

          minLength: 1, maxLength: 255

        - `configs: optional array of BetaManagedAgentsMCPToolConfigParams`

          Per-tool configuration overrides.

          - `name: string`

            Name of the MCP tool to configure. 1-128 characters.

            minLength: 1, maxLength: 128

          - `enabled: optional boolean or null`

            Whether this tool is enabled. Overrides the `default_config` setting.

          - `permission_policy: optional BetaManagedAgentsAlwaysAllowPolicy or BetaManagedAgentsAlwaysAskPolicy or BetaManagedAgentsAutoPolicy or null`

            Permission policy for this tool. Overrides the `default_config` setting.

            - `BetaManagedAgentsAlwaysAllowPolicy object`

              Tool calls are automatically approved without user confirmation.

            - `BetaManagedAgentsAlwaysAskPolicy object`

              Tool calls require user confirmation before execution.

            - `BetaManagedAgentsAutoPolicy object`

              The server decides each tool call individually: it judges, from the tool, its input, and the session content so far, whether the call is safe to execute or high-risk, and evaluates it to allow when judged safe and to deny when judged high-risk. A call the server cannot reach a judgement on evaluates to ask, or for some causes to deny, for example when the organization is out of credits or has reached a spend limit.

        - `default_config: optional BetaManagedAgentsMCPToolsetDefaultConfigParams or null`

          Default configuration for all tools from this server.

          - `enabled: optional boolean or null`

            Whether tools are enabled by default. Defaults to true if not specified.

          - `permission_policy: optional BetaManagedAgentsAlwaysAllowPolicy or BetaManagedAgentsAlwaysAskPolicy or BetaManagedAgentsAutoPolicy or null`

            Default permission policy for tools from this server.

            - `BetaManagedAgentsAlwaysAllowPolicy object`

              Tool calls are automatically approved without user confirmation.

            - `BetaManagedAgentsAlwaysAskPolicy object`

              Tool calls require user confirmation before execution.

            - `BetaManagedAgentsAutoPolicy object`

              The server decides each tool call individually: it judges, from the tool, its input, and the session content so far, whether the call is safe to execute or high-risk, and evaluates it to allow when judged safe and to deny when judged high-risk. A call the server cannot reach a judgement on evaluates to ask, or for some causes to deny, for example when the organization is out of credits or has reached a spend limit.

      - `BetaManagedAgentsCustomToolParams object`

        A custom tool that the API client runs rather than the agent. Calls reach the client as `agent.custom_tool_use` events, and each event says what the client does next. The tool's `permission_policy` sets how the server decides each call: it allows the call (`always_allow`), asks for a `user.tool_confirmation` first (`always_ask`), or judges each call and can allow it, ask or refuse it (`auto`).

        - `type: "custom"`

        - `description: string`

          Description of what the tool does, shown to the agent to help it decide when to use the tool.

          minLength: 1

        - `input_schema: BetaManagedAgentsCustomToolInputSchema`

          JSON Schema defining the expected input parameters for the tool.

          - `type: "object"`

          - `properties: optional map[unknown] or null`

          - `required: optional array of string or null`

        - `name: string`

          Unique name for the tool. 1-128 characters; letters, digits, underscores, and hyphens.

          minLength: 1, maxLength: 128, pattern: ^[a-zA-Z0-9_-]{1,128}$

        - `permission_policy: optional BetaManagedAgentsAlwaysAllowPolicy or BetaManagedAgentsAlwaysAskPolicy or BetaManagedAgentsAutoPolicy or null`

          Permission policy for this tool, evaluated by the server for each call. The decision is in `evaluated_permission` on the call's `agent.custom_tool_use` event. On allow the client runs the tool and sends `user.custom_tool_result`. On ask the client first answers with `user.tool_confirmation` naming the event id and, if it allowed the call, runs the tool and sends `user.custom_tool_result` for the same id. On deny the client does not run the tool: the server closes the call with an error result itself, any result the client sends for that id has no effect, and the agent continues. Defaults to always_allow.

          - `BetaManagedAgentsAlwaysAllowPolicy object`

            Tool calls are automatically approved without user confirmation.

          - `BetaManagedAgentsAlwaysAskPolicy object`

            Tool calls require user confirmation before execution.

          - `BetaManagedAgentsAutoPolicy object`

            The server decides each tool call individually: it judges, from the tool, its input, and the session content so far, whether the call is safe to execute or high-risk, and evaluates it to allow when judged safe and to deny when judged high-risk. A call the server cannot reach a judgement on evaluates to ask, or for some causes to deny, for example when the organization is out of credits or has reached a spend limit.

      - `BetaManagedAgentsMemoryToolset20261030Params object`

        Gives an agent the memory tools, through which it reads and writes the memory stores attached to its session. An entry with `type` alone enables every memory tool with `always_allow`.

        A thread is offered a memory tool only if its own agent's entry enables it and the session has a `memory_store` resource. A writing tool also needs a store attached `read_write`.

        - `type: "memory_toolset_20261030"`

        - `configs: optional array of BetaManagedAgentsMemoryToolConfigParams or null`

          Per-tool configuration overrides. Null is treated as an empty array.

          - `type: optional BetaManagedAgentsMemoryToolName`

            Optional. Must equal `name`.

            - `"memory_list"`

            - `"memory_read"`

            - `"memory_search"`

            - `"memory_write"`

            - `"memory_str_replace"`

            - `"memory_append"`

            - `"memory_delete"`

          - `name: BetaManagedAgentsMemoryToolName`

            The memory tool this entry configures. At most one entry per tool.

          - `enabled: optional boolean or null`

            Whether this tool is enabled and available to Claude. Overrides the default_config setting.

          - `permission_policy: optional BetaManagedAgentsAlwaysAllowPolicy or BetaManagedAgentsAlwaysAskPolicy or BetaManagedAgentsAutoPolicy or null`

            Permission policy for this tool. Overrides the default_config setting.

            - `BetaManagedAgentsAlwaysAllowPolicy object`

              Tool calls are automatically approved without user confirmation.

            - `BetaManagedAgentsAlwaysAskPolicy object`

              Tool calls require user confirmation before execution.

            - `BetaManagedAgentsAutoPolicy object`

              The server decides each tool call individually: it judges, from the tool, its input, and the session content so far, whether the call is safe to execute or high-risk, and evaluates it to allow when judged safe and to deny when judged high-risk. A call the server cannot reach a judgement on evaluates to ask, or for some causes to deny, for example when the organization is out of credits or has reached a spend limit.

        - `default_config: optional BetaManagedAgentsAgentToolsetDefaultConfigParams or null`

          Default configuration applied to all tools in this set. Defaults: `enabled` true, `permission_policy` `always_allow`.

    - `version: optional number or null`

      The specific `agent` version to use. Omit, or send null, to use the latest version.

      format: int32

- `environment_id: string`

  ARN of the sandbox where the session's built-in tools run. Up to 2048 printable ASCII characters, with no space and no `#`.

  maxLength: 2048, pattern: ^arn:[!-"$-~]*$

- `budget: optional BetaManagedAgentsBudgetLimit`

  Enforced spend ceiling for the session. Omit to create an uncapped session. Every model the session can run (the agent's model and the model of each agent in its `multiagent` roster) must have a list price, or the request fails with a 400 error. If the service does not support this field, the request fails with a 400 error that names `budget`, and the session is not created. A retry does not help. A session created without this field has no spend ceiling, so send the request again without it only if you accept that.

  - `type: "limit"`

  - `max_list_cost: BetaMonetaryAmount`

    Maximum list cost the session may accrue. List price is used regardless of any negotiated discount, so the cap fires at or before the actual charge.

    - `amount: string`

      Amount in minor units of the currency, as an integer decimal string with no leading zeros: "2500" is $25.00 and "50" is fifty cents. A string rather than a number so no float rounding is ever applied.

      maxLength: 19, pattern: ^(0|[1-9]\d*)$

    - `currency: BetaCurrency`

      Uppercase ISO-4217 currency code. `USD` is the only currency currently supported; the accepted set is closed and grows only when a new currency is priced.

- `execution_identity: optional BetaManagedAgentsBedrockExecutionIdentityParams`

  The IAM role that the session runs as, in your account, as an object: `{"type": "aws_role", "role_arn": "<role ARN>"}`. It is not the execution role of the sandbox that `environment_id` names. `role_arn` is the older name for this field. New code uses this field. A request with both fails with a 400 error. If the agent has a list of allowed roles, which no response shows, the role must be in that list, also when the session takes the agent's role, or the request fails with a 400 error. If that happens, use a new agent, which has no list.

  If you sign in as an IAM role, name the role here. If you leave out this field and `role_arn`, Amazon Bedrock can add a role, the session can take the agent's `execution_identity`, or the request can fail with a 400 error. To be sure of the role, name it.

  If you signed in through an identity provider (`person_actor`), you cannot name a role: a request that holds this field or `role_arn` fails. Amazon Bedrock can also refuse every agent operation, such as create agent and list agents. Leave out this field and `role_arn`, and send in `agent` only the ID of an agent that has an `execution_identity`. Only a caller that signs in as an IAM role can create that agent and give you its ID. The session runs as the agent's role. A create-session request on an agent with no role fails with a 400 error.

  - `BetaManagedAgentsAWSRoleExecutionIdentityParams object`

    An AWS IAM role principal.

    - `type: "aws_role"`

    - `role_arn: string`

      The IAM role's ARN, e.g. "arn:aws:iam::123456789012:role/my-agent-runner". Maximum 2048 characters.

      maxLength: 2048, pattern: ^arn:aws(-[a-z]+)*:iam::[0-9]{12}:role/[\w+=,.@/-]+$

- `initial_events: optional array of BetaManagedAgentsBedrockSessionInitialEventParams or null`

  Initial events to send to the `session` at creation, processed in order. Supports only `user.message` events. Maximum 50 events. Null is treated as absent.

  - `BetaManagedAgentsBedrockUserMessageEventParams object`

    Parameters for sending a user message to the session.

    - `type: "user.message"`

    - `content: array of BetaManagedAgentsBedrockUserContentBlock`

      Array of content blocks for the user message.

      - `BetaManagedAgentsTextBlock object`

        Regular text content.

        - `type: "text"`

        - `text: string`

          The text content.

          minLength: 1

      - `BetaManagedAgentsBedrockImageBlock object`

        Image content, specified directly as base64 data. Amazon Bedrock does not take an image by URL or by file ID.

        - `type: "image"`

        - `source: BetaManagedAgentsBedrockImageSource`

          The source of the image data.

          - `BetaManagedAgentsBase64ImageSource object`

            Base64-encoded image data.

            - `type: "base64"`

            - `data: string`

              Base64-encoded image data.

              minLength: 1

            - `media_type: string`

              MIME type of the image (e.g., "image/png", "image/jpeg", "image/gif", "image/webp").

              minLength: 1

      - `BetaManagedAgentsBedrockDocumentBlock object`

        Document content, specified directly as base64 data or as text. Amazon Bedrock does not take a document by URL or by file ID. A base64 document must be a PDF, with `media_type` set to `application/pdf`.

        - `type: "document"`

        - `source: BetaManagedAgentsBedrockDocumentSource`

          The source of the document data.

          - `BetaManagedAgentsBase64DocumentSource object`

            Base64-encoded document data.

            - `type: "base64"`

            - `data: string`

              Base64-encoded document data.

              minLength: 1

            - `media_type: string`

              MIME type of the document (e.g., "application/pdf").

              minLength: 1

          - `BetaManagedAgentsPlainTextDocumentSource object`

            Plain text document content.

            - `type: "text"`

            - `data: string`

              The plain text content.

              minLength: 1

            - `media_type: "text/plain"`

              MIME type of the text content. Must be "text/plain".

        - `context: optional string or null`

          Additional context about the document for the model.

        - `title: optional string or null`

          The title of the document.

- `metadata: optional map[string]`

  Arbitrary key-value metadata attached to the session. Maximum 16 pairs, keys up to 64 chars, values up to 512 chars.

- `resources: optional array of BetaManagedAgentsBedrockSessionResourceParams or null`

  Resources for the session's sandbox. Maximum 8 `memory_store` entries, and 20 of the other types together. Null is treated as absent.

  - `BetaManagedAgentsMemoryStoreResourceParam object`

    Parameters for attaching a memory store to an agent session.

    - `type: "memory_store"`

    - `memory_store_id: string`

      The memory store ID (memstore_...). Must belong to the caller's organization and workspace.

      pattern: ^memstore_[a-zA-Z0-9_]+$

    - `access: optional "read_write" or "read_only" or null`

      Access mode for the mounted store. Defaults to read_write. read_only mounts the store as a read-only filesystem.

      - `"read_write"`

      - `"read_only"`

    - `instructions: optional string or null`

      Per-attachment guidance for the agent on how to use this store. Rendered into the memory section of the system prompt. Max 4096 chars.

      maxLength: 4096

  - `BetaManagedAgentsS3MountResourceParams object`

    An S3 folder to mount into the session's sandbox. It is mounted each time the sandbox starts. If S3 folders and files are not turned on for your account, the create-session request fails with a 400 error: ask your AWS contact. The session's `environment_id` must name an AgentCore Runtime on platform version V2, or an endpoint of one, and that runtime's image must be able to mount S3 folders (the Claude Managed Agents for Amazon Bedrock guide shows how to build one). Otherwise the create-session request fails with a 400 error, or every start of the sandbox fails with `s3_mount_error`. The session's agent must have the `read` tool enabled.

    - `type: "s3_mount"`

    - `mount_as: "read_write" or "read_only"`

      The mode the folder is mounted in each time the sandbox starts. Required, so no folder starts writable unless you ask for it. In a `read_write` folder a tool can create, replace and delete files, but cannot append to or rename them. A save that appends, renames or changes a file in place fails and can leave the file empty, so a tool should build the file elsewhere and copy it in.

      This is only the starting mode. Code in the sandbox may be able to mount the folder again in the other mode, and can call S3 directly as the execution role of the sandbox that `environment_id` names. That role is not the one in `execution_identity`. To keep a folder read-only, give the sandbox's execution role no write access to it.

      In either mode, the sandbox's execution role must be able to list and read the folder. A folder that it can write but not read can mount while it is empty, and then fail at every start with `s3_access_denied_error` once it holds a file.

      - `"read_write"`

      - `"read_only"`

    - `mount_path: string`

      Where the folder is mounted in the sandbox: a path under `/mnt/` of letters, digits, `.`, `_`, `-` and `/`, with no empty, "." or ".." segment and no trailing `/`. Up to 1024 characters, and up to 255 characters in each segment. A segment is the text between two `/`, or the text after the last `/`. Not `/mnt/workspace` or anything under it.

      maxLength: 1024, pattern: ^/mnt(/[A-Za-z0-9._-]+)+$

    - `region: string`

      AWS Region of the bucket, such as `us-east-1`.

      minLength: 1, maxLength: 32, pattern: ^[a-z]{2}(-[a-z]+)+-[0-9]+$

    - `s3_uri: string`

      The S3 folder, as `s3://bucket/folder/` with one or more folder names. Up to 1024 characters, with any `{session_id}` filled in. The bucket must be a general purpose bucket. Use the bucket's name, not an access point alias. A folder name can be the template variable `{session_id}`. Send those characters as written: the service replaces them with the session's ID when the session is created.

      maxLength: 1024, pattern: ^s3://[a-z0-9][a-z0-9.-]{1,61}[a-z0-9](/(\{session_id\}|[A-Za-z0-9][A-Za-z0-9._-]{0,254}))+/?$

    - `description: optional string or null`

      What the folder holds. Given to the model as context. Up to 1024 characters.

      maxLength: 1024

    - `instructions: optional string or null`

      How the agent should use the folder. Given to the model as context. Up to 4096 characters.

      maxLength: 4096

    - `is_output: optional boolean or null`

      Whether the agent writes finished work here. If true, the model is told to put finished work there. Defaults to false, which null also selects. Needs `mount_as` to be `read_write`.

  - `BetaManagedAgentsS3ObjectResourceParams object`

    One S3 object to copy into the session's sandbox. It is copied when the sandbox first starts, and again at a later start only if the copy is gone. To keep a changed file, have the agent save it in an `s3_mount` folder mounted `read_write`. An object can be up to 100 MB, and the objects of one session up to 250 MB in all, where 1 MB is 1,000,000 bytes. If S3 folders and files are not turned on for your account, the create-session request fails with a 400 error: ask your AWS contact. The session's `environment_id` must name an AgentCore Runtime on platform version V2, or an endpoint of one, and that runtime's image must support S3 folders and files (the Claude Managed Agents for Amazon Bedrock guide shows how to build one). Otherwise the create-session request fails with a 400 error, or every start of the sandbox fails with `s3_copy_error`. The session's agent must have the `read` tool enabled. The sandbox's execution role must be able to read the object. That role is not the one in `execution_identity`.

    - `type: "s3_object"`

    - `mount_path: string`

      Full path of the copied file, its name included: a path under `/mnt/` of letters, digits, `.`, `_`, `-` and `/`, with no empty, "." or ".." segment and no trailing `/`. Up to 1024 characters, and up to 255 characters in each segment. A segment is the text between two `/`, or the text after the last `/`. Not `/mnt/workspace` itself; a path under it is accepted. The copy fails with `s3_copy_error` if the session's tools cannot write there, so use a path they can write to, such as one under `/mnt/workspace`. It fails with `mount_path_conflict_error` if the path is on storage shared between sessions.

      maxLength: 1024, pattern: ^/mnt(/[A-Za-z0-9._-]+)+$

    - `region: string`

      AWS Region of the bucket, such as `us-east-1`.

      minLength: 1, maxLength: 32, pattern: ^[a-z]{2}(-[a-z]+)+-[0-9]+$

    - `s3_uri: string`

      The S3 object, as `s3://bucket/name` or `s3://bucket/folder/name`, with no trailing `/`. Up to 1024 bytes in total, with any `{session_id}` filled in, and up to 255 bytes in each name after the bucket. The bucket must be a general purpose bucket. Use the bucket's name, not an access point alias.

      Each folder name must begin with an ASCII letter or digit and hold only ASCII letters, digits, `.`, `_` and `-`.

      The object's own name is accepted if it follows the same rule. Other names can fail with a 400 error, as `Q3 report.xlsx` does, and a retry does not help. Copy the object to a name that follows the rule, and send that name. For more on object names, see the Claude Managed Agents for Amazon Bedrock guide.

      Any name after the bucket can instead be exactly the template variable `{session_id}`, with no other text in that name. Send those characters as written: the service replaces them with the session's ID when the session is created.

      maxLength: 1024, pattern: ^s3://[a-z0-9][a-z0-9.-]{1,61}[a-z0-9]/((\{session_id\}|[A-Za-z0-9][A-Za-z0-9._-]{0,254})/)*(\{session_id\}|[^\x00-\x20\x22-\x25\x2A\x2D\x2F\x3C\x3E\x3F\x5B-\x5E\x60\x7B-\x9F][^\x00-\x1F\x22-\x25\x2A\x2F\x3C\x3E\x3F\x5B-\x5E\x60\x7B-\x9F]{0,254})$

    - `description: optional string or null`

      What the file holds. Given to the model as context. Up to 1024 characters.

      maxLength: 1024

    - `instructions: optional string or null`

      How the agent should use the file. Given to the model as context. Up to 4096 characters.

      maxLength: 4096

  - `BetaManagedAgentsSandboxPathResourceParams object`

    A folder or file that the session's sandbox already holds. Nothing is mounted, and the path is not checked to exist. The session's agent must have the `read` tool enabled.

    - `type: "sandbox_path"`

    - `path: string`

      Absolute path of the folder or file. Up to 1024 printable ASCII characters, with no ".." segment and no template variable.

      minLength: 1, maxLength: 1024, pattern: ^/[\x20-\x7E]*$

    - `description: optional string or null`

      What the path holds. Given to the model as context. Up to 1024 characters.

      maxLength: 1024

    - `instructions: optional string or null`

      How the agent should use the path. Given to the model as context. Up to 4096 characters.

      maxLength: 4096

    - `is_output: optional boolean or null`

      Whether the agent writes finished work here. If true, the model is told to put finished work there. Defaults to false, which null also selects.

- `role_arn: optional string`

  IAM role the session runs as, in your account. Up to 2048 characters. This is the older name for `execution_identity`, and every rule in that field's text applies to it. A request with both fields fails with a 400 error. An empty string does not leave this field out: the request fails with a 400 error.

  maxLength: 2048, pattern: ^arn:[!-9;-~]+:iam::[!-9;-~]+:role/[!-~]+$

- `title: optional string or null`

  Human-readable session title.

  maxLength: 500

- `working_directory: optional string or null`

  Absolute path in the sandbox where the session's built-in tools start. Up to 1024 printable ASCII characters, with no ".." segment. Defaults to `/mnt/workspace`, which null and an empty string also select.

  maxLength: 1024, pattern: ^(/[ -~]*)?$

### Returns

- `BetaManagedAgentsBedrockSession object`

  A Managed Agents `session` on Amazon Bedrock.

  - `type: "session"`

  - `id: string`

    Unique identifier of the session.

    maxLength: 64, pattern: ^sesn_(local_)?01[1-9A-HJ-NP-Za-km-z]{22,}$

  - `agent: BetaManagedAgentsBedrockSessionAgent`

    The session's copy of its agent.

    - `type: "agent"`

    - `id: string`

      Unique identifier of the agent.

    - `description: string or null`

      Description of what the agent does. Null if unset.

    - `mcp_servers: array of BetaManagedAgentsGatewayMCPServer`

      MCP servers the agent connects to.

      - `BetaManagedAgentsAWSAgentCoreGatewayMCPServer object`

        MCP server connection through an Amazon Bedrock AgentCore gateway as returned in API responses.

        - `type: "aws_agentcore_gateway"`

        - `gateway_arn: string`

          ARN of the gateway.

        - `name: string`

          Unique name of this server, referenced by mcp_toolset configurations.

    - `model: BetaManagedAgentsModelConfig`

      Model the agent uses.

      - `id: BetaManagedAgentsModel`

        The model that will power your agent.

        See [models](https://docs.anthropic.com/en/docs/models-overview) for additional details and options.

        - `"claude-opus-5-6"`

          Powerful intelligence for coding, knowledge work, and long-running agents

        - `"claude-sonnet-5-6"`

          Efficient model for coding and agents

        - `"claude-fable-5-2"`

          Built for the most ambitious work in coding, enterprise workflows, and the sciences

        - `"claude-haiku-5-5"`

          Fastest model for high-volume, real-time tasks

        - `"claude-sonnet-5-5"`

          Efficient model for coding and agents

        - `"claude-opus-5-5"`

          Powerful intelligence for coding, knowledge work, and long-running agents

        - `"claude-fable-5-1"`

          Frontier intelligence for ambitious tasks across coding, scientific discovery, and enterprise workflows

        - `"claude-sonnet-5"`

          Efficient model for coding and agents

        - `"claude-fable-5"`

          Next generation of intelligence for the hardest knowledge work and coding problems

        - `"claude-opus-5"`

          Powerful intelligence for long-running agents and coding

        - `"claude-opus-4-8"`

          Powerful intelligence for long-running agents and coding

        - `"claude-opus-4-7"`

          Powerful intelligence for long-running agents and coding

        - `"claude-opus-4-6"`

          Powerful intelligence for long-running agents and coding

        - `"claude-sonnet-4-6"`

          Best combination of speed and intelligence

        - `"claude-haiku-4-5"`

        - `"claude-haiku-4-5-20251001"`

        - `"claude-opus-4-5"`

          **Deprecated**: Will reach end-of-life on January 22, 2027. Please migrate to claude-opus-5-5. Visit https://docs.anthropic.com/en/docs/resources/model-deprecations for more information.

          Powerful intelligence for long-running agents and coding

        - `"claude-opus-4-5-20251101"`

          **Deprecated**: Will reach end-of-life on January 22, 2027. Please migrate to claude-opus-5-5. Visit https://docs.anthropic.com/en/docs/resources/model-deprecations for more information.

          Powerful intelligence for long-running agents and coding

        - `string`

      - `effort: optional BetaManagedAgentsEffortLow or BetaManagedAgentsEffortMedium or BetaManagedAgentsEffortHigh or 2 more`

        How hard Claude works on each inference call. One of `low`, `medium`, `high`, `xhigh`, `max`. Always present; resolved to the per-model default at save time when not supplied.

        - `BetaManagedAgentsEffortLow object`

          Low effort. Favors latency over reasoning depth.

          - `type: "low"`

        - `BetaManagedAgentsEffortMedium object`

          Medium effort. Balances latency and reasoning depth.

          - `type: "medium"`

        - `BetaManagedAgentsEffortHigh object`

          High effort. Favors reasoning depth.

          - `type: "high"`

        - `BetaManagedAgentsEffortXHigh object`

          Extra-high effort. Not all models accept this level.

          - `type: "xhigh"`

        - `BetaManagedAgentsEffortMax object`

          Maximum effort. Favors reasoning depth over latency.

          - `type: "max"`

      - `inference_geo: optional string`

        Geographic region for model inference. When unset, requests fall through to the workspace's default_inference_geo.

      - `speed: optional "standard" or "fast"`

        Inference speed mode. `fast` provides significantly faster output token generation at premium pricing. Defaults to `standard`. Not all models support `fast`; invalid combinations are rejected at create time.

        - `"standard"`

        - `"fast"`

    - `multiagent: BetaManagedAgentsBedrockSessionMultiagent or null`

      Resolved multiagent orchestration configuration. Null when the agent is single-threaded.

      - `BetaManagedAgentsBedrockSessionMultiagentCoordinator object`

        Resolved coordinator topology with full agent definitions for each roster member.

        - `type: "coordinator"`

        - `agents: array of BetaManagedAgentsBedrockSessionRosterEntry`

          Full `agent` definitions the coordinator may spawn as session threads.

          - `BetaManagedAgentsBedrockSessionThreadAgent object`

            Resolved `agent` definition for a single `session_thread` on Amazon Bedrock. Snapshot of the agent at thread creation time. The multiagent roster is not repeated here; read it from the session's `agent`.

            - `type: "agent"`

            - `id: string`

              Unique identifier of the agent.

            - `description: string or null`

              Description of what the agent does. Null if unset.

            - `mcp_servers: array of BetaManagedAgentsGatewayMCPServer`

              MCP servers the agent connects to.

              - `BetaManagedAgentsAWSAgentCoreGatewayMCPServer object`

                MCP server connection through an Amazon Bedrock AgentCore gateway as returned in API responses.

            - `model: BetaManagedAgentsModelConfig`

              Model the agent uses.

            - `name: string`

              Human-readable name of the agent.

            - `skills: array of BetaManagedAgentsSandboxSkill`

              Folders of skills available to the agent, with `{session_id}` filled in.

              - `BetaManagedAgentsSandboxPathSkill object`

                A folder in the session's sandbox that contains skills, as returned in API responses.

                - `type: "sandbox_path"`

                - `path: string`

                  Absolute path of the folder.

              - `BetaManagedAgentsS3MountSkill object`

                An S3 folder that contains skills, as returned in API responses.

                - `type: "s3_mount"`

                - `mount_path: string`

                  Where the folder is mounted in the sandbox.

                - `region: string`

                  AWS Region of the bucket.

                - `s3_uri: string`

                  The S3 folder, with exactly one trailing `/`. `{session_id}` is returned as written.

            - `system: string or null`

              System prompt. Null if unset.

            - `tools: array of BetaManagedAgentsBedrockAgentTool`

              Tool configurations available to the agent.

              - `BetaManagedAgentsAgentToolset20260401 object`

                - `type: "agent_toolset_20260401"`

                - `configs: array of BetaManagedAgentsAgentToolConfig`

                  - `BetaManagedAgentsBashToolConfig object`

                    Configuration for the bash tool.

                    - `type: "bash"`

                    - `enabled: boolean`

                    - `name: "bash"`

                    - `permission_policy: BetaManagedAgentsAlwaysAllowPolicy or BetaManagedAgentsAlwaysAskPolicy or BetaManagedAgentsAutoPolicy`

                      Permission policy for tool execution.

                      - `BetaManagedAgentsAlwaysAllowPolicy object`

                        Tool calls are automatically approved without user confirmation.

                        - `type: "always_allow"`

                      - `BetaManagedAgentsAlwaysAskPolicy object`

                        Tool calls require user confirmation before execution.

                        - `type: "always_ask"`

                      - `BetaManagedAgentsAutoPolicy object`

                        The server decides each tool call individually: it judges, from the tool, its input, and the session content so far, whether the call is safe to execute or high-risk, and evaluates it to allow when judged safe and to deny when judged high-risk. A call the server cannot reach a judgement on evaluates to ask, or for some causes to deny, for example when the organization is out of credits or has reached a spend limit.

                        - `type: "auto"`

                  - `BetaManagedAgentsEditToolConfig object`

                    Configuration for the edit tool.

                    - `type: "edit"`

                    - `enabled: boolean`

                    - `name: "edit"`

                    - `permission_policy: BetaManagedAgentsAlwaysAllowPolicy or BetaManagedAgentsAlwaysAskPolicy or BetaManagedAgentsAutoPolicy`

                      Permission policy for tool execution.

                      - `BetaManagedAgentsAlwaysAllowPolicy object`

                        Tool calls are automatically approved without user confirmation.

                      - `BetaManagedAgentsAlwaysAskPolicy object`

                        Tool calls require user confirmation before execution.

                      - `BetaManagedAgentsAutoPolicy object`

                        The server decides each tool call individually: it judges, from the tool, its input, and the session content so far, whether the call is safe to execute or high-risk, and evaluates it to allow when judged safe and to deny when judged high-risk. A call the server cannot reach a judgement on evaluates to ask, or for some causes to deny, for example when the organization is out of credits or has reached a spend limit.

                  - `BetaManagedAgentsReadToolConfig object`

                    Configuration for the read tool.

                    - `type: "read"`

                    - `enabled: boolean`

                    - `name: "read"`

                    - `permission_policy: BetaManagedAgentsAlwaysAllowPolicy or BetaManagedAgentsAlwaysAskPolicy or BetaManagedAgentsAutoPolicy`

                      Permission policy for tool execution.

                      - `BetaManagedAgentsAlwaysAllowPolicy object`

                        Tool calls are automatically approved without user confirmation.

                      - `BetaManagedAgentsAlwaysAskPolicy object`

                        Tool calls require user confirmation before execution.

                      - `BetaManagedAgentsAutoPolicy object`

                        The server decides each tool call individually: it judges, from the tool, its input, and the session content so far, whether the call is safe to execute or high-risk, and evaluates it to allow when judged safe and to deny when judged high-risk. A call the server cannot reach a judgement on evaluates to ask, or for some causes to deny, for example when the organization is out of credits or has reached a spend limit.

                  - `BetaManagedAgentsWriteToolConfig object`

                    Configuration for the write tool.

                    - `type: "write"`

                    - `enabled: boolean`

                    - `name: "write"`

                    - `permission_policy: BetaManagedAgentsAlwaysAllowPolicy or BetaManagedAgentsAlwaysAskPolicy or BetaManagedAgentsAutoPolicy`

                      Permission policy for tool execution.

                      - `BetaManagedAgentsAlwaysAllowPolicy object`

                        Tool calls are automatically approved without user confirmation.

                      - `BetaManagedAgentsAlwaysAskPolicy object`

                        Tool calls require user confirmation before execution.

                      - `BetaManagedAgentsAutoPolicy object`

                        The server decides each tool call individually: it judges, from the tool, its input, and the session content so far, whether the call is safe to execute or high-risk, and evaluates it to allow when judged safe and to deny when judged high-risk. A call the server cannot reach a judgement on evaluates to ask, or for some causes to deny, for example when the organization is out of credits or has reached a spend limit.

                  - `BetaManagedAgentsGlobToolConfig object`

                    Configuration for the glob tool.

                    - `type: "glob"`

                    - `enabled: boolean`

                    - `name: "glob"`

                    - `permission_policy: BetaManagedAgentsAlwaysAllowPolicy or BetaManagedAgentsAlwaysAskPolicy or BetaManagedAgentsAutoPolicy`

                      Permission policy for tool execution.

                      - `BetaManagedAgentsAlwaysAllowPolicy object`

                        Tool calls are automatically approved without user confirmation.

                      - `BetaManagedAgentsAlwaysAskPolicy object`

                        Tool calls require user confirmation before execution.

                      - `BetaManagedAgentsAutoPolicy object`

                        The server decides each tool call individually: it judges, from the tool, its input, and the session content so far, whether the call is safe to execute or high-risk, and evaluates it to allow when judged safe and to deny when judged high-risk. A call the server cannot reach a judgement on evaluates to ask, or for some causes to deny, for example when the organization is out of credits or has reached a spend limit.

                  - `BetaManagedAgentsGrepToolConfig object`

                    Configuration for the grep tool.

                    - `type: "grep"`

                    - `enabled: boolean`

                    - `name: "grep"`

                    - `permission_policy: BetaManagedAgentsAlwaysAllowPolicy or BetaManagedAgentsAlwaysAskPolicy or BetaManagedAgentsAutoPolicy`

                      Permission policy for tool execution.

                      - `BetaManagedAgentsAlwaysAllowPolicy object`

                        Tool calls are automatically approved without user confirmation.

                      - `BetaManagedAgentsAlwaysAskPolicy object`

                        Tool calls require user confirmation before execution.

                      - `BetaManagedAgentsAutoPolicy object`

                        The server decides each tool call individually: it judges, from the tool, its input, and the session content so far, whether the call is safe to execute or high-risk, and evaluates it to allow when judged safe and to deny when judged high-risk. A call the server cannot reach a judgement on evaluates to ask, or for some causes to deny, for example when the organization is out of credits or has reached a spend limit.

                  - `BetaManagedAgentsWebFetchToolConfig object`

                    Configuration for the web_fetch tool.

                    - `type: "web_fetch"`

                    - `enabled: boolean`

                    - `name: "web_fetch"`

                    - `permission_policy: BetaManagedAgentsAlwaysAllowPolicy or BetaManagedAgentsAlwaysAskPolicy or BetaManagedAgentsAutoPolicy`

                      Permission policy for tool execution.

                      - `BetaManagedAgentsAlwaysAllowPolicy object`

                        Tool calls are automatically approved without user confirmation.

                      - `BetaManagedAgentsAlwaysAskPolicy object`

                        Tool calls require user confirmation before execution.

                      - `BetaManagedAgentsAutoPolicy object`

                        The server decides each tool call individually: it judges, from the tool, its input, and the session content so far, whether the call is safe to execute or high-risk, and evaluates it to allow when judged safe and to deny when judged high-risk. A call the server cannot reach a judgement on evaluates to ask, or for some causes to deny, for example when the organization is out of credits or has reached a spend limit.

                    - `url_sources: BetaManagedAgentsWebFetchURLSources or null`

                      Which sources contribute URLs the tool may fetch, always in the object form. Null when not set, which allows every source.

                      - `client_tool_results: BetaManagedAgentsWebFetchURLSourceToolFilter or null`

                        Which custom tools' results contribute URLs that may be fetched. Null when not set, which allows every custom tool's results.

                        - `BetaManagedAgentsWebFetchURLSourceAll object`

                          Every URL from this source may be fetched. This is the default.

                          - `type: "all"`

                        - `BetaManagedAgentsWebFetchURLSourceNone object`

                          This source contributes no URLs that may be fetched.

                          - `type: "none"`

                        - `BetaManagedAgentsWebFetchURLSourceOnly object`

                          Only the named tools' results contribute URLs that may be fetched.

                          - `type: "only"`

                          - `tools: array of BetaManagedAgentsWebFetchURLSourceToolReference`

                            The tools whose results contribute. Between 1 and 128 entries, each with a different name. An empty list is rejected; use "none" to allow no tool's results.

                            - `type: "tool_reference"`

                              Must be "tool_reference".

                            - `name: string`

                              Name of the tool. Compared exactly, so upper and lower case letters are different.

                              minLength: 1, maxLength: 128

                        - `BetaManagedAgentsWebFetchURLSourceExcept object`

                          Every tool's results contribute URLs that may be fetched, except the named tools' results.

                          - `type: "except"`

                          - `tools: array of BetaManagedAgentsWebFetchURLSourceToolReference`

                            The tools whose results do not contribute. Between 1 and 128 entries, each with a different name. An empty list is rejected; use "all" to leave out no tool's results.

                            - `type: "tool_reference"`

                              Must be "tool_reference".

                            - `name: string`

                              Name of the tool. Compared exactly, so upper and lower case letters are different.

                              minLength: 1, maxLength: 128

                      - `server_tool_results: BetaManagedAgentsWebFetchURLSourceToolFilter or null`

                        Which of the web_search and web_fetch tools' results contribute URLs that may be fetched. Null when not set, which allows both.

                      - `user_input: BetaManagedAgentsWebFetchURLSourceUserInput or null`

                        Whether URLs in the text of user messages may be fetched. Null when not set, which allows them.

                        - `BetaManagedAgentsWebFetchURLSourceAll object`

                          Every URL from this source may be fetched. This is the default.

                        - `BetaManagedAgentsWebFetchURLSourceNone object`

                          This source contributes no URLs that may be fetched.

                    - `allowed_domains: optional array of string`

                    - `blocked_domains: optional array of string`

                    - `max_content_tokens: optional number or null`

                      format: int32

                  - `BetaManagedAgentsWebSearchToolConfig object`

                    Configuration for the web_search tool.

                    - `type: "web_search"`

                    - `enabled: boolean`

                    - `name: "web_search"`

                    - `permission_policy: BetaManagedAgentsAlwaysAllowPolicy or BetaManagedAgentsAlwaysAskPolicy or BetaManagedAgentsAutoPolicy`

                      Permission policy for tool execution.

                      - `BetaManagedAgentsAlwaysAllowPolicy object`

                        Tool calls are automatically approved without user confirmation.

                      - `BetaManagedAgentsAlwaysAskPolicy object`

                        Tool calls require user confirmation before execution.

                      - `BetaManagedAgentsAutoPolicy object`

                        The server decides each tool call individually: it judges, from the tool, its input, and the session content so far, whether the call is safe to execute or high-risk, and evaluates it to allow when judged safe and to deny when judged high-risk. A call the server cannot reach a judgement on evaluates to ask, or for some causes to deny, for example when the organization is out of credits or has reached a spend limit.

                    - `allowed_domains: optional array of string`

                    - `blocked_domains: optional array of string`

                    - `user_location: optional BetaManagedAgentsUserLocation or null`

                      Approximate user location for search result localization.

                      - `type: "approximate"`

                        Location precision. Only "approximate" is supported.

                      - `city: optional string or null`

                        City name.

                        minLength: 1, maxLength: 255

                      - `country: optional string or null`

                        Two-letter ISO 3166-1 country code, uppercase.

                        pattern: ^[A-Z]{2}$

                      - `region: optional string or null`

                        Region or state name.

                        minLength: 1, maxLength: 255

                      - `timezone: optional string or null`

                        IANA timezone identifier, e.g. "America/Los_Angeles".

                        minLength: 1, maxLength: 255

                - `default_config: BetaManagedAgentsAgentToolsetDefaultConfig`

                  Resolved default configuration for agent tools.

                  - `enabled: boolean`

                  - `permission_policy: BetaManagedAgentsAlwaysAllowPolicy or BetaManagedAgentsAlwaysAskPolicy or BetaManagedAgentsAutoPolicy`

                    Permission policy for tool execution.

                    - `BetaManagedAgentsAlwaysAllowPolicy object`

                      Tool calls are automatically approved without user confirmation.

                    - `BetaManagedAgentsAlwaysAskPolicy object`

                      Tool calls require user confirmation before execution.

                    - `BetaManagedAgentsAutoPolicy object`

                      The server decides each tool call individually: it judges, from the tool, its input, and the session content so far, whether the call is safe to execute or high-risk, and evaluates it to allow when judged safe and to deny when judged high-risk. A call the server cannot reach a judgement on evaluates to ask, or for some causes to deny, for example when the organization is out of credits or has reached a spend limit.

              - `BetaManagedAgentsMCPToolset object`

                - `type: "mcp_toolset"`

                - `configs: array of BetaManagedAgentsMCPToolConfig`

                  - `enabled: boolean`

                  - `name: string`

                  - `permission_policy: BetaManagedAgentsAlwaysAllowPolicy or BetaManagedAgentsAlwaysAskPolicy or BetaManagedAgentsAutoPolicy`

                    Permission policy for tool execution.

                    - `BetaManagedAgentsAlwaysAllowPolicy object`

                      Tool calls are automatically approved without user confirmation.

                    - `BetaManagedAgentsAlwaysAskPolicy object`

                      Tool calls require user confirmation before execution.

                    - `BetaManagedAgentsAutoPolicy object`

                      The server decides each tool call individually: it judges, from the tool, its input, and the session content so far, whether the call is safe to execute or high-risk, and evaluates it to allow when judged safe and to deny when judged high-risk. A call the server cannot reach a judgement on evaluates to ask, or for some causes to deny, for example when the organization is out of credits or has reached a spend limit.

                - `default_config: BetaManagedAgentsMCPToolsetDefaultConfig`

                  Resolved default configuration for all tools from an MCP server.

                  - `enabled: boolean`

                  - `permission_policy: BetaManagedAgentsAlwaysAllowPolicy or BetaManagedAgentsAlwaysAskPolicy or BetaManagedAgentsAutoPolicy`

                    Permission policy for tool execution.

                    - `BetaManagedAgentsAlwaysAllowPolicy object`

                      Tool calls are automatically approved without user confirmation.

                    - `BetaManagedAgentsAlwaysAskPolicy object`

                      Tool calls require user confirmation before execution.

                    - `BetaManagedAgentsAutoPolicy object`

                      The server decides each tool call individually: it judges, from the tool, its input, and the session content so far, whether the call is safe to execute or high-risk, and evaluates it to allow when judged safe and to deny when judged high-risk. A call the server cannot reach a judgement on evaluates to ask, or for some causes to deny, for example when the organization is out of credits or has reached a spend limit.

                - `mcp_server_name: string`

              - `BetaManagedAgentsCustomTool object`

                A custom tool as returned in API responses.

                - `type: "custom"`

                - `description: string`

                - `input_schema: BetaManagedAgentsCustomToolInputSchema`

                  JSON Schema for custom tool input parameters.

                  - `type: "object"`

                  - `properties: optional map[unknown] or null`

                  - `required: optional array of string or null`

                - `name: string`

                - `permission_policy: optional BetaManagedAgentsAlwaysAllowPolicy or BetaManagedAgentsAlwaysAskPolicy or BetaManagedAgentsAutoPolicy`

                  Permission policy for this tool. Can be absent when none was set, which means always_allow.

                  - `BetaManagedAgentsAlwaysAllowPolicy object`

                    Tool calls are automatically approved without user confirmation.

                  - `BetaManagedAgentsAlwaysAskPolicy object`

                    Tool calls require user confirmation before execution.

                  - `BetaManagedAgentsAutoPolicy object`

                    The server decides each tool call individually: it judges, from the tool, its input, and the session content so far, whether the call is safe to execute or high-risk, and evaluates it to allow when judged safe and to deny when judged high-risk. A call the server cannot reach a judgement on evaluates to ask, or for some causes to deny, for example when the organization is out of credits or has reached a spend limit.

              - `BetaManagedAgentsMemoryToolset20261030 object`

                The memory toolset of an agent, with every default filled in.

                - `type: "memory_toolset_20261030"`

                - `configs: array of BetaManagedAgentsMemoryToolConfig`

                  The entries the request sent, in its order. Empty if it sent none.

                  - `type: BetaManagedAgentsMemoryToolName`

                    The same value as `name`.

                    - `"memory_list"`

                    - `"memory_read"`

                    - `"memory_search"`

                    - `"memory_write"`

                    - `"memory_str_replace"`

                    - `"memory_append"`

                    - `"memory_delete"`

                  - `enabled: boolean`

                  - `name: BetaManagedAgentsMemoryToolName`

                    Memory tool identifier. `memory_list`, `memory_read` and `memory_search` read. `memory_write`, `memory_str_replace`, `memory_append` and `memory_delete` write.

                  - `permission_policy: BetaManagedAgentsAlwaysAllowPolicy or BetaManagedAgentsAlwaysAskPolicy or BetaManagedAgentsAutoPolicy`

                    Permission policy for tool execution.

                    - `BetaManagedAgentsAlwaysAllowPolicy object`

                      Tool calls are automatically approved without user confirmation.

                    - `BetaManagedAgentsAlwaysAskPolicy object`

                      Tool calls require user confirmation before execution.

                    - `BetaManagedAgentsAutoPolicy object`

                      The server decides each tool call individually: it judges, from the tool, its input, and the session content so far, whether the call is safe to execute or high-risk, and evaluates it to allow when judged safe and to deny when judged high-risk. A call the server cannot reach a judgement on evaluates to ask, or for some causes to deny, for example when the organization is out of credits or has reached a spend limit.

                - `default_config: BetaManagedAgentsAgentToolsetDefaultConfig`

                  Resolved default configuration for agent tools.

            - `version: number`

              Version of the agent the snapshot was taken from.

              format: int32

    - `name: string`

      Human-readable name of the agent.

    - `skills: array of BetaManagedAgentsSandboxSkill`

      Folders of skills available to the agent, with `{session_id}` filled in.

      - `BetaManagedAgentsSandboxPathSkill object`

        A folder in the session's sandbox that contains skills, as returned in API responses.

      - `BetaManagedAgentsS3MountSkill object`

        An S3 folder that contains skills, as returned in API responses.

    - `system: string or null`

      System prompt. Null if unset.

    - `tools: array of BetaManagedAgentsBedrockAgentTool`

      Tool configurations available to the agent.

      - `BetaManagedAgentsAgentToolset20260401 object`

      - `BetaManagedAgentsMCPToolset object`

      - `BetaManagedAgentsCustomTool object`

        A custom tool as returned in API responses.

      - `BetaManagedAgentsMemoryToolset20261030 object`

        The memory toolset of an agent, with every default filled in.

    - `version: number`

      Version of the agent the session was created from.

      format: int32

  - `archived_at: string or null`

    When the session was archived. Null if not archived.

    format: date-time

  - `budget: BetaManagedAgentsBudgetLimit or null`

    The session's enforced spend ceiling, or null when no budget is set. The field can also be absent: read that as no budget.

    - `type: "limit"`

    - `max_list_cost: BetaMonetaryAmount`

      Maximum list cost the session may accrue. List price is used regardless of any negotiated discount, so the cap fires at or before the actual charge.

      - `amount: string`

        Amount in minor units of the currency, as an integer decimal string with no leading zeros: "2500" is $25.00 and "50" is fifty cents. A string rather than a number so no float rounding is ever applied.

        maxLength: 19, pattern: ^(0|[1-9]\d*)$

      - `currency: BetaCurrency`

        Uppercase ISO-4217 currency code. `USD` is the only currency currently supported; the accepted set is closed and grows only when a new currency is priced.

  - `created_at: string`

    When the session was created.

    format: date-time

  - `created_by: BetaManagedAgentsCallerIdentity or null`

    The caller that created the session. Null when no creator was recorded.

    - `BetaManagedAgentsPersonActor object`

      A person who signed in through an identity provider.

      - `type: "person_actor"`

      - `issuer: string`

        The person's identity provider.

        maxLength: 512

      - `subject: string`

        The person's subject at that identity provider.

        maxLength: 1024

    - `BetaManagedAgentsRoleActor object`

      An IAM role.

      - `type: "role_actor"`

      - `arn: string`

        The IAM role's ARN.

        maxLength: 768

      - `role_id: string`

        The IAM role's unique ID.

        maxLength: 128

    - `BetaManagedAgentsIAMUserActor object`

      An IAM user.

      - `type: "iam_user_actor"`

      - `arn: string`

        The IAM user's ARN at the time of the request. Renaming the user changes its ARN and not its ID.

        maxLength: 768

      - `iam_user_id: string`

        The IAM user's unique ID.

        maxLength: 128

    - `BetaManagedAgentsRootUserActor object`

      The root user of an AWS account.

      - `type: "root_user_actor"`

      - `arn: string`

        The root user's ARN.

        maxLength: 768

  - `environment_id: string`

    ARN of the sandbox where the session's built-in tools run.

  - `metadata: map[string]`

    Arbitrary key-value metadata.

  - `outcome_evaluations: array of BetaManagedAgentsOutcomeEvaluationResource`

    Per-outcome evaluation state. Amazon Bedrock does not support outcomes, so the list is empty unless the session already holds one.

    - `type: "outcome_evaluation"`

    - `completed_at: string or null`

      When the outcome reached a terminal result. Null while `pending`/`running`/`evaluating`.

      format: date-time

    - `description: string`

      What the agent should produce.

    - `explanation: string or null`

      Grader's verdict text from the most recent evaluation. For `satisfied`, explains why criteria are met; for `needs_revision` (intermediate), what's missing; for `failed`, why unrecoverable.

    - `iteration: number`

      0-indexed revision cycle the outcome is currently on.

      format: int32

    - `outcome_id: string`

      Server-generated outc_ ID for this outcome.

    - `result: string`

      Current evaluation state. `pending` before the agent begins work; `running` while producing or revising; `evaluating` while the grader scores; `satisfied`/`max_iterations_reached`/`failed`/`interrupted` are terminal.

  - `resource_arn: string or null`

    ARN of the session itself, not of an IAM role. It never changes. Null for a session that was created without one.

    maxLength: 512

  - `resources: array of BetaManagedAgentsBedrockSessionResource`

    Resources of the session's sandbox. They cannot be changed after the session is created.

    - `BetaManagedAgentsBedrockMemoryStoreResource object`

      A memory store attached to an agent session on Amazon Bedrock. `name` and `description` are copied from the memory store when the session is created.

      - `type: "memory_store"`

      - `id: string`

        Unique identifier of the resource.

        pattern: ^sesrsc_(local_)?01[1-9A-HJ-NP-Za-km-z]{22}$

      - `access: "read_write" or "read_only"`

        Access mode for the store. `read_write` if the request didn't set it.

        - `"read_write"`

        - `"read_only"`

      - `created_at: string`

        When the resource was created.

        format: date-time

      - `description: string`

        Description of the memory store when the session was created. Empty string when the store has none.

      - `instructions: string or null`

        Per-attachment guidance for the agent on how to use this store. Null if unset.

      - `memory_store_id: string`

        ID of the attached memory store (`memstore_...`).

      - `name: string`

        Display name of the memory store when the session was created.

      - `updated_at: string`

        When the resource was last updated.

        format: date-time

    - `BetaManagedAgentsS3MountResource object`

      An S3 folder mounted into the session's sandbox.

      - `type: "s3_mount"`

      - `id: string`

        Unique identifier of the resource.

        pattern: ^sesrsc_(local_)?01[1-9A-HJ-NP-Za-km-z]{22}$

      - `created_at: string`

        When the resource was created.

        format: date-time

      - `description: string or null`

        What the folder holds. Null if unset.

      - `instructions: string or null`

        How the agent should use the folder. Null if unset.

      - `is_output: boolean`

        Whether the agent writes finished work here.

      - `mount_as: "read_write" or "read_only"`

        The mode the folder is mounted in each time the sandbox starts, as set when the session was created. It does not report the folder's current mode.

        - `"read_write"`

        - `"read_only"`

      - `mount_path: string`

        Where the folder is mounted in the sandbox.

      - `region: string`

        AWS Region of the bucket.

      - `s3_uri: string`

        The S3 folder, with `{session_id}` filled in and exactly one trailing `/`.

      - `updated_at: string`

        When the resource was last updated.

        format: date-time

    - `BetaManagedAgentsS3ObjectResource object`

      One S3 object copied into the session's sandbox.

      - `type: "s3_object"`

      - `id: string`

        Unique identifier of the resource.

        pattern: ^sesrsc_(local_)?01[1-9A-HJ-NP-Za-km-z]{22}$

      - `created_at: string`

        When the resource was created.

        format: date-time

      - `description: string or null`

        What the file holds. Null if unset.

      - `instructions: string or null`

        How the agent should use the file. Null if unset.

      - `mount_path: string`

        Full path of the copied file in the sandbox.

      - `region: string`

        AWS Region of the bucket.

      - `s3_uri: string`

        The S3 object, with `{session_id}` filled in.

      - `updated_at: string`

        When the resource was last updated.

        format: date-time

    - `BetaManagedAgentsSandboxPathResource object`

      A folder or file that the session's sandbox already holds.

      - `type: "sandbox_path"`

      - `id: string`

        Unique identifier of the resource.

        pattern: ^sesrsc_(local_)?01[1-9A-HJ-NP-Za-km-z]{22}$

      - `created_at: string`

        When the resource was created.

        format: date-time

      - `description: string or null`

        What the path holds. Null if unset.

      - `instructions: string or null`

        How the agent should use the path. Null if unset.

      - `is_output: boolean`

        Whether the agent writes finished work here.

      - `path: string`

        Absolute path of the folder or file.

      - `updated_at: string`

        When the resource was last updated.

        format: date-time

  - `stats: BetaManagedAgentsSessionStats`

    Timing statistics for the session.

    - `active_seconds: optional number`

      Cumulative time in seconds the session spent in `running` status. Excludes idle time.

      format: double

    - `duration_seconds: optional number`

      Elapsed time since session creation in seconds. For terminated sessions, frozen at the final update.

      format: double

  - `status: "rescheduling" or "running" or "idle" or "terminated"`

    Current status of the session.

    - `"rescheduling"`

      Transient error occurred, retrying automatically.

    - `"running"`

      Agent is actively executing.

    - `"idle"`

      Agent is waiting for input, including user messages or tool confirmations. Sessions start in idle.

    - `"terminated"`

      Session has ended, either due to an error or completion.

  - `title: string or null`

    Human-readable session title. Null until set.

  - `updated_at: string`

    When the session was last updated.

    format: date-time

  - `usage: BetaManagedAgentsSessionUsage`

    Cumulative token usage for the session.

    - `active_seconds: optional number`

      Cumulative time in seconds during which the session had at least one thread in running status. Overlapping activity from concurrent threads is counted once, unlike `stats.active_seconds`, which sums each thread's own active time. This is the duration the session's runtime cost is priced on.

      format: double

    - `cache_creation: optional BetaManagedAgentsCacheCreationUsage`

      Tokens used to create prompt cache entries, broken down by cache TTL.

      - `ephemeral_1h_input_tokens: optional number`

        Tokens used to create 1-hour ephemeral cache entries.

        format: int64

      - `ephemeral_5m_input_tokens: optional number`

        Tokens used to create 5-minute ephemeral cache entries.

        format: int64

    - `cache_read_input_tokens: optional number`

      Total tokens read from prompt cache.

      format: int64

    - `input_tokens: optional number`

      Total input tokens consumed across all turns.

      format: int64

    - `list_cost: optional BetaMonetaryAmount or null`

      Cumulative list cost of the session across all turns, priced at public list rates. Absent until cost tracking is available for the session.

    - `output_tokens: optional number`

      Total output tokens generated across all turns.

      format: int64

    - `server_tool_use: optional BetaManagedAgentsServerToolUsage or null`

      Cumulative server-executed tool usage across all turns. Absent until server-tool tracking is available for the session.

      - `web_fetch_requests: optional number`

        Number of server-executed web fetch requests.

        format: int32

      - `web_search_requests: optional number`

        Number of server-executed web search requests.

        format: int32

  - `working_directory: string`

    Absolute path in the sandbox where the session's built-in tools start.

  - `execution_identity: optional BetaManagedAgentsBedrockExecutionIdentity or null`

    The IAM role that the session runs as, as an object: `{"type": "aws_role", "role_arn": "<role ARN>"}`. The role is set when the session is created and does not change. It is not the execution role of the sandbox that `environment_id` names. This field is null only for a session that was stored with no role, which no request can create.

    - `BetaManagedAgentsAWSRoleExecutionIdentity object`

      An AWS IAM role principal as returned in API responses.

      - `type: "aws_role"`

      - `role_arn: string`

        The IAM role's ARN.

### Example

```bash
curl https://bedrock.$AWS_REGION.amazonaws.com/anthropic/v1/sessions \
    -H 'Content-Type: application/json' \
    -H 'anthropic-version: 2026-10-21' \
    -H 'anthropic-beta: managed-agents-2026-04-01' \
    --aws-sigv4 "aws:amz:$AWS_REGION:bedrock" \
    --user "$AWS_ACCESS_KEY_ID:$AWS_SECRET_ACCESS_KEY" \
    -H "x-amz-security-token: $AWS_SESSION_TOKEN" \
    -d '{
          "agent": "agent_011CZkYpogX7uDKUyvBTophP",
          "environment_id": "arn:aws:bedrock-agentcore:us-east-1:111122223333:runtime/example-sandbox-a1b2c3d4e5",
          "execution_identity": {
            "role_arn": "arn:aws:iam::111122223333:role/ExampleRole",
            "type": "aws_role"
          },
          "initial_events": [
            {
              "content": [
                {
                  "text": "Summarize claim 2291.",
                  "type": "text"
                }
              ],
              "type": "user.message"
            }
          ],
          "resources": [
            {
              "mount_as": "read_write",
              "mount_path": "/mnt/outputs",
              "region": "us-east-1",
              "s3_uri": "s3://acme-agents/outputs/{session_id}/",
              "type": "s3_mount",
              "description": "The finished claim report",
              "is_output": true
            }
          ],
          "title": "Claim 2291"
        }'
```

#### Response (200)

```json
{
  "id": "sesn_011CZkZAtmR3yMPDzynEDxu7",
  "agent": {
    "id": "agent_011CZkYpogX7uDKUyvBTophP",
    "description": "A general-purpose starter agent.",
    "mcp_servers": [],
    "model": {
      "id": "us.anthropic.claude-sonnet-5-5",
      "effort": {
        "type": "low"
      },
      "inference_geo": "inference_geo",
      "speed": "standard"
    },
    "multiagent": null,
    "name": "My First Agent",
    "skills": [
      {
        "path": "/opt/company-skills",
        "type": "sandbox_path"
      }
    ],
    "system": "You are a general-purpose agent that can research, write code, run commands, and use connected tools to complete the user's task end to end.",
    "tools": [
      {
        "configs": [],
        "default_config": {
          "enabled": true,
          "permission_policy": {
            "type": "always_ask"
          }
        },
        "type": "agent_toolset_20260401"
      }
    ],
    "type": "agent",
    "version": 1
  },
  "archived_at": null,
  "budget": null,
  "created_at": "2026-03-15T10:00:00Z",
  "created_by": {
    "arn": "arn:aws:iam::111122223333:role/ExampleRole",
    "role_id": "AROAEXAMPLEID",
    "type": "role_actor"
  },
  "environment_id": "arn:aws:bedrock-agentcore:us-east-1:111122223333:runtime/example-sandbox-a1b2c3d4e5",
  "metadata": {
    "foo": "bar"
  },
  "outcome_evaluations": [],
  "resource_arn": null,
  "resources": [
    {
      "id": "sesrsc_011CZkZB2nPq8yVxKdE4wQ1b",
      "created_at": "2026-03-15T10:00:00Z",
      "description": "The finished claim report",
      "instructions": null,
      "is_output": true,
      "mount_as": "read_write",
      "mount_path": "/mnt/outputs",
      "region": "us-east-1",
      "s3_uri": "s3://acme-agents/outputs/sesn_011CZkZAtmR3yMPDzynEDxu7/",
      "type": "s3_mount",
      "updated_at": "2026-03-15T10:00:00Z"
    }
  ],
  "stats": {
    "active_seconds": 0,
    "duration_seconds": 0
  },
  "status": "idle",
  "title": "Claim 2291",
  "type": "session",
  "updated_at": "2026-03-15T10:00:00Z",
  "usage": {
    "active_seconds": 0,
    "cache_creation": {
      "ephemeral_1h_input_tokens": 0,
      "ephemeral_5m_input_tokens": 0
    },
    "cache_read_input_tokens": 0,
    "input_tokens": 0,
    "list_cost": {
      "amount": "2500",
      "currency": "USD"
    },
    "output_tokens": 0,
    "server_tool_use": {
      "web_fetch_requests": 0,
      "web_search_requests": 3
    }
  },
  "working_directory": "/mnt/workspace",
  "execution_identity": {
    "role_arn": "arn:aws:iam::111122223333:role/ExampleRole",
    "type": "aws_role"
  }
}
```

## List Sessions

**GET** `/anthropic/v1/sessions`

List Sessions

### Query parameters

- `agent_id: optional string`

  Filter sessions created with this agent ID.

- `agent_version: optional number`

  Filter by agent version. Only applies when `agent_id` is also set.

  format: int32

- `"created_at[gt]": optional string`

  Return sessions created after this time (exclusive).

  format: date-time

- `"created_at[gte]": optional string`

  Return sessions created at or after this time (inclusive).

  format: date-time

- `"created_at[lt]": optional string`

  Return sessions created before this time (exclusive).

  format: date-time

- `"created_at[lte]": optional string`

  Return sessions created at or before this time (inclusive).

  format: date-time

- `created_by_me: optional boolean`

  When true, returns only sessions that the caller created. Default: false.

- `include_archived: optional boolean`

  When true, includes archived sessions. Default: false (exclude archived).

- `limit: optional number`

  Maximum results per page. Default 100, maximum 100.

  format: int32, maximum: 100

- `memory_store_id: optional string`

  Filter sessions whose resources contain a `memory_store` with this memory store ID.

- `order: optional "asc" or "desc"`

  Sort direction for results, ordered by `created_at`. Defaults to `desc` (newest first).

  - `"asc"`

  - `"desc"`

- `page: optional string`

  Opaque pagination cursor from a previous response.

- `"statuses[]": optional array of "rescheduling" or "running" or "idle" or "terminated"`

  Filter by session status. Repeat the parameter to match any of multiple statuses.

  - `"rescheduling"`

    Transient error occurred, retrying automatically.

  - `"running"`

    Agent is actively executing.

  - `"idle"`

    Agent is waiting for input, including user messages or tool confirmations. Sessions start in idle.

  - `"terminated"`

    Session has ended, either due to an error or completion.

### Headers

- `"anthropic-version": optional string`

  The version of the Claude API you want to use.

  Read more about versioning and our version history [here](https://platform.claude.com/docs/en/api/versioning?sdk=http).

- `"anthropic-beta": optional array of AnthropicBeta`

  This endpoint is in beta: requests must send `managed-agents-2026-04-01` in this header.

  - `string`

  - `"computer-use-2024-10-22"`

  - `"computer-use-2025-01-24"`

  - `"output-128k-2025-02-19"`

  - `"mcp-client-2025-04-04"`

  - `"mcp-client-2025-11-20"`

  - `"dev-full-thinking-2025-05-14"`

  - `"interleaved-thinking-2025-05-14"`

  - `"code-execution-2025-05-22"`

  - `"context-1m-2025-08-07"`

  - `"context-management-2025-06-27"`

  - `"model-context-window-exceeded-2025-08-26"`

  - `"fast-mode-2026-02-01"`

  - `"output-300k-2026-03-24"`

  - `"user-profiles-2026-03-24"`

  - `"user-profiles-2026-08-18"`

  - `"user-profiles-2026-09-04"`

  - `"advisor-tool-2026-03-01"`

  - `"managed-agents-2026-04-01"`

  - `"dreaming-2026-04-21"`

  - `"thinking-token-count-2026-05-13"`

  - `"server-side-fallback-2026-06-01"`

  - `"server-side-fallback-2026-07-01"`

  - `"fallback-credit-2026-06-01"`

  - `"fallback-credit-2026-07-01"`

  - `"agent-memory-2026-07-22"`

  - `"mid-conversation-tool-changes-2026-07-01"`

  - `"compact-2026-01-12"`

  - `"computer-use-2025-11-24"`

  - `"mcp-tunnels-2026-06-22"`

  - `"structured-outputs-2025-11-13"`

  - `"task-budgets-2026-03-13"`

  - `"thinking-display-updates-2026-08-18"`

  - `"mid-conversation-output-config-2026-07-01"`

  - `"thinking-binding-controls-2026-08-01"`

  - `"mid-conversation-system-clear-at-2026-08-21"`

  - `"compact-2026-09-04"`

  - `"inline-tools-2026-09-15"`

  - `"mcp-client-2026-09-15"`

  - `"ce-plugins-2026-09-01"`

  - `"spend-limit-reads-2026-09-26"`

  - `"telemetry-destinations-2026-08-11"`

  - `"webhooks-2026-10-07"`

  - `"admin-user-sign-out-2026-10-08"`

  - `"message-threads-2026-08-12"`

  - `"analytics-usage-cost-2026-08-24"`

  - `"experimental-claude-tag-2026-10-21"`

  - `"admin-ip-allowlist-2026-10-22"`

  - `"ce-claude-code-managed-settings-2026-10-06"`

  - `"ce-connectors-2026-09-16"`

  - `"ce-project-tags-2026-10-09"`

  - `"efs-2026-10-01"`

  - `"google-managed-data-controls-2026-09-01"`

  - `"mcp-client-2026-11-21"`

  - `"platform-efs-attestation-2026-11-05"`

  - `"resumption-2026-10-08"`

  - `"thinking-display-titles-2026-12-01"`

  - `"user-profiles-billing-2026-10-01"`

### Returns

- `data: array of BetaManagedAgentsBedrockSessionListItem`

  List of sessions.

  - `type: "session"`

  - `id: string`

    Unique identifier of the session.

    maxLength: 64, pattern: ^sesn_(local_)?01[1-9A-HJ-NP-Za-km-z]{22,}$

  - `agent: BetaManagedAgentsBedrockSessionListItemAgent`

    The ID and the version of the agent that the session was created from. Retrieve the session to read its copy of the agent.

    - `id: string`

      Unique identifier of the agent.

    - `version: number`

      Version of the agent the session was created from.

      format: int32

  - `archived_at: string or null`

    When the session was archived. Null if not archived.

    format: date-time

  - `created_at: string`

    When the session was created.

    format: date-time

  - `created_by_me: boolean`

    True when the caller that made this list request created the session. Otherwise false.

  - `resource_arn: string or null`

    ARN of the session itself, not of an IAM role. It never changes. Null for a session that was created without one.

    maxLength: 512

  - `resources: array of BetaManagedAgentsBedrockSessionListItemResource`

    The session's memory store resources, each as its type tag and two IDs. A list shows no other kind of resource: a session whose resources are all of other kinds has an empty list here. Retrieve the session to read every resource in full.

    - `BetaManagedAgentsBedrockSessionListItemMemoryStoreResource object`

      A memory store attached to a `session`, as the list of sessions on Amazon Bedrock returns it: the type tag and the two IDs only. Retrieve the session to read the resource's other fields.

      - `type: "memory_store"`

      - `id: string`

        Unique identifier of the resource.

        pattern: ^sesrsc_(local_)?01[1-9A-HJ-NP-Za-km-z]{22}$

      - `memory_store_id: string`

        ID of the attached memory store (`memstore_...`).

  - `status: "rescheduling" or "running" or "idle" or "terminated"`

    Current status of the session.

    - `"rescheduling"`

      Transient error occurred, retrying automatically.

    - `"running"`

      Agent is actively executing.

    - `"idle"`

      Agent is waiting for input, including user messages or tool confirmations. Sessions start in idle.

    - `"terminated"`

      Session has ended, either due to an error or completion.

  - `title: string or null`

    Human-readable session title. Null until set.

  - `updated_at: string`

    When the session was last updated.

    format: date-time

  - `usage: BetaManagedAgentsBedrockSessionListItemUsage or null`

    Cumulative token usage for the session. A list returns only `input_tokens` and `output_tokens`.

    - `input_tokens: optional number`

      Total input tokens consumed across all turns.

      format: int64

    - `output_tokens: optional number`

      Total output tokens generated across all turns.

      format: int64

- `next_page: optional string or null`

  Opaque cursor for the next page. Null or omitted when there are no more results.

  pattern: ^page_[A-Za-z0-9_-]+$

- `prev_page: optional string or null`

  Opaque cursor for the previous page. Null or omitted on the first page. Pass as the `page` parameter to navigate backward.

  pattern: ^page_[A-Za-z0-9_-]+$

### Example

```bash
curl https://bedrock.$AWS_REGION.amazonaws.com/anthropic/v1/sessions \
    -H 'anthropic-version: 2026-10-21' \
    -H 'anthropic-beta: managed-agents-2026-04-01' \
    --aws-sigv4 "aws:amz:$AWS_REGION:bedrock" \
    --user "$AWS_ACCESS_KEY_ID:$AWS_SECRET_ACCESS_KEY" \
    -H "x-amz-security-token: $AWS_SESSION_TOKEN"
```

#### Response (200)

```json
{
  "data": [
    {
      "id": "sesn_011CZkZAtmR3yMPDzynEDxu7",
      "agent": {
        "id": "agent_011CZkYpogX7uDKUyvBTophP",
        "version": 1
      },
      "archived_at": null,
      "created_at": "2026-03-15T10:00:00Z",
      "created_by_me": true,
      "resource_arn": null,
      "resources": [
        {
          "id": "sesrsc_011CZkZB2nPq8yVxKdE4wQ1a",
          "memory_store_id": "memstore_01Wf3kQ8tZxB2mVr7HcJ4aNd",
          "type": "memory_store"
        }
      ],
      "status": "idle",
      "title": "Claim 2291",
      "type": "session",
      "updated_at": "2026-03-15T10:00:00Z",
      "usage": {
        "input_tokens": 0,
        "output_tokens": 0
      }
    }
  ],
  "next_page": "page_N",
  "prev_page": "page_N"
}
```

## Get Session

**GET** `/anthropic/v1/sessions/{session_id}`

Get Session

### Path parameters

- `session_id: string`

  Unique identifier of the session to retrieve.

### Headers

- `"anthropic-version": optional string`

  The version of the Claude API you want to use.

  Read more about versioning and our version history [here](https://platform.claude.com/docs/en/api/versioning?sdk=http).

- `"anthropic-beta": optional array of AnthropicBeta`

  This endpoint is in beta: requests must send `managed-agents-2026-04-01` in this header.

  - `string`

  - `"computer-use-2024-10-22"`

  - `"computer-use-2025-01-24"`

  - `"output-128k-2025-02-19"`

  - `"mcp-client-2025-04-04"`

  - `"mcp-client-2025-11-20"`

  - `"dev-full-thinking-2025-05-14"`

  - `"interleaved-thinking-2025-05-14"`

  - `"code-execution-2025-05-22"`

  - `"context-1m-2025-08-07"`

  - `"context-management-2025-06-27"`

  - `"model-context-window-exceeded-2025-08-26"`

  - `"fast-mode-2026-02-01"`

  - `"output-300k-2026-03-24"`

  - `"user-profiles-2026-03-24"`

  - `"user-profiles-2026-08-18"`

  - `"user-profiles-2026-09-04"`

  - `"advisor-tool-2026-03-01"`

  - `"managed-agents-2026-04-01"`

  - `"dreaming-2026-04-21"`

  - `"thinking-token-count-2026-05-13"`

  - `"server-side-fallback-2026-06-01"`

  - `"server-side-fallback-2026-07-01"`

  - `"fallback-credit-2026-06-01"`

  - `"fallback-credit-2026-07-01"`

  - `"agent-memory-2026-07-22"`

  - `"mid-conversation-tool-changes-2026-07-01"`

  - `"compact-2026-01-12"`

  - `"computer-use-2025-11-24"`

  - `"mcp-tunnels-2026-06-22"`

  - `"structured-outputs-2025-11-13"`

  - `"task-budgets-2026-03-13"`

  - `"thinking-display-updates-2026-08-18"`

  - `"mid-conversation-output-config-2026-07-01"`

  - `"thinking-binding-controls-2026-08-01"`

  - `"mid-conversation-system-clear-at-2026-08-21"`

  - `"compact-2026-09-04"`

  - `"inline-tools-2026-09-15"`

  - `"mcp-client-2026-09-15"`

  - `"ce-plugins-2026-09-01"`

  - `"spend-limit-reads-2026-09-26"`

  - `"telemetry-destinations-2026-08-11"`

  - `"webhooks-2026-10-07"`

  - `"admin-user-sign-out-2026-10-08"`

  - `"message-threads-2026-08-12"`

  - `"analytics-usage-cost-2026-08-24"`

  - `"experimental-claude-tag-2026-10-21"`

  - `"admin-ip-allowlist-2026-10-22"`

  - `"ce-claude-code-managed-settings-2026-10-06"`

  - `"ce-connectors-2026-09-16"`

  - `"ce-project-tags-2026-10-09"`

  - `"efs-2026-10-01"`

  - `"google-managed-data-controls-2026-09-01"`

  - `"mcp-client-2026-11-21"`

  - `"platform-efs-attestation-2026-11-05"`

  - `"resumption-2026-10-08"`

  - `"thinking-display-titles-2026-12-01"`

  - `"user-profiles-billing-2026-10-01"`

### Returns

- `BetaManagedAgentsBedrockSession object`

  A Managed Agents `session` on Amazon Bedrock.

  - `type: "session"`

  - `id: string`

    Unique identifier of the session.

    maxLength: 64, pattern: ^sesn_(local_)?01[1-9A-HJ-NP-Za-km-z]{22,}$

  - `agent: BetaManagedAgentsBedrockSessionAgent`

    The session's copy of its agent.

    - `type: "agent"`

    - `id: string`

      Unique identifier of the agent.

    - `description: string or null`

      Description of what the agent does. Null if unset.

    - `mcp_servers: array of BetaManagedAgentsGatewayMCPServer`

      MCP servers the agent connects to.

      - `BetaManagedAgentsAWSAgentCoreGatewayMCPServer object`

        MCP server connection through an Amazon Bedrock AgentCore gateway as returned in API responses.

        - `type: "aws_agentcore_gateway"`

        - `gateway_arn: string`

          ARN of the gateway.

        - `name: string`

          Unique name of this server, referenced by mcp_toolset configurations.

    - `model: BetaManagedAgentsModelConfig`

      Model the agent uses.

      - `id: BetaManagedAgentsModel`

        The model that will power your agent.

        See [models](https://docs.anthropic.com/en/docs/models-overview) for additional details and options.

        - `"claude-opus-5-6"`

          Powerful intelligence for coding, knowledge work, and long-running agents

        - `"claude-sonnet-5-6"`

          Efficient model for coding and agents

        - `"claude-fable-5-2"`

          Built for the most ambitious work in coding, enterprise workflows, and the sciences

        - `"claude-haiku-5-5"`

          Fastest model for high-volume, real-time tasks

        - `"claude-sonnet-5-5"`

          Efficient model for coding and agents

        - `"claude-opus-5-5"`

          Powerful intelligence for coding, knowledge work, and long-running agents

        - `"claude-fable-5-1"`

          Frontier intelligence for ambitious tasks across coding, scientific discovery, and enterprise workflows

        - `"claude-sonnet-5"`

          Efficient model for coding and agents

        - `"claude-fable-5"`

          Next generation of intelligence for the hardest knowledge work and coding problems

        - `"claude-opus-5"`

          Powerful intelligence for long-running agents and coding

        - `"claude-opus-4-8"`

          Powerful intelligence for long-running agents and coding

        - `"claude-opus-4-7"`

          Powerful intelligence for long-running agents and coding

        - `"claude-opus-4-6"`

          Powerful intelligence for long-running agents and coding

        - `"claude-sonnet-4-6"`

          Best combination of speed and intelligence

        - `"claude-haiku-4-5"`

        - `"claude-haiku-4-5-20251001"`

        - `"claude-opus-4-5"`

          **Deprecated**: Will reach end-of-life on January 22, 2027. Please migrate to claude-opus-5-5. Visit https://docs.anthropic.com/en/docs/resources/model-deprecations for more information.

          Powerful intelligence for long-running agents and coding

        - `"claude-opus-4-5-20251101"`

          **Deprecated**: Will reach end-of-life on January 22, 2027. Please migrate to claude-opus-5-5. Visit https://docs.anthropic.com/en/docs/resources/model-deprecations for more information.

          Powerful intelligence for long-running agents and coding

        - `string`

      - `effort: optional BetaManagedAgentsEffortLow or BetaManagedAgentsEffortMedium or BetaManagedAgentsEffortHigh or 2 more`

        How hard Claude works on each inference call. One of `low`, `medium`, `high`, `xhigh`, `max`. Always present; resolved to the per-model default at save time when not supplied.

        - `BetaManagedAgentsEffortLow object`

          Low effort. Favors latency over reasoning depth.

          - `type: "low"`

        - `BetaManagedAgentsEffortMedium object`

          Medium effort. Balances latency and reasoning depth.

          - `type: "medium"`

        - `BetaManagedAgentsEffortHigh object`

          High effort. Favors reasoning depth.

          - `type: "high"`

        - `BetaManagedAgentsEffortXHigh object`

          Extra-high effort. Not all models accept this level.

          - `type: "xhigh"`

        - `BetaManagedAgentsEffortMax object`

          Maximum effort. Favors reasoning depth over latency.

          - `type: "max"`

      - `inference_geo: optional string`

        Geographic region for model inference. When unset, requests fall through to the workspace's default_inference_geo.

      - `speed: optional "standard" or "fast"`

        Inference speed mode. `fast` provides significantly faster output token generation at premium pricing. Defaults to `standard`. Not all models support `fast`; invalid combinations are rejected at create time.

        - `"standard"`

        - `"fast"`

    - `multiagent: BetaManagedAgentsBedrockSessionMultiagent or null`

      Resolved multiagent orchestration configuration. Null when the agent is single-threaded.

      - `BetaManagedAgentsBedrockSessionMultiagentCoordinator object`

        Resolved coordinator topology with full agent definitions for each roster member.

        - `type: "coordinator"`

        - `agents: array of BetaManagedAgentsBedrockSessionRosterEntry`

          Full `agent` definitions the coordinator may spawn as session threads.

          - `BetaManagedAgentsBedrockSessionThreadAgent object`

            Resolved `agent` definition for a single `session_thread` on Amazon Bedrock. Snapshot of the agent at thread creation time. The multiagent roster is not repeated here; read it from the session's `agent`.

            - `type: "agent"`

            - `id: string`

              Unique identifier of the agent.

            - `description: string or null`

              Description of what the agent does. Null if unset.

            - `mcp_servers: array of BetaManagedAgentsGatewayMCPServer`

              MCP servers the agent connects to.

              - `BetaManagedAgentsAWSAgentCoreGatewayMCPServer object`

                MCP server connection through an Amazon Bedrock AgentCore gateway as returned in API responses.

            - `model: BetaManagedAgentsModelConfig`

              Model the agent uses.

            - `name: string`

              Human-readable name of the agent.

            - `skills: array of BetaManagedAgentsSandboxSkill`

              Folders of skills available to the agent, with `{session_id}` filled in.

              - `BetaManagedAgentsSandboxPathSkill object`

                A folder in the session's sandbox that contains skills, as returned in API responses.

                - `type: "sandbox_path"`

                - `path: string`

                  Absolute path of the folder.

              - `BetaManagedAgentsS3MountSkill object`

                An S3 folder that contains skills, as returned in API responses.

                - `type: "s3_mount"`

                - `mount_path: string`

                  Where the folder is mounted in the sandbox.

                - `region: string`

                  AWS Region of the bucket.

                - `s3_uri: string`

                  The S3 folder, with exactly one trailing `/`. `{session_id}` is returned as written.

            - `system: string or null`

              System prompt. Null if unset.

            - `tools: array of BetaManagedAgentsBedrockAgentTool`

              Tool configurations available to the agent.

              - `BetaManagedAgentsAgentToolset20260401 object`

                - `type: "agent_toolset_20260401"`

                - `configs: array of BetaManagedAgentsAgentToolConfig`

                  - `BetaManagedAgentsBashToolConfig object`

                    Configuration for the bash tool.

                    - `type: "bash"`

                    - `enabled: boolean`

                    - `name: "bash"`

                    - `permission_policy: BetaManagedAgentsAlwaysAllowPolicy or BetaManagedAgentsAlwaysAskPolicy or BetaManagedAgentsAutoPolicy`

                      Permission policy for tool execution.

                      - `BetaManagedAgentsAlwaysAllowPolicy object`

                        Tool calls are automatically approved without user confirmation.

                        - `type: "always_allow"`

                      - `BetaManagedAgentsAlwaysAskPolicy object`

                        Tool calls require user confirmation before execution.

                        - `type: "always_ask"`

                      - `BetaManagedAgentsAutoPolicy object`

                        The server decides each tool call individually: it judges, from the tool, its input, and the session content so far, whether the call is safe to execute or high-risk, and evaluates it to allow when judged safe and to deny when judged high-risk. A call the server cannot reach a judgement on evaluates to ask, or for some causes to deny, for example when the organization is out of credits or has reached a spend limit.

                        - `type: "auto"`

                  - `BetaManagedAgentsEditToolConfig object`

                    Configuration for the edit tool.

                    - `type: "edit"`

                    - `enabled: boolean`

                    - `name: "edit"`

                    - `permission_policy: BetaManagedAgentsAlwaysAllowPolicy or BetaManagedAgentsAlwaysAskPolicy or BetaManagedAgentsAutoPolicy`

                      Permission policy for tool execution.

                      - `BetaManagedAgentsAlwaysAllowPolicy object`

                        Tool calls are automatically approved without user confirmation.

                      - `BetaManagedAgentsAlwaysAskPolicy object`

                        Tool calls require user confirmation before execution.

                      - `BetaManagedAgentsAutoPolicy object`

                        The server decides each tool call individually: it judges, from the tool, its input, and the session content so far, whether the call is safe to execute or high-risk, and evaluates it to allow when judged safe and to deny when judged high-risk. A call the server cannot reach a judgement on evaluates to ask, or for some causes to deny, for example when the organization is out of credits or has reached a spend limit.

                  - `BetaManagedAgentsReadToolConfig object`

                    Configuration for the read tool.

                    - `type: "read"`

                    - `enabled: boolean`

                    - `name: "read"`

                    - `permission_policy: BetaManagedAgentsAlwaysAllowPolicy or BetaManagedAgentsAlwaysAskPolicy or BetaManagedAgentsAutoPolicy`

                      Permission policy for tool execution.

                      - `BetaManagedAgentsAlwaysAllowPolicy object`

                        Tool calls are automatically approved without user confirmation.

                      - `BetaManagedAgentsAlwaysAskPolicy object`

                        Tool calls require user confirmation before execution.

                      - `BetaManagedAgentsAutoPolicy object`

                        The server decides each tool call individually: it judges, from the tool, its input, and the session content so far, whether the call is safe to execute or high-risk, and evaluates it to allow when judged safe and to deny when judged high-risk. A call the server cannot reach a judgement on evaluates to ask, or for some causes to deny, for example when the organization is out of credits or has reached a spend limit.

                  - `BetaManagedAgentsWriteToolConfig object`

                    Configuration for the write tool.

                    - `type: "write"`

                    - `enabled: boolean`

                    - `name: "write"`

                    - `permission_policy: BetaManagedAgentsAlwaysAllowPolicy or BetaManagedAgentsAlwaysAskPolicy or BetaManagedAgentsAutoPolicy`

                      Permission policy for tool execution.

                      - `BetaManagedAgentsAlwaysAllowPolicy object`

                        Tool calls are automatically approved without user confirmation.

                      - `BetaManagedAgentsAlwaysAskPolicy object`

                        Tool calls require user confirmation before execution.

                      - `BetaManagedAgentsAutoPolicy object`

                        The server decides each tool call individually: it judges, from the tool, its input, and the session content so far, whether the call is safe to execute or high-risk, and evaluates it to allow when judged safe and to deny when judged high-risk. A call the server cannot reach a judgement on evaluates to ask, or for some causes to deny, for example when the organization is out of credits or has reached a spend limit.

                  - `BetaManagedAgentsGlobToolConfig object`

                    Configuration for the glob tool.

                    - `type: "glob"`

                    - `enabled: boolean`

                    - `name: "glob"`

                    - `permission_policy: BetaManagedAgentsAlwaysAllowPolicy or BetaManagedAgentsAlwaysAskPolicy or BetaManagedAgentsAutoPolicy`

                      Permission policy for tool execution.

                      - `BetaManagedAgentsAlwaysAllowPolicy object`

                        Tool calls are automatically approved without user confirmation.

                      - `BetaManagedAgentsAlwaysAskPolicy object`

                        Tool calls require user confirmation before execution.

                      - `BetaManagedAgentsAutoPolicy object`

                        The server decides each tool call individually: it judges, from the tool, its input, and the session content so far, whether the call is safe to execute or high-risk, and evaluates it to allow when judged safe and to deny when judged high-risk. A call the server cannot reach a judgement on evaluates to ask, or for some causes to deny, for example when the organization is out of credits or has reached a spend limit.

                  - `BetaManagedAgentsGrepToolConfig object`

                    Configuration for the grep tool.

                    - `type: "grep"`

                    - `enabled: boolean`

                    - `name: "grep"`

                    - `permission_policy: BetaManagedAgentsAlwaysAllowPolicy or BetaManagedAgentsAlwaysAskPolicy or BetaManagedAgentsAutoPolicy`

                      Permission policy for tool execution.

                      - `BetaManagedAgentsAlwaysAllowPolicy object`

                        Tool calls are automatically approved without user confirmation.

                      - `BetaManagedAgentsAlwaysAskPolicy object`

                        Tool calls require user confirmation before execution.

                      - `BetaManagedAgentsAutoPolicy object`

                        The server decides each tool call individually: it judges, from the tool, its input, and the session content so far, whether the call is safe to execute or high-risk, and evaluates it to allow when judged safe and to deny when judged high-risk. A call the server cannot reach a judgement on evaluates to ask, or for some causes to deny, for example when the organization is out of credits or has reached a spend limit.

                  - `BetaManagedAgentsWebFetchToolConfig object`

                    Configuration for the web_fetch tool.

                    - `type: "web_fetch"`

                    - `enabled: boolean`

                    - `name: "web_fetch"`

                    - `permission_policy: BetaManagedAgentsAlwaysAllowPolicy or BetaManagedAgentsAlwaysAskPolicy or BetaManagedAgentsAutoPolicy`

                      Permission policy for tool execution.

                      - `BetaManagedAgentsAlwaysAllowPolicy object`

                        Tool calls are automatically approved without user confirmation.

                      - `BetaManagedAgentsAlwaysAskPolicy object`

                        Tool calls require user confirmation before execution.

                      - `BetaManagedAgentsAutoPolicy object`

                        The server decides each tool call individually: it judges, from the tool, its input, and the session content so far, whether the call is safe to execute or high-risk, and evaluates it to allow when judged safe and to deny when judged high-risk. A call the server cannot reach a judgement on evaluates to ask, or for some causes to deny, for example when the organization is out of credits or has reached a spend limit.

                    - `url_sources: BetaManagedAgentsWebFetchURLSources or null`

                      Which sources contribute URLs the tool may fetch, always in the object form. Null when not set, which allows every source.

                      - `client_tool_results: BetaManagedAgentsWebFetchURLSourceToolFilter or null`

                        Which custom tools' results contribute URLs that may be fetched. Null when not set, which allows every custom tool's results.

                        - `BetaManagedAgentsWebFetchURLSourceAll object`

                          Every URL from this source may be fetched. This is the default.

                          - `type: "all"`

                        - `BetaManagedAgentsWebFetchURLSourceNone object`

                          This source contributes no URLs that may be fetched.

                          - `type: "none"`

                        - `BetaManagedAgentsWebFetchURLSourceOnly object`

                          Only the named tools' results contribute URLs that may be fetched.

                          - `type: "only"`

                          - `tools: array of BetaManagedAgentsWebFetchURLSourceToolReference`

                            The tools whose results contribute. Between 1 and 128 entries, each with a different name. An empty list is rejected; use "none" to allow no tool's results.

                            - `type: "tool_reference"`

                              Must be "tool_reference".

                            - `name: string`

                              Name of the tool. Compared exactly, so upper and lower case letters are different.

                              minLength: 1, maxLength: 128

                        - `BetaManagedAgentsWebFetchURLSourceExcept object`

                          Every tool's results contribute URLs that may be fetched, except the named tools' results.

                          - `type: "except"`

                          - `tools: array of BetaManagedAgentsWebFetchURLSourceToolReference`

                            The tools whose results do not contribute. Between 1 and 128 entries, each with a different name. An empty list is rejected; use "all" to leave out no tool's results.

                            - `type: "tool_reference"`

                              Must be "tool_reference".

                            - `name: string`

                              Name of the tool. Compared exactly, so upper and lower case letters are different.

                              minLength: 1, maxLength: 128

                      - `server_tool_results: BetaManagedAgentsWebFetchURLSourceToolFilter or null`

                        Which of the web_search and web_fetch tools' results contribute URLs that may be fetched. Null when not set, which allows both.

                      - `user_input: BetaManagedAgentsWebFetchURLSourceUserInput or null`

                        Whether URLs in the text of user messages may be fetched. Null when not set, which allows them.

                        - `BetaManagedAgentsWebFetchURLSourceAll object`

                          Every URL from this source may be fetched. This is the default.

                        - `BetaManagedAgentsWebFetchURLSourceNone object`

                          This source contributes no URLs that may be fetched.

                    - `allowed_domains: optional array of string`

                    - `blocked_domains: optional array of string`

                    - `max_content_tokens: optional number or null`

                      format: int32

                  - `BetaManagedAgentsWebSearchToolConfig object`

                    Configuration for the web_search tool.

                    - `type: "web_search"`

                    - `enabled: boolean`

                    - `name: "web_search"`

                    - `permission_policy: BetaManagedAgentsAlwaysAllowPolicy or BetaManagedAgentsAlwaysAskPolicy or BetaManagedAgentsAutoPolicy`

                      Permission policy for tool execution.

                      - `BetaManagedAgentsAlwaysAllowPolicy object`

                        Tool calls are automatically approved without user confirmation.

                      - `BetaManagedAgentsAlwaysAskPolicy object`

                        Tool calls require user confirmation before execution.

                      - `BetaManagedAgentsAutoPolicy object`

                        The server decides each tool call individually: it judges, from the tool, its input, and the session content so far, whether the call is safe to execute or high-risk, and evaluates it to allow when judged safe and to deny when judged high-risk. A call the server cannot reach a judgement on evaluates to ask, or for some causes to deny, for example when the organization is out of credits or has reached a spend limit.

                    - `allowed_domains: optional array of string`

                    - `blocked_domains: optional array of string`

                    - `user_location: optional BetaManagedAgentsUserLocation or null`

                      Approximate user location for search result localization.

                      - `type: "approximate"`

                        Location precision. Only "approximate" is supported.

                      - `city: optional string or null`

                        City name.

                        minLength: 1, maxLength: 255

                      - `country: optional string or null`

                        Two-letter ISO 3166-1 country code, uppercase.

                        pattern: ^[A-Z]{2}$

                      - `region: optional string or null`

                        Region or state name.

                        minLength: 1, maxLength: 255

                      - `timezone: optional string or null`

                        IANA timezone identifier, e.g. "America/Los_Angeles".

                        minLength: 1, maxLength: 255

                - `default_config: BetaManagedAgentsAgentToolsetDefaultConfig`

                  Resolved default configuration for agent tools.

                  - `enabled: boolean`

                  - `permission_policy: BetaManagedAgentsAlwaysAllowPolicy or BetaManagedAgentsAlwaysAskPolicy or BetaManagedAgentsAutoPolicy`

                    Permission policy for tool execution.

                    - `BetaManagedAgentsAlwaysAllowPolicy object`

                      Tool calls are automatically approved without user confirmation.

                    - `BetaManagedAgentsAlwaysAskPolicy object`

                      Tool calls require user confirmation before execution.

                    - `BetaManagedAgentsAutoPolicy object`

                      The server decides each tool call individually: it judges, from the tool, its input, and the session content so far, whether the call is safe to execute or high-risk, and evaluates it to allow when judged safe and to deny when judged high-risk. A call the server cannot reach a judgement on evaluates to ask, or for some causes to deny, for example when the organization is out of credits or has reached a spend limit.

              - `BetaManagedAgentsMCPToolset object`

                - `type: "mcp_toolset"`

                - `configs: array of BetaManagedAgentsMCPToolConfig`

                  - `enabled: boolean`

                  - `name: string`

                  - `permission_policy: BetaManagedAgentsAlwaysAllowPolicy or BetaManagedAgentsAlwaysAskPolicy or BetaManagedAgentsAutoPolicy`

                    Permission policy for tool execution.

                    - `BetaManagedAgentsAlwaysAllowPolicy object`

                      Tool calls are automatically approved without user confirmation.

                    - `BetaManagedAgentsAlwaysAskPolicy object`

                      Tool calls require user confirmation before execution.

                    - `BetaManagedAgentsAutoPolicy object`

                      The server decides each tool call individually: it judges, from the tool, its input, and the session content so far, whether the call is safe to execute or high-risk, and evaluates it to allow when judged safe and to deny when judged high-risk. A call the server cannot reach a judgement on evaluates to ask, or for some causes to deny, for example when the organization is out of credits or has reached a spend limit.

                - `default_config: BetaManagedAgentsMCPToolsetDefaultConfig`

                  Resolved default configuration for all tools from an MCP server.

                  - `enabled: boolean`

                  - `permission_policy: BetaManagedAgentsAlwaysAllowPolicy or BetaManagedAgentsAlwaysAskPolicy or BetaManagedAgentsAutoPolicy`

                    Permission policy for tool execution.

                    - `BetaManagedAgentsAlwaysAllowPolicy object`

                      Tool calls are automatically approved without user confirmation.

                    - `BetaManagedAgentsAlwaysAskPolicy object`

                      Tool calls require user confirmation before execution.

                    - `BetaManagedAgentsAutoPolicy object`

                      The server decides each tool call individually: it judges, from the tool, its input, and the session content so far, whether the call is safe to execute or high-risk, and evaluates it to allow when judged safe and to deny when judged high-risk. A call the server cannot reach a judgement on evaluates to ask, or for some causes to deny, for example when the organization is out of credits or has reached a spend limit.

                - `mcp_server_name: string`

              - `BetaManagedAgentsCustomTool object`

                A custom tool as returned in API responses.

                - `type: "custom"`

                - `description: string`

                - `input_schema: BetaManagedAgentsCustomToolInputSchema`

                  JSON Schema for custom tool input parameters.

                  - `type: "object"`

                  - `properties: optional map[unknown] or null`

                  - `required: optional array of string or null`

                - `name: string`

                - `permission_policy: optional BetaManagedAgentsAlwaysAllowPolicy or BetaManagedAgentsAlwaysAskPolicy or BetaManagedAgentsAutoPolicy`

                  Permission policy for this tool. Can be absent when none was set, which means always_allow.

                  - `BetaManagedAgentsAlwaysAllowPolicy object`

                    Tool calls are automatically approved without user confirmation.

                  - `BetaManagedAgentsAlwaysAskPolicy object`

                    Tool calls require user confirmation before execution.

                  - `BetaManagedAgentsAutoPolicy object`

                    The server decides each tool call individually: it judges, from the tool, its input, and the session content so far, whether the call is safe to execute or high-risk, and evaluates it to allow when judged safe and to deny when judged high-risk. A call the server cannot reach a judgement on evaluates to ask, or for some causes to deny, for example when the organization is out of credits or has reached a spend limit.

              - `BetaManagedAgentsMemoryToolset20261030 object`

                The memory toolset of an agent, with every default filled in.

                - `type: "memory_toolset_20261030"`

                - `configs: array of BetaManagedAgentsMemoryToolConfig`

                  The entries the request sent, in its order. Empty if it sent none.

                  - `type: BetaManagedAgentsMemoryToolName`

                    The same value as `name`.

                    - `"memory_list"`

                    - `"memory_read"`

                    - `"memory_search"`

                    - `"memory_write"`

                    - `"memory_str_replace"`

                    - `"memory_append"`

                    - `"memory_delete"`

                  - `enabled: boolean`

                  - `name: BetaManagedAgentsMemoryToolName`

                    Memory tool identifier. `memory_list`, `memory_read` and `memory_search` read. `memory_write`, `memory_str_replace`, `memory_append` and `memory_delete` write.

                  - `permission_policy: BetaManagedAgentsAlwaysAllowPolicy or BetaManagedAgentsAlwaysAskPolicy or BetaManagedAgentsAutoPolicy`

                    Permission policy for tool execution.

                    - `BetaManagedAgentsAlwaysAllowPolicy object`

                      Tool calls are automatically approved without user confirmation.

                    - `BetaManagedAgentsAlwaysAskPolicy object`

                      Tool calls require user confirmation before execution.

                    - `BetaManagedAgentsAutoPolicy object`

                      The server decides each tool call individually: it judges, from the tool, its input, and the session content so far, whether the call is safe to execute or high-risk, and evaluates it to allow when judged safe and to deny when judged high-risk. A call the server cannot reach a judgement on evaluates to ask, or for some causes to deny, for example when the organization is out of credits or has reached a spend limit.

                - `default_config: BetaManagedAgentsAgentToolsetDefaultConfig`

                  Resolved default configuration for agent tools.

            - `version: number`

              Version of the agent the snapshot was taken from.

              format: int32

    - `name: string`

      Human-readable name of the agent.

    - `skills: array of BetaManagedAgentsSandboxSkill`

      Folders of skills available to the agent, with `{session_id}` filled in.

      - `BetaManagedAgentsSandboxPathSkill object`

        A folder in the session's sandbox that contains skills, as returned in API responses.

      - `BetaManagedAgentsS3MountSkill object`

        An S3 folder that contains skills, as returned in API responses.

    - `system: string or null`

      System prompt. Null if unset.

    - `tools: array of BetaManagedAgentsBedrockAgentTool`

      Tool configurations available to the agent.

      - `BetaManagedAgentsAgentToolset20260401 object`

      - `BetaManagedAgentsMCPToolset object`

      - `BetaManagedAgentsCustomTool object`

        A custom tool as returned in API responses.

      - `BetaManagedAgentsMemoryToolset20261030 object`

        The memory toolset of an agent, with every default filled in.

    - `version: number`

      Version of the agent the session was created from.

      format: int32

  - `archived_at: string or null`

    When the session was archived. Null if not archived.

    format: date-time

  - `budget: BetaManagedAgentsBudgetLimit or null`

    The session's enforced spend ceiling, or null when no budget is set. The field can also be absent: read that as no budget.

    - `type: "limit"`

    - `max_list_cost: BetaMonetaryAmount`

      Maximum list cost the session may accrue. List price is used regardless of any negotiated discount, so the cap fires at or before the actual charge.

      - `amount: string`

        Amount in minor units of the currency, as an integer decimal string with no leading zeros: "2500" is $25.00 and "50" is fifty cents. A string rather than a number so no float rounding is ever applied.

        maxLength: 19, pattern: ^(0|[1-9]\d*)$

      - `currency: BetaCurrency`

        Uppercase ISO-4217 currency code. `USD` is the only currency currently supported; the accepted set is closed and grows only when a new currency is priced.

  - `created_at: string`

    When the session was created.

    format: date-time

  - `created_by: BetaManagedAgentsCallerIdentity or null`

    The caller that created the session. Null when no creator was recorded.

    - `BetaManagedAgentsPersonActor object`

      A person who signed in through an identity provider.

      - `type: "person_actor"`

      - `issuer: string`

        The person's identity provider.

        maxLength: 512

      - `subject: string`

        The person's subject at that identity provider.

        maxLength: 1024

    - `BetaManagedAgentsRoleActor object`

      An IAM role.

      - `type: "role_actor"`

      - `arn: string`

        The IAM role's ARN.

        maxLength: 768

      - `role_id: string`

        The IAM role's unique ID.

        maxLength: 128

    - `BetaManagedAgentsIAMUserActor object`

      An IAM user.

      - `type: "iam_user_actor"`

      - `arn: string`

        The IAM user's ARN at the time of the request. Renaming the user changes its ARN and not its ID.

        maxLength: 768

      - `iam_user_id: string`

        The IAM user's unique ID.

        maxLength: 128

    - `BetaManagedAgentsRootUserActor object`

      The root user of an AWS account.

      - `type: "root_user_actor"`

      - `arn: string`

        The root user's ARN.

        maxLength: 768

  - `environment_id: string`

    ARN of the sandbox where the session's built-in tools run.

  - `metadata: map[string]`

    Arbitrary key-value metadata.

  - `outcome_evaluations: array of BetaManagedAgentsOutcomeEvaluationResource`

    Per-outcome evaluation state. Amazon Bedrock does not support outcomes, so the list is empty unless the session already holds one.

    - `type: "outcome_evaluation"`

    - `completed_at: string or null`

      When the outcome reached a terminal result. Null while `pending`/`running`/`evaluating`.

      format: date-time

    - `description: string`

      What the agent should produce.

    - `explanation: string or null`

      Grader's verdict text from the most recent evaluation. For `satisfied`, explains why criteria are met; for `needs_revision` (intermediate), what's missing; for `failed`, why unrecoverable.

    - `iteration: number`

      0-indexed revision cycle the outcome is currently on.

      format: int32

    - `outcome_id: string`

      Server-generated outc_ ID for this outcome.

    - `result: string`

      Current evaluation state. `pending` before the agent begins work; `running` while producing or revising; `evaluating` while the grader scores; `satisfied`/`max_iterations_reached`/`failed`/`interrupted` are terminal.

  - `resource_arn: string or null`

    ARN of the session itself, not of an IAM role. It never changes. Null for a session that was created without one.

    maxLength: 512

  - `resources: array of BetaManagedAgentsBedrockSessionResource`

    Resources of the session's sandbox. They cannot be changed after the session is created.

    - `BetaManagedAgentsBedrockMemoryStoreResource object`

      A memory store attached to an agent session on Amazon Bedrock. `name` and `description` are copied from the memory store when the session is created.

      - `type: "memory_store"`

      - `id: string`

        Unique identifier of the resource.

        pattern: ^sesrsc_(local_)?01[1-9A-HJ-NP-Za-km-z]{22}$

      - `access: "read_write" or "read_only"`

        Access mode for the store. `read_write` if the request didn't set it.

        - `"read_write"`

        - `"read_only"`

      - `created_at: string`

        When the resource was created.

        format: date-time

      - `description: string`

        Description of the memory store when the session was created. Empty string when the store has none.

      - `instructions: string or null`

        Per-attachment guidance for the agent on how to use this store. Null if unset.

      - `memory_store_id: string`

        ID of the attached memory store (`memstore_...`).

      - `name: string`

        Display name of the memory store when the session was created.

      - `updated_at: string`

        When the resource was last updated.

        format: date-time

    - `BetaManagedAgentsS3MountResource object`

      An S3 folder mounted into the session's sandbox.

      - `type: "s3_mount"`

      - `id: string`

        Unique identifier of the resource.

        pattern: ^sesrsc_(local_)?01[1-9A-HJ-NP-Za-km-z]{22}$

      - `created_at: string`

        When the resource was created.

        format: date-time

      - `description: string or null`

        What the folder holds. Null if unset.

      - `instructions: string or null`

        How the agent should use the folder. Null if unset.

      - `is_output: boolean`

        Whether the agent writes finished work here.

      - `mount_as: "read_write" or "read_only"`

        The mode the folder is mounted in each time the sandbox starts, as set when the session was created. It does not report the folder's current mode.

        - `"read_write"`

        - `"read_only"`

      - `mount_path: string`

        Where the folder is mounted in the sandbox.

      - `region: string`

        AWS Region of the bucket.

      - `s3_uri: string`

        The S3 folder, with `{session_id}` filled in and exactly one trailing `/`.

      - `updated_at: string`

        When the resource was last updated.

        format: date-time

    - `BetaManagedAgentsS3ObjectResource object`

      One S3 object copied into the session's sandbox.

      - `type: "s3_object"`

      - `id: string`

        Unique identifier of the resource.

        pattern: ^sesrsc_(local_)?01[1-9A-HJ-NP-Za-km-z]{22}$

      - `created_at: string`

        When the resource was created.

        format: date-time

      - `description: string or null`

        What the file holds. Null if unset.

      - `instructions: string or null`

        How the agent should use the file. Null if unset.

      - `mount_path: string`

        Full path of the copied file in the sandbox.

      - `region: string`

        AWS Region of the bucket.

      - `s3_uri: string`

        The S3 object, with `{session_id}` filled in.

      - `updated_at: string`

        When the resource was last updated.

        format: date-time

    - `BetaManagedAgentsSandboxPathResource object`

      A folder or file that the session's sandbox already holds.

      - `type: "sandbox_path"`

      - `id: string`

        Unique identifier of the resource.

        pattern: ^sesrsc_(local_)?01[1-9A-HJ-NP-Za-km-z]{22}$

      - `created_at: string`

        When the resource was created.

        format: date-time

      - `description: string or null`

        What the path holds. Null if unset.

      - `instructions: string or null`

        How the agent should use the path. Null if unset.

      - `is_output: boolean`

        Whether the agent writes finished work here.

      - `path: string`

        Absolute path of the folder or file.

      - `updated_at: string`

        When the resource was last updated.

        format: date-time

  - `stats: BetaManagedAgentsSessionStats`

    Timing statistics for the session.

    - `active_seconds: optional number`

      Cumulative time in seconds the session spent in `running` status. Excludes idle time.

      format: double

    - `duration_seconds: optional number`

      Elapsed time since session creation in seconds. For terminated sessions, frozen at the final update.

      format: double

  - `status: "rescheduling" or "running" or "idle" or "terminated"`

    Current status of the session.

    - `"rescheduling"`

      Transient error occurred, retrying automatically.

    - `"running"`

      Agent is actively executing.

    - `"idle"`

      Agent is waiting for input, including user messages or tool confirmations. Sessions start in idle.

    - `"terminated"`

      Session has ended, either due to an error or completion.

  - `title: string or null`

    Human-readable session title. Null until set.

  - `updated_at: string`

    When the session was last updated.

    format: date-time

  - `usage: BetaManagedAgentsSessionUsage`

    Cumulative token usage for the session.

    - `active_seconds: optional number`

      Cumulative time in seconds during which the session had at least one thread in running status. Overlapping activity from concurrent threads is counted once, unlike `stats.active_seconds`, which sums each thread's own active time. This is the duration the session's runtime cost is priced on.

      format: double

    - `cache_creation: optional BetaManagedAgentsCacheCreationUsage`

      Tokens used to create prompt cache entries, broken down by cache TTL.

      - `ephemeral_1h_input_tokens: optional number`

        Tokens used to create 1-hour ephemeral cache entries.

        format: int64

      - `ephemeral_5m_input_tokens: optional number`

        Tokens used to create 5-minute ephemeral cache entries.

        format: int64

    - `cache_read_input_tokens: optional number`

      Total tokens read from prompt cache.

      format: int64

    - `input_tokens: optional number`

      Total input tokens consumed across all turns.

      format: int64

    - `list_cost: optional BetaMonetaryAmount or null`

      Cumulative list cost of the session across all turns, priced at public list rates. Absent until cost tracking is available for the session.

    - `output_tokens: optional number`

      Total output tokens generated across all turns.

      format: int64

    - `server_tool_use: optional BetaManagedAgentsServerToolUsage or null`

      Cumulative server-executed tool usage across all turns. Absent until server-tool tracking is available for the session.

      - `web_fetch_requests: optional number`

        Number of server-executed web fetch requests.

        format: int32

      - `web_search_requests: optional number`

        Number of server-executed web search requests.

        format: int32

  - `working_directory: string`

    Absolute path in the sandbox where the session's built-in tools start.

  - `execution_identity: optional BetaManagedAgentsBedrockExecutionIdentity or null`

    The IAM role that the session runs as, as an object: `{"type": "aws_role", "role_arn": "<role ARN>"}`. The role is set when the session is created and does not change. It is not the execution role of the sandbox that `environment_id` names. This field is null only for a session that was stored with no role, which no request can create.

    - `BetaManagedAgentsAWSRoleExecutionIdentity object`

      An AWS IAM role principal as returned in API responses.

      - `type: "aws_role"`

      - `role_arn: string`

        The IAM role's ARN.

### Example

```bash
curl https://bedrock.$AWS_REGION.amazonaws.com/anthropic/v1/sessions/$SESSION_ID \
    -H 'anthropic-version: 2026-10-21' \
    -H 'anthropic-beta: managed-agents-2026-04-01' \
    --aws-sigv4 "aws:amz:$AWS_REGION:bedrock" \
    --user "$AWS_ACCESS_KEY_ID:$AWS_SECRET_ACCESS_KEY" \
    -H "x-amz-security-token: $AWS_SESSION_TOKEN"
```

#### Response (200)

```json
{
  "id": "sesn_011CZkZAtmR3yMPDzynEDxu7",
  "agent": {
    "id": "agent_011CZkYpogX7uDKUyvBTophP",
    "description": "A general-purpose starter agent.",
    "mcp_servers": [],
    "model": {
      "id": "us.anthropic.claude-sonnet-5-5",
      "effort": {
        "type": "low"
      },
      "inference_geo": "inference_geo",
      "speed": "standard"
    },
    "multiagent": null,
    "name": "My First Agent",
    "skills": [
      {
        "path": "/opt/company-skills",
        "type": "sandbox_path"
      }
    ],
    "system": "You are a general-purpose agent that can research, write code, run commands, and use connected tools to complete the user's task end to end.",
    "tools": [
      {
        "configs": [],
        "default_config": {
          "enabled": true,
          "permission_policy": {
            "type": "always_ask"
          }
        },
        "type": "agent_toolset_20260401"
      }
    ],
    "type": "agent",
    "version": 1
  },
  "archived_at": null,
  "budget": null,
  "created_at": "2026-03-15T10:00:00Z",
  "created_by": {
    "arn": "arn:aws:iam::111122223333:role/ExampleRole",
    "role_id": "AROAEXAMPLEID",
    "type": "role_actor"
  },
  "environment_id": "arn:aws:bedrock-agentcore:us-east-1:111122223333:runtime/example-sandbox-a1b2c3d4e5",
  "metadata": {
    "foo": "bar"
  },
  "outcome_evaluations": [],
  "resource_arn": null,
  "resources": [
    {
      "id": "sesrsc_011CZkZB2nPq8yVxKdE4wQ1b",
      "created_at": "2026-03-15T10:00:00Z",
      "description": "The finished claim report",
      "instructions": null,
      "is_output": true,
      "mount_as": "read_write",
      "mount_path": "/mnt/outputs",
      "region": "us-east-1",
      "s3_uri": "s3://acme-agents/outputs/sesn_011CZkZAtmR3yMPDzynEDxu7/",
      "type": "s3_mount",
      "updated_at": "2026-03-15T10:00:00Z"
    }
  ],
  "stats": {
    "active_seconds": 0,
    "duration_seconds": 0
  },
  "status": "idle",
  "title": "Claim 2291",
  "type": "session",
  "updated_at": "2026-03-15T10:00:00Z",
  "usage": {
    "active_seconds": 0,
    "cache_creation": {
      "ephemeral_1h_input_tokens": 0,
      "ephemeral_5m_input_tokens": 0
    },
    "cache_read_input_tokens": 0,
    "input_tokens": 0,
    "list_cost": {
      "amount": "2500",
      "currency": "USD"
    },
    "output_tokens": 0,
    "server_tool_use": {
      "web_fetch_requests": 0,
      "web_search_requests": 3
    }
  },
  "working_directory": "/mnt/workspace",
  "execution_identity": {
    "role_arn": "arn:aws:iam::111122223333:role/ExampleRole",
    "type": "aws_role"
  }
}
```

## Update Session

**POST** `/anthropic/v1/sessions/{session_id}`

Update Session

### Path parameters

- `session_id: string`

  Unique identifier of the session to update.

### Headers

- `"anthropic-version": optional string`

  The version of the Claude API you want to use.

  Read more about versioning and our version history [here](https://platform.claude.com/docs/en/api/versioning?sdk=http).

- `"anthropic-beta": optional array of AnthropicBeta`

  This endpoint is in beta: requests must send `managed-agents-2026-04-01` in this header.

  - `string`

  - `"computer-use-2024-10-22"`

  - `"computer-use-2025-01-24"`

  - `"output-128k-2025-02-19"`

  - `"mcp-client-2025-04-04"`

  - `"mcp-client-2025-11-20"`

  - `"dev-full-thinking-2025-05-14"`

  - `"interleaved-thinking-2025-05-14"`

  - `"code-execution-2025-05-22"`

  - `"context-1m-2025-08-07"`

  - `"context-management-2025-06-27"`

  - `"model-context-window-exceeded-2025-08-26"`

  - `"fast-mode-2026-02-01"`

  - `"output-300k-2026-03-24"`

  - `"user-profiles-2026-03-24"`

  - `"user-profiles-2026-08-18"`

  - `"user-profiles-2026-09-04"`

  - `"advisor-tool-2026-03-01"`

  - `"managed-agents-2026-04-01"`

  - `"dreaming-2026-04-21"`

  - `"thinking-token-count-2026-05-13"`

  - `"server-side-fallback-2026-06-01"`

  - `"server-side-fallback-2026-07-01"`

  - `"fallback-credit-2026-06-01"`

  - `"fallback-credit-2026-07-01"`

  - `"agent-memory-2026-07-22"`

  - `"mid-conversation-tool-changes-2026-07-01"`

  - `"compact-2026-01-12"`

  - `"computer-use-2025-11-24"`

  - `"mcp-tunnels-2026-06-22"`

  - `"structured-outputs-2025-11-13"`

  - `"task-budgets-2026-03-13"`

  - `"thinking-display-updates-2026-08-18"`

  - `"mid-conversation-output-config-2026-07-01"`

  - `"thinking-binding-controls-2026-08-01"`

  - `"mid-conversation-system-clear-at-2026-08-21"`

  - `"compact-2026-09-04"`

  - `"inline-tools-2026-09-15"`

  - `"mcp-client-2026-09-15"`

  - `"ce-plugins-2026-09-01"`

  - `"spend-limit-reads-2026-09-26"`

  - `"telemetry-destinations-2026-08-11"`

  - `"webhooks-2026-10-07"`

  - `"admin-user-sign-out-2026-10-08"`

  - `"message-threads-2026-08-12"`

  - `"analytics-usage-cost-2026-08-24"`

  - `"experimental-claude-tag-2026-10-21"`

  - `"admin-ip-allowlist-2026-10-22"`

  - `"ce-claude-code-managed-settings-2026-10-06"`

  - `"ce-connectors-2026-09-16"`

  - `"ce-project-tags-2026-10-09"`

  - `"efs-2026-10-01"`

  - `"google-managed-data-controls-2026-09-01"`

  - `"mcp-client-2026-11-21"`

  - `"platform-efs-attestation-2026-11-05"`

  - `"resumption-2026-10-08"`

  - `"thinking-display-titles-2026-12-01"`

  - `"user-profiles-billing-2026-10-01"`

### Body parameters

- `agent: optional BetaManagedAgentsBedrockSessionAgentUpdate or null`

  Agent configuration update. Only `tools` and `mcp_servers` are updatable mid-session. The session must not be running. Null is treated as absent.

  - `mcp_servers: optional array of BetaManagedAgentsGatewayMCPServerParams or null`

    Replacement MCP server list. Full replacement: the provided array becomes the new value. Send an empty array or null to clear; omit to preserve.

    - `BetaManagedAgentsAWSAgentCoreGatewayMCPServerParams object`

      MCP server connection through an Amazon Bedrock AgentCore gateway.

      - `type: "aws_agentcore_gateway"`

      - `gateway_arn: string`

        ARN of the gateway. Each server of an agent names a different gateway.

        minLength: 1, maxLength: 2048, pattern: ^arn:aws:bedrock-agentcore:[a-z]{2}(-[a-z]+)+-[0-9]:[0-9]{12}:gateway/([0-9a-z]-?){1,48}-[0-9a-z]{10}$

      - `name: string`

        Unique name for this server, referenced by mcp_toolset configurations. 1-255 characters.

        minLength: 1, maxLength: 255

  - `tools: optional array of BetaManagedAgentsBedrockAgentToolParams or null`

    Replacement tool list. Full replacement: the provided array becomes the new value. Send an empty array or null to clear; omit to preserve. `web_fetch` and `web_search` are not supported on Amazon Bedrock: a `configs` entry that names either fails with a 400 error.

    - `BetaManagedAgentsAgentToolset20260401Params object`

      Configuration for built-in agent tools. Use this to enable or disable groups of tools available to the agent.

      - `type: "agent_toolset_20260401"`

      - `configs: optional array of BetaManagedAgentsAgentToolConfigParams`

        Per-tool configuration overrides.

        - `BetaManagedAgentsBashToolConfigParams object`

          Configuration override for the bash tool.

          - `type: optional "bash"`

          - `name: "bash"`

            Must be "bash".

          - `enabled: optional boolean or null`

            Whether this tool is enabled and available to Claude. Overrides the default_config setting.

          - `permission_policy: optional BetaManagedAgentsAlwaysAllowPolicy or BetaManagedAgentsAlwaysAskPolicy or BetaManagedAgentsAutoPolicy or null`

            Permission policy for this tool. Controls whether tool calls are auto-approved or require confirmation.

            - `BetaManagedAgentsAlwaysAllowPolicy object`

              Tool calls are automatically approved without user confirmation.

              - `type: "always_allow"`

            - `BetaManagedAgentsAlwaysAskPolicy object`

              Tool calls require user confirmation before execution.

              - `type: "always_ask"`

            - `BetaManagedAgentsAutoPolicy object`

              The server decides each tool call individually: it judges, from the tool, its input, and the session content so far, whether the call is safe to execute or high-risk, and evaluates it to allow when judged safe and to deny when judged high-risk. A call the server cannot reach a judgement on evaluates to ask, or for some causes to deny, for example when the organization is out of credits or has reached a spend limit.

              - `type: "auto"`

        - `BetaManagedAgentsEditToolConfigParams object`

          Configuration override for the edit tool.

          - `type: optional "edit"`

          - `name: "edit"`

            Must be "edit".

          - `enabled: optional boolean or null`

            Whether this tool is enabled and available to Claude. Overrides the default_config setting.

          - `permission_policy: optional BetaManagedAgentsAlwaysAllowPolicy or BetaManagedAgentsAlwaysAskPolicy or BetaManagedAgentsAutoPolicy or null`

            Permission policy for this tool. Controls whether tool calls are auto-approved or require confirmation.

            - `BetaManagedAgentsAlwaysAllowPolicy object`

              Tool calls are automatically approved without user confirmation.

            - `BetaManagedAgentsAlwaysAskPolicy object`

              Tool calls require user confirmation before execution.

            - `BetaManagedAgentsAutoPolicy object`

              The server decides each tool call individually: it judges, from the tool, its input, and the session content so far, whether the call is safe to execute or high-risk, and evaluates it to allow when judged safe and to deny when judged high-risk. A call the server cannot reach a judgement on evaluates to ask, or for some causes to deny, for example when the organization is out of credits or has reached a spend limit.

        - `BetaManagedAgentsReadToolConfigParams object`

          Configuration override for the read tool.

          - `type: optional "read"`

          - `name: "read"`

            Must be "read".

          - `enabled: optional boolean or null`

            Whether this tool is enabled and available to Claude. Overrides the default_config setting.

          - `permission_policy: optional BetaManagedAgentsAlwaysAllowPolicy or BetaManagedAgentsAlwaysAskPolicy or BetaManagedAgentsAutoPolicy or null`

            Permission policy for this tool. Controls whether tool calls are auto-approved or require confirmation.

            - `BetaManagedAgentsAlwaysAllowPolicy object`

              Tool calls are automatically approved without user confirmation.

            - `BetaManagedAgentsAlwaysAskPolicy object`

              Tool calls require user confirmation before execution.

            - `BetaManagedAgentsAutoPolicy object`

              The server decides each tool call individually: it judges, from the tool, its input, and the session content so far, whether the call is safe to execute or high-risk, and evaluates it to allow when judged safe and to deny when judged high-risk. A call the server cannot reach a judgement on evaluates to ask, or for some causes to deny, for example when the organization is out of credits or has reached a spend limit.

        - `BetaManagedAgentsWriteToolConfigParams object`

          Configuration override for the write tool.

          - `type: optional "write"`

          - `name: "write"`

            Must be "write".

          - `enabled: optional boolean or null`

            Whether this tool is enabled and available to Claude. Overrides the default_config setting.

          - `permission_policy: optional BetaManagedAgentsAlwaysAllowPolicy or BetaManagedAgentsAlwaysAskPolicy or BetaManagedAgentsAutoPolicy or null`

            Permission policy for this tool. Controls whether tool calls are auto-approved or require confirmation.

            - `BetaManagedAgentsAlwaysAllowPolicy object`

              Tool calls are automatically approved without user confirmation.

            - `BetaManagedAgentsAlwaysAskPolicy object`

              Tool calls require user confirmation before execution.

            - `BetaManagedAgentsAutoPolicy object`

              The server decides each tool call individually: it judges, from the tool, its input, and the session content so far, whether the call is safe to execute or high-risk, and evaluates it to allow when judged safe and to deny when judged high-risk. A call the server cannot reach a judgement on evaluates to ask, or for some causes to deny, for example when the organization is out of credits or has reached a spend limit.

        - `BetaManagedAgentsGlobToolConfigParams object`

          Configuration override for the glob tool.

          - `type: optional "glob"`

          - `name: "glob"`

            Must be "glob".

          - `enabled: optional boolean or null`

            Whether this tool is enabled and available to Claude. Overrides the default_config setting.

          - `permission_policy: optional BetaManagedAgentsAlwaysAllowPolicy or BetaManagedAgentsAlwaysAskPolicy or BetaManagedAgentsAutoPolicy or null`

            Permission policy for this tool. Controls whether tool calls are auto-approved or require confirmation.

            - `BetaManagedAgentsAlwaysAllowPolicy object`

              Tool calls are automatically approved without user confirmation.

            - `BetaManagedAgentsAlwaysAskPolicy object`

              Tool calls require user confirmation before execution.

            - `BetaManagedAgentsAutoPolicy object`

              The server decides each tool call individually: it judges, from the tool, its input, and the session content so far, whether the call is safe to execute or high-risk, and evaluates it to allow when judged safe and to deny when judged high-risk. A call the server cannot reach a judgement on evaluates to ask, or for some causes to deny, for example when the organization is out of credits or has reached a spend limit.

        - `BetaManagedAgentsGrepToolConfigParams object`

          Configuration override for the grep tool.

          - `type: optional "grep"`

          - `name: "grep"`

            Must be "grep".

          - `enabled: optional boolean or null`

            Whether this tool is enabled and available to Claude. Overrides the default_config setting.

          - `permission_policy: optional BetaManagedAgentsAlwaysAllowPolicy or BetaManagedAgentsAlwaysAskPolicy or BetaManagedAgentsAutoPolicy or null`

            Permission policy for this tool. Controls whether tool calls are auto-approved or require confirmation.

            - `BetaManagedAgentsAlwaysAllowPolicy object`

              Tool calls are automatically approved without user confirmation.

            - `BetaManagedAgentsAlwaysAskPolicy object`

              Tool calls require user confirmation before execution.

            - `BetaManagedAgentsAutoPolicy object`

              The server decides each tool call individually: it judges, from the tool, its input, and the session content so far, whether the call is safe to execute or high-risk, and evaluates it to allow when judged safe and to deny when judged high-risk. A call the server cannot reach a judgement on evaluates to ask, or for some causes to deny, for example when the organization is out of credits or has reached a spend limit.

        - `BetaManagedAgentsWebFetchToolConfigParams object`

          Configuration override for the web_fetch tool.

          - `type: optional "web_fetch"`

          - `name: "web_fetch"`

            Must be "web_fetch".

          - `allowed_domains: optional array of string`

            Only fetch URLs whose host is one of these domains or a subdomain of one. Each entry is a plain hostname like "docs.example.com" (no scheme, port, or path). At most 64 entries; an empty list is rejected (omit the field instead). Cannot be combined with blocked_domains.

          - `blocked_domains: optional array of string`

            Never fetch URLs whose host is one of these domains or a subdomain of one. Each entry is a plain hostname like "ads.example.com" (no scheme, port, or path). At most 64 entries; an empty list is rejected (omit the field instead). Cannot be combined with allowed_domains.

          - `enabled: optional boolean or null`

            Whether this tool is enabled and available to Claude. Overrides the default_config setting.

          - `max_content_tokens: optional number or null`

            Maximum number of tokens of fetched text content to include in context per call. Does not apply to binary content such as PDFs.

            format: int32

          - `permission_policy: optional BetaManagedAgentsAlwaysAllowPolicy or BetaManagedAgentsAlwaysAskPolicy or BetaManagedAgentsAutoPolicy or null`

            Permission policy for this tool. Controls whether tool calls are auto-approved or require confirmation.

            - `BetaManagedAgentsAlwaysAllowPolicy object`

              Tool calls are automatically approved without user confirmation.

            - `BetaManagedAgentsAlwaysAskPolicy object`

              Tool calls require user confirmation before execution.

            - `BetaManagedAgentsAutoPolicy object`

              The server decides each tool call individually: it judges, from the tool, its input, and the session content so far, whether the call is safe to execute or high-risk, and evaluates it to allow when judged safe and to deny when judged high-risk. A call the server cannot reach a judgement on evaluates to ask, or for some causes to deny, for example when the organization is out of credits or has reached a spend limit.

          - `url_sources: optional BetaManagedAgentsWebFetchURLSourcesParams or null`

            Which sources contribute URLs the tool may fetch. Omit to allow every source.

            - `client_tool_results: optional BetaManagedAgentsWebFetchURLSourceToolFilterParams or null`

              Which custom tools' results contribute URLs that may be fetched: "all" (the default), "none", or an only or except list. Each name in a list must be a custom tool in the same tools array.

              - `BetaManagedAgentsWebFetchURLSourceShorthand = "all" or "none"`

                String form of a url_sources value that has no field other than its type: "all" means {"type": "all"} and "none" means {"type": "none"}.

                - `"all"`

                - `"none"`

              - `BetaManagedAgentsWebFetchURLSourceToolFilter = BetaManagedAgentsWebFetchURLSourceAll or BetaManagedAgentsWebFetchURLSourceNone or BetaManagedAgentsWebFetchURLSourceOnly or BetaManagedAgentsWebFetchURLSourceExcept`

                Which tools' results contribute URLs that may be fetched.

                - `BetaManagedAgentsWebFetchURLSourceAll object`

                  Every URL from this source may be fetched. This is the default.

                  - `type: "all"`

                - `BetaManagedAgentsWebFetchURLSourceNone object`

                  This source contributes no URLs that may be fetched.

                  - `type: "none"`

                - `BetaManagedAgentsWebFetchURLSourceOnly object`

                  Only the named tools' results contribute URLs that may be fetched.

                  - `type: "only"`

                  - `tools: array of BetaManagedAgentsWebFetchURLSourceToolReference`

                    The tools whose results contribute. Between 1 and 128 entries, each with a different name. An empty list is rejected; use "none" to allow no tool's results.

                    - `type: "tool_reference"`

                      Must be "tool_reference".

                    - `name: string`

                      Name of the tool. Compared exactly, so upper and lower case letters are different.

                      minLength: 1, maxLength: 128

                - `BetaManagedAgentsWebFetchURLSourceExcept object`

                  Every tool's results contribute URLs that may be fetched, except the named tools' results.

                  - `type: "except"`

                  - `tools: array of BetaManagedAgentsWebFetchURLSourceToolReference`

                    The tools whose results do not contribute. Between 1 and 128 entries, each with a different name. An empty list is rejected; use "all" to leave out no tool's results.

                    - `type: "tool_reference"`

                      Must be "tool_reference".

                    - `name: string`

                      Name of the tool. Compared exactly, so upper and lower case letters are different.

                      minLength: 1, maxLength: 128

            - `server_tool_results: optional BetaManagedAgentsWebFetchURLSourceToolFilterParams or null`

              Which of the web_search and web_fetch tools' results contribute URLs that may be fetched: "all" (the default), "none", or an only or except list. Each name in a list must be "web_search" or "web_fetch".

            - `user_input: optional BetaManagedAgentsWebFetchURLSourceUserInputParams or null`

              Whether URLs in the text of user messages may be fetched: "all" (the default) or "none".

              - `BetaManagedAgentsWebFetchURLSourceShorthand = "all" or "none"`

                String form of a url_sources value that has no field other than its type: "all" means {"type": "all"} and "none" means {"type": "none"}.

              - `BetaManagedAgentsWebFetchURLSourceUserInput = BetaManagedAgentsWebFetchURLSourceAll or BetaManagedAgentsWebFetchURLSourceNone`

                Whether URLs in the text of user messages may be fetched.

                - `BetaManagedAgentsWebFetchURLSourceAll object`

                  Every URL from this source may be fetched. This is the default.

                - `BetaManagedAgentsWebFetchURLSourceNone object`

                  This source contributes no URLs that may be fetched.

        - `BetaManagedAgentsWebSearchToolConfigParams object`

          Configuration override for the web_search tool.

          - `type: optional "web_search"`

          - `name: "web_search"`

            Must be "web_search".

          - `allowed_domains: optional array of string`

            Only return search results whose host is one of these domains or a subdomain of one. Each entry is a plain hostname like "docs.example.com" (no scheme or port; an optional path suffix is accepted). At most 64 entries; an empty list is rejected (omit the field instead). Cannot be combined with blocked_domains.

          - `blocked_domains: optional array of string`

            Never return search results whose host is one of these domains or a subdomain of one. Each entry is a plain hostname like "ads.example.com" (no scheme or port; an optional path suffix is accepted). At most 64 entries; an empty list is rejected (omit the field instead). Cannot be combined with allowed_domains.

          - `enabled: optional boolean or null`

            Whether this tool is enabled and available to Claude. Overrides the default_config setting.

          - `permission_policy: optional BetaManagedAgentsAlwaysAllowPolicy or BetaManagedAgentsAlwaysAskPolicy or BetaManagedAgentsAutoPolicy or null`

            Permission policy for this tool. Controls whether tool calls are auto-approved or require confirmation.

            - `BetaManagedAgentsAlwaysAllowPolicy object`

              Tool calls are automatically approved without user confirmation.

            - `BetaManagedAgentsAlwaysAskPolicy object`

              Tool calls require user confirmation before execution.

            - `BetaManagedAgentsAutoPolicy object`

              The server decides each tool call individually: it judges, from the tool, its input, and the session content so far, whether the call is safe to execute or high-risk, and evaluates it to allow when judged safe and to deny when judged high-risk. A call the server cannot reach a judgement on evaluates to ask, or for some causes to deny, for example when the organization is out of credits or has reached a spend limit.

          - `user_location: optional BetaManagedAgentsUserLocation or null`

            Approximate user location for search result localization.

            - `type: "approximate"`

              Location precision. Only "approximate" is supported.

            - `city: optional string or null`

              City name.

              minLength: 1, maxLength: 255

            - `country: optional string or null`

              Two-letter ISO 3166-1 country code, uppercase.

              pattern: ^[A-Z]{2}$

            - `region: optional string or null`

              Region or state name.

              minLength: 1, maxLength: 255

            - `timezone: optional string or null`

              IANA timezone identifier, e.g. "America/Los_Angeles".

              minLength: 1, maxLength: 255

      - `default_config: optional BetaManagedAgentsAgentToolsetDefaultConfigParams or null`

        Default configuration applied to all tools in this set.

        - `enabled: optional boolean or null`

          Whether tools are enabled and available to Claude by default. Defaults to true if not specified.

        - `permission_policy: optional BetaManagedAgentsAlwaysAllowPolicy or BetaManagedAgentsAlwaysAskPolicy or BetaManagedAgentsAutoPolicy or null`

          Default permission policy for tools. Controls whether tool calls are auto-approved or require confirmation.

          - `BetaManagedAgentsAlwaysAllowPolicy object`

            Tool calls are automatically approved without user confirmation.

          - `BetaManagedAgentsAlwaysAskPolicy object`

            Tool calls require user confirmation before execution.

          - `BetaManagedAgentsAutoPolicy object`

            The server decides each tool call individually: it judges, from the tool, its input, and the session content so far, whether the call is safe to execute or high-risk, and evaluates it to allow when judged safe and to deny when judged high-risk. A call the server cannot reach a judgement on evaluates to ask, or for some causes to deny, for example when the organization is out of credits or has reached a spend limit.

    - `BetaManagedAgentsMCPToolsetParams object`

      Configuration for tools from an MCP server defined in `mcp_servers`.

      - `type: "mcp_toolset"`

      - `mcp_server_name: string`

        Name of the MCP server. Must match a server name from the mcp_servers array. 1-255 characters.

        minLength: 1, maxLength: 255

      - `configs: optional array of BetaManagedAgentsMCPToolConfigParams`

        Per-tool configuration overrides.

        - `name: string`

          Name of the MCP tool to configure. 1-128 characters.

          minLength: 1, maxLength: 128

        - `enabled: optional boolean or null`

          Whether this tool is enabled. Overrides the `default_config` setting.

        - `permission_policy: optional BetaManagedAgentsAlwaysAllowPolicy or BetaManagedAgentsAlwaysAskPolicy or BetaManagedAgentsAutoPolicy or null`

          Permission policy for this tool. Overrides the `default_config` setting.

          - `BetaManagedAgentsAlwaysAllowPolicy object`

            Tool calls are automatically approved without user confirmation.

          - `BetaManagedAgentsAlwaysAskPolicy object`

            Tool calls require user confirmation before execution.

          - `BetaManagedAgentsAutoPolicy object`

            The server decides each tool call individually: it judges, from the tool, its input, and the session content so far, whether the call is safe to execute or high-risk, and evaluates it to allow when judged safe and to deny when judged high-risk. A call the server cannot reach a judgement on evaluates to ask, or for some causes to deny, for example when the organization is out of credits or has reached a spend limit.

      - `default_config: optional BetaManagedAgentsMCPToolsetDefaultConfigParams or null`

        Default configuration for all tools from this server.

        - `enabled: optional boolean or null`

          Whether tools are enabled by default. Defaults to true if not specified.

        - `permission_policy: optional BetaManagedAgentsAlwaysAllowPolicy or BetaManagedAgentsAlwaysAskPolicy or BetaManagedAgentsAutoPolicy or null`

          Default permission policy for tools from this server.

          - `BetaManagedAgentsAlwaysAllowPolicy object`

            Tool calls are automatically approved without user confirmation.

          - `BetaManagedAgentsAlwaysAskPolicy object`

            Tool calls require user confirmation before execution.

          - `BetaManagedAgentsAutoPolicy object`

            The server decides each tool call individually: it judges, from the tool, its input, and the session content so far, whether the call is safe to execute or high-risk, and evaluates it to allow when judged safe and to deny when judged high-risk. A call the server cannot reach a judgement on evaluates to ask, or for some causes to deny, for example when the organization is out of credits or has reached a spend limit.

    - `BetaManagedAgentsCustomToolParams object`

      A custom tool that the API client runs rather than the agent. Calls reach the client as `agent.custom_tool_use` events, and each event says what the client does next. The tool's `permission_policy` sets how the server decides each call: it allows the call (`always_allow`), asks for a `user.tool_confirmation` first (`always_ask`), or judges each call and can allow it, ask or refuse it (`auto`).

      - `type: "custom"`

      - `description: string`

        Description of what the tool does, shown to the agent to help it decide when to use the tool.

        minLength: 1

      - `input_schema: BetaManagedAgentsCustomToolInputSchema`

        JSON Schema defining the expected input parameters for the tool.

        - `type: "object"`

        - `properties: optional map[unknown] or null`

        - `required: optional array of string or null`

      - `name: string`

        Unique name for the tool. 1-128 characters; letters, digits, underscores, and hyphens.

        minLength: 1, maxLength: 128, pattern: ^[a-zA-Z0-9_-]{1,128}$

      - `permission_policy: optional BetaManagedAgentsAlwaysAllowPolicy or BetaManagedAgentsAlwaysAskPolicy or BetaManagedAgentsAutoPolicy or null`

        Permission policy for this tool, evaluated by the server for each call. The decision is in `evaluated_permission` on the call's `agent.custom_tool_use` event. On allow the client runs the tool and sends `user.custom_tool_result`. On ask the client first answers with `user.tool_confirmation` naming the event id and, if it allowed the call, runs the tool and sends `user.custom_tool_result` for the same id. On deny the client does not run the tool: the server closes the call with an error result itself, any result the client sends for that id has no effect, and the agent continues. Defaults to always_allow.

        - `BetaManagedAgentsAlwaysAllowPolicy object`

          Tool calls are automatically approved without user confirmation.

        - `BetaManagedAgentsAlwaysAskPolicy object`

          Tool calls require user confirmation before execution.

        - `BetaManagedAgentsAutoPolicy object`

          The server decides each tool call individually: it judges, from the tool, its input, and the session content so far, whether the call is safe to execute or high-risk, and evaluates it to allow when judged safe and to deny when judged high-risk. A call the server cannot reach a judgement on evaluates to ask, or for some causes to deny, for example when the organization is out of credits or has reached a spend limit.

    - `BetaManagedAgentsMemoryToolset20261030Params object`

      Gives an agent the memory tools, through which it reads and writes the memory stores attached to its session. An entry with `type` alone enables every memory tool with `always_allow`.

      A thread is offered a memory tool only if its own agent's entry enables it and the session has a `memory_store` resource. A writing tool also needs a store attached `read_write`.

      - `type: "memory_toolset_20261030"`

      - `configs: optional array of BetaManagedAgentsMemoryToolConfigParams or null`

        Per-tool configuration overrides. Null is treated as an empty array.

        - `type: optional BetaManagedAgentsMemoryToolName`

          Optional. Must equal `name`.

          - `"memory_list"`

          - `"memory_read"`

          - `"memory_search"`

          - `"memory_write"`

          - `"memory_str_replace"`

          - `"memory_append"`

          - `"memory_delete"`

        - `name: BetaManagedAgentsMemoryToolName`

          The memory tool this entry configures. At most one entry per tool.

        - `enabled: optional boolean or null`

          Whether this tool is enabled and available to Claude. Overrides the default_config setting.

        - `permission_policy: optional BetaManagedAgentsAlwaysAllowPolicy or BetaManagedAgentsAlwaysAskPolicy or BetaManagedAgentsAutoPolicy or null`

          Permission policy for this tool. Overrides the default_config setting.

          - `BetaManagedAgentsAlwaysAllowPolicy object`

            Tool calls are automatically approved without user confirmation.

          - `BetaManagedAgentsAlwaysAskPolicy object`

            Tool calls require user confirmation before execution.

          - `BetaManagedAgentsAutoPolicy object`

            The server decides each tool call individually: it judges, from the tool, its input, and the session content so far, whether the call is safe to execute or high-risk, and evaluates it to allow when judged safe and to deny when judged high-risk. A call the server cannot reach a judgement on evaluates to ask, or for some causes to deny, for example when the organization is out of credits or has reached a spend limit.

      - `default_config: optional BetaManagedAgentsAgentToolsetDefaultConfigParams or null`

        Default configuration applied to all tools in this set. Defaults: `enabled` true, `permission_policy` `always_allow`.

- `budget: optional BetaManagedAgentsBudgetLimit or null`

  Enforced spend ceiling for the session. Set an object to replace the budget of a session that was created with one, or `null` to remove it; omit this field to keep the budget. A budget cannot be added to a session created without one, and a removed budget cannot be re-added. You can change the budget until the session is terminated. An object fails with a 400 error if its `max_list_cost` is at or below the session's consumed list cost, or if the session has used a model that has no list price. `null` skips those two checks, and changes nothing on a session that has no budget. A change restarts the work that the budget stopped, with no new event from the client. In a session that has an `s3_mount` or `s3_object` resource, restarting the work also starts the sandbox if none is running. If the sandbox does not start, the update still succeeds. In such a session, `session.error` events report a failed mount or copy, or a `working_directory` that cannot be created, and can report other causes. If the service does not support this field, the request fails with a 400 error that names `budget`, even with `null`, and nothing is saved. A retry does not help. To make the other changes, send the request again without this field. The session's budget then stays as it was.

  - `type: "limit"`

  - `max_list_cost: BetaMonetaryAmount`

    Maximum list cost the session may accrue. List price is used regardless of any negotiated discount, so the cap fires at or before the actual charge.

    - `amount: string`

      Amount in minor units of the currency, as an integer decimal string with no leading zeros: "2500" is $25.00 and "50" is fifty cents. A string rather than a number so no float rounding is ever applied.

      maxLength: 19, pattern: ^(0|[1-9]\d*)$

    - `currency: BetaCurrency`

      Uppercase ISO-4217 currency code. `USD` is the only currency currently supported; the accepted set is closed and grows only when a new currency is priced.

- `metadata: optional map[string] or null`

  Changes to the metadata. Set a key to a string to add or replace it, or to null to delete it. Omit this field to keep the metadata as it is. Do not set the whole field to null. It does not clear the metadata: the service either ignores the null or fails the request with a 400 error and saves nothing. To clear the metadata, set each key to null.

- `title: optional string or null`

  Human-readable session title. Null leaves the title unchanged.

  minLength: 1, maxLength: 500

### Returns

- `BetaManagedAgentsBedrockSession object`

  A Managed Agents `session` on Amazon Bedrock.

  - `type: "session"`

  - `id: string`

    Unique identifier of the session.

    maxLength: 64, pattern: ^sesn_(local_)?01[1-9A-HJ-NP-Za-km-z]{22,}$

  - `agent: BetaManagedAgentsBedrockSessionAgent`

    The session's copy of its agent.

    - `type: "agent"`

    - `id: string`

      Unique identifier of the agent.

    - `description: string or null`

      Description of what the agent does. Null if unset.

    - `mcp_servers: array of BetaManagedAgentsGatewayMCPServer`

      MCP servers the agent connects to.

      - `BetaManagedAgentsAWSAgentCoreGatewayMCPServer object`

        MCP server connection through an Amazon Bedrock AgentCore gateway as returned in API responses.

        - `type: "aws_agentcore_gateway"`

        - `gateway_arn: string`

          ARN of the gateway.

        - `name: string`

          Unique name of this server, referenced by mcp_toolset configurations.

    - `model: BetaManagedAgentsModelConfig`

      Model the agent uses.

      - `id: BetaManagedAgentsModel`

        The model that will power your agent.

        See [models](https://docs.anthropic.com/en/docs/models-overview) for additional details and options.

        - `"claude-opus-5-6"`

          Powerful intelligence for coding, knowledge work, and long-running agents

        - `"claude-sonnet-5-6"`

          Efficient model for coding and agents

        - `"claude-fable-5-2"`

          Built for the most ambitious work in coding, enterprise workflows, and the sciences

        - `"claude-haiku-5-5"`

          Fastest model for high-volume, real-time tasks

        - `"claude-sonnet-5-5"`

          Efficient model for coding and agents

        - `"claude-opus-5-5"`

          Powerful intelligence for coding, knowledge work, and long-running agents

        - `"claude-fable-5-1"`

          Frontier intelligence for ambitious tasks across coding, scientific discovery, and enterprise workflows

        - `"claude-sonnet-5"`

          Efficient model for coding and agents

        - `"claude-fable-5"`

          Next generation of intelligence for the hardest knowledge work and coding problems

        - `"claude-opus-5"`

          Powerful intelligence for long-running agents and coding

        - `"claude-opus-4-8"`

          Powerful intelligence for long-running agents and coding

        - `"claude-opus-4-7"`

          Powerful intelligence for long-running agents and coding

        - `"claude-opus-4-6"`

          Powerful intelligence for long-running agents and coding

        - `"claude-sonnet-4-6"`

          Best combination of speed and intelligence

        - `"claude-haiku-4-5"`

        - `"claude-haiku-4-5-20251001"`

        - `"claude-opus-4-5"`

          **Deprecated**: Will reach end-of-life on January 22, 2027. Please migrate to claude-opus-5-5. Visit https://docs.anthropic.com/en/docs/resources/model-deprecations for more information.

          Powerful intelligence for long-running agents and coding

        - `"claude-opus-4-5-20251101"`

          **Deprecated**: Will reach end-of-life on January 22, 2027. Please migrate to claude-opus-5-5. Visit https://docs.anthropic.com/en/docs/resources/model-deprecations for more information.

          Powerful intelligence for long-running agents and coding

        - `string`

      - `effort: optional BetaManagedAgentsEffortLow or BetaManagedAgentsEffortMedium or BetaManagedAgentsEffortHigh or 2 more`

        How hard Claude works on each inference call. One of `low`, `medium`, `high`, `xhigh`, `max`. Always present; resolved to the per-model default at save time when not supplied.

        - `BetaManagedAgentsEffortLow object`

          Low effort. Favors latency over reasoning depth.

          - `type: "low"`

        - `BetaManagedAgentsEffortMedium object`

          Medium effort. Balances latency and reasoning depth.

          - `type: "medium"`

        - `BetaManagedAgentsEffortHigh object`

          High effort. Favors reasoning depth.

          - `type: "high"`

        - `BetaManagedAgentsEffortXHigh object`

          Extra-high effort. Not all models accept this level.

          - `type: "xhigh"`

        - `BetaManagedAgentsEffortMax object`

          Maximum effort. Favors reasoning depth over latency.

          - `type: "max"`

      - `inference_geo: optional string`

        Geographic region for model inference. When unset, requests fall through to the workspace's default_inference_geo.

      - `speed: optional "standard" or "fast"`

        Inference speed mode. `fast` provides significantly faster output token generation at premium pricing. Defaults to `standard`. Not all models support `fast`; invalid combinations are rejected at create time.

        - `"standard"`

        - `"fast"`

    - `multiagent: BetaManagedAgentsBedrockSessionMultiagent or null`

      Resolved multiagent orchestration configuration. Null when the agent is single-threaded.

      - `BetaManagedAgentsBedrockSessionMultiagentCoordinator object`

        Resolved coordinator topology with full agent definitions for each roster member.

        - `type: "coordinator"`

        - `agents: array of BetaManagedAgentsBedrockSessionRosterEntry`

          Full `agent` definitions the coordinator may spawn as session threads.

          - `BetaManagedAgentsBedrockSessionThreadAgent object`

            Resolved `agent` definition for a single `session_thread` on Amazon Bedrock. Snapshot of the agent at thread creation time. The multiagent roster is not repeated here; read it from the session's `agent`.

            - `type: "agent"`

            - `id: string`

              Unique identifier of the agent.

            - `description: string or null`

              Description of what the agent does. Null if unset.

            - `mcp_servers: array of BetaManagedAgentsGatewayMCPServer`

              MCP servers the agent connects to.

              - `BetaManagedAgentsAWSAgentCoreGatewayMCPServer object`

                MCP server connection through an Amazon Bedrock AgentCore gateway as returned in API responses.

            - `model: BetaManagedAgentsModelConfig`

              Model the agent uses.

            - `name: string`

              Human-readable name of the agent.

            - `skills: array of BetaManagedAgentsSandboxSkill`

              Folders of skills available to the agent, with `{session_id}` filled in.

              - `BetaManagedAgentsSandboxPathSkill object`

                A folder in the session's sandbox that contains skills, as returned in API responses.

                - `type: "sandbox_path"`

                - `path: string`

                  Absolute path of the folder.

              - `BetaManagedAgentsS3MountSkill object`

                An S3 folder that contains skills, as returned in API responses.

                - `type: "s3_mount"`

                - `mount_path: string`

                  Where the folder is mounted in the sandbox.

                - `region: string`

                  AWS Region of the bucket.

                - `s3_uri: string`

                  The S3 folder, with exactly one trailing `/`. `{session_id}` is returned as written.

            - `system: string or null`

              System prompt. Null if unset.

            - `tools: array of BetaManagedAgentsBedrockAgentTool`

              Tool configurations available to the agent.

              - `BetaManagedAgentsAgentToolset20260401 object`

                - `type: "agent_toolset_20260401"`

                - `configs: array of BetaManagedAgentsAgentToolConfig`

                  - `BetaManagedAgentsBashToolConfig object`

                    Configuration for the bash tool.

                    - `type: "bash"`

                    - `enabled: boolean`

                    - `name: "bash"`

                    - `permission_policy: BetaManagedAgentsAlwaysAllowPolicy or BetaManagedAgentsAlwaysAskPolicy or BetaManagedAgentsAutoPolicy`

                      Permission policy for tool execution.

                      - `BetaManagedAgentsAlwaysAllowPolicy object`

                        Tool calls are automatically approved without user confirmation.

                        - `type: "always_allow"`

                      - `BetaManagedAgentsAlwaysAskPolicy object`

                        Tool calls require user confirmation before execution.

                        - `type: "always_ask"`

                      - `BetaManagedAgentsAutoPolicy object`

                        The server decides each tool call individually: it judges, from the tool, its input, and the session content so far, whether the call is safe to execute or high-risk, and evaluates it to allow when judged safe and to deny when judged high-risk. A call the server cannot reach a judgement on evaluates to ask, or for some causes to deny, for example when the organization is out of credits or has reached a spend limit.

                        - `type: "auto"`

                  - `BetaManagedAgentsEditToolConfig object`

                    Configuration for the edit tool.

                    - `type: "edit"`

                    - `enabled: boolean`

                    - `name: "edit"`

                    - `permission_policy: BetaManagedAgentsAlwaysAllowPolicy or BetaManagedAgentsAlwaysAskPolicy or BetaManagedAgentsAutoPolicy`

                      Permission policy for tool execution.

                      - `BetaManagedAgentsAlwaysAllowPolicy object`

                        Tool calls are automatically approved without user confirmation.

                      - `BetaManagedAgentsAlwaysAskPolicy object`

                        Tool calls require user confirmation before execution.

                      - `BetaManagedAgentsAutoPolicy object`

                        The server decides each tool call individually: it judges, from the tool, its input, and the session content so far, whether the call is safe to execute or high-risk, and evaluates it to allow when judged safe and to deny when judged high-risk. A call the server cannot reach a judgement on evaluates to ask, or for some causes to deny, for example when the organization is out of credits or has reached a spend limit.

                  - `BetaManagedAgentsReadToolConfig object`

                    Configuration for the read tool.

                    - `type: "read"`

                    - `enabled: boolean`

                    - `name: "read"`

                    - `permission_policy: BetaManagedAgentsAlwaysAllowPolicy or BetaManagedAgentsAlwaysAskPolicy or BetaManagedAgentsAutoPolicy`

                      Permission policy for tool execution.

                      - `BetaManagedAgentsAlwaysAllowPolicy object`

                        Tool calls are automatically approved without user confirmation.

                      - `BetaManagedAgentsAlwaysAskPolicy object`

                        Tool calls require user confirmation before execution.

                      - `BetaManagedAgentsAutoPolicy object`

                        The server decides each tool call individually: it judges, from the tool, its input, and the session content so far, whether the call is safe to execute or high-risk, and evaluates it to allow when judged safe and to deny when judged high-risk. A call the server cannot reach a judgement on evaluates to ask, or for some causes to deny, for example when the organization is out of credits or has reached a spend limit.

                  - `BetaManagedAgentsWriteToolConfig object`

                    Configuration for the write tool.

                    - `type: "write"`

                    - `enabled: boolean`

                    - `name: "write"`

                    - `permission_policy: BetaManagedAgentsAlwaysAllowPolicy or BetaManagedAgentsAlwaysAskPolicy or BetaManagedAgentsAutoPolicy`

                      Permission policy for tool execution.

                      - `BetaManagedAgentsAlwaysAllowPolicy object`

                        Tool calls are automatically approved without user confirmation.

                      - `BetaManagedAgentsAlwaysAskPolicy object`

                        Tool calls require user confirmation before execution.

                      - `BetaManagedAgentsAutoPolicy object`

                        The server decides each tool call individually: it judges, from the tool, its input, and the session content so far, whether the call is safe to execute or high-risk, and evaluates it to allow when judged safe and to deny when judged high-risk. A call the server cannot reach a judgement on evaluates to ask, or for some causes to deny, for example when the organization is out of credits or has reached a spend limit.

                  - `BetaManagedAgentsGlobToolConfig object`

                    Configuration for the glob tool.

                    - `type: "glob"`

                    - `enabled: boolean`

                    - `name: "glob"`

                    - `permission_policy: BetaManagedAgentsAlwaysAllowPolicy or BetaManagedAgentsAlwaysAskPolicy or BetaManagedAgentsAutoPolicy`

                      Permission policy for tool execution.

                      - `BetaManagedAgentsAlwaysAllowPolicy object`

                        Tool calls are automatically approved without user confirmation.

                      - `BetaManagedAgentsAlwaysAskPolicy object`

                        Tool calls require user confirmation before execution.

                      - `BetaManagedAgentsAutoPolicy object`

                        The server decides each tool call individually: it judges, from the tool, its input, and the session content so far, whether the call is safe to execute or high-risk, and evaluates it to allow when judged safe and to deny when judged high-risk. A call the server cannot reach a judgement on evaluates to ask, or for some causes to deny, for example when the organization is out of credits or has reached a spend limit.

                  - `BetaManagedAgentsGrepToolConfig object`

                    Configuration for the grep tool.

                    - `type: "grep"`

                    - `enabled: boolean`

                    - `name: "grep"`

                    - `permission_policy: BetaManagedAgentsAlwaysAllowPolicy or BetaManagedAgentsAlwaysAskPolicy or BetaManagedAgentsAutoPolicy`

                      Permission policy for tool execution.

                      - `BetaManagedAgentsAlwaysAllowPolicy object`

                        Tool calls are automatically approved without user confirmation.

                      - `BetaManagedAgentsAlwaysAskPolicy object`

                        Tool calls require user confirmation before execution.

                      - `BetaManagedAgentsAutoPolicy object`

                        The server decides each tool call individually: it judges, from the tool, its input, and the session content so far, whether the call is safe to execute or high-risk, and evaluates it to allow when judged safe and to deny when judged high-risk. A call the server cannot reach a judgement on evaluates to ask, or for some causes to deny, for example when the organization is out of credits or has reached a spend limit.

                  - `BetaManagedAgentsWebFetchToolConfig object`

                    Configuration for the web_fetch tool.

                    - `type: "web_fetch"`

                    - `enabled: boolean`

                    - `name: "web_fetch"`

                    - `permission_policy: BetaManagedAgentsAlwaysAllowPolicy or BetaManagedAgentsAlwaysAskPolicy or BetaManagedAgentsAutoPolicy`

                      Permission policy for tool execution.

                      - `BetaManagedAgentsAlwaysAllowPolicy object`

                        Tool calls are automatically approved without user confirmation.

                      - `BetaManagedAgentsAlwaysAskPolicy object`

                        Tool calls require user confirmation before execution.

                      - `BetaManagedAgentsAutoPolicy object`

                        The server decides each tool call individually: it judges, from the tool, its input, and the session content so far, whether the call is safe to execute or high-risk, and evaluates it to allow when judged safe and to deny when judged high-risk. A call the server cannot reach a judgement on evaluates to ask, or for some causes to deny, for example when the organization is out of credits or has reached a spend limit.

                    - `url_sources: BetaManagedAgentsWebFetchURLSources or null`

                      Which sources contribute URLs the tool may fetch, always in the object form. Null when not set, which allows every source.

                      - `client_tool_results: BetaManagedAgentsWebFetchURLSourceToolFilter or null`

                        Which custom tools' results contribute URLs that may be fetched. Null when not set, which allows every custom tool's results.

                        - `BetaManagedAgentsWebFetchURLSourceAll object`

                          Every URL from this source may be fetched. This is the default.

                          - `type: "all"`

                        - `BetaManagedAgentsWebFetchURLSourceNone object`

                          This source contributes no URLs that may be fetched.

                          - `type: "none"`

                        - `BetaManagedAgentsWebFetchURLSourceOnly object`

                          Only the named tools' results contribute URLs that may be fetched.

                          - `type: "only"`

                          - `tools: array of BetaManagedAgentsWebFetchURLSourceToolReference`

                            The tools whose results contribute. Between 1 and 128 entries, each with a different name. An empty list is rejected; use "none" to allow no tool's results.

                            - `type: "tool_reference"`

                              Must be "tool_reference".

                            - `name: string`

                              Name of the tool. Compared exactly, so upper and lower case letters are different.

                              minLength: 1, maxLength: 128

                        - `BetaManagedAgentsWebFetchURLSourceExcept object`

                          Every tool's results contribute URLs that may be fetched, except the named tools' results.

                          - `type: "except"`

                          - `tools: array of BetaManagedAgentsWebFetchURLSourceToolReference`

                            The tools whose results do not contribute. Between 1 and 128 entries, each with a different name. An empty list is rejected; use "all" to leave out no tool's results.

                            - `type: "tool_reference"`

                              Must be "tool_reference".

                            - `name: string`

                              Name of the tool. Compared exactly, so upper and lower case letters are different.

                              minLength: 1, maxLength: 128

                      - `server_tool_results: BetaManagedAgentsWebFetchURLSourceToolFilter or null`

                        Which of the web_search and web_fetch tools' results contribute URLs that may be fetched. Null when not set, which allows both.

                      - `user_input: BetaManagedAgentsWebFetchURLSourceUserInput or null`

                        Whether URLs in the text of user messages may be fetched. Null when not set, which allows them.

                        - `BetaManagedAgentsWebFetchURLSourceAll object`

                          Every URL from this source may be fetched. This is the default.

                        - `BetaManagedAgentsWebFetchURLSourceNone object`

                          This source contributes no URLs that may be fetched.

                    - `allowed_domains: optional array of string`

                    - `blocked_domains: optional array of string`

                    - `max_content_tokens: optional number or null`

                      format: int32

                  - `BetaManagedAgentsWebSearchToolConfig object`

                    Configuration for the web_search tool.

                    - `type: "web_search"`

                    - `enabled: boolean`

                    - `name: "web_search"`

                    - `permission_policy: BetaManagedAgentsAlwaysAllowPolicy or BetaManagedAgentsAlwaysAskPolicy or BetaManagedAgentsAutoPolicy`

                      Permission policy for tool execution.

                      - `BetaManagedAgentsAlwaysAllowPolicy object`

                        Tool calls are automatically approved without user confirmation.

                      - `BetaManagedAgentsAlwaysAskPolicy object`

                        Tool calls require user confirmation before execution.

                      - `BetaManagedAgentsAutoPolicy object`

                        The server decides each tool call individually: it judges, from the tool, its input, and the session content so far, whether the call is safe to execute or high-risk, and evaluates it to allow when judged safe and to deny when judged high-risk. A call the server cannot reach a judgement on evaluates to ask, or for some causes to deny, for example when the organization is out of credits or has reached a spend limit.

                    - `allowed_domains: optional array of string`

                    - `blocked_domains: optional array of string`

                    - `user_location: optional BetaManagedAgentsUserLocation or null`

                      Approximate user location for search result localization.

                      - `type: "approximate"`

                        Location precision. Only "approximate" is supported.

                      - `city: optional string or null`

                        City name.

                        minLength: 1, maxLength: 255

                      - `country: optional string or null`

                        Two-letter ISO 3166-1 country code, uppercase.

                        pattern: ^[A-Z]{2}$

                      - `region: optional string or null`

                        Region or state name.

                        minLength: 1, maxLength: 255

                      - `timezone: optional string or null`

                        IANA timezone identifier, e.g. "America/Los_Angeles".

                        minLength: 1, maxLength: 255

                - `default_config: BetaManagedAgentsAgentToolsetDefaultConfig`

                  Resolved default configuration for agent tools.

                  - `enabled: boolean`

                  - `permission_policy: BetaManagedAgentsAlwaysAllowPolicy or BetaManagedAgentsAlwaysAskPolicy or BetaManagedAgentsAutoPolicy`

                    Permission policy for tool execution.

                    - `BetaManagedAgentsAlwaysAllowPolicy object`

                      Tool calls are automatically approved without user confirmation.

                    - `BetaManagedAgentsAlwaysAskPolicy object`

                      Tool calls require user confirmation before execution.

                    - `BetaManagedAgentsAutoPolicy object`

                      The server decides each tool call individually: it judges, from the tool, its input, and the session content so far, whether the call is safe to execute or high-risk, and evaluates it to allow when judged safe and to deny when judged high-risk. A call the server cannot reach a judgement on evaluates to ask, or for some causes to deny, for example when the organization is out of credits or has reached a spend limit.

              - `BetaManagedAgentsMCPToolset object`

                - `type: "mcp_toolset"`

                - `configs: array of BetaManagedAgentsMCPToolConfig`

                  - `enabled: boolean`

                  - `name: string`

                  - `permission_policy: BetaManagedAgentsAlwaysAllowPolicy or BetaManagedAgentsAlwaysAskPolicy or BetaManagedAgentsAutoPolicy`

                    Permission policy for tool execution.

                    - `BetaManagedAgentsAlwaysAllowPolicy object`

                      Tool calls are automatically approved without user confirmation.

                    - `BetaManagedAgentsAlwaysAskPolicy object`

                      Tool calls require user confirmation before execution.

                    - `BetaManagedAgentsAutoPolicy object`

                      The server decides each tool call individually: it judges, from the tool, its input, and the session content so far, whether the call is safe to execute or high-risk, and evaluates it to allow when judged safe and to deny when judged high-risk. A call the server cannot reach a judgement on evaluates to ask, or for some causes to deny, for example when the organization is out of credits or has reached a spend limit.

                - `default_config: BetaManagedAgentsMCPToolsetDefaultConfig`

                  Resolved default configuration for all tools from an MCP server.

                  - `enabled: boolean`

                  - `permission_policy: BetaManagedAgentsAlwaysAllowPolicy or BetaManagedAgentsAlwaysAskPolicy or BetaManagedAgentsAutoPolicy`

                    Permission policy for tool execution.

                    - `BetaManagedAgentsAlwaysAllowPolicy object`

                      Tool calls are automatically approved without user confirmation.

                    - `BetaManagedAgentsAlwaysAskPolicy object`

                      Tool calls require user confirmation before execution.

                    - `BetaManagedAgentsAutoPolicy object`

                      The server decides each tool call individually: it judges, from the tool, its input, and the session content so far, whether the call is safe to execute or high-risk, and evaluates it to allow when judged safe and to deny when judged high-risk. A call the server cannot reach a judgement on evaluates to ask, or for some causes to deny, for example when the organization is out of credits or has reached a spend limit.

                - `mcp_server_name: string`

              - `BetaManagedAgentsCustomTool object`

                A custom tool as returned in API responses.

                - `type: "custom"`

                - `description: string`

                - `input_schema: BetaManagedAgentsCustomToolInputSchema`

                  JSON Schema for custom tool input parameters.

                  - `type: "object"`

                  - `properties: optional map[unknown] or null`

                  - `required: optional array of string or null`

                - `name: string`

                - `permission_policy: optional BetaManagedAgentsAlwaysAllowPolicy or BetaManagedAgentsAlwaysAskPolicy or BetaManagedAgentsAutoPolicy`

                  Permission policy for this tool. Can be absent when none was set, which means always_allow.

                  - `BetaManagedAgentsAlwaysAllowPolicy object`

                    Tool calls are automatically approved without user confirmation.

                  - `BetaManagedAgentsAlwaysAskPolicy object`

                    Tool calls require user confirmation before execution.

                  - `BetaManagedAgentsAutoPolicy object`

                    The server decides each tool call individually: it judges, from the tool, its input, and the session content so far, whether the call is safe to execute or high-risk, and evaluates it to allow when judged safe and to deny when judged high-risk. A call the server cannot reach a judgement on evaluates to ask, or for some causes to deny, for example when the organization is out of credits or has reached a spend limit.

              - `BetaManagedAgentsMemoryToolset20261030 object`

                The memory toolset of an agent, with every default filled in.

                - `type: "memory_toolset_20261030"`

                - `configs: array of BetaManagedAgentsMemoryToolConfig`

                  The entries the request sent, in its order. Empty if it sent none.

                  - `type: BetaManagedAgentsMemoryToolName`

                    The same value as `name`.

                    - `"memory_list"`

                    - `"memory_read"`

                    - `"memory_search"`

                    - `"memory_write"`

                    - `"memory_str_replace"`

                    - `"memory_append"`

                    - `"memory_delete"`

                  - `enabled: boolean`

                  - `name: BetaManagedAgentsMemoryToolName`

                    Memory tool identifier. `memory_list`, `memory_read` and `memory_search` read. `memory_write`, `memory_str_replace`, `memory_append` and `memory_delete` write.

                  - `permission_policy: BetaManagedAgentsAlwaysAllowPolicy or BetaManagedAgentsAlwaysAskPolicy or BetaManagedAgentsAutoPolicy`

                    Permission policy for tool execution.

                    - `BetaManagedAgentsAlwaysAllowPolicy object`

                      Tool calls are automatically approved without user confirmation.

                    - `BetaManagedAgentsAlwaysAskPolicy object`

                      Tool calls require user confirmation before execution.

                    - `BetaManagedAgentsAutoPolicy object`

                      The server decides each tool call individually: it judges, from the tool, its input, and the session content so far, whether the call is safe to execute or high-risk, and evaluates it to allow when judged safe and to deny when judged high-risk. A call the server cannot reach a judgement on evaluates to ask, or for some causes to deny, for example when the organization is out of credits or has reached a spend limit.

                - `default_config: BetaManagedAgentsAgentToolsetDefaultConfig`

                  Resolved default configuration for agent tools.

            - `version: number`

              Version of the agent the snapshot was taken from.

              format: int32

    - `name: string`

      Human-readable name of the agent.

    - `skills: array of BetaManagedAgentsSandboxSkill`

      Folders of skills available to the agent, with `{session_id}` filled in.

      - `BetaManagedAgentsSandboxPathSkill object`

        A folder in the session's sandbox that contains skills, as returned in API responses.

      - `BetaManagedAgentsS3MountSkill object`

        An S3 folder that contains skills, as returned in API responses.

    - `system: string or null`

      System prompt. Null if unset.

    - `tools: array of BetaManagedAgentsBedrockAgentTool`

      Tool configurations available to the agent.

      - `BetaManagedAgentsAgentToolset20260401 object`

      - `BetaManagedAgentsMCPToolset object`

      - `BetaManagedAgentsCustomTool object`

        A custom tool as returned in API responses.

      - `BetaManagedAgentsMemoryToolset20261030 object`

        The memory toolset of an agent, with every default filled in.

    - `version: number`

      Version of the agent the session was created from.

      format: int32

  - `archived_at: string or null`

    When the session was archived. Null if not archived.

    format: date-time

  - `budget: BetaManagedAgentsBudgetLimit or null`

    The session's enforced spend ceiling, or null when no budget is set. The field can also be absent: read that as no budget.

    - `type: "limit"`

    - `max_list_cost: BetaMonetaryAmount`

      Maximum list cost the session may accrue. List price is used regardless of any negotiated discount, so the cap fires at or before the actual charge.

      - `amount: string`

        Amount in minor units of the currency, as an integer decimal string with no leading zeros: "2500" is $25.00 and "50" is fifty cents. A string rather than a number so no float rounding is ever applied.

        maxLength: 19, pattern: ^(0|[1-9]\d*)$

      - `currency: BetaCurrency`

        Uppercase ISO-4217 currency code. `USD` is the only currency currently supported; the accepted set is closed and grows only when a new currency is priced.

  - `created_at: string`

    When the session was created.

    format: date-time

  - `created_by: BetaManagedAgentsCallerIdentity or null`

    The caller that created the session. Null when no creator was recorded.

    - `BetaManagedAgentsPersonActor object`

      A person who signed in through an identity provider.

      - `type: "person_actor"`

      - `issuer: string`

        The person's identity provider.

        maxLength: 512

      - `subject: string`

        The person's subject at that identity provider.

        maxLength: 1024

    - `BetaManagedAgentsRoleActor object`

      An IAM role.

      - `type: "role_actor"`

      - `arn: string`

        The IAM role's ARN.

        maxLength: 768

      - `role_id: string`

        The IAM role's unique ID.

        maxLength: 128

    - `BetaManagedAgentsIAMUserActor object`

      An IAM user.

      - `type: "iam_user_actor"`

      - `arn: string`

        The IAM user's ARN at the time of the request. Renaming the user changes its ARN and not its ID.

        maxLength: 768

      - `iam_user_id: string`

        The IAM user's unique ID.

        maxLength: 128

    - `BetaManagedAgentsRootUserActor object`

      The root user of an AWS account.

      - `type: "root_user_actor"`

      - `arn: string`

        The root user's ARN.

        maxLength: 768

  - `environment_id: string`

    ARN of the sandbox where the session's built-in tools run.

  - `metadata: map[string]`

    Arbitrary key-value metadata.

  - `outcome_evaluations: array of BetaManagedAgentsOutcomeEvaluationResource`

    Per-outcome evaluation state. Amazon Bedrock does not support outcomes, so the list is empty unless the session already holds one.

    - `type: "outcome_evaluation"`

    - `completed_at: string or null`

      When the outcome reached a terminal result. Null while `pending`/`running`/`evaluating`.

      format: date-time

    - `description: string`

      What the agent should produce.

    - `explanation: string or null`

      Grader's verdict text from the most recent evaluation. For `satisfied`, explains why criteria are met; for `needs_revision` (intermediate), what's missing; for `failed`, why unrecoverable.

    - `iteration: number`

      0-indexed revision cycle the outcome is currently on.

      format: int32

    - `outcome_id: string`

      Server-generated outc_ ID for this outcome.

    - `result: string`

      Current evaluation state. `pending` before the agent begins work; `running` while producing or revising; `evaluating` while the grader scores; `satisfied`/`max_iterations_reached`/`failed`/`interrupted` are terminal.

  - `resource_arn: string or null`

    ARN of the session itself, not of an IAM role. It never changes. Null for a session that was created without one.

    maxLength: 512

  - `resources: array of BetaManagedAgentsBedrockSessionResource`

    Resources of the session's sandbox. They cannot be changed after the session is created.

    - `BetaManagedAgentsBedrockMemoryStoreResource object`

      A memory store attached to an agent session on Amazon Bedrock. `name` and `description` are copied from the memory store when the session is created.

      - `type: "memory_store"`

      - `id: string`

        Unique identifier of the resource.

        pattern: ^sesrsc_(local_)?01[1-9A-HJ-NP-Za-km-z]{22}$

      - `access: "read_write" or "read_only"`

        Access mode for the store. `read_write` if the request didn't set it.

        - `"read_write"`

        - `"read_only"`

      - `created_at: string`

        When the resource was created.

        format: date-time

      - `description: string`

        Description of the memory store when the session was created. Empty string when the store has none.

      - `instructions: string or null`

        Per-attachment guidance for the agent on how to use this store. Null if unset.

      - `memory_store_id: string`

        ID of the attached memory store (`memstore_...`).

      - `name: string`

        Display name of the memory store when the session was created.

      - `updated_at: string`

        When the resource was last updated.

        format: date-time

    - `BetaManagedAgentsS3MountResource object`

      An S3 folder mounted into the session's sandbox.

      - `type: "s3_mount"`

      - `id: string`

        Unique identifier of the resource.

        pattern: ^sesrsc_(local_)?01[1-9A-HJ-NP-Za-km-z]{22}$

      - `created_at: string`

        When the resource was created.

        format: date-time

      - `description: string or null`

        What the folder holds. Null if unset.

      - `instructions: string or null`

        How the agent should use the folder. Null if unset.

      - `is_output: boolean`

        Whether the agent writes finished work here.

      - `mount_as: "read_write" or "read_only"`

        The mode the folder is mounted in each time the sandbox starts, as set when the session was created. It does not report the folder's current mode.

        - `"read_write"`

        - `"read_only"`

      - `mount_path: string`

        Where the folder is mounted in the sandbox.

      - `region: string`

        AWS Region of the bucket.

      - `s3_uri: string`

        The S3 folder, with `{session_id}` filled in and exactly one trailing `/`.

      - `updated_at: string`

        When the resource was last updated.

        format: date-time

    - `BetaManagedAgentsS3ObjectResource object`

      One S3 object copied into the session's sandbox.

      - `type: "s3_object"`

      - `id: string`

        Unique identifier of the resource.

        pattern: ^sesrsc_(local_)?01[1-9A-HJ-NP-Za-km-z]{22}$

      - `created_at: string`

        When the resource was created.

        format: date-time

      - `description: string or null`

        What the file holds. Null if unset.

      - `instructions: string or null`

        How the agent should use the file. Null if unset.

      - `mount_path: string`

        Full path of the copied file in the sandbox.

      - `region: string`

        AWS Region of the bucket.

      - `s3_uri: string`

        The S3 object, with `{session_id}` filled in.

      - `updated_at: string`

        When the resource was last updated.

        format: date-time

    - `BetaManagedAgentsSandboxPathResource object`

      A folder or file that the session's sandbox already holds.

      - `type: "sandbox_path"`

      - `id: string`

        Unique identifier of the resource.

        pattern: ^sesrsc_(local_)?01[1-9A-HJ-NP-Za-km-z]{22}$

      - `created_at: string`

        When the resource was created.

        format: date-time

      - `description: string or null`

        What the path holds. Null if unset.

      - `instructions: string or null`

        How the agent should use the path. Null if unset.

      - `is_output: boolean`

        Whether the agent writes finished work here.

      - `path: string`

        Absolute path of the folder or file.

      - `updated_at: string`

        When the resource was last updated.

        format: date-time

  - `stats: BetaManagedAgentsSessionStats`

    Timing statistics for the session.

    - `active_seconds: optional number`

      Cumulative time in seconds the session spent in `running` status. Excludes idle time.

      format: double

    - `duration_seconds: optional number`

      Elapsed time since session creation in seconds. For terminated sessions, frozen at the final update.

      format: double

  - `status: "rescheduling" or "running" or "idle" or "terminated"`

    Current status of the session.

    - `"rescheduling"`

      Transient error occurred, retrying automatically.

    - `"running"`

      Agent is actively executing.

    - `"idle"`

      Agent is waiting for input, including user messages or tool confirmations. Sessions start in idle.

    - `"terminated"`

      Session has ended, either due to an error or completion.

  - `title: string or null`

    Human-readable session title. Null until set.

  - `updated_at: string`

    When the session was last updated.

    format: date-time

  - `usage: BetaManagedAgentsSessionUsage`

    Cumulative token usage for the session.

    - `active_seconds: optional number`

      Cumulative time in seconds during which the session had at least one thread in running status. Overlapping activity from concurrent threads is counted once, unlike `stats.active_seconds`, which sums each thread's own active time. This is the duration the session's runtime cost is priced on.

      format: double

    - `cache_creation: optional BetaManagedAgentsCacheCreationUsage`

      Tokens used to create prompt cache entries, broken down by cache TTL.

      - `ephemeral_1h_input_tokens: optional number`

        Tokens used to create 1-hour ephemeral cache entries.

        format: int64

      - `ephemeral_5m_input_tokens: optional number`

        Tokens used to create 5-minute ephemeral cache entries.

        format: int64

    - `cache_read_input_tokens: optional number`

      Total tokens read from prompt cache.

      format: int64

    - `input_tokens: optional number`

      Total input tokens consumed across all turns.

      format: int64

    - `list_cost: optional BetaMonetaryAmount or null`

      Cumulative list cost of the session across all turns, priced at public list rates. Absent until cost tracking is available for the session.

    - `output_tokens: optional number`

      Total output tokens generated across all turns.

      format: int64

    - `server_tool_use: optional BetaManagedAgentsServerToolUsage or null`

      Cumulative server-executed tool usage across all turns. Absent until server-tool tracking is available for the session.

      - `web_fetch_requests: optional number`

        Number of server-executed web fetch requests.

        format: int32

      - `web_search_requests: optional number`

        Number of server-executed web search requests.

        format: int32

  - `working_directory: string`

    Absolute path in the sandbox where the session's built-in tools start.

  - `execution_identity: optional BetaManagedAgentsBedrockExecutionIdentity or null`

    The IAM role that the session runs as, as an object: `{"type": "aws_role", "role_arn": "<role ARN>"}`. The role is set when the session is created and does not change. It is not the execution role of the sandbox that `environment_id` names. This field is null only for a session that was stored with no role, which no request can create.

    - `BetaManagedAgentsAWSRoleExecutionIdentity object`

      An AWS IAM role principal as returned in API responses.

      - `type: "aws_role"`

      - `role_arn: string`

        The IAM role's ARN.

### Example

```bash
curl https://bedrock.$AWS_REGION.amazonaws.com/anthropic/v1/sessions/$SESSION_ID \
    -H 'Content-Type: application/json' \
    -H 'anthropic-version: 2026-10-21' \
    -H 'anthropic-beta: managed-agents-2026-04-01' \
    --aws-sigv4 "aws:amz:$AWS_REGION:bedrock" \
    --user "$AWS_ACCESS_KEY_ID:$AWS_SECRET_ACCESS_KEY" \
    -H "x-amz-security-token: $AWS_SESSION_TOKEN" \
    -d '{
          "title": "Claim 2291"
        }'
```

#### Response (200)

```json
{
  "id": "sesn_011CZkZAtmR3yMPDzynEDxu7",
  "agent": {
    "id": "agent_011CZkYpogX7uDKUyvBTophP",
    "description": "A general-purpose starter agent.",
    "mcp_servers": [],
    "model": {
      "id": "us.anthropic.claude-sonnet-5-5",
      "effort": {
        "type": "low"
      },
      "inference_geo": "inference_geo",
      "speed": "standard"
    },
    "multiagent": null,
    "name": "My First Agent",
    "skills": [
      {
        "path": "/opt/company-skills",
        "type": "sandbox_path"
      }
    ],
    "system": "You are a general-purpose agent that can research, write code, run commands, and use connected tools to complete the user's task end to end.",
    "tools": [
      {
        "configs": [],
        "default_config": {
          "enabled": true,
          "permission_policy": {
            "type": "always_ask"
          }
        },
        "type": "agent_toolset_20260401"
      }
    ],
    "type": "agent",
    "version": 1
  },
  "archived_at": null,
  "budget": null,
  "created_at": "2026-03-15T10:00:00Z",
  "created_by": {
    "arn": "arn:aws:iam::111122223333:role/ExampleRole",
    "role_id": "AROAEXAMPLEID",
    "type": "role_actor"
  },
  "environment_id": "arn:aws:bedrock-agentcore:us-east-1:111122223333:runtime/example-sandbox-a1b2c3d4e5",
  "metadata": {
    "foo": "bar"
  },
  "outcome_evaluations": [],
  "resource_arn": null,
  "resources": [
    {
      "id": "sesrsc_011CZkZB2nPq8yVxKdE4wQ1b",
      "created_at": "2026-03-15T10:00:00Z",
      "description": "The finished claim report",
      "instructions": null,
      "is_output": true,
      "mount_as": "read_write",
      "mount_path": "/mnt/outputs",
      "region": "us-east-1",
      "s3_uri": "s3://acme-agents/outputs/sesn_011CZkZAtmR3yMPDzynEDxu7/",
      "type": "s3_mount",
      "updated_at": "2026-03-15T10:00:00Z"
    }
  ],
  "stats": {
    "active_seconds": 0,
    "duration_seconds": 0
  },
  "status": "idle",
  "title": "Claim 2291",
  "type": "session",
  "updated_at": "2026-03-15T10:00:00Z",
  "usage": {
    "active_seconds": 0,
    "cache_creation": {
      "ephemeral_1h_input_tokens": 0,
      "ephemeral_5m_input_tokens": 0
    },
    "cache_read_input_tokens": 0,
    "input_tokens": 0,
    "list_cost": {
      "amount": "2500",
      "currency": "USD"
    },
    "output_tokens": 0,
    "server_tool_use": {
      "web_fetch_requests": 0,
      "web_search_requests": 3
    }
  },
  "working_directory": "/mnt/workspace",
  "execution_identity": {
    "role_arn": "arn:aws:iam::111122223333:role/ExampleRole",
    "type": "aws_role"
  }
}
```

## Delete Session

**DELETE** `/anthropic/v1/sessions/{session_id}`

Delete Session

### Path parameters

- `session_id: string`

  Unique identifier of the session to delete.

### Headers

- `"anthropic-version": optional string`

  The version of the Claude API you want to use.

  Read more about versioning and our version history [here](https://platform.claude.com/docs/en/api/versioning?sdk=http).

- `"anthropic-beta": optional array of AnthropicBeta`

  This endpoint is in beta: requests must send `managed-agents-2026-04-01` in this header.

  - `string`

  - `"computer-use-2024-10-22"`

  - `"computer-use-2025-01-24"`

  - `"output-128k-2025-02-19"`

  - `"mcp-client-2025-04-04"`

  - `"mcp-client-2025-11-20"`

  - `"dev-full-thinking-2025-05-14"`

  - `"interleaved-thinking-2025-05-14"`

  - `"code-execution-2025-05-22"`

  - `"context-1m-2025-08-07"`

  - `"context-management-2025-06-27"`

  - `"model-context-window-exceeded-2025-08-26"`

  - `"fast-mode-2026-02-01"`

  - `"output-300k-2026-03-24"`

  - `"user-profiles-2026-03-24"`

  - `"user-profiles-2026-08-18"`

  - `"user-profiles-2026-09-04"`

  - `"advisor-tool-2026-03-01"`

  - `"managed-agents-2026-04-01"`

  - `"dreaming-2026-04-21"`

  - `"thinking-token-count-2026-05-13"`

  - `"server-side-fallback-2026-06-01"`

  - `"server-side-fallback-2026-07-01"`

  - `"fallback-credit-2026-06-01"`

  - `"fallback-credit-2026-07-01"`

  - `"agent-memory-2026-07-22"`

  - `"mid-conversation-tool-changes-2026-07-01"`

  - `"compact-2026-01-12"`

  - `"computer-use-2025-11-24"`

  - `"mcp-tunnels-2026-06-22"`

  - `"structured-outputs-2025-11-13"`

  - `"task-budgets-2026-03-13"`

  - `"thinking-display-updates-2026-08-18"`

  - `"mid-conversation-output-config-2026-07-01"`

  - `"thinking-binding-controls-2026-08-01"`

  - `"mid-conversation-system-clear-at-2026-08-21"`

  - `"compact-2026-09-04"`

  - `"inline-tools-2026-09-15"`

  - `"mcp-client-2026-09-15"`

  - `"ce-plugins-2026-09-01"`

  - `"spend-limit-reads-2026-09-26"`

  - `"telemetry-destinations-2026-08-11"`

  - `"webhooks-2026-10-07"`

  - `"admin-user-sign-out-2026-10-08"`

  - `"message-threads-2026-08-12"`

  - `"analytics-usage-cost-2026-08-24"`

  - `"experimental-claude-tag-2026-10-21"`

  - `"admin-ip-allowlist-2026-10-22"`

  - `"ce-claude-code-managed-settings-2026-10-06"`

  - `"ce-connectors-2026-09-16"`

  - `"ce-project-tags-2026-10-09"`

  - `"efs-2026-10-01"`

  - `"google-managed-data-controls-2026-09-01"`

  - `"mcp-client-2026-11-21"`

  - `"platform-efs-attestation-2026-11-05"`

  - `"resumption-2026-10-08"`

  - `"thinking-display-titles-2026-12-01"`

  - `"user-profiles-billing-2026-10-01"`

### Returns

- `BetaManagedAgentsDeletedSession object`

  Confirmation that a `session` has been permanently deleted.

  - `type: "session_deleted"`

  - `session_id: string`

    ID of the deleted session.

  - `id: string`

    **Deprecated**: Use `session_id` instead.

### Example

```bash
curl https://bedrock.$AWS_REGION.amazonaws.com/anthropic/v1/sessions/$SESSION_ID \
    -X DELETE \
    -H 'anthropic-version: 2026-10-21' \
    -H 'anthropic-beta: managed-agents-2026-04-01' \
    --aws-sigv4 "aws:amz:$AWS_REGION:bedrock" \
    --user "$AWS_ACCESS_KEY_ID:$AWS_SECRET_ACCESS_KEY" \
    -H "x-amz-security-token: $AWS_SESSION_TOKEN"
```

#### Response (200)

```json
{
  "id": "sesn_011CZkZAtmR3yMPDzynEDxu7",
  "session_id": "sesn_011CZkZAtmR3yMPDzynEDxu7",
  "type": "session_deleted"
}
```

## Archive Session

**POST** `/anthropic/v1/sessions/{session_id}/archive`

Archive Session

### Path parameters

- `session_id: string`

  Unique identifier of the session to archive.

### Headers

- `"anthropic-version": optional string`

  The version of the Claude API you want to use.

  Read more about versioning and our version history [here](https://platform.claude.com/docs/en/api/versioning?sdk=http).

- `"anthropic-beta": optional array of AnthropicBeta`

  This endpoint is in beta: requests must send `managed-agents-2026-04-01` in this header.

  - `string`

  - `"computer-use-2024-10-22"`

  - `"computer-use-2025-01-24"`

  - `"output-128k-2025-02-19"`

  - `"mcp-client-2025-04-04"`

  - `"mcp-client-2025-11-20"`

  - `"dev-full-thinking-2025-05-14"`

  - `"interleaved-thinking-2025-05-14"`

  - `"code-execution-2025-05-22"`

  - `"context-1m-2025-08-07"`

  - `"context-management-2025-06-27"`

  - `"model-context-window-exceeded-2025-08-26"`

  - `"fast-mode-2026-02-01"`

  - `"output-300k-2026-03-24"`

  - `"user-profiles-2026-03-24"`

  - `"user-profiles-2026-08-18"`

  - `"user-profiles-2026-09-04"`

  - `"advisor-tool-2026-03-01"`

  - `"managed-agents-2026-04-01"`

  - `"dreaming-2026-04-21"`

  - `"thinking-token-count-2026-05-13"`

  - `"server-side-fallback-2026-06-01"`

  - `"server-side-fallback-2026-07-01"`

  - `"fallback-credit-2026-06-01"`

  - `"fallback-credit-2026-07-01"`

  - `"agent-memory-2026-07-22"`

  - `"mid-conversation-tool-changes-2026-07-01"`

  - `"compact-2026-01-12"`

  - `"computer-use-2025-11-24"`

  - `"mcp-tunnels-2026-06-22"`

  - `"structured-outputs-2025-11-13"`

  - `"task-budgets-2026-03-13"`

  - `"thinking-display-updates-2026-08-18"`

  - `"mid-conversation-output-config-2026-07-01"`

  - `"thinking-binding-controls-2026-08-01"`

  - `"mid-conversation-system-clear-at-2026-08-21"`

  - `"compact-2026-09-04"`

  - `"inline-tools-2026-09-15"`

  - `"mcp-client-2026-09-15"`

  - `"ce-plugins-2026-09-01"`

  - `"spend-limit-reads-2026-09-26"`

  - `"telemetry-destinations-2026-08-11"`

  - `"webhooks-2026-10-07"`

  - `"admin-user-sign-out-2026-10-08"`

  - `"message-threads-2026-08-12"`

  - `"analytics-usage-cost-2026-08-24"`

  - `"experimental-claude-tag-2026-10-21"`

  - `"admin-ip-allowlist-2026-10-22"`

  - `"ce-claude-code-managed-settings-2026-10-06"`

  - `"ce-connectors-2026-09-16"`

  - `"ce-project-tags-2026-10-09"`

  - `"efs-2026-10-01"`

  - `"google-managed-data-controls-2026-09-01"`

  - `"mcp-client-2026-11-21"`

  - `"platform-efs-attestation-2026-11-05"`

  - `"resumption-2026-10-08"`

  - `"thinking-display-titles-2026-12-01"`

  - `"user-profiles-billing-2026-10-01"`

### Returns

- `BetaManagedAgentsBedrockSession object`

  A Managed Agents `session` on Amazon Bedrock.

  - `type: "session"`

  - `id: string`

    Unique identifier of the session.

    maxLength: 64, pattern: ^sesn_(local_)?01[1-9A-HJ-NP-Za-km-z]{22,}$

  - `agent: BetaManagedAgentsBedrockSessionAgent`

    The session's copy of its agent.

    - `type: "agent"`

    - `id: string`

      Unique identifier of the agent.

    - `description: string or null`

      Description of what the agent does. Null if unset.

    - `mcp_servers: array of BetaManagedAgentsGatewayMCPServer`

      MCP servers the agent connects to.

      - `BetaManagedAgentsAWSAgentCoreGatewayMCPServer object`

        MCP server connection through an Amazon Bedrock AgentCore gateway as returned in API responses.

        - `type: "aws_agentcore_gateway"`

        - `gateway_arn: string`

          ARN of the gateway.

        - `name: string`

          Unique name of this server, referenced by mcp_toolset configurations.

    - `model: BetaManagedAgentsModelConfig`

      Model the agent uses.

      - `id: BetaManagedAgentsModel`

        The model that will power your agent.

        See [models](https://docs.anthropic.com/en/docs/models-overview) for additional details and options.

        - `"claude-opus-5-6"`

          Powerful intelligence for coding, knowledge work, and long-running agents

        - `"claude-sonnet-5-6"`

          Efficient model for coding and agents

        - `"claude-fable-5-2"`

          Built for the most ambitious work in coding, enterprise workflows, and the sciences

        - `"claude-haiku-5-5"`

          Fastest model for high-volume, real-time tasks

        - `"claude-sonnet-5-5"`

          Efficient model for coding and agents

        - `"claude-opus-5-5"`

          Powerful intelligence for coding, knowledge work, and long-running agents

        - `"claude-fable-5-1"`

          Frontier intelligence for ambitious tasks across coding, scientific discovery, and enterprise workflows

        - `"claude-sonnet-5"`

          Efficient model for coding and agents

        - `"claude-fable-5"`

          Next generation of intelligence for the hardest knowledge work and coding problems

        - `"claude-opus-5"`

          Powerful intelligence for long-running agents and coding

        - `"claude-opus-4-8"`

          Powerful intelligence for long-running agents and coding

        - `"claude-opus-4-7"`

          Powerful intelligence for long-running agents and coding

        - `"claude-opus-4-6"`

          Powerful intelligence for long-running agents and coding

        - `"claude-sonnet-4-6"`

          Best combination of speed and intelligence

        - `"claude-haiku-4-5"`

        - `"claude-haiku-4-5-20251001"`

        - `"claude-opus-4-5"`

          **Deprecated**: Will reach end-of-life on January 22, 2027. Please migrate to claude-opus-5-5. Visit https://docs.anthropic.com/en/docs/resources/model-deprecations for more information.

          Powerful intelligence for long-running agents and coding

        - `"claude-opus-4-5-20251101"`

          **Deprecated**: Will reach end-of-life on January 22, 2027. Please migrate to claude-opus-5-5. Visit https://docs.anthropic.com/en/docs/resources/model-deprecations for more information.

          Powerful intelligence for long-running agents and coding

        - `string`

      - `effort: optional BetaManagedAgentsEffortLow or BetaManagedAgentsEffortMedium or BetaManagedAgentsEffortHigh or 2 more`

        How hard Claude works on each inference call. One of `low`, `medium`, `high`, `xhigh`, `max`. Always present; resolved to the per-model default at save time when not supplied.

        - `BetaManagedAgentsEffortLow object`

          Low effort. Favors latency over reasoning depth.

          - `type: "low"`

        - `BetaManagedAgentsEffortMedium object`

          Medium effort. Balances latency and reasoning depth.

          - `type: "medium"`

        - `BetaManagedAgentsEffortHigh object`

          High effort. Favors reasoning depth.

          - `type: "high"`

        - `BetaManagedAgentsEffortXHigh object`

          Extra-high effort. Not all models accept this level.

          - `type: "xhigh"`

        - `BetaManagedAgentsEffortMax object`

          Maximum effort. Favors reasoning depth over latency.

          - `type: "max"`

      - `inference_geo: optional string`

        Geographic region for model inference. When unset, requests fall through to the workspace's default_inference_geo.

      - `speed: optional "standard" or "fast"`

        Inference speed mode. `fast` provides significantly faster output token generation at premium pricing. Defaults to `standard`. Not all models support `fast`; invalid combinations are rejected at create time.

        - `"standard"`

        - `"fast"`

    - `multiagent: BetaManagedAgentsBedrockSessionMultiagent or null`

      Resolved multiagent orchestration configuration. Null when the agent is single-threaded.

      - `BetaManagedAgentsBedrockSessionMultiagentCoordinator object`

        Resolved coordinator topology with full agent definitions for each roster member.

        - `type: "coordinator"`

        - `agents: array of BetaManagedAgentsBedrockSessionRosterEntry`

          Full `agent` definitions the coordinator may spawn as session threads.

          - `BetaManagedAgentsBedrockSessionThreadAgent object`

            Resolved `agent` definition for a single `session_thread` on Amazon Bedrock. Snapshot of the agent at thread creation time. The multiagent roster is not repeated here; read it from the session's `agent`.

            - `type: "agent"`

            - `id: string`

              Unique identifier of the agent.

            - `description: string or null`

              Description of what the agent does. Null if unset.

            - `mcp_servers: array of BetaManagedAgentsGatewayMCPServer`

              MCP servers the agent connects to.

              - `BetaManagedAgentsAWSAgentCoreGatewayMCPServer object`

                MCP server connection through an Amazon Bedrock AgentCore gateway as returned in API responses.

            - `model: BetaManagedAgentsModelConfig`

              Model the agent uses.

            - `name: string`

              Human-readable name of the agent.

            - `skills: array of BetaManagedAgentsSandboxSkill`

              Folders of skills available to the agent, with `{session_id}` filled in.

              - `BetaManagedAgentsSandboxPathSkill object`

                A folder in the session's sandbox that contains skills, as returned in API responses.

                - `type: "sandbox_path"`

                - `path: string`

                  Absolute path of the folder.

              - `BetaManagedAgentsS3MountSkill object`

                An S3 folder that contains skills, as returned in API responses.

                - `type: "s3_mount"`

                - `mount_path: string`

                  Where the folder is mounted in the sandbox.

                - `region: string`

                  AWS Region of the bucket.

                - `s3_uri: string`

                  The S3 folder, with exactly one trailing `/`. `{session_id}` is returned as written.

            - `system: string or null`

              System prompt. Null if unset.

            - `tools: array of BetaManagedAgentsBedrockAgentTool`

              Tool configurations available to the agent.

              - `BetaManagedAgentsAgentToolset20260401 object`

                - `type: "agent_toolset_20260401"`

                - `configs: array of BetaManagedAgentsAgentToolConfig`

                  - `BetaManagedAgentsBashToolConfig object`

                    Configuration for the bash tool.

                    - `type: "bash"`

                    - `enabled: boolean`

                    - `name: "bash"`

                    - `permission_policy: BetaManagedAgentsAlwaysAllowPolicy or BetaManagedAgentsAlwaysAskPolicy or BetaManagedAgentsAutoPolicy`

                      Permission policy for tool execution.

                      - `BetaManagedAgentsAlwaysAllowPolicy object`

                        Tool calls are automatically approved without user confirmation.

                        - `type: "always_allow"`

                      - `BetaManagedAgentsAlwaysAskPolicy object`

                        Tool calls require user confirmation before execution.

                        - `type: "always_ask"`

                      - `BetaManagedAgentsAutoPolicy object`

                        The server decides each tool call individually: it judges, from the tool, its input, and the session content so far, whether the call is safe to execute or high-risk, and evaluates it to allow when judged safe and to deny when judged high-risk. A call the server cannot reach a judgement on evaluates to ask, or for some causes to deny, for example when the organization is out of credits or has reached a spend limit.

                        - `type: "auto"`

                  - `BetaManagedAgentsEditToolConfig object`

                    Configuration for the edit tool.

                    - `type: "edit"`

                    - `enabled: boolean`

                    - `name: "edit"`

                    - `permission_policy: BetaManagedAgentsAlwaysAllowPolicy or BetaManagedAgentsAlwaysAskPolicy or BetaManagedAgentsAutoPolicy`

                      Permission policy for tool execution.

                      - `BetaManagedAgentsAlwaysAllowPolicy object`

                        Tool calls are automatically approved without user confirmation.

                      - `BetaManagedAgentsAlwaysAskPolicy object`

                        Tool calls require user confirmation before execution.

                      - `BetaManagedAgentsAutoPolicy object`

                        The server decides each tool call individually: it judges, from the tool, its input, and the session content so far, whether the call is safe to execute or high-risk, and evaluates it to allow when judged safe and to deny when judged high-risk. A call the server cannot reach a judgement on evaluates to ask, or for some causes to deny, for example when the organization is out of credits or has reached a spend limit.

                  - `BetaManagedAgentsReadToolConfig object`

                    Configuration for the read tool.

                    - `type: "read"`

                    - `enabled: boolean`

                    - `name: "read"`

                    - `permission_policy: BetaManagedAgentsAlwaysAllowPolicy or BetaManagedAgentsAlwaysAskPolicy or BetaManagedAgentsAutoPolicy`

                      Permission policy for tool execution.

                      - `BetaManagedAgentsAlwaysAllowPolicy object`

                        Tool calls are automatically approved without user confirmation.

                      - `BetaManagedAgentsAlwaysAskPolicy object`

                        Tool calls require user confirmation before execution.

                      - `BetaManagedAgentsAutoPolicy object`

                        The server decides each tool call individually: it judges, from the tool, its input, and the session content so far, whether the call is safe to execute or high-risk, and evaluates it to allow when judged safe and to deny when judged high-risk. A call the server cannot reach a judgement on evaluates to ask, or for some causes to deny, for example when the organization is out of credits or has reached a spend limit.

                  - `BetaManagedAgentsWriteToolConfig object`

                    Configuration for the write tool.

                    - `type: "write"`

                    - `enabled: boolean`

                    - `name: "write"`

                    - `permission_policy: BetaManagedAgentsAlwaysAllowPolicy or BetaManagedAgentsAlwaysAskPolicy or BetaManagedAgentsAutoPolicy`

                      Permission policy for tool execution.

                      - `BetaManagedAgentsAlwaysAllowPolicy object`

                        Tool calls are automatically approved without user confirmation.

                      - `BetaManagedAgentsAlwaysAskPolicy object`

                        Tool calls require user confirmation before execution.

                      - `BetaManagedAgentsAutoPolicy object`

                        The server decides each tool call individually: it judges, from the tool, its input, and the session content so far, whether the call is safe to execute or high-risk, and evaluates it to allow when judged safe and to deny when judged high-risk. A call the server cannot reach a judgement on evaluates to ask, or for some causes to deny, for example when the organization is out of credits or has reached a spend limit.

                  - `BetaManagedAgentsGlobToolConfig object`

                    Configuration for the glob tool.

                    - `type: "glob"`

                    - `enabled: boolean`

                    - `name: "glob"`

                    - `permission_policy: BetaManagedAgentsAlwaysAllowPolicy or BetaManagedAgentsAlwaysAskPolicy or BetaManagedAgentsAutoPolicy`

                      Permission policy for tool execution.

                      - `BetaManagedAgentsAlwaysAllowPolicy object`

                        Tool calls are automatically approved without user confirmation.

                      - `BetaManagedAgentsAlwaysAskPolicy object`

                        Tool calls require user confirmation before execution.

                      - `BetaManagedAgentsAutoPolicy object`

                        The server decides each tool call individually: it judges, from the tool, its input, and the session content so far, whether the call is safe to execute or high-risk, and evaluates it to allow when judged safe and to deny when judged high-risk. A call the server cannot reach a judgement on evaluates to ask, or for some causes to deny, for example when the organization is out of credits or has reached a spend limit.

                  - `BetaManagedAgentsGrepToolConfig object`

                    Configuration for the grep tool.

                    - `type: "grep"`

                    - `enabled: boolean`

                    - `name: "grep"`

                    - `permission_policy: BetaManagedAgentsAlwaysAllowPolicy or BetaManagedAgentsAlwaysAskPolicy or BetaManagedAgentsAutoPolicy`

                      Permission policy for tool execution.

                      - `BetaManagedAgentsAlwaysAllowPolicy object`

                        Tool calls are automatically approved without user confirmation.

                      - `BetaManagedAgentsAlwaysAskPolicy object`

                        Tool calls require user confirmation before execution.

                      - `BetaManagedAgentsAutoPolicy object`

                        The server decides each tool call individually: it judges, from the tool, its input, and the session content so far, whether the call is safe to execute or high-risk, and evaluates it to allow when judged safe and to deny when judged high-risk. A call the server cannot reach a judgement on evaluates to ask, or for some causes to deny, for example when the organization is out of credits or has reached a spend limit.

                  - `BetaManagedAgentsWebFetchToolConfig object`

                    Configuration for the web_fetch tool.

                    - `type: "web_fetch"`

                    - `enabled: boolean`

                    - `name: "web_fetch"`

                    - `permission_policy: BetaManagedAgentsAlwaysAllowPolicy or BetaManagedAgentsAlwaysAskPolicy or BetaManagedAgentsAutoPolicy`

                      Permission policy for tool execution.

                      - `BetaManagedAgentsAlwaysAllowPolicy object`

                        Tool calls are automatically approved without user confirmation.

                      - `BetaManagedAgentsAlwaysAskPolicy object`

                        Tool calls require user confirmation before execution.

                      - `BetaManagedAgentsAutoPolicy object`

                        The server decides each tool call individually: it judges, from the tool, its input, and the session content so far, whether the call is safe to execute or high-risk, and evaluates it to allow when judged safe and to deny when judged high-risk. A call the server cannot reach a judgement on evaluates to ask, or for some causes to deny, for example when the organization is out of credits or has reached a spend limit.

                    - `url_sources: BetaManagedAgentsWebFetchURLSources or null`

                      Which sources contribute URLs the tool may fetch, always in the object form. Null when not set, which allows every source.

                      - `client_tool_results: BetaManagedAgentsWebFetchURLSourceToolFilter or null`

                        Which custom tools' results contribute URLs that may be fetched. Null when not set, which allows every custom tool's results.

                        - `BetaManagedAgentsWebFetchURLSourceAll object`

                          Every URL from this source may be fetched. This is the default.

                          - `type: "all"`

                        - `BetaManagedAgentsWebFetchURLSourceNone object`

                          This source contributes no URLs that may be fetched.

                          - `type: "none"`

                        - `BetaManagedAgentsWebFetchURLSourceOnly object`

                          Only the named tools' results contribute URLs that may be fetched.

                          - `type: "only"`

                          - `tools: array of BetaManagedAgentsWebFetchURLSourceToolReference`

                            The tools whose results contribute. Between 1 and 128 entries, each with a different name. An empty list is rejected; use "none" to allow no tool's results.

                            - `type: "tool_reference"`

                              Must be "tool_reference".

                            - `name: string`

                              Name of the tool. Compared exactly, so upper and lower case letters are different.

                              minLength: 1, maxLength: 128

                        - `BetaManagedAgentsWebFetchURLSourceExcept object`

                          Every tool's results contribute URLs that may be fetched, except the named tools' results.

                          - `type: "except"`

                          - `tools: array of BetaManagedAgentsWebFetchURLSourceToolReference`

                            The tools whose results do not contribute. Between 1 and 128 entries, each with a different name. An empty list is rejected; use "all" to leave out no tool's results.

                            - `type: "tool_reference"`

                              Must be "tool_reference".

                            - `name: string`

                              Name of the tool. Compared exactly, so upper and lower case letters are different.

                              minLength: 1, maxLength: 128

                      - `server_tool_results: BetaManagedAgentsWebFetchURLSourceToolFilter or null`

                        Which of the web_search and web_fetch tools' results contribute URLs that may be fetched. Null when not set, which allows both.

                      - `user_input: BetaManagedAgentsWebFetchURLSourceUserInput or null`

                        Whether URLs in the text of user messages may be fetched. Null when not set, which allows them.

                        - `BetaManagedAgentsWebFetchURLSourceAll object`

                          Every URL from this source may be fetched. This is the default.

                        - `BetaManagedAgentsWebFetchURLSourceNone object`

                          This source contributes no URLs that may be fetched.

                    - `allowed_domains: optional array of string`

                    - `blocked_domains: optional array of string`

                    - `max_content_tokens: optional number or null`

                      format: int32

                  - `BetaManagedAgentsWebSearchToolConfig object`

                    Configuration for the web_search tool.

                    - `type: "web_search"`

                    - `enabled: boolean`

                    - `name: "web_search"`

                    - `permission_policy: BetaManagedAgentsAlwaysAllowPolicy or BetaManagedAgentsAlwaysAskPolicy or BetaManagedAgentsAutoPolicy`

                      Permission policy for tool execution.

                      - `BetaManagedAgentsAlwaysAllowPolicy object`

                        Tool calls are automatically approved without user confirmation.

                      - `BetaManagedAgentsAlwaysAskPolicy object`

                        Tool calls require user confirmation before execution.

                      - `BetaManagedAgentsAutoPolicy object`

                        The server decides each tool call individually: it judges, from the tool, its input, and the session content so far, whether the call is safe to execute or high-risk, and evaluates it to allow when judged safe and to deny when judged high-risk. A call the server cannot reach a judgement on evaluates to ask, or for some causes to deny, for example when the organization is out of credits or has reached a spend limit.

                    - `allowed_domains: optional array of string`

                    - `blocked_domains: optional array of string`

                    - `user_location: optional BetaManagedAgentsUserLocation or null`

                      Approximate user location for search result localization.

                      - `type: "approximate"`

                        Location precision. Only "approximate" is supported.

                      - `city: optional string or null`

                        City name.

                        minLength: 1, maxLength: 255

                      - `country: optional string or null`

                        Two-letter ISO 3166-1 country code, uppercase.

                        pattern: ^[A-Z]{2}$

                      - `region: optional string or null`

                        Region or state name.

                        minLength: 1, maxLength: 255

                      - `timezone: optional string or null`

                        IANA timezone identifier, e.g. "America/Los_Angeles".

                        minLength: 1, maxLength: 255

                - `default_config: BetaManagedAgentsAgentToolsetDefaultConfig`

                  Resolved default configuration for agent tools.

                  - `enabled: boolean`

                  - `permission_policy: BetaManagedAgentsAlwaysAllowPolicy or BetaManagedAgentsAlwaysAskPolicy or BetaManagedAgentsAutoPolicy`

                    Permission policy for tool execution.

                    - `BetaManagedAgentsAlwaysAllowPolicy object`

                      Tool calls are automatically approved without user confirmation.

                    - `BetaManagedAgentsAlwaysAskPolicy object`

                      Tool calls require user confirmation before execution.

                    - `BetaManagedAgentsAutoPolicy object`

                      The server decides each tool call individually: it judges, from the tool, its input, and the session content so far, whether the call is safe to execute or high-risk, and evaluates it to allow when judged safe and to deny when judged high-risk. A call the server cannot reach a judgement on evaluates to ask, or for some causes to deny, for example when the organization is out of credits or has reached a spend limit.

              - `BetaManagedAgentsMCPToolset object`

                - `type: "mcp_toolset"`

                - `configs: array of BetaManagedAgentsMCPToolConfig`

                  - `enabled: boolean`

                  - `name: string`

                  - `permission_policy: BetaManagedAgentsAlwaysAllowPolicy or BetaManagedAgentsAlwaysAskPolicy or BetaManagedAgentsAutoPolicy`

                    Permission policy for tool execution.

                    - `BetaManagedAgentsAlwaysAllowPolicy object`

                      Tool calls are automatically approved without user confirmation.

                    - `BetaManagedAgentsAlwaysAskPolicy object`

                      Tool calls require user confirmation before execution.

                    - `BetaManagedAgentsAutoPolicy object`

                      The server decides each tool call individually: it judges, from the tool, its input, and the session content so far, whether the call is safe to execute or high-risk, and evaluates it to allow when judged safe and to deny when judged high-risk. A call the server cannot reach a judgement on evaluates to ask, or for some causes to deny, for example when the organization is out of credits or has reached a spend limit.

                - `default_config: BetaManagedAgentsMCPToolsetDefaultConfig`

                  Resolved default configuration for all tools from an MCP server.

                  - `enabled: boolean`

                  - `permission_policy: BetaManagedAgentsAlwaysAllowPolicy or BetaManagedAgentsAlwaysAskPolicy or BetaManagedAgentsAutoPolicy`

                    Permission policy for tool execution.

                    - `BetaManagedAgentsAlwaysAllowPolicy object`

                      Tool calls are automatically approved without user confirmation.

                    - `BetaManagedAgentsAlwaysAskPolicy object`

                      Tool calls require user confirmation before execution.

                    - `BetaManagedAgentsAutoPolicy object`

                      The server decides each tool call individually: it judges, from the tool, its input, and the session content so far, whether the call is safe to execute or high-risk, and evaluates it to allow when judged safe and to deny when judged high-risk. A call the server cannot reach a judgement on evaluates to ask, or for some causes to deny, for example when the organization is out of credits or has reached a spend limit.

                - `mcp_server_name: string`

              - `BetaManagedAgentsCustomTool object`

                A custom tool as returned in API responses.

                - `type: "custom"`

                - `description: string`

                - `input_schema: BetaManagedAgentsCustomToolInputSchema`

                  JSON Schema for custom tool input parameters.

                  - `type: "object"`

                  - `properties: optional map[unknown] or null`

                  - `required: optional array of string or null`

                - `name: string`

                - `permission_policy: optional BetaManagedAgentsAlwaysAllowPolicy or BetaManagedAgentsAlwaysAskPolicy or BetaManagedAgentsAutoPolicy`

                  Permission policy for this tool. Can be absent when none was set, which means always_allow.

                  - `BetaManagedAgentsAlwaysAllowPolicy object`

                    Tool calls are automatically approved without user confirmation.

                  - `BetaManagedAgentsAlwaysAskPolicy object`

                    Tool calls require user confirmation before execution.

                  - `BetaManagedAgentsAutoPolicy object`

                    The server decides each tool call individually: it judges, from the tool, its input, and the session content so far, whether the call is safe to execute or high-risk, and evaluates it to allow when judged safe and to deny when judged high-risk. A call the server cannot reach a judgement on evaluates to ask, or for some causes to deny, for example when the organization is out of credits or has reached a spend limit.

              - `BetaManagedAgentsMemoryToolset20261030 object`

                The memory toolset of an agent, with every default filled in.

                - `type: "memory_toolset_20261030"`

                - `configs: array of BetaManagedAgentsMemoryToolConfig`

                  The entries the request sent, in its order. Empty if it sent none.

                  - `type: BetaManagedAgentsMemoryToolName`

                    The same value as `name`.

                    - `"memory_list"`

                    - `"memory_read"`

                    - `"memory_search"`

                    - `"memory_write"`

                    - `"memory_str_replace"`

                    - `"memory_append"`

                    - `"memory_delete"`

                  - `enabled: boolean`

                  - `name: BetaManagedAgentsMemoryToolName`

                    Memory tool identifier. `memory_list`, `memory_read` and `memory_search` read. `memory_write`, `memory_str_replace`, `memory_append` and `memory_delete` write.

                  - `permission_policy: BetaManagedAgentsAlwaysAllowPolicy or BetaManagedAgentsAlwaysAskPolicy or BetaManagedAgentsAutoPolicy`

                    Permission policy for tool execution.

                    - `BetaManagedAgentsAlwaysAllowPolicy object`

                      Tool calls are automatically approved without user confirmation.

                    - `BetaManagedAgentsAlwaysAskPolicy object`

                      Tool calls require user confirmation before execution.

                    - `BetaManagedAgentsAutoPolicy object`

                      The server decides each tool call individually: it judges, from the tool, its input, and the session content so far, whether the call is safe to execute or high-risk, and evaluates it to allow when judged safe and to deny when judged high-risk. A call the server cannot reach a judgement on evaluates to ask, or for some causes to deny, for example when the organization is out of credits or has reached a spend limit.

                - `default_config: BetaManagedAgentsAgentToolsetDefaultConfig`

                  Resolved default configuration for agent tools.

            - `version: number`

              Version of the agent the snapshot was taken from.

              format: int32

    - `name: string`

      Human-readable name of the agent.

    - `skills: array of BetaManagedAgentsSandboxSkill`

      Folders of skills available to the agent, with `{session_id}` filled in.

      - `BetaManagedAgentsSandboxPathSkill object`

        A folder in the session's sandbox that contains skills, as returned in API responses.

      - `BetaManagedAgentsS3MountSkill object`

        An S3 folder that contains skills, as returned in API responses.

    - `system: string or null`

      System prompt. Null if unset.

    - `tools: array of BetaManagedAgentsBedrockAgentTool`

      Tool configurations available to the agent.

      - `BetaManagedAgentsAgentToolset20260401 object`

      - `BetaManagedAgentsMCPToolset object`

      - `BetaManagedAgentsCustomTool object`

        A custom tool as returned in API responses.

      - `BetaManagedAgentsMemoryToolset20261030 object`

        The memory toolset of an agent, with every default filled in.

    - `version: number`

      Version of the agent the session was created from.

      format: int32

  - `archived_at: string or null`

    When the session was archived. Null if not archived.

    format: date-time

  - `budget: BetaManagedAgentsBudgetLimit or null`

    The session's enforced spend ceiling, or null when no budget is set. The field can also be absent: read that as no budget.

    - `type: "limit"`

    - `max_list_cost: BetaMonetaryAmount`

      Maximum list cost the session may accrue. List price is used regardless of any negotiated discount, so the cap fires at or before the actual charge.

      - `amount: string`

        Amount in minor units of the currency, as an integer decimal string with no leading zeros: "2500" is $25.00 and "50" is fifty cents. A string rather than a number so no float rounding is ever applied.

        maxLength: 19, pattern: ^(0|[1-9]\d*)$

      - `currency: BetaCurrency`

        Uppercase ISO-4217 currency code. `USD` is the only currency currently supported; the accepted set is closed and grows only when a new currency is priced.

  - `created_at: string`

    When the session was created.

    format: date-time

  - `created_by: BetaManagedAgentsCallerIdentity or null`

    The caller that created the session. Null when no creator was recorded.

    - `BetaManagedAgentsPersonActor object`

      A person who signed in through an identity provider.

      - `type: "person_actor"`

      - `issuer: string`

        The person's identity provider.

        maxLength: 512

      - `subject: string`

        The person's subject at that identity provider.

        maxLength: 1024

    - `BetaManagedAgentsRoleActor object`

      An IAM role.

      - `type: "role_actor"`

      - `arn: string`

        The IAM role's ARN.

        maxLength: 768

      - `role_id: string`

        The IAM role's unique ID.

        maxLength: 128

    - `BetaManagedAgentsIAMUserActor object`

      An IAM user.

      - `type: "iam_user_actor"`

      - `arn: string`

        The IAM user's ARN at the time of the request. Renaming the user changes its ARN and not its ID.

        maxLength: 768

      - `iam_user_id: string`

        The IAM user's unique ID.

        maxLength: 128

    - `BetaManagedAgentsRootUserActor object`

      The root user of an AWS account.

      - `type: "root_user_actor"`

      - `arn: string`

        The root user's ARN.

        maxLength: 768

  - `environment_id: string`

    ARN of the sandbox where the session's built-in tools run.

  - `metadata: map[string]`

    Arbitrary key-value metadata.

  - `outcome_evaluations: array of BetaManagedAgentsOutcomeEvaluationResource`

    Per-outcome evaluation state. Amazon Bedrock does not support outcomes, so the list is empty unless the session already holds one.

    - `type: "outcome_evaluation"`

    - `completed_at: string or null`

      When the outcome reached a terminal result. Null while `pending`/`running`/`evaluating`.

      format: date-time

    - `description: string`

      What the agent should produce.

    - `explanation: string or null`

      Grader's verdict text from the most recent evaluation. For `satisfied`, explains why criteria are met; for `needs_revision` (intermediate), what's missing; for `failed`, why unrecoverable.

    - `iteration: number`

      0-indexed revision cycle the outcome is currently on.

      format: int32

    - `outcome_id: string`

      Server-generated outc_ ID for this outcome.

    - `result: string`

      Current evaluation state. `pending` before the agent begins work; `running` while producing or revising; `evaluating` while the grader scores; `satisfied`/`max_iterations_reached`/`failed`/`interrupted` are terminal.

  - `resource_arn: string or null`

    ARN of the session itself, not of an IAM role. It never changes. Null for a session that was created without one.

    maxLength: 512

  - `resources: array of BetaManagedAgentsBedrockSessionResource`

    Resources of the session's sandbox. They cannot be changed after the session is created.

    - `BetaManagedAgentsBedrockMemoryStoreResource object`

      A memory store attached to an agent session on Amazon Bedrock. `name` and `description` are copied from the memory store when the session is created.

      - `type: "memory_store"`

      - `id: string`

        Unique identifier of the resource.

        pattern: ^sesrsc_(local_)?01[1-9A-HJ-NP-Za-km-z]{22}$

      - `access: "read_write" or "read_only"`

        Access mode for the store. `read_write` if the request didn't set it.

        - `"read_write"`

        - `"read_only"`

      - `created_at: string`

        When the resource was created.

        format: date-time

      - `description: string`

        Description of the memory store when the session was created. Empty string when the store has none.

      - `instructions: string or null`

        Per-attachment guidance for the agent on how to use this store. Null if unset.

      - `memory_store_id: string`

        ID of the attached memory store (`memstore_...`).

      - `name: string`

        Display name of the memory store when the session was created.

      - `updated_at: string`

        When the resource was last updated.

        format: date-time

    - `BetaManagedAgentsS3MountResource object`

      An S3 folder mounted into the session's sandbox.

      - `type: "s3_mount"`

      - `id: string`

        Unique identifier of the resource.

        pattern: ^sesrsc_(local_)?01[1-9A-HJ-NP-Za-km-z]{22}$

      - `created_at: string`

        When the resource was created.

        format: date-time

      - `description: string or null`

        What the folder holds. Null if unset.

      - `instructions: string or null`

        How the agent should use the folder. Null if unset.

      - `is_output: boolean`

        Whether the agent writes finished work here.

      - `mount_as: "read_write" or "read_only"`

        The mode the folder is mounted in each time the sandbox starts, as set when the session was created. It does not report the folder's current mode.

        - `"read_write"`

        - `"read_only"`

      - `mount_path: string`

        Where the folder is mounted in the sandbox.

      - `region: string`

        AWS Region of the bucket.

      - `s3_uri: string`

        The S3 folder, with `{session_id}` filled in and exactly one trailing `/`.

      - `updated_at: string`

        When the resource was last updated.

        format: date-time

    - `BetaManagedAgentsS3ObjectResource object`

      One S3 object copied into the session's sandbox.

      - `type: "s3_object"`

      - `id: string`

        Unique identifier of the resource.

        pattern: ^sesrsc_(local_)?01[1-9A-HJ-NP-Za-km-z]{22}$

      - `created_at: string`

        When the resource was created.

        format: date-time

      - `description: string or null`

        What the file holds. Null if unset.

      - `instructions: string or null`

        How the agent should use the file. Null if unset.

      - `mount_path: string`

        Full path of the copied file in the sandbox.

      - `region: string`

        AWS Region of the bucket.

      - `s3_uri: string`

        The S3 object, with `{session_id}` filled in.

      - `updated_at: string`

        When the resource was last updated.

        format: date-time

    - `BetaManagedAgentsSandboxPathResource object`

      A folder or file that the session's sandbox already holds.

      - `type: "sandbox_path"`

      - `id: string`

        Unique identifier of the resource.

        pattern: ^sesrsc_(local_)?01[1-9A-HJ-NP-Za-km-z]{22}$

      - `created_at: string`

        When the resource was created.

        format: date-time

      - `description: string or null`

        What the path holds. Null if unset.

      - `instructions: string or null`

        How the agent should use the path. Null if unset.

      - `is_output: boolean`

        Whether the agent writes finished work here.

      - `path: string`

        Absolute path of the folder or file.

      - `updated_at: string`

        When the resource was last updated.

        format: date-time

  - `stats: BetaManagedAgentsSessionStats`

    Timing statistics for the session.

    - `active_seconds: optional number`

      Cumulative time in seconds the session spent in `running` status. Excludes idle time.

      format: double

    - `duration_seconds: optional number`

      Elapsed time since session creation in seconds. For terminated sessions, frozen at the final update.

      format: double

  - `status: "rescheduling" or "running" or "idle" or "terminated"`

    Current status of the session.

    - `"rescheduling"`

      Transient error occurred, retrying automatically.

    - `"running"`

      Agent is actively executing.

    - `"idle"`

      Agent is waiting for input, including user messages or tool confirmations. Sessions start in idle.

    - `"terminated"`

      Session has ended, either due to an error or completion.

  - `title: string or null`

    Human-readable session title. Null until set.

  - `updated_at: string`

    When the session was last updated.

    format: date-time

  - `usage: BetaManagedAgentsSessionUsage`

    Cumulative token usage for the session.

    - `active_seconds: optional number`

      Cumulative time in seconds during which the session had at least one thread in running status. Overlapping activity from concurrent threads is counted once, unlike `stats.active_seconds`, which sums each thread's own active time. This is the duration the session's runtime cost is priced on.

      format: double

    - `cache_creation: optional BetaManagedAgentsCacheCreationUsage`

      Tokens used to create prompt cache entries, broken down by cache TTL.

      - `ephemeral_1h_input_tokens: optional number`

        Tokens used to create 1-hour ephemeral cache entries.

        format: int64

      - `ephemeral_5m_input_tokens: optional number`

        Tokens used to create 5-minute ephemeral cache entries.

        format: int64

    - `cache_read_input_tokens: optional number`

      Total tokens read from prompt cache.

      format: int64

    - `input_tokens: optional number`

      Total input tokens consumed across all turns.

      format: int64

    - `list_cost: optional BetaMonetaryAmount or null`

      Cumulative list cost of the session across all turns, priced at public list rates. Absent until cost tracking is available for the session.

    - `output_tokens: optional number`

      Total output tokens generated across all turns.

      format: int64

    - `server_tool_use: optional BetaManagedAgentsServerToolUsage or null`

      Cumulative server-executed tool usage across all turns. Absent until server-tool tracking is available for the session.

      - `web_fetch_requests: optional number`

        Number of server-executed web fetch requests.

        format: int32

      - `web_search_requests: optional number`

        Number of server-executed web search requests.

        format: int32

  - `working_directory: string`

    Absolute path in the sandbox where the session's built-in tools start.

  - `execution_identity: optional BetaManagedAgentsBedrockExecutionIdentity or null`

    The IAM role that the session runs as, as an object: `{"type": "aws_role", "role_arn": "<role ARN>"}`. The role is set when the session is created and does not change. It is not the execution role of the sandbox that `environment_id` names. This field is null only for a session that was stored with no role, which no request can create.

    - `BetaManagedAgentsAWSRoleExecutionIdentity object`

      An AWS IAM role principal as returned in API responses.

      - `type: "aws_role"`

      - `role_arn: string`

        The IAM role's ARN.

### Example

```bash
curl https://bedrock.$AWS_REGION.amazonaws.com/anthropic/v1/sessions/$SESSION_ID/archive \
    -X POST \
    -H 'anthropic-version: 2026-10-21' \
    -H 'anthropic-beta: managed-agents-2026-04-01' \
    --aws-sigv4 "aws:amz:$AWS_REGION:bedrock" \
    --user "$AWS_ACCESS_KEY_ID:$AWS_SECRET_ACCESS_KEY" \
    -H "x-amz-security-token: $AWS_SESSION_TOKEN"
```

#### Response (200)

```json
{
  "id": "sesn_011CZkZAtmR3yMPDzynEDxu7",
  "agent": {
    "id": "agent_011CZkYpogX7uDKUyvBTophP",
    "description": "A general-purpose starter agent.",
    "mcp_servers": [],
    "model": {
      "id": "us.anthropic.claude-sonnet-5-5",
      "effort": {
        "type": "low"
      },
      "inference_geo": "inference_geo",
      "speed": "standard"
    },
    "multiagent": null,
    "name": "My First Agent",
    "skills": [
      {
        "path": "/opt/company-skills",
        "type": "sandbox_path"
      }
    ],
    "system": "You are a general-purpose agent that can research, write code, run commands, and use connected tools to complete the user's task end to end.",
    "tools": [
      {
        "configs": [],
        "default_config": {
          "enabled": true,
          "permission_policy": {
            "type": "always_ask"
          }
        },
        "type": "agent_toolset_20260401"
      }
    ],
    "type": "agent",
    "version": 1
  },
  "archived_at": null,
  "budget": null,
  "created_at": "2026-03-15T10:00:00Z",
  "created_by": {
    "arn": "arn:aws:iam::111122223333:role/ExampleRole",
    "role_id": "AROAEXAMPLEID",
    "type": "role_actor"
  },
  "environment_id": "arn:aws:bedrock-agentcore:us-east-1:111122223333:runtime/example-sandbox-a1b2c3d4e5",
  "metadata": {
    "foo": "bar"
  },
  "outcome_evaluations": [],
  "resource_arn": null,
  "resources": [
    {
      "id": "sesrsc_011CZkZB2nPq8yVxKdE4wQ1b",
      "created_at": "2026-03-15T10:00:00Z",
      "description": "The finished claim report",
      "instructions": null,
      "is_output": true,
      "mount_as": "read_write",
      "mount_path": "/mnt/outputs",
      "region": "us-east-1",
      "s3_uri": "s3://acme-agents/outputs/sesn_011CZkZAtmR3yMPDzynEDxu7/",
      "type": "s3_mount",
      "updated_at": "2026-03-15T10:00:00Z"
    }
  ],
  "stats": {
    "active_seconds": 0,
    "duration_seconds": 0
  },
  "status": "idle",
  "title": "Claim 2291",
  "type": "session",
  "updated_at": "2026-03-15T10:00:00Z",
  "usage": {
    "active_seconds": 0,
    "cache_creation": {
      "ephemeral_1h_input_tokens": 0,
      "ephemeral_5m_input_tokens": 0
    },
    "cache_read_input_tokens": 0,
    "input_tokens": 0,
    "list_cost": {
      "amount": "2500",
      "currency": "USD"
    },
    "output_tokens": 0,
    "server_tool_use": {
      "web_fetch_requests": 0,
      "web_search_requests": 3
    }
  },
  "working_directory": "/mnt/workspace",
  "execution_identity": {
    "role_arn": "arn:aws:iam::111122223333:role/ExampleRole",
    "type": "aws_role"
  }
}
```

## Domain types

### Beta Managed Agents Bedrock Agent With Overrides Params

- `BetaManagedAgentsBedrockAgentWithOverridesParams object`

  Reference to an `agent` plus optional configuration overrides. Each provided field replaces the agent's value for this session; the agent resource is unchanged.

  - `type: "agent_with_overrides"`

  - `id: string`

    The `agent` ID.

  - `mcp_servers: optional array of BetaManagedAgentsGatewayMCPServerParams or null`

    Replacement MCP server list. Full replacement: the provided array becomes the MCP servers. Send an empty array or null to clear; omit to preserve the agent's servers. Maximum 20.

    - `BetaManagedAgentsAWSAgentCoreGatewayMCPServerParams object`

      MCP server connection through an Amazon Bedrock AgentCore gateway.

      - `type: "aws_agentcore_gateway"`

      - `gateway_arn: string`

        ARN of the gateway. Each server of an agent names a different gateway.

        minLength: 1, maxLength: 2048, pattern: ^arn:aws:bedrock-agentcore:[a-z]{2}(-[a-z]+)+-[0-9]:[0-9]{12}:gateway/([0-9a-z]-?){1,48}-[0-9a-z]{10}$

      - `name: string`

        Unique name for this server, referenced by mcp_toolset configurations. 1-255 characters.

        minLength: 1, maxLength: 255

  - `model: optional string or BetaManagedAgentsBedrockModelConfigParams`

    Replacement model. Amazon Bedrock takes an inference profile ID, such as `us.anthropic.claude-sonnet-5-5`. The prefix of the ID, such as `us.`, `eu.` or `global.`, decides where the model runs. Amazon Bedrock refuses these with a 400 error: a Claude model name (`claude-sonnet-5-5`), an ID with no geography prefix (`anthropic.claude-sonnet-5-5`) and an inference profile ARN. Send the inference profile ID as a string, or as `id` in an object. Omit to use the agent's model.

    - `string`

    - `BetaManagedAgentsBedrockModelConfigParams object`

      An object that defines additional configuration control over model use

      - `id: string`

        The inference profile ID of the model, such as `us.anthropic.claude-sonnet-5-5`.

        minLength: 1, maxLength: 256

      - `effort: optional "low" or "medium" or "high" or 2 more or BetaManagedAgentsEffortLow or BetaManagedAgentsEffortMedium or 3 more or null`

        How hard Claude works on each inference call. Accepts a bare level string (`"high"`) or `{"type": "high"}`. When omitted, the model's default level applies, if the model has one. An agent update that omits it and sends the stored model ID keeps the stored level, if the model still accepts that level.

        - `"low"`

          Low effort. Favors latency over reasoning depth.

        - `"medium"`

          Medium effort. Balances latency and reasoning depth.

        - `"high"`

          High effort. Favors reasoning depth.

        - `"xhigh"`

          Extra-high effort. Not all models accept this level.

        - `"max"`

          Maximum effort. Favors reasoning depth over latency.

        - `BetaManagedAgentsEffortLow object`

          Low effort. Favors latency over reasoning depth.

          - `type: "low"`

        - `BetaManagedAgentsEffortMedium object`

          Medium effort. Balances latency and reasoning depth.

          - `type: "medium"`

        - `BetaManagedAgentsEffortHigh object`

          High effort. Favors reasoning depth.

          - `type: "high"`

        - `BetaManagedAgentsEffortXHigh object`

          Extra-high effort. Not all models accept this level.

          - `type: "xhigh"`

        - `BetaManagedAgentsEffortMax object`

          Maximum effort. Favors reasoning depth over latency.

          - `type: "max"`

  - `skills: optional array of BetaManagedAgentsSandboxSkillParams or null`

    Replacement list of skills folders. Full replacement: the provided array becomes the skills. Send an empty array or null to clear; omit to preserve the agent's skills. Maximum 20.

    - `BetaManagedAgentsSandboxPathSkillParams object`

      A folder in the session's sandbox that contains skills. The session's agent must have the `read` tool enabled.

      - `type: "sandbox_path"`

      - `path: string`

        Absolute path of the folder. Up to 1024 printable ASCII characters, with no ".." segment and no template variable. Not `/mnt/memory` or anything under it, because sessions write there.

        minLength: 1, maxLength: 1024, pattern: ^/[\x20-\x7E]*$

    - `BetaManagedAgentsS3MountSkillParams object`

      An S3 folder that contains skills. It is mounted read-only at `mount_path` each time the session's sandbox starts. If S3 folders and files are not turned on for your account, any request that names this entry fails with a 400 error: ask your AWS contact. The session's `environment_id` must name an AgentCore Runtime on platform version V2, or an endpoint of one, and that runtime's image must be able to mount S3 folders (the Claude Managed Agents for Amazon Bedrock guide shows how to build one). Otherwise the create-session request fails with a 400 error, or every start of the sandbox fails with `s3_mount_error`. The session's agent must have the `read` tool enabled. The sandbox's execution role must be able to list and read the folder. That role is not the one in `execution_identity`.

      - `type: "s3_mount"`

      - `mount_path: string`

        Where the folder is mounted in the sandbox: a path under `/mnt/` of letters, digits, `.`, `_`, `-` and `/`, with no empty, "." or ".." segment and no trailing `/`. Up to 1024 characters, and up to 255 characters in each segment. A segment is the text between two `/`, or the text after the last `/`. Not `/mnt/workspace`, `/mnt/memory`, or anything under either.

        maxLength: 1024, pattern: ^/mnt(/[A-Za-z0-9._-]+)+$

      - `region: string`

        AWS Region of the bucket, such as `us-east-1`.

        minLength: 1, maxLength: 32, pattern: ^[a-z]{2}(-[a-z]+)+-[0-9]+$

      - `s3_uri: string`

        The S3 folder, as `s3://bucket/folder/` with one or more folder names. Up to 1024 characters, with any `{session_id}` filled in. The bucket must be a general purpose bucket. Use the bucket's name, not an access point alias. A folder name can be the template variable `{session_id}`. Send those characters as written: the service replaces them with each session's own ID when that session is created.

        maxLength: 1024, pattern: ^s3://[a-z0-9][a-z0-9.-]{1,61}[a-z0-9](/(\{session_id\}|[A-Za-z0-9][A-Za-z0-9._-]{0,254}))+/?$

  - `system: optional string or null`

    Replacement system prompt. Up to 100,000 characters. Set to null to clear the agent's system prompt; omit to preserve it.

    maxLength: 100000

  - `tools: optional array of BetaManagedAgentsBedrockAgentToolParams or null`

    Replacement tool list. Full replacement: the provided array becomes the tool configuration. Send an empty array or null to clear; omit to preserve the agent's tools. Maximum 256. `web_fetch` and `web_search` are not supported on Amazon Bedrock: a `configs` entry that names either fails with a 400 error.

    - `BetaManagedAgentsAgentToolset20260401Params object`

      Configuration for built-in agent tools. Use this to enable or disable groups of tools available to the agent.

      - `type: "agent_toolset_20260401"`

      - `configs: optional array of BetaManagedAgentsAgentToolConfigParams`

        Per-tool configuration overrides.

        - `BetaManagedAgentsBashToolConfigParams object`

          Configuration override for the bash tool.

          - `type: optional "bash"`

          - `name: "bash"`

            Must be "bash".

          - `enabled: optional boolean or null`

            Whether this tool is enabled and available to Claude. Overrides the default_config setting.

          - `permission_policy: optional BetaManagedAgentsAlwaysAllowPolicy or BetaManagedAgentsAlwaysAskPolicy or BetaManagedAgentsAutoPolicy or null`

            Permission policy for this tool. Controls whether tool calls are auto-approved or require confirmation.

            - `BetaManagedAgentsAlwaysAllowPolicy object`

              Tool calls are automatically approved without user confirmation.

              - `type: "always_allow"`

            - `BetaManagedAgentsAlwaysAskPolicy object`

              Tool calls require user confirmation before execution.

              - `type: "always_ask"`

            - `BetaManagedAgentsAutoPolicy object`

              The server decides each tool call individually: it judges, from the tool, its input, and the session content so far, whether the call is safe to execute or high-risk, and evaluates it to allow when judged safe and to deny when judged high-risk. A call the server cannot reach a judgement on evaluates to ask, or for some causes to deny, for example when the organization is out of credits or has reached a spend limit.

              - `type: "auto"`

        - `BetaManagedAgentsEditToolConfigParams object`

          Configuration override for the edit tool.

          - `type: optional "edit"`

          - `name: "edit"`

            Must be "edit".

          - `enabled: optional boolean or null`

            Whether this tool is enabled and available to Claude. Overrides the default_config setting.

          - `permission_policy: optional BetaManagedAgentsAlwaysAllowPolicy or BetaManagedAgentsAlwaysAskPolicy or BetaManagedAgentsAutoPolicy or null`

            Permission policy for this tool. Controls whether tool calls are auto-approved or require confirmation.

            - `BetaManagedAgentsAlwaysAllowPolicy object`

              Tool calls are automatically approved without user confirmation.

            - `BetaManagedAgentsAlwaysAskPolicy object`

              Tool calls require user confirmation before execution.

            - `BetaManagedAgentsAutoPolicy object`

              The server decides each tool call individually: it judges, from the tool, its input, and the session content so far, whether the call is safe to execute or high-risk, and evaluates it to allow when judged safe and to deny when judged high-risk. A call the server cannot reach a judgement on evaluates to ask, or for some causes to deny, for example when the organization is out of credits or has reached a spend limit.

        - `BetaManagedAgentsReadToolConfigParams object`

          Configuration override for the read tool.

          - `type: optional "read"`

          - `name: "read"`

            Must be "read".

          - `enabled: optional boolean or null`

            Whether this tool is enabled and available to Claude. Overrides the default_config setting.

          - `permission_policy: optional BetaManagedAgentsAlwaysAllowPolicy or BetaManagedAgentsAlwaysAskPolicy or BetaManagedAgentsAutoPolicy or null`

            Permission policy for this tool. Controls whether tool calls are auto-approved or require confirmation.

            - `BetaManagedAgentsAlwaysAllowPolicy object`

              Tool calls are automatically approved without user confirmation.

            - `BetaManagedAgentsAlwaysAskPolicy object`

              Tool calls require user confirmation before execution.

            - `BetaManagedAgentsAutoPolicy object`

              The server decides each tool call individually: it judges, from the tool, its input, and the session content so far, whether the call is safe to execute or high-risk, and evaluates it to allow when judged safe and to deny when judged high-risk. A call the server cannot reach a judgement on evaluates to ask, or for some causes to deny, for example when the organization is out of credits or has reached a spend limit.

        - `BetaManagedAgentsWriteToolConfigParams object`

          Configuration override for the write tool.

          - `type: optional "write"`

          - `name: "write"`

            Must be "write".

          - `enabled: optional boolean or null`

            Whether this tool is enabled and available to Claude. Overrides the default_config setting.

          - `permission_policy: optional BetaManagedAgentsAlwaysAllowPolicy or BetaManagedAgentsAlwaysAskPolicy or BetaManagedAgentsAutoPolicy or null`

            Permission policy for this tool. Controls whether tool calls are auto-approved or require confirmation.

            - `BetaManagedAgentsAlwaysAllowPolicy object`

              Tool calls are automatically approved without user confirmation.

            - `BetaManagedAgentsAlwaysAskPolicy object`

              Tool calls require user confirmation before execution.

            - `BetaManagedAgentsAutoPolicy object`

              The server decides each tool call individually: it judges, from the tool, its input, and the session content so far, whether the call is safe to execute or high-risk, and evaluates it to allow when judged safe and to deny when judged high-risk. A call the server cannot reach a judgement on evaluates to ask, or for some causes to deny, for example when the organization is out of credits or has reached a spend limit.

        - `BetaManagedAgentsGlobToolConfigParams object`

          Configuration override for the glob tool.

          - `type: optional "glob"`

          - `name: "glob"`

            Must be "glob".

          - `enabled: optional boolean or null`

            Whether this tool is enabled and available to Claude. Overrides the default_config setting.

          - `permission_policy: optional BetaManagedAgentsAlwaysAllowPolicy or BetaManagedAgentsAlwaysAskPolicy or BetaManagedAgentsAutoPolicy or null`

            Permission policy for this tool. Controls whether tool calls are auto-approved or require confirmation.

            - `BetaManagedAgentsAlwaysAllowPolicy object`

              Tool calls are automatically approved without user confirmation.

            - `BetaManagedAgentsAlwaysAskPolicy object`

              Tool calls require user confirmation before execution.

            - `BetaManagedAgentsAutoPolicy object`

              The server decides each tool call individually: it judges, from the tool, its input, and the session content so far, whether the call is safe to execute or high-risk, and evaluates it to allow when judged safe and to deny when judged high-risk. A call the server cannot reach a judgement on evaluates to ask, or for some causes to deny, for example when the organization is out of credits or has reached a spend limit.

        - `BetaManagedAgentsGrepToolConfigParams object`

          Configuration override for the grep tool.

          - `type: optional "grep"`

          - `name: "grep"`

            Must be "grep".

          - `enabled: optional boolean or null`

            Whether this tool is enabled and available to Claude. Overrides the default_config setting.

          - `permission_policy: optional BetaManagedAgentsAlwaysAllowPolicy or BetaManagedAgentsAlwaysAskPolicy or BetaManagedAgentsAutoPolicy or null`

            Permission policy for this tool. Controls whether tool calls are auto-approved or require confirmation.

            - `BetaManagedAgentsAlwaysAllowPolicy object`

              Tool calls are automatically approved without user confirmation.

            - `BetaManagedAgentsAlwaysAskPolicy object`

              Tool calls require user confirmation before execution.

            - `BetaManagedAgentsAutoPolicy object`

              The server decides each tool call individually: it judges, from the tool, its input, and the session content so far, whether the call is safe to execute or high-risk, and evaluates it to allow when judged safe and to deny when judged high-risk. A call the server cannot reach a judgement on evaluates to ask, or for some causes to deny, for example when the organization is out of credits or has reached a spend limit.

        - `BetaManagedAgentsWebFetchToolConfigParams object`

          Configuration override for the web_fetch tool.

          - `type: optional "web_fetch"`

          - `name: "web_fetch"`

            Must be "web_fetch".

          - `allowed_domains: optional array of string`

            Only fetch URLs whose host is one of these domains or a subdomain of one. Each entry is a plain hostname like "docs.example.com" (no scheme, port, or path). At most 64 entries; an empty list is rejected (omit the field instead). Cannot be combined with blocked_domains.

          - `blocked_domains: optional array of string`

            Never fetch URLs whose host is one of these domains or a subdomain of one. Each entry is a plain hostname like "ads.example.com" (no scheme, port, or path). At most 64 entries; an empty list is rejected (omit the field instead). Cannot be combined with allowed_domains.

          - `enabled: optional boolean or null`

            Whether this tool is enabled and available to Claude. Overrides the default_config setting.

          - `max_content_tokens: optional number or null`

            Maximum number of tokens of fetched text content to include in context per call. Does not apply to binary content such as PDFs.

            format: int32

          - `permission_policy: optional BetaManagedAgentsAlwaysAllowPolicy or BetaManagedAgentsAlwaysAskPolicy or BetaManagedAgentsAutoPolicy or null`

            Permission policy for this tool. Controls whether tool calls are auto-approved or require confirmation.

            - `BetaManagedAgentsAlwaysAllowPolicy object`

              Tool calls are automatically approved without user confirmation.

            - `BetaManagedAgentsAlwaysAskPolicy object`

              Tool calls require user confirmation before execution.

            - `BetaManagedAgentsAutoPolicy object`

              The server decides each tool call individually: it judges, from the tool, its input, and the session content so far, whether the call is safe to execute or high-risk, and evaluates it to allow when judged safe and to deny when judged high-risk. A call the server cannot reach a judgement on evaluates to ask, or for some causes to deny, for example when the organization is out of credits or has reached a spend limit.

          - `url_sources: optional BetaManagedAgentsWebFetchURLSourcesParams or null`

            Which sources contribute URLs the tool may fetch. Omit to allow every source.

            - `client_tool_results: optional BetaManagedAgentsWebFetchURLSourceToolFilterParams or null`

              Which custom tools' results contribute URLs that may be fetched: "all" (the default), "none", or an only or except list. Each name in a list must be a custom tool in the same tools array.

              - `BetaManagedAgentsWebFetchURLSourceShorthand = "all" or "none"`

                String form of a url_sources value that has no field other than its type: "all" means {"type": "all"} and "none" means {"type": "none"}.

                - `"all"`

                - `"none"`

              - `BetaManagedAgentsWebFetchURLSourceToolFilter = BetaManagedAgentsWebFetchURLSourceAll or BetaManagedAgentsWebFetchURLSourceNone or BetaManagedAgentsWebFetchURLSourceOnly or BetaManagedAgentsWebFetchURLSourceExcept`

                Which tools' results contribute URLs that may be fetched.

                - `BetaManagedAgentsWebFetchURLSourceAll object`

                  Every URL from this source may be fetched. This is the default.

                  - `type: "all"`

                - `BetaManagedAgentsWebFetchURLSourceNone object`

                  This source contributes no URLs that may be fetched.

                  - `type: "none"`

                - `BetaManagedAgentsWebFetchURLSourceOnly object`

                  Only the named tools' results contribute URLs that may be fetched.

                  - `type: "only"`

                  - `tools: array of BetaManagedAgentsWebFetchURLSourceToolReference`

                    The tools whose results contribute. Between 1 and 128 entries, each with a different name. An empty list is rejected; use "none" to allow no tool's results.

                    - `type: "tool_reference"`

                      Must be "tool_reference".

                    - `name: string`

                      Name of the tool. Compared exactly, so upper and lower case letters are different.

                      minLength: 1, maxLength: 128

                - `BetaManagedAgentsWebFetchURLSourceExcept object`

                  Every tool's results contribute URLs that may be fetched, except the named tools' results.

                  - `type: "except"`

                  - `tools: array of BetaManagedAgentsWebFetchURLSourceToolReference`

                    The tools whose results do not contribute. Between 1 and 128 entries, each with a different name. An empty list is rejected; use "all" to leave out no tool's results.

                    - `type: "tool_reference"`

                      Must be "tool_reference".

                    - `name: string`

                      Name of the tool. Compared exactly, so upper and lower case letters are different.

                      minLength: 1, maxLength: 128

            - `server_tool_results: optional BetaManagedAgentsWebFetchURLSourceToolFilterParams or null`

              Which of the web_search and web_fetch tools' results contribute URLs that may be fetched: "all" (the default), "none", or an only or except list. Each name in a list must be "web_search" or "web_fetch".

            - `user_input: optional BetaManagedAgentsWebFetchURLSourceUserInputParams or null`

              Whether URLs in the text of user messages may be fetched: "all" (the default) or "none".

              - `BetaManagedAgentsWebFetchURLSourceShorthand = "all" or "none"`

                String form of a url_sources value that has no field other than its type: "all" means {"type": "all"} and "none" means {"type": "none"}.

              - `BetaManagedAgentsWebFetchURLSourceUserInput = BetaManagedAgentsWebFetchURLSourceAll or BetaManagedAgentsWebFetchURLSourceNone`

                Whether URLs in the text of user messages may be fetched.

                - `BetaManagedAgentsWebFetchURLSourceAll object`

                  Every URL from this source may be fetched. This is the default.

                - `BetaManagedAgentsWebFetchURLSourceNone object`

                  This source contributes no URLs that may be fetched.

        - `BetaManagedAgentsWebSearchToolConfigParams object`

          Configuration override for the web_search tool.

          - `type: optional "web_search"`

          - `name: "web_search"`

            Must be "web_search".

          - `allowed_domains: optional array of string`

            Only return search results whose host is one of these domains or a subdomain of one. Each entry is a plain hostname like "docs.example.com" (no scheme or port; an optional path suffix is accepted). At most 64 entries; an empty list is rejected (omit the field instead). Cannot be combined with blocked_domains.

          - `blocked_domains: optional array of string`

            Never return search results whose host is one of these domains or a subdomain of one. Each entry is a plain hostname like "ads.example.com" (no scheme or port; an optional path suffix is accepted). At most 64 entries; an empty list is rejected (omit the field instead). Cannot be combined with allowed_domains.

          - `enabled: optional boolean or null`

            Whether this tool is enabled and available to Claude. Overrides the default_config setting.

          - `permission_policy: optional BetaManagedAgentsAlwaysAllowPolicy or BetaManagedAgentsAlwaysAskPolicy or BetaManagedAgentsAutoPolicy or null`

            Permission policy for this tool. Controls whether tool calls are auto-approved or require confirmation.

            - `BetaManagedAgentsAlwaysAllowPolicy object`

              Tool calls are automatically approved without user confirmation.

            - `BetaManagedAgentsAlwaysAskPolicy object`

              Tool calls require user confirmation before execution.

            - `BetaManagedAgentsAutoPolicy object`

              The server decides each tool call individually: it judges, from the tool, its input, and the session content so far, whether the call is safe to execute or high-risk, and evaluates it to allow when judged safe and to deny when judged high-risk. A call the server cannot reach a judgement on evaluates to ask, or for some causes to deny, for example when the organization is out of credits or has reached a spend limit.

          - `user_location: optional BetaManagedAgentsUserLocation or null`

            Approximate user location for search result localization.

            - `type: "approximate"`

              Location precision. Only "approximate" is supported.

            - `city: optional string or null`

              City name.

              minLength: 1, maxLength: 255

            - `country: optional string or null`

              Two-letter ISO 3166-1 country code, uppercase.

              pattern: ^[A-Z]{2}$

            - `region: optional string or null`

              Region or state name.

              minLength: 1, maxLength: 255

            - `timezone: optional string or null`

              IANA timezone identifier, e.g. "America/Los_Angeles".

              minLength: 1, maxLength: 255

      - `default_config: optional BetaManagedAgentsAgentToolsetDefaultConfigParams or null`

        Default configuration applied to all tools in this set.

        - `enabled: optional boolean or null`

          Whether tools are enabled and available to Claude by default. Defaults to true if not specified.

        - `permission_policy: optional BetaManagedAgentsAlwaysAllowPolicy or BetaManagedAgentsAlwaysAskPolicy or BetaManagedAgentsAutoPolicy or null`

          Default permission policy for tools. Controls whether tool calls are auto-approved or require confirmation.

          - `BetaManagedAgentsAlwaysAllowPolicy object`

            Tool calls are automatically approved without user confirmation.

          - `BetaManagedAgentsAlwaysAskPolicy object`

            Tool calls require user confirmation before execution.

          - `BetaManagedAgentsAutoPolicy object`

            The server decides each tool call individually: it judges, from the tool, its input, and the session content so far, whether the call is safe to execute or high-risk, and evaluates it to allow when judged safe and to deny when judged high-risk. A call the server cannot reach a judgement on evaluates to ask, or for some causes to deny, for example when the organization is out of credits or has reached a spend limit.

    - `BetaManagedAgentsMCPToolsetParams object`

      Configuration for tools from an MCP server defined in `mcp_servers`.

      - `type: "mcp_toolset"`

      - `mcp_server_name: string`

        Name of the MCP server. Must match a server name from the mcp_servers array. 1-255 characters.

        minLength: 1, maxLength: 255

      - `configs: optional array of BetaManagedAgentsMCPToolConfigParams`

        Per-tool configuration overrides.

        - `name: string`

          Name of the MCP tool to configure. 1-128 characters.

          minLength: 1, maxLength: 128

        - `enabled: optional boolean or null`

          Whether this tool is enabled. Overrides the `default_config` setting.

        - `permission_policy: optional BetaManagedAgentsAlwaysAllowPolicy or BetaManagedAgentsAlwaysAskPolicy or BetaManagedAgentsAutoPolicy or null`

          Permission policy for this tool. Overrides the `default_config` setting.

          - `BetaManagedAgentsAlwaysAllowPolicy object`

            Tool calls are automatically approved without user confirmation.

          - `BetaManagedAgentsAlwaysAskPolicy object`

            Tool calls require user confirmation before execution.

          - `BetaManagedAgentsAutoPolicy object`

            The server decides each tool call individually: it judges, from the tool, its input, and the session content so far, whether the call is safe to execute or high-risk, and evaluates it to allow when judged safe and to deny when judged high-risk. A call the server cannot reach a judgement on evaluates to ask, or for some causes to deny, for example when the organization is out of credits or has reached a spend limit.

      - `default_config: optional BetaManagedAgentsMCPToolsetDefaultConfigParams or null`

        Default configuration for all tools from this server.

        - `enabled: optional boolean or null`

          Whether tools are enabled by default. Defaults to true if not specified.

        - `permission_policy: optional BetaManagedAgentsAlwaysAllowPolicy or BetaManagedAgentsAlwaysAskPolicy or BetaManagedAgentsAutoPolicy or null`

          Default permission policy for tools from this server.

          - `BetaManagedAgentsAlwaysAllowPolicy object`

            Tool calls are automatically approved without user confirmation.

          - `BetaManagedAgentsAlwaysAskPolicy object`

            Tool calls require user confirmation before execution.

          - `BetaManagedAgentsAutoPolicy object`

            The server decides each tool call individually: it judges, from the tool, its input, and the session content so far, whether the call is safe to execute or high-risk, and evaluates it to allow when judged safe and to deny when judged high-risk. A call the server cannot reach a judgement on evaluates to ask, or for some causes to deny, for example when the organization is out of credits or has reached a spend limit.

    - `BetaManagedAgentsCustomToolParams object`

      A custom tool that the API client runs rather than the agent. Calls reach the client as `agent.custom_tool_use` events, and each event says what the client does next. The tool's `permission_policy` sets how the server decides each call: it allows the call (`always_allow`), asks for a `user.tool_confirmation` first (`always_ask`), or judges each call and can allow it, ask or refuse it (`auto`).

      - `type: "custom"`

      - `description: string`

        Description of what the tool does, shown to the agent to help it decide when to use the tool.

        minLength: 1

      - `input_schema: BetaManagedAgentsCustomToolInputSchema`

        JSON Schema defining the expected input parameters for the tool.

        - `type: "object"`

        - `properties: optional map[unknown] or null`

        - `required: optional array of string or null`

      - `name: string`

        Unique name for the tool. 1-128 characters; letters, digits, underscores, and hyphens.

        minLength: 1, maxLength: 128, pattern: ^[a-zA-Z0-9_-]{1,128}$

      - `permission_policy: optional BetaManagedAgentsAlwaysAllowPolicy or BetaManagedAgentsAlwaysAskPolicy or BetaManagedAgentsAutoPolicy or null`

        Permission policy for this tool, evaluated by the server for each call. The decision is in `evaluated_permission` on the call's `agent.custom_tool_use` event. On allow the client runs the tool and sends `user.custom_tool_result`. On ask the client first answers with `user.tool_confirmation` naming the event id and, if it allowed the call, runs the tool and sends `user.custom_tool_result` for the same id. On deny the client does not run the tool: the server closes the call with an error result itself, any result the client sends for that id has no effect, and the agent continues. Defaults to always_allow.

        - `BetaManagedAgentsAlwaysAllowPolicy object`

          Tool calls are automatically approved without user confirmation.

        - `BetaManagedAgentsAlwaysAskPolicy object`

          Tool calls require user confirmation before execution.

        - `BetaManagedAgentsAutoPolicy object`

          The server decides each tool call individually: it judges, from the tool, its input, and the session content so far, whether the call is safe to execute or high-risk, and evaluates it to allow when judged safe and to deny when judged high-risk. A call the server cannot reach a judgement on evaluates to ask, or for some causes to deny, for example when the organization is out of credits or has reached a spend limit.

    - `BetaManagedAgentsMemoryToolset20261030Params object`

      Gives an agent the memory tools, through which it reads and writes the memory stores attached to its session. An entry with `type` alone enables every memory tool with `always_allow`.

      A thread is offered a memory tool only if its own agent's entry enables it and the session has a `memory_store` resource. A writing tool also needs a store attached `read_write`.

      - `type: "memory_toolset_20261030"`

      - `configs: optional array of BetaManagedAgentsMemoryToolConfigParams or null`

        Per-tool configuration overrides. Null is treated as an empty array.

        - `type: optional BetaManagedAgentsMemoryToolName`

          Optional. Must equal `name`.

          - `"memory_list"`

          - `"memory_read"`

          - `"memory_search"`

          - `"memory_write"`

          - `"memory_str_replace"`

          - `"memory_append"`

          - `"memory_delete"`

        - `name: BetaManagedAgentsMemoryToolName`

          The memory tool this entry configures. At most one entry per tool.

        - `enabled: optional boolean or null`

          Whether this tool is enabled and available to Claude. Overrides the default_config setting.

        - `permission_policy: optional BetaManagedAgentsAlwaysAllowPolicy or BetaManagedAgentsAlwaysAskPolicy or BetaManagedAgentsAutoPolicy or null`

          Permission policy for this tool. Overrides the default_config setting.

          - `BetaManagedAgentsAlwaysAllowPolicy object`

            Tool calls are automatically approved without user confirmation.

          - `BetaManagedAgentsAlwaysAskPolicy object`

            Tool calls require user confirmation before execution.

          - `BetaManagedAgentsAutoPolicy object`

            The server decides each tool call individually: it judges, from the tool, its input, and the session content so far, whether the call is safe to execute or high-risk, and evaluates it to allow when judged safe and to deny when judged high-risk. A call the server cannot reach a judgement on evaluates to ask, or for some causes to deny, for example when the organization is out of credits or has reached a spend limit.

      - `default_config: optional BetaManagedAgentsAgentToolsetDefaultConfigParams or null`

        Default configuration applied to all tools in this set. Defaults: `enabled` true, `permission_policy` `always_allow`.

  - `version: optional number or null`

    The specific `agent` version to use. Omit, or send null, to use the latest version.

    format: int32

### Beta Managed Agents Bedrock Delta Type

- `BetaManagedAgentsBedrockDeltaType = "agent.message" or "agent.thinking"`

  - `"agent.message"`

  - `"agent.thinking"`

### Beta Managed Agents Bedrock Memory Store Resource

- `BetaManagedAgentsBedrockMemoryStoreResource object`

  A memory store attached to an agent session on Amazon Bedrock. `name` and `description` are copied from the memory store when the session is created.

  - `type: "memory_store"`

  - `id: string`

    Unique identifier of the resource.

    pattern: ^sesrsc_(local_)?01[1-9A-HJ-NP-Za-km-z]{22}$

  - `access: "read_write" or "read_only"`

    Access mode for the store. `read_write` if the request didn't set it.

    - `"read_write"`

    - `"read_only"`

  - `created_at: string`

    When the resource was created.

    format: date-time

  - `description: string`

    Description of the memory store when the session was created. Empty string when the store has none.

  - `instructions: string or null`

    Per-attachment guidance for the agent on how to use this store. Null if unset.

  - `memory_store_id: string`

    ID of the attached memory store (`memstore_...`).

  - `name: string`

    Display name of the memory store when the session was created.

  - `updated_at: string`

    When the resource was last updated.

    format: date-time

### Beta Managed Agents Bedrock Session

- `BetaManagedAgentsBedrockSession object`

  A Managed Agents `session` on Amazon Bedrock.

  - `type: "session"`

  - `id: string`

    Unique identifier of the session.

    maxLength: 64, pattern: ^sesn_(local_)?01[1-9A-HJ-NP-Za-km-z]{22,}$

  - `agent: BetaManagedAgentsBedrockSessionAgent`

    The session's copy of its agent.

    - `type: "agent"`

    - `id: string`

      Unique identifier of the agent.

    - `description: string or null`

      Description of what the agent does. Null if unset.

    - `mcp_servers: array of BetaManagedAgentsGatewayMCPServer`

      MCP servers the agent connects to.

      - `BetaManagedAgentsAWSAgentCoreGatewayMCPServer object`

        MCP server connection through an Amazon Bedrock AgentCore gateway as returned in API responses.

        - `type: "aws_agentcore_gateway"`

        - `gateway_arn: string`

          ARN of the gateway.

        - `name: string`

          Unique name of this server, referenced by mcp_toolset configurations.

    - `model: BetaManagedAgentsModelConfig`

      Model the agent uses.

      - `id: BetaManagedAgentsModel`

        The model that will power your agent.

        See [models](https://docs.anthropic.com/en/docs/models-overview) for additional details and options.

        - `"claude-opus-5-6"`

          Powerful intelligence for coding, knowledge work, and long-running agents

        - `"claude-sonnet-5-6"`

          Efficient model for coding and agents

        - `"claude-fable-5-2"`

          Built for the most ambitious work in coding, enterprise workflows, and the sciences

        - `"claude-haiku-5-5"`

          Fastest model for high-volume, real-time tasks

        - `"claude-sonnet-5-5"`

          Efficient model for coding and agents

        - `"claude-opus-5-5"`

          Powerful intelligence for coding, knowledge work, and long-running agents

        - `"claude-fable-5-1"`

          Frontier intelligence for ambitious tasks across coding, scientific discovery, and enterprise workflows

        - `"claude-sonnet-5"`

          Efficient model for coding and agents

        - `"claude-fable-5"`

          Next generation of intelligence for the hardest knowledge work and coding problems

        - `"claude-opus-5"`

          Powerful intelligence for long-running agents and coding

        - `"claude-opus-4-8"`

          Powerful intelligence for long-running agents and coding

        - `"claude-opus-4-7"`

          Powerful intelligence for long-running agents and coding

        - `"claude-opus-4-6"`

          Powerful intelligence for long-running agents and coding

        - `"claude-sonnet-4-6"`

          Best combination of speed and intelligence

        - `"claude-haiku-4-5"`

        - `"claude-haiku-4-5-20251001"`

        - `"claude-opus-4-5"`

          **Deprecated**: Will reach end-of-life on January 22, 2027. Please migrate to claude-opus-5-5. Visit https://docs.anthropic.com/en/docs/resources/model-deprecations for more information.

          Powerful intelligence for long-running agents and coding

        - `"claude-opus-4-5-20251101"`

          **Deprecated**: Will reach end-of-life on January 22, 2027. Please migrate to claude-opus-5-5. Visit https://docs.anthropic.com/en/docs/resources/model-deprecations for more information.

          Powerful intelligence for long-running agents and coding

        - `string`

      - `effort: optional BetaManagedAgentsEffortLow or BetaManagedAgentsEffortMedium or BetaManagedAgentsEffortHigh or 2 more`

        How hard Claude works on each inference call. One of `low`, `medium`, `high`, `xhigh`, `max`. Always present; resolved to the per-model default at save time when not supplied.

        - `BetaManagedAgentsEffortLow object`

          Low effort. Favors latency over reasoning depth.

          - `type: "low"`

        - `BetaManagedAgentsEffortMedium object`

          Medium effort. Balances latency and reasoning depth.

          - `type: "medium"`

        - `BetaManagedAgentsEffortHigh object`

          High effort. Favors reasoning depth.

          - `type: "high"`

        - `BetaManagedAgentsEffortXHigh object`

          Extra-high effort. Not all models accept this level.

          - `type: "xhigh"`

        - `BetaManagedAgentsEffortMax object`

          Maximum effort. Favors reasoning depth over latency.

          - `type: "max"`

      - `inference_geo: optional string`

        Geographic region for model inference. When unset, requests fall through to the workspace's default_inference_geo.

      - `speed: optional "standard" or "fast"`

        Inference speed mode. `fast` provides significantly faster output token generation at premium pricing. Defaults to `standard`. Not all models support `fast`; invalid combinations are rejected at create time.

        - `"standard"`

        - `"fast"`

    - `multiagent: BetaManagedAgentsBedrockSessionMultiagent or null`

      Resolved multiagent orchestration configuration. Null when the agent is single-threaded.

      - `BetaManagedAgentsBedrockSessionMultiagentCoordinator object`

        Resolved coordinator topology with full agent definitions for each roster member.

        - `type: "coordinator"`

        - `agents: array of BetaManagedAgentsBedrockSessionRosterEntry`

          Full `agent` definitions the coordinator may spawn as session threads.

          - `BetaManagedAgentsBedrockSessionThreadAgent object`

            Resolved `agent` definition for a single `session_thread` on Amazon Bedrock. Snapshot of the agent at thread creation time. The multiagent roster is not repeated here; read it from the session's `agent`.

            - `type: "agent"`

            - `id: string`

              Unique identifier of the agent.

            - `description: string or null`

              Description of what the agent does. Null if unset.

            - `mcp_servers: array of BetaManagedAgentsGatewayMCPServer`

              MCP servers the agent connects to.

              - `BetaManagedAgentsAWSAgentCoreGatewayMCPServer object`

                MCP server connection through an Amazon Bedrock AgentCore gateway as returned in API responses.

            - `model: BetaManagedAgentsModelConfig`

              Model the agent uses.

            - `name: string`

              Human-readable name of the agent.

            - `skills: array of BetaManagedAgentsSandboxSkill`

              Folders of skills available to the agent, with `{session_id}` filled in.

              - `BetaManagedAgentsSandboxPathSkill object`

                A folder in the session's sandbox that contains skills, as returned in API responses.

                - `type: "sandbox_path"`

                - `path: string`

                  Absolute path of the folder.

              - `BetaManagedAgentsS3MountSkill object`

                An S3 folder that contains skills, as returned in API responses.

                - `type: "s3_mount"`

                - `mount_path: string`

                  Where the folder is mounted in the sandbox.

                - `region: string`

                  AWS Region of the bucket.

                - `s3_uri: string`

                  The S3 folder, with exactly one trailing `/`. `{session_id}` is returned as written.

            - `system: string or null`

              System prompt. Null if unset.

            - `tools: array of BetaManagedAgentsBedrockAgentTool`

              Tool configurations available to the agent.

              - `BetaManagedAgentsAgentToolset20260401 object`

                - `type: "agent_toolset_20260401"`

                - `configs: array of BetaManagedAgentsAgentToolConfig`

                  - `BetaManagedAgentsBashToolConfig object`

                    Configuration for the bash tool.

                    - `type: "bash"`

                    - `enabled: boolean`

                    - `name: "bash"`

                    - `permission_policy: BetaManagedAgentsAlwaysAllowPolicy or BetaManagedAgentsAlwaysAskPolicy or BetaManagedAgentsAutoPolicy`

                      Permission policy for tool execution.

                      - `BetaManagedAgentsAlwaysAllowPolicy object`

                        Tool calls are automatically approved without user confirmation.

                        - `type: "always_allow"`

                      - `BetaManagedAgentsAlwaysAskPolicy object`

                        Tool calls require user confirmation before execution.

                        - `type: "always_ask"`

                      - `BetaManagedAgentsAutoPolicy object`

                        The server decides each tool call individually: it judges, from the tool, its input, and the session content so far, whether the call is safe to execute or high-risk, and evaluates it to allow when judged safe and to deny when judged high-risk. A call the server cannot reach a judgement on evaluates to ask, or for some causes to deny, for example when the organization is out of credits or has reached a spend limit.

                        - `type: "auto"`

                  - `BetaManagedAgentsEditToolConfig object`

                    Configuration for the edit tool.

                    - `type: "edit"`

                    - `enabled: boolean`

                    - `name: "edit"`

                    - `permission_policy: BetaManagedAgentsAlwaysAllowPolicy or BetaManagedAgentsAlwaysAskPolicy or BetaManagedAgentsAutoPolicy`

                      Permission policy for tool execution.

                      - `BetaManagedAgentsAlwaysAllowPolicy object`

                        Tool calls are automatically approved without user confirmation.

                      - `BetaManagedAgentsAlwaysAskPolicy object`

                        Tool calls require user confirmation before execution.

                      - `BetaManagedAgentsAutoPolicy object`

                        The server decides each tool call individually: it judges, from the tool, its input, and the session content so far, whether the call is safe to execute or high-risk, and evaluates it to allow when judged safe and to deny when judged high-risk. A call the server cannot reach a judgement on evaluates to ask, or for some causes to deny, for example when the organization is out of credits or has reached a spend limit.

                  - `BetaManagedAgentsReadToolConfig object`

                    Configuration for the read tool.

                    - `type: "read"`

                    - `enabled: boolean`

                    - `name: "read"`

                    - `permission_policy: BetaManagedAgentsAlwaysAllowPolicy or BetaManagedAgentsAlwaysAskPolicy or BetaManagedAgentsAutoPolicy`

                      Permission policy for tool execution.

                      - `BetaManagedAgentsAlwaysAllowPolicy object`

                        Tool calls are automatically approved without user confirmation.

                      - `BetaManagedAgentsAlwaysAskPolicy object`

                        Tool calls require user confirmation before execution.

                      - `BetaManagedAgentsAutoPolicy object`

                        The server decides each tool call individually: it judges, from the tool, its input, and the session content so far, whether the call is safe to execute or high-risk, and evaluates it to allow when judged safe and to deny when judged high-risk. A call the server cannot reach a judgement on evaluates to ask, or for some causes to deny, for example when the organization is out of credits or has reached a spend limit.

                  - `BetaManagedAgentsWriteToolConfig object`

                    Configuration for the write tool.

                    - `type: "write"`

                    - `enabled: boolean`

                    - `name: "write"`

                    - `permission_policy: BetaManagedAgentsAlwaysAllowPolicy or BetaManagedAgentsAlwaysAskPolicy or BetaManagedAgentsAutoPolicy`

                      Permission policy for tool execution.

                      - `BetaManagedAgentsAlwaysAllowPolicy object`

                        Tool calls are automatically approved without user confirmation.

                      - `BetaManagedAgentsAlwaysAskPolicy object`

                        Tool calls require user confirmation before execution.

                      - `BetaManagedAgentsAutoPolicy object`

                        The server decides each tool call individually: it judges, from the tool, its input, and the session content so far, whether the call is safe to execute or high-risk, and evaluates it to allow when judged safe and to deny when judged high-risk. A call the server cannot reach a judgement on evaluates to ask, or for some causes to deny, for example when the organization is out of credits or has reached a spend limit.

                  - `BetaManagedAgentsGlobToolConfig object`

                    Configuration for the glob tool.

                    - `type: "glob"`

                    - `enabled: boolean`

                    - `name: "glob"`

                    - `permission_policy: BetaManagedAgentsAlwaysAllowPolicy or BetaManagedAgentsAlwaysAskPolicy or BetaManagedAgentsAutoPolicy`

                      Permission policy for tool execution.

                      - `BetaManagedAgentsAlwaysAllowPolicy object`

                        Tool calls are automatically approved without user confirmation.

                      - `BetaManagedAgentsAlwaysAskPolicy object`

                        Tool calls require user confirmation before execution.

                      - `BetaManagedAgentsAutoPolicy object`

                        The server decides each tool call individually: it judges, from the tool, its input, and the session content so far, whether the call is safe to execute or high-risk, and evaluates it to allow when judged safe and to deny when judged high-risk. A call the server cannot reach a judgement on evaluates to ask, or for some causes to deny, for example when the organization is out of credits or has reached a spend limit.

                  - `BetaManagedAgentsGrepToolConfig object`

                    Configuration for the grep tool.

                    - `type: "grep"`

                    - `enabled: boolean`

                    - `name: "grep"`

                    - `permission_policy: BetaManagedAgentsAlwaysAllowPolicy or BetaManagedAgentsAlwaysAskPolicy or BetaManagedAgentsAutoPolicy`

                      Permission policy for tool execution.

                      - `BetaManagedAgentsAlwaysAllowPolicy object`

                        Tool calls are automatically approved without user confirmation.

                      - `BetaManagedAgentsAlwaysAskPolicy object`

                        Tool calls require user confirmation before execution.

                      - `BetaManagedAgentsAutoPolicy object`

                        The server decides each tool call individually: it judges, from the tool, its input, and the session content so far, whether the call is safe to execute or high-risk, and evaluates it to allow when judged safe and to deny when judged high-risk. A call the server cannot reach a judgement on evaluates to ask, or for some causes to deny, for example when the organization is out of credits or has reached a spend limit.

                  - `BetaManagedAgentsWebFetchToolConfig object`

                    Configuration for the web_fetch tool.

                    - `type: "web_fetch"`

                    - `enabled: boolean`

                    - `name: "web_fetch"`

                    - `permission_policy: BetaManagedAgentsAlwaysAllowPolicy or BetaManagedAgentsAlwaysAskPolicy or BetaManagedAgentsAutoPolicy`

                      Permission policy for tool execution.

                      - `BetaManagedAgentsAlwaysAllowPolicy object`

                        Tool calls are automatically approved without user confirmation.

                      - `BetaManagedAgentsAlwaysAskPolicy object`

                        Tool calls require user confirmation before execution.

                      - `BetaManagedAgentsAutoPolicy object`

                        The server decides each tool call individually: it judges, from the tool, its input, and the session content so far, whether the call is safe to execute or high-risk, and evaluates it to allow when judged safe and to deny when judged high-risk. A call the server cannot reach a judgement on evaluates to ask, or for some causes to deny, for example when the organization is out of credits or has reached a spend limit.

                    - `url_sources: BetaManagedAgentsWebFetchURLSources or null`

                      Which sources contribute URLs the tool may fetch, always in the object form. Null when not set, which allows every source.

                      - `client_tool_results: BetaManagedAgentsWebFetchURLSourceToolFilter or null`

                        Which custom tools' results contribute URLs that may be fetched. Null when not set, which allows every custom tool's results.

                        - `BetaManagedAgentsWebFetchURLSourceAll object`

                          Every URL from this source may be fetched. This is the default.

                          - `type: "all"`

                        - `BetaManagedAgentsWebFetchURLSourceNone object`

                          This source contributes no URLs that may be fetched.

                          - `type: "none"`

                        - `BetaManagedAgentsWebFetchURLSourceOnly object`

                          Only the named tools' results contribute URLs that may be fetched.

                          - `type: "only"`

                          - `tools: array of BetaManagedAgentsWebFetchURLSourceToolReference`

                            The tools whose results contribute. Between 1 and 128 entries, each with a different name. An empty list is rejected; use "none" to allow no tool's results.

                            - `type: "tool_reference"`

                              Must be "tool_reference".

                            - `name: string`

                              Name of the tool. Compared exactly, so upper and lower case letters are different.

                              minLength: 1, maxLength: 128

                        - `BetaManagedAgentsWebFetchURLSourceExcept object`

                          Every tool's results contribute URLs that may be fetched, except the named tools' results.

                          - `type: "except"`

                          - `tools: array of BetaManagedAgentsWebFetchURLSourceToolReference`

                            The tools whose results do not contribute. Between 1 and 128 entries, each with a different name. An empty list is rejected; use "all" to leave out no tool's results.

                            - `type: "tool_reference"`

                              Must be "tool_reference".

                            - `name: string`

                              Name of the tool. Compared exactly, so upper and lower case letters are different.

                              minLength: 1, maxLength: 128

                      - `server_tool_results: BetaManagedAgentsWebFetchURLSourceToolFilter or null`

                        Which of the web_search and web_fetch tools' results contribute URLs that may be fetched. Null when not set, which allows both.

                      - `user_input: BetaManagedAgentsWebFetchURLSourceUserInput or null`

                        Whether URLs in the text of user messages may be fetched. Null when not set, which allows them.

                        - `BetaManagedAgentsWebFetchURLSourceAll object`

                          Every URL from this source may be fetched. This is the default.

                        - `BetaManagedAgentsWebFetchURLSourceNone object`

                          This source contributes no URLs that may be fetched.

                    - `allowed_domains: optional array of string`

                    - `blocked_domains: optional array of string`

                    - `max_content_tokens: optional number or null`

                      format: int32

                  - `BetaManagedAgentsWebSearchToolConfig object`

                    Configuration for the web_search tool.

                    - `type: "web_search"`

                    - `enabled: boolean`

                    - `name: "web_search"`

                    - `permission_policy: BetaManagedAgentsAlwaysAllowPolicy or BetaManagedAgentsAlwaysAskPolicy or BetaManagedAgentsAutoPolicy`

                      Permission policy for tool execution.

                      - `BetaManagedAgentsAlwaysAllowPolicy object`

                        Tool calls are automatically approved without user confirmation.

                      - `BetaManagedAgentsAlwaysAskPolicy object`

                        Tool calls require user confirmation before execution.

                      - `BetaManagedAgentsAutoPolicy object`

                        The server decides each tool call individually: it judges, from the tool, its input, and the session content so far, whether the call is safe to execute or high-risk, and evaluates it to allow when judged safe and to deny when judged high-risk. A call the server cannot reach a judgement on evaluates to ask, or for some causes to deny, for example when the organization is out of credits or has reached a spend limit.

                    - `allowed_domains: optional array of string`

                    - `blocked_domains: optional array of string`

                    - `user_location: optional BetaManagedAgentsUserLocation or null`

                      Approximate user location for search result localization.

                      - `type: "approximate"`

                        Location precision. Only "approximate" is supported.

                      - `city: optional string or null`

                        City name.

                        minLength: 1, maxLength: 255

                      - `country: optional string or null`

                        Two-letter ISO 3166-1 country code, uppercase.

                        pattern: ^[A-Z]{2}$

                      - `region: optional string or null`

                        Region or state name.

                        minLength: 1, maxLength: 255

                      - `timezone: optional string or null`

                        IANA timezone identifier, e.g. "America/Los_Angeles".

                        minLength: 1, maxLength: 255

                - `default_config: BetaManagedAgentsAgentToolsetDefaultConfig`

                  Resolved default configuration for agent tools.

                  - `enabled: boolean`

                  - `permission_policy: BetaManagedAgentsAlwaysAllowPolicy or BetaManagedAgentsAlwaysAskPolicy or BetaManagedAgentsAutoPolicy`

                    Permission policy for tool execution.

                    - `BetaManagedAgentsAlwaysAllowPolicy object`

                      Tool calls are automatically approved without user confirmation.

                    - `BetaManagedAgentsAlwaysAskPolicy object`

                      Tool calls require user confirmation before execution.

                    - `BetaManagedAgentsAutoPolicy object`

                      The server decides each tool call individually: it judges, from the tool, its input, and the session content so far, whether the call is safe to execute or high-risk, and evaluates it to allow when judged safe and to deny when judged high-risk. A call the server cannot reach a judgement on evaluates to ask, or for some causes to deny, for example when the organization is out of credits or has reached a spend limit.

              - `BetaManagedAgentsMCPToolset object`

                - `type: "mcp_toolset"`

                - `configs: array of BetaManagedAgentsMCPToolConfig`

                  - `enabled: boolean`

                  - `name: string`

                  - `permission_policy: BetaManagedAgentsAlwaysAllowPolicy or BetaManagedAgentsAlwaysAskPolicy or BetaManagedAgentsAutoPolicy`

                    Permission policy for tool execution.

                    - `BetaManagedAgentsAlwaysAllowPolicy object`

                      Tool calls are automatically approved without user confirmation.

                    - `BetaManagedAgentsAlwaysAskPolicy object`

                      Tool calls require user confirmation before execution.

                    - `BetaManagedAgentsAutoPolicy object`

                      The server decides each tool call individually: it judges, from the tool, its input, and the session content so far, whether the call is safe to execute or high-risk, and evaluates it to allow when judged safe and to deny when judged high-risk. A call the server cannot reach a judgement on evaluates to ask, or for some causes to deny, for example when the organization is out of credits or has reached a spend limit.

                - `default_config: BetaManagedAgentsMCPToolsetDefaultConfig`

                  Resolved default configuration for all tools from an MCP server.

                  - `enabled: boolean`

                  - `permission_policy: BetaManagedAgentsAlwaysAllowPolicy or BetaManagedAgentsAlwaysAskPolicy or BetaManagedAgentsAutoPolicy`

                    Permission policy for tool execution.

                    - `BetaManagedAgentsAlwaysAllowPolicy object`

                      Tool calls are automatically approved without user confirmation.

                    - `BetaManagedAgentsAlwaysAskPolicy object`

                      Tool calls require user confirmation before execution.

                    - `BetaManagedAgentsAutoPolicy object`

                      The server decides each tool call individually: it judges, from the tool, its input, and the session content so far, whether the call is safe to execute or high-risk, and evaluates it to allow when judged safe and to deny when judged high-risk. A call the server cannot reach a judgement on evaluates to ask, or for some causes to deny, for example when the organization is out of credits or has reached a spend limit.

                - `mcp_server_name: string`

              - `BetaManagedAgentsCustomTool object`

                A custom tool as returned in API responses.

                - `type: "custom"`

                - `description: string`

                - `input_schema: BetaManagedAgentsCustomToolInputSchema`

                  JSON Schema for custom tool input parameters.

                  - `type: "object"`

                  - `properties: optional map[unknown] or null`

                  - `required: optional array of string or null`

                - `name: string`

                - `permission_policy: optional BetaManagedAgentsAlwaysAllowPolicy or BetaManagedAgentsAlwaysAskPolicy or BetaManagedAgentsAutoPolicy`

                  Permission policy for this tool. Can be absent when none was set, which means always_allow.

                  - `BetaManagedAgentsAlwaysAllowPolicy object`

                    Tool calls are automatically approved without user confirmation.

                  - `BetaManagedAgentsAlwaysAskPolicy object`

                    Tool calls require user confirmation before execution.

                  - `BetaManagedAgentsAutoPolicy object`

                    The server decides each tool call individually: it judges, from the tool, its input, and the session content so far, whether the call is safe to execute or high-risk, and evaluates it to allow when judged safe and to deny when judged high-risk. A call the server cannot reach a judgement on evaluates to ask, or for some causes to deny, for example when the organization is out of credits or has reached a spend limit.

              - `BetaManagedAgentsMemoryToolset20261030 object`

                The memory toolset of an agent, with every default filled in.

                - `type: "memory_toolset_20261030"`

                - `configs: array of BetaManagedAgentsMemoryToolConfig`

                  The entries the request sent, in its order. Empty if it sent none.

                  - `type: BetaManagedAgentsMemoryToolName`

                    The same value as `name`.

                    - `"memory_list"`

                    - `"memory_read"`

                    - `"memory_search"`

                    - `"memory_write"`

                    - `"memory_str_replace"`

                    - `"memory_append"`

                    - `"memory_delete"`

                  - `enabled: boolean`

                  - `name: BetaManagedAgentsMemoryToolName`

                    Memory tool identifier. `memory_list`, `memory_read` and `memory_search` read. `memory_write`, `memory_str_replace`, `memory_append` and `memory_delete` write.

                  - `permission_policy: BetaManagedAgentsAlwaysAllowPolicy or BetaManagedAgentsAlwaysAskPolicy or BetaManagedAgentsAutoPolicy`

                    Permission policy for tool execution.

                    - `BetaManagedAgentsAlwaysAllowPolicy object`

                      Tool calls are automatically approved without user confirmation.

                    - `BetaManagedAgentsAlwaysAskPolicy object`

                      Tool calls require user confirmation before execution.

                    - `BetaManagedAgentsAutoPolicy object`

                      The server decides each tool call individually: it judges, from the tool, its input, and the session content so far, whether the call is safe to execute or high-risk, and evaluates it to allow when judged safe and to deny when judged high-risk. A call the server cannot reach a judgement on evaluates to ask, or for some causes to deny, for example when the organization is out of credits or has reached a spend limit.

                - `default_config: BetaManagedAgentsAgentToolsetDefaultConfig`

                  Resolved default configuration for agent tools.

            - `version: number`

              Version of the agent the snapshot was taken from.

              format: int32

    - `name: string`

      Human-readable name of the agent.

    - `skills: array of BetaManagedAgentsSandboxSkill`

      Folders of skills available to the agent, with `{session_id}` filled in.

      - `BetaManagedAgentsSandboxPathSkill object`

        A folder in the session's sandbox that contains skills, as returned in API responses.

      - `BetaManagedAgentsS3MountSkill object`

        An S3 folder that contains skills, as returned in API responses.

    - `system: string or null`

      System prompt. Null if unset.

    - `tools: array of BetaManagedAgentsBedrockAgentTool`

      Tool configurations available to the agent.

      - `BetaManagedAgentsAgentToolset20260401 object`

      - `BetaManagedAgentsMCPToolset object`

      - `BetaManagedAgentsCustomTool object`

        A custom tool as returned in API responses.

      - `BetaManagedAgentsMemoryToolset20261030 object`

        The memory toolset of an agent, with every default filled in.

    - `version: number`

      Version of the agent the session was created from.

      format: int32

  - `archived_at: string or null`

    When the session was archived. Null if not archived.

    format: date-time

  - `budget: BetaManagedAgentsBudgetLimit or null`

    The session's enforced spend ceiling, or null when no budget is set. The field can also be absent: read that as no budget.

    - `type: "limit"`

    - `max_list_cost: BetaMonetaryAmount`

      Maximum list cost the session may accrue. List price is used regardless of any negotiated discount, so the cap fires at or before the actual charge.

      - `amount: string`

        Amount in minor units of the currency, as an integer decimal string with no leading zeros: "2500" is $25.00 and "50" is fifty cents. A string rather than a number so no float rounding is ever applied.

        maxLength: 19, pattern: ^(0|[1-9]\d*)$

      - `currency: BetaCurrency`

        Uppercase ISO-4217 currency code. `USD` is the only currency currently supported; the accepted set is closed and grows only when a new currency is priced.

  - `created_at: string`

    When the session was created.

    format: date-time

  - `created_by: BetaManagedAgentsCallerIdentity or null`

    The caller that created the session. Null when no creator was recorded.

    - `BetaManagedAgentsPersonActor object`

      A person who signed in through an identity provider.

      - `type: "person_actor"`

      - `issuer: string`

        The person's identity provider.

        maxLength: 512

      - `subject: string`

        The person's subject at that identity provider.

        maxLength: 1024

    - `BetaManagedAgentsRoleActor object`

      An IAM role.

      - `type: "role_actor"`

      - `arn: string`

        The IAM role's ARN.

        maxLength: 768

      - `role_id: string`

        The IAM role's unique ID.

        maxLength: 128

    - `BetaManagedAgentsIAMUserActor object`

      An IAM user.

      - `type: "iam_user_actor"`

      - `arn: string`

        The IAM user's ARN at the time of the request. Renaming the user changes its ARN and not its ID.

        maxLength: 768

      - `iam_user_id: string`

        The IAM user's unique ID.

        maxLength: 128

    - `BetaManagedAgentsRootUserActor object`

      The root user of an AWS account.

      - `type: "root_user_actor"`

      - `arn: string`

        The root user's ARN.

        maxLength: 768

  - `environment_id: string`

    ARN of the sandbox where the session's built-in tools run.

  - `metadata: map[string]`

    Arbitrary key-value metadata.

  - `outcome_evaluations: array of BetaManagedAgentsOutcomeEvaluationResource`

    Per-outcome evaluation state. Amazon Bedrock does not support outcomes, so the list is empty unless the session already holds one.

    - `type: "outcome_evaluation"`

    - `completed_at: string or null`

      When the outcome reached a terminal result. Null while `pending`/`running`/`evaluating`.

      format: date-time

    - `description: string`

      What the agent should produce.

    - `explanation: string or null`

      Grader's verdict text from the most recent evaluation. For `satisfied`, explains why criteria are met; for `needs_revision` (intermediate), what's missing; for `failed`, why unrecoverable.

    - `iteration: number`

      0-indexed revision cycle the outcome is currently on.

      format: int32

    - `outcome_id: string`

      Server-generated outc_ ID for this outcome.

    - `result: string`

      Current evaluation state. `pending` before the agent begins work; `running` while producing or revising; `evaluating` while the grader scores; `satisfied`/`max_iterations_reached`/`failed`/`interrupted` are terminal.

  - `resource_arn: string or null`

    ARN of the session itself, not of an IAM role. It never changes. Null for a session that was created without one.

    maxLength: 512

  - `resources: array of BetaManagedAgentsBedrockSessionResource`

    Resources of the session's sandbox. They cannot be changed after the session is created.

    - `BetaManagedAgentsBedrockMemoryStoreResource object`

      A memory store attached to an agent session on Amazon Bedrock. `name` and `description` are copied from the memory store when the session is created.

      - `type: "memory_store"`

      - `id: string`

        Unique identifier of the resource.

        pattern: ^sesrsc_(local_)?01[1-9A-HJ-NP-Za-km-z]{22}$

      - `access: "read_write" or "read_only"`

        Access mode for the store. `read_write` if the request didn't set it.

        - `"read_write"`

        - `"read_only"`

      - `created_at: string`

        When the resource was created.

        format: date-time

      - `description: string`

        Description of the memory store when the session was created. Empty string when the store has none.

      - `instructions: string or null`

        Per-attachment guidance for the agent on how to use this store. Null if unset.

      - `memory_store_id: string`

        ID of the attached memory store (`memstore_...`).

      - `name: string`

        Display name of the memory store when the session was created.

      - `updated_at: string`

        When the resource was last updated.

        format: date-time

    - `BetaManagedAgentsS3MountResource object`

      An S3 folder mounted into the session's sandbox.

      - `type: "s3_mount"`

      - `id: string`

        Unique identifier of the resource.

        pattern: ^sesrsc_(local_)?01[1-9A-HJ-NP-Za-km-z]{22}$

      - `created_at: string`

        When the resource was created.

        format: date-time

      - `description: string or null`

        What the folder holds. Null if unset.

      - `instructions: string or null`

        How the agent should use the folder. Null if unset.

      - `is_output: boolean`

        Whether the agent writes finished work here.

      - `mount_as: "read_write" or "read_only"`

        The mode the folder is mounted in each time the sandbox starts, as set when the session was created. It does not report the folder's current mode.

        - `"read_write"`

        - `"read_only"`

      - `mount_path: string`

        Where the folder is mounted in the sandbox.

      - `region: string`

        AWS Region of the bucket.

      - `s3_uri: string`

        The S3 folder, with `{session_id}` filled in and exactly one trailing `/`.

      - `updated_at: string`

        When the resource was last updated.

        format: date-time

    - `BetaManagedAgentsS3ObjectResource object`

      One S3 object copied into the session's sandbox.

      - `type: "s3_object"`

      - `id: string`

        Unique identifier of the resource.

        pattern: ^sesrsc_(local_)?01[1-9A-HJ-NP-Za-km-z]{22}$

      - `created_at: string`

        When the resource was created.

        format: date-time

      - `description: string or null`

        What the file holds. Null if unset.

      - `instructions: string or null`

        How the agent should use the file. Null if unset.

      - `mount_path: string`

        Full path of the copied file in the sandbox.

      - `region: string`

        AWS Region of the bucket.

      - `s3_uri: string`

        The S3 object, with `{session_id}` filled in.

      - `updated_at: string`

        When the resource was last updated.

        format: date-time

    - `BetaManagedAgentsSandboxPathResource object`

      A folder or file that the session's sandbox already holds.

      - `type: "sandbox_path"`

      - `id: string`

        Unique identifier of the resource.

        pattern: ^sesrsc_(local_)?01[1-9A-HJ-NP-Za-km-z]{22}$

      - `created_at: string`

        When the resource was created.

        format: date-time

      - `description: string or null`

        What the path holds. Null if unset.

      - `instructions: string or null`

        How the agent should use the path. Null if unset.

      - `is_output: boolean`

        Whether the agent writes finished work here.

      - `path: string`

        Absolute path of the folder or file.

      - `updated_at: string`

        When the resource was last updated.

        format: date-time

  - `stats: BetaManagedAgentsSessionStats`

    Timing statistics for the session.

    - `active_seconds: optional number`

      Cumulative time in seconds the session spent in `running` status. Excludes idle time.

      format: double

    - `duration_seconds: optional number`

      Elapsed time since session creation in seconds. For terminated sessions, frozen at the final update.

      format: double

  - `status: "rescheduling" or "running" or "idle" or "terminated"`

    Current status of the session.

    - `"rescheduling"`

      Transient error occurred, retrying automatically.

    - `"running"`

      Agent is actively executing.

    - `"idle"`

      Agent is waiting for input, including user messages or tool confirmations. Sessions start in idle.

    - `"terminated"`

      Session has ended, either due to an error or completion.

  - `title: string or null`

    Human-readable session title. Null until set.

  - `updated_at: string`

    When the session was last updated.

    format: date-time

  - `usage: BetaManagedAgentsSessionUsage`

    Cumulative token usage for the session.

    - `active_seconds: optional number`

      Cumulative time in seconds during which the session had at least one thread in running status. Overlapping activity from concurrent threads is counted once, unlike `stats.active_seconds`, which sums each thread's own active time. This is the duration the session's runtime cost is priced on.

      format: double

    - `cache_creation: optional BetaManagedAgentsCacheCreationUsage`

      Tokens used to create prompt cache entries, broken down by cache TTL.

      - `ephemeral_1h_input_tokens: optional number`

        Tokens used to create 1-hour ephemeral cache entries.

        format: int64

      - `ephemeral_5m_input_tokens: optional number`

        Tokens used to create 5-minute ephemeral cache entries.

        format: int64

    - `cache_read_input_tokens: optional number`

      Total tokens read from prompt cache.

      format: int64

    - `input_tokens: optional number`

      Total input tokens consumed across all turns.

      format: int64

    - `list_cost: optional BetaMonetaryAmount or null`

      Cumulative list cost of the session across all turns, priced at public list rates. Absent until cost tracking is available for the session.

    - `output_tokens: optional number`

      Total output tokens generated across all turns.

      format: int64

    - `server_tool_use: optional BetaManagedAgentsServerToolUsage or null`

      Cumulative server-executed tool usage across all turns. Absent until server-tool tracking is available for the session.

      - `web_fetch_requests: optional number`

        Number of server-executed web fetch requests.

        format: int32

      - `web_search_requests: optional number`

        Number of server-executed web search requests.

        format: int32

  - `working_directory: string`

    Absolute path in the sandbox where the session's built-in tools start.

  - `execution_identity: optional BetaManagedAgentsBedrockExecutionIdentity or null`

    The IAM role that the session runs as, as an object: `{"type": "aws_role", "role_arn": "<role ARN>"}`. The role is set when the session is created and does not change. It is not the execution role of the sandbox that `environment_id` names. This field is null only for a session that was stored with no role, which no request can create.

    - `BetaManagedAgentsAWSRoleExecutionIdentity object`

      An AWS IAM role principal as returned in API responses.

      - `type: "aws_role"`

      - `role_arn: string`

        The IAM role's ARN.

### Beta Managed Agents Bedrock Session Agent

- `BetaManagedAgentsBedrockSessionAgent object`

  Resolved `agent` definition for a `session` on Amazon Bedrock. Snapshot of the `agent` at `session` creation time.

  - `type: "agent"`

  - `id: string`

    Unique identifier of the agent.

  - `description: string or null`

    Description of what the agent does. Null if unset.

  - `mcp_servers: array of BetaManagedAgentsGatewayMCPServer`

    MCP servers the agent connects to.

    - `BetaManagedAgentsAWSAgentCoreGatewayMCPServer object`

      MCP server connection through an Amazon Bedrock AgentCore gateway as returned in API responses.

      - `type: "aws_agentcore_gateway"`

      - `gateway_arn: string`

        ARN of the gateway.

      - `name: string`

        Unique name of this server, referenced by mcp_toolset configurations.

  - `model: BetaManagedAgentsModelConfig`

    Model the agent uses.

    - `id: BetaManagedAgentsModel`

      The model that will power your agent.

      See [models](https://docs.anthropic.com/en/docs/models-overview) for additional details and options.

      - `"claude-opus-5-6"`

        Powerful intelligence for coding, knowledge work, and long-running agents

      - `"claude-sonnet-5-6"`

        Efficient model for coding and agents

      - `"claude-fable-5-2"`

        Built for the most ambitious work in coding, enterprise workflows, and the sciences

      - `"claude-haiku-5-5"`

        Fastest model for high-volume, real-time tasks

      - `"claude-sonnet-5-5"`

        Efficient model for coding and agents

      - `"claude-opus-5-5"`

        Powerful intelligence for coding, knowledge work, and long-running agents

      - `"claude-fable-5-1"`

        Frontier intelligence for ambitious tasks across coding, scientific discovery, and enterprise workflows

      - `"claude-sonnet-5"`

        Efficient model for coding and agents

      - `"claude-fable-5"`

        Next generation of intelligence for the hardest knowledge work and coding problems

      - `"claude-opus-5"`

        Powerful intelligence for long-running agents and coding

      - `"claude-opus-4-8"`

        Powerful intelligence for long-running agents and coding

      - `"claude-opus-4-7"`

        Powerful intelligence for long-running agents and coding

      - `"claude-opus-4-6"`

        Powerful intelligence for long-running agents and coding

      - `"claude-sonnet-4-6"`

        Best combination of speed and intelligence

      - `"claude-haiku-4-5"`

      - `"claude-haiku-4-5-20251001"`

      - `"claude-opus-4-5"`

        **Deprecated**: Will reach end-of-life on January 22, 2027. Please migrate to claude-opus-5-5. Visit https://docs.anthropic.com/en/docs/resources/model-deprecations for more information.

        Powerful intelligence for long-running agents and coding

      - `"claude-opus-4-5-20251101"`

        **Deprecated**: Will reach end-of-life on January 22, 2027. Please migrate to claude-opus-5-5. Visit https://docs.anthropic.com/en/docs/resources/model-deprecations for more information.

        Powerful intelligence for long-running agents and coding

      - `string`

    - `effort: optional BetaManagedAgentsEffortLow or BetaManagedAgentsEffortMedium or BetaManagedAgentsEffortHigh or 2 more`

      How hard Claude works on each inference call. One of `low`, `medium`, `high`, `xhigh`, `max`. Always present; resolved to the per-model default at save time when not supplied.

      - `BetaManagedAgentsEffortLow object`

        Low effort. Favors latency over reasoning depth.

        - `type: "low"`

      - `BetaManagedAgentsEffortMedium object`

        Medium effort. Balances latency and reasoning depth.

        - `type: "medium"`

      - `BetaManagedAgentsEffortHigh object`

        High effort. Favors reasoning depth.

        - `type: "high"`

      - `BetaManagedAgentsEffortXHigh object`

        Extra-high effort. Not all models accept this level.

        - `type: "xhigh"`

      - `BetaManagedAgentsEffortMax object`

        Maximum effort. Favors reasoning depth over latency.

        - `type: "max"`

    - `inference_geo: optional string`

      Geographic region for model inference. When unset, requests fall through to the workspace's default_inference_geo.

    - `speed: optional "standard" or "fast"`

      Inference speed mode. `fast` provides significantly faster output token generation at premium pricing. Defaults to `standard`. Not all models support `fast`; invalid combinations are rejected at create time.

      - `"standard"`

      - `"fast"`

  - `multiagent: BetaManagedAgentsBedrockSessionMultiagent or null`

    Resolved multiagent orchestration configuration. Null when the agent is single-threaded.

    - `BetaManagedAgentsBedrockSessionMultiagentCoordinator object`

      Resolved coordinator topology with full agent definitions for each roster member.

      - `type: "coordinator"`

      - `agents: array of BetaManagedAgentsBedrockSessionRosterEntry`

        Full `agent` definitions the coordinator may spawn as session threads.

        - `BetaManagedAgentsBedrockSessionThreadAgent object`

          Resolved `agent` definition for a single `session_thread` on Amazon Bedrock. Snapshot of the agent at thread creation time. The multiagent roster is not repeated here; read it from the session's `agent`.

          - `type: "agent"`

          - `id: string`

            Unique identifier of the agent.

          - `description: string or null`

            Description of what the agent does. Null if unset.

          - `mcp_servers: array of BetaManagedAgentsGatewayMCPServer`

            MCP servers the agent connects to.

            - `BetaManagedAgentsAWSAgentCoreGatewayMCPServer object`

              MCP server connection through an Amazon Bedrock AgentCore gateway as returned in API responses.

          - `model: BetaManagedAgentsModelConfig`

            Model the agent uses.

          - `name: string`

            Human-readable name of the agent.

          - `skills: array of BetaManagedAgentsSandboxSkill`

            Folders of skills available to the agent, with `{session_id}` filled in.

            - `BetaManagedAgentsSandboxPathSkill object`

              A folder in the session's sandbox that contains skills, as returned in API responses.

              - `type: "sandbox_path"`

              - `path: string`

                Absolute path of the folder.

            - `BetaManagedAgentsS3MountSkill object`

              An S3 folder that contains skills, as returned in API responses.

              - `type: "s3_mount"`

              - `mount_path: string`

                Where the folder is mounted in the sandbox.

              - `region: string`

                AWS Region of the bucket.

              - `s3_uri: string`

                The S3 folder, with exactly one trailing `/`. `{session_id}` is returned as written.

          - `system: string or null`

            System prompt. Null if unset.

          - `tools: array of BetaManagedAgentsBedrockAgentTool`

            Tool configurations available to the agent.

            - `BetaManagedAgentsAgentToolset20260401 object`

              - `type: "agent_toolset_20260401"`

              - `configs: array of BetaManagedAgentsAgentToolConfig`

                - `BetaManagedAgentsBashToolConfig object`

                  Configuration for the bash tool.

                  - `type: "bash"`

                  - `enabled: boolean`

                  - `name: "bash"`

                  - `permission_policy: BetaManagedAgentsAlwaysAllowPolicy or BetaManagedAgentsAlwaysAskPolicy or BetaManagedAgentsAutoPolicy`

                    Permission policy for tool execution.

                    - `BetaManagedAgentsAlwaysAllowPolicy object`

                      Tool calls are automatically approved without user confirmation.

                      - `type: "always_allow"`

                    - `BetaManagedAgentsAlwaysAskPolicy object`

                      Tool calls require user confirmation before execution.

                      - `type: "always_ask"`

                    - `BetaManagedAgentsAutoPolicy object`

                      The server decides each tool call individually: it judges, from the tool, its input, and the session content so far, whether the call is safe to execute or high-risk, and evaluates it to allow when judged safe and to deny when judged high-risk. A call the server cannot reach a judgement on evaluates to ask, or for some causes to deny, for example when the organization is out of credits or has reached a spend limit.

                      - `type: "auto"`

                - `BetaManagedAgentsEditToolConfig object`

                  Configuration for the edit tool.

                  - `type: "edit"`

                  - `enabled: boolean`

                  - `name: "edit"`

                  - `permission_policy: BetaManagedAgentsAlwaysAllowPolicy or BetaManagedAgentsAlwaysAskPolicy or BetaManagedAgentsAutoPolicy`

                    Permission policy for tool execution.

                    - `BetaManagedAgentsAlwaysAllowPolicy object`

                      Tool calls are automatically approved without user confirmation.

                    - `BetaManagedAgentsAlwaysAskPolicy object`

                      Tool calls require user confirmation before execution.

                    - `BetaManagedAgentsAutoPolicy object`

                      The server decides each tool call individually: it judges, from the tool, its input, and the session content so far, whether the call is safe to execute or high-risk, and evaluates it to allow when judged safe and to deny when judged high-risk. A call the server cannot reach a judgement on evaluates to ask, or for some causes to deny, for example when the organization is out of credits or has reached a spend limit.

                - `BetaManagedAgentsReadToolConfig object`

                  Configuration for the read tool.

                  - `type: "read"`

                  - `enabled: boolean`

                  - `name: "read"`

                  - `permission_policy: BetaManagedAgentsAlwaysAllowPolicy or BetaManagedAgentsAlwaysAskPolicy or BetaManagedAgentsAutoPolicy`

                    Permission policy for tool execution.

                    - `BetaManagedAgentsAlwaysAllowPolicy object`

                      Tool calls are automatically approved without user confirmation.

                    - `BetaManagedAgentsAlwaysAskPolicy object`

                      Tool calls require user confirmation before execution.

                    - `BetaManagedAgentsAutoPolicy object`

                      The server decides each tool call individually: it judges, from the tool, its input, and the session content so far, whether the call is safe to execute or high-risk, and evaluates it to allow when judged safe and to deny when judged high-risk. A call the server cannot reach a judgement on evaluates to ask, or for some causes to deny, for example when the organization is out of credits or has reached a spend limit.

                - `BetaManagedAgentsWriteToolConfig object`

                  Configuration for the write tool.

                  - `type: "write"`

                  - `enabled: boolean`

                  - `name: "write"`

                  - `permission_policy: BetaManagedAgentsAlwaysAllowPolicy or BetaManagedAgentsAlwaysAskPolicy or BetaManagedAgentsAutoPolicy`

                    Permission policy for tool execution.

                    - `BetaManagedAgentsAlwaysAllowPolicy object`

                      Tool calls are automatically approved without user confirmation.

                    - `BetaManagedAgentsAlwaysAskPolicy object`

                      Tool calls require user confirmation before execution.

                    - `BetaManagedAgentsAutoPolicy object`

                      The server decides each tool call individually: it judges, from the tool, its input, and the session content so far, whether the call is safe to execute or high-risk, and evaluates it to allow when judged safe and to deny when judged high-risk. A call the server cannot reach a judgement on evaluates to ask, or for some causes to deny, for example when the organization is out of credits or has reached a spend limit.

                - `BetaManagedAgentsGlobToolConfig object`

                  Configuration for the glob tool.

                  - `type: "glob"`

                  - `enabled: boolean`

                  - `name: "glob"`

                  - `permission_policy: BetaManagedAgentsAlwaysAllowPolicy or BetaManagedAgentsAlwaysAskPolicy or BetaManagedAgentsAutoPolicy`

                    Permission policy for tool execution.

                    - `BetaManagedAgentsAlwaysAllowPolicy object`

                      Tool calls are automatically approved without user confirmation.

                    - `BetaManagedAgentsAlwaysAskPolicy object`

                      Tool calls require user confirmation before execution.

                    - `BetaManagedAgentsAutoPolicy object`

                      The server decides each tool call individually: it judges, from the tool, its input, and the session content so far, whether the call is safe to execute or high-risk, and evaluates it to allow when judged safe and to deny when judged high-risk. A call the server cannot reach a judgement on evaluates to ask, or for some causes to deny, for example when the organization is out of credits or has reached a spend limit.

                - `BetaManagedAgentsGrepToolConfig object`

                  Configuration for the grep tool.

                  - `type: "grep"`

                  - `enabled: boolean`

                  - `name: "grep"`

                  - `permission_policy: BetaManagedAgentsAlwaysAllowPolicy or BetaManagedAgentsAlwaysAskPolicy or BetaManagedAgentsAutoPolicy`

                    Permission policy for tool execution.

                    - `BetaManagedAgentsAlwaysAllowPolicy object`

                      Tool calls are automatically approved without user confirmation.

                    - `BetaManagedAgentsAlwaysAskPolicy object`

                      Tool calls require user confirmation before execution.

                    - `BetaManagedAgentsAutoPolicy object`

                      The server decides each tool call individually: it judges, from the tool, its input, and the session content so far, whether the call is safe to execute or high-risk, and evaluates it to allow when judged safe and to deny when judged high-risk. A call the server cannot reach a judgement on evaluates to ask, or for some causes to deny, for example when the organization is out of credits or has reached a spend limit.

                - `BetaManagedAgentsWebFetchToolConfig object`

                  Configuration for the web_fetch tool.

                  - `type: "web_fetch"`

                  - `enabled: boolean`

                  - `name: "web_fetch"`

                  - `permission_policy: BetaManagedAgentsAlwaysAllowPolicy or BetaManagedAgentsAlwaysAskPolicy or BetaManagedAgentsAutoPolicy`

                    Permission policy for tool execution.

                    - `BetaManagedAgentsAlwaysAllowPolicy object`

                      Tool calls are automatically approved without user confirmation.

                    - `BetaManagedAgentsAlwaysAskPolicy object`

                      Tool calls require user confirmation before execution.

                    - `BetaManagedAgentsAutoPolicy object`

                      The server decides each tool call individually: it judges, from the tool, its input, and the session content so far, whether the call is safe to execute or high-risk, and evaluates it to allow when judged safe and to deny when judged high-risk. A call the server cannot reach a judgement on evaluates to ask, or for some causes to deny, for example when the organization is out of credits or has reached a spend limit.

                  - `url_sources: BetaManagedAgentsWebFetchURLSources or null`

                    Which sources contribute URLs the tool may fetch, always in the object form. Null when not set, which allows every source.

                    - `client_tool_results: BetaManagedAgentsWebFetchURLSourceToolFilter or null`

                      Which custom tools' results contribute URLs that may be fetched. Null when not set, which allows every custom tool's results.

                      - `BetaManagedAgentsWebFetchURLSourceAll object`

                        Every URL from this source may be fetched. This is the default.

                        - `type: "all"`

                      - `BetaManagedAgentsWebFetchURLSourceNone object`

                        This source contributes no URLs that may be fetched.

                        - `type: "none"`

                      - `BetaManagedAgentsWebFetchURLSourceOnly object`

                        Only the named tools' results contribute URLs that may be fetched.

                        - `type: "only"`

                        - `tools: array of BetaManagedAgentsWebFetchURLSourceToolReference`

                          The tools whose results contribute. Between 1 and 128 entries, each with a different name. An empty list is rejected; use "none" to allow no tool's results.

                          - `type: "tool_reference"`

                            Must be "tool_reference".

                          - `name: string`

                            Name of the tool. Compared exactly, so upper and lower case letters are different.

                            minLength: 1, maxLength: 128

                      - `BetaManagedAgentsWebFetchURLSourceExcept object`

                        Every tool's results contribute URLs that may be fetched, except the named tools' results.

                        - `type: "except"`

                        - `tools: array of BetaManagedAgentsWebFetchURLSourceToolReference`

                          The tools whose results do not contribute. Between 1 and 128 entries, each with a different name. An empty list is rejected; use "all" to leave out no tool's results.

                          - `type: "tool_reference"`

                            Must be "tool_reference".

                          - `name: string`

                            Name of the tool. Compared exactly, so upper and lower case letters are different.

                            minLength: 1, maxLength: 128

                    - `server_tool_results: BetaManagedAgentsWebFetchURLSourceToolFilter or null`

                      Which of the web_search and web_fetch tools' results contribute URLs that may be fetched. Null when not set, which allows both.

                    - `user_input: BetaManagedAgentsWebFetchURLSourceUserInput or null`

                      Whether URLs in the text of user messages may be fetched. Null when not set, which allows them.

                      - `BetaManagedAgentsWebFetchURLSourceAll object`

                        Every URL from this source may be fetched. This is the default.

                      - `BetaManagedAgentsWebFetchURLSourceNone object`

                        This source contributes no URLs that may be fetched.

                  - `allowed_domains: optional array of string`

                  - `blocked_domains: optional array of string`

                  - `max_content_tokens: optional number or null`

                    format: int32

                - `BetaManagedAgentsWebSearchToolConfig object`

                  Configuration for the web_search tool.

                  - `type: "web_search"`

                  - `enabled: boolean`

                  - `name: "web_search"`

                  - `permission_policy: BetaManagedAgentsAlwaysAllowPolicy or BetaManagedAgentsAlwaysAskPolicy or BetaManagedAgentsAutoPolicy`

                    Permission policy for tool execution.

                    - `BetaManagedAgentsAlwaysAllowPolicy object`

                      Tool calls are automatically approved without user confirmation.

                    - `BetaManagedAgentsAlwaysAskPolicy object`

                      Tool calls require user confirmation before execution.

                    - `BetaManagedAgentsAutoPolicy object`

                      The server decides each tool call individually: it judges, from the tool, its input, and the session content so far, whether the call is safe to execute or high-risk, and evaluates it to allow when judged safe and to deny when judged high-risk. A call the server cannot reach a judgement on evaluates to ask, or for some causes to deny, for example when the organization is out of credits or has reached a spend limit.

                  - `allowed_domains: optional array of string`

                  - `blocked_domains: optional array of string`

                  - `user_location: optional BetaManagedAgentsUserLocation or null`

                    Approximate user location for search result localization.

                    - `type: "approximate"`

                      Location precision. Only "approximate" is supported.

                    - `city: optional string or null`

                      City name.

                      minLength: 1, maxLength: 255

                    - `country: optional string or null`

                      Two-letter ISO 3166-1 country code, uppercase.

                      pattern: ^[A-Z]{2}$

                    - `region: optional string or null`

                      Region or state name.

                      minLength: 1, maxLength: 255

                    - `timezone: optional string or null`

                      IANA timezone identifier, e.g. "America/Los_Angeles".

                      minLength: 1, maxLength: 255

              - `default_config: BetaManagedAgentsAgentToolsetDefaultConfig`

                Resolved default configuration for agent tools.

                - `enabled: boolean`

                - `permission_policy: BetaManagedAgentsAlwaysAllowPolicy or BetaManagedAgentsAlwaysAskPolicy or BetaManagedAgentsAutoPolicy`

                  Permission policy for tool execution.

                  - `BetaManagedAgentsAlwaysAllowPolicy object`

                    Tool calls are automatically approved without user confirmation.

                  - `BetaManagedAgentsAlwaysAskPolicy object`

                    Tool calls require user confirmation before execution.

                  - `BetaManagedAgentsAutoPolicy object`

                    The server decides each tool call individually: it judges, from the tool, its input, and the session content so far, whether the call is safe to execute or high-risk, and evaluates it to allow when judged safe and to deny when judged high-risk. A call the server cannot reach a judgement on evaluates to ask, or for some causes to deny, for example when the organization is out of credits or has reached a spend limit.

            - `BetaManagedAgentsMCPToolset object`

              - `type: "mcp_toolset"`

              - `configs: array of BetaManagedAgentsMCPToolConfig`

                - `enabled: boolean`

                - `name: string`

                - `permission_policy: BetaManagedAgentsAlwaysAllowPolicy or BetaManagedAgentsAlwaysAskPolicy or BetaManagedAgentsAutoPolicy`

                  Permission policy for tool execution.

                  - `BetaManagedAgentsAlwaysAllowPolicy object`

                    Tool calls are automatically approved without user confirmation.

                  - `BetaManagedAgentsAlwaysAskPolicy object`

                    Tool calls require user confirmation before execution.

                  - `BetaManagedAgentsAutoPolicy object`

                    The server decides each tool call individually: it judges, from the tool, its input, and the session content so far, whether the call is safe to execute or high-risk, and evaluates it to allow when judged safe and to deny when judged high-risk. A call the server cannot reach a judgement on evaluates to ask, or for some causes to deny, for example when the organization is out of credits or has reached a spend limit.

              - `default_config: BetaManagedAgentsMCPToolsetDefaultConfig`

                Resolved default configuration for all tools from an MCP server.

                - `enabled: boolean`

                - `permission_policy: BetaManagedAgentsAlwaysAllowPolicy or BetaManagedAgentsAlwaysAskPolicy or BetaManagedAgentsAutoPolicy`

                  Permission policy for tool execution.

                  - `BetaManagedAgentsAlwaysAllowPolicy object`

                    Tool calls are automatically approved without user confirmation.

                  - `BetaManagedAgentsAlwaysAskPolicy object`

                    Tool calls require user confirmation before execution.

                  - `BetaManagedAgentsAutoPolicy object`

                    The server decides each tool call individually: it judges, from the tool, its input, and the session content so far, whether the call is safe to execute or high-risk, and evaluates it to allow when judged safe and to deny when judged high-risk. A call the server cannot reach a judgement on evaluates to ask, or for some causes to deny, for example when the organization is out of credits or has reached a spend limit.

              - `mcp_server_name: string`

            - `BetaManagedAgentsCustomTool object`

              A custom tool as returned in API responses.

              - `type: "custom"`

              - `description: string`

              - `input_schema: BetaManagedAgentsCustomToolInputSchema`

                JSON Schema for custom tool input parameters.

                - `type: "object"`

                - `properties: optional map[unknown] or null`

                - `required: optional array of string or null`

              - `name: string`

              - `permission_policy: optional BetaManagedAgentsAlwaysAllowPolicy or BetaManagedAgentsAlwaysAskPolicy or BetaManagedAgentsAutoPolicy`

                Permission policy for this tool. Can be absent when none was set, which means always_allow.

                - `BetaManagedAgentsAlwaysAllowPolicy object`

                  Tool calls are automatically approved without user confirmation.

                - `BetaManagedAgentsAlwaysAskPolicy object`

                  Tool calls require user confirmation before execution.

                - `BetaManagedAgentsAutoPolicy object`

                  The server decides each tool call individually: it judges, from the tool, its input, and the session content so far, whether the call is safe to execute or high-risk, and evaluates it to allow when judged safe and to deny when judged high-risk. A call the server cannot reach a judgement on evaluates to ask, or for some causes to deny, for example when the organization is out of credits or has reached a spend limit.

            - `BetaManagedAgentsMemoryToolset20261030 object`

              The memory toolset of an agent, with every default filled in.

              - `type: "memory_toolset_20261030"`

              - `configs: array of BetaManagedAgentsMemoryToolConfig`

                The entries the request sent, in its order. Empty if it sent none.

                - `type: BetaManagedAgentsMemoryToolName`

                  The same value as `name`.

                  - `"memory_list"`

                  - `"memory_read"`

                  - `"memory_search"`

                  - `"memory_write"`

                  - `"memory_str_replace"`

                  - `"memory_append"`

                  - `"memory_delete"`

                - `enabled: boolean`

                - `name: BetaManagedAgentsMemoryToolName`

                  Memory tool identifier. `memory_list`, `memory_read` and `memory_search` read. `memory_write`, `memory_str_replace`, `memory_append` and `memory_delete` write.

                - `permission_policy: BetaManagedAgentsAlwaysAllowPolicy or BetaManagedAgentsAlwaysAskPolicy or BetaManagedAgentsAutoPolicy`

                  Permission policy for tool execution.

                  - `BetaManagedAgentsAlwaysAllowPolicy object`

                    Tool calls are automatically approved without user confirmation.

                  - `BetaManagedAgentsAlwaysAskPolicy object`

                    Tool calls require user confirmation before execution.

                  - `BetaManagedAgentsAutoPolicy object`

                    The server decides each tool call individually: it judges, from the tool, its input, and the session content so far, whether the call is safe to execute or high-risk, and evaluates it to allow when judged safe and to deny when judged high-risk. A call the server cannot reach a judgement on evaluates to ask, or for some causes to deny, for example when the organization is out of credits or has reached a spend limit.

              - `default_config: BetaManagedAgentsAgentToolsetDefaultConfig`

                Resolved default configuration for agent tools.

          - `version: number`

            Version of the agent the snapshot was taken from.

            format: int32

  - `name: string`

    Human-readable name of the agent.

  - `skills: array of BetaManagedAgentsSandboxSkill`

    Folders of skills available to the agent, with `{session_id}` filled in.

    - `BetaManagedAgentsSandboxPathSkill object`

      A folder in the session's sandbox that contains skills, as returned in API responses.

    - `BetaManagedAgentsS3MountSkill object`

      An S3 folder that contains skills, as returned in API responses.

  - `system: string or null`

    System prompt. Null if unset.

  - `tools: array of BetaManagedAgentsBedrockAgentTool`

    Tool configurations available to the agent.

    - `BetaManagedAgentsAgentToolset20260401 object`

    - `BetaManagedAgentsMCPToolset object`

    - `BetaManagedAgentsCustomTool object`

      A custom tool as returned in API responses.

    - `BetaManagedAgentsMemoryToolset20261030 object`

      The memory toolset of an agent, with every default filled in.

  - `version: number`

    Version of the agent the session was created from.

    format: int32

### Beta Managed Agents Bedrock Session Agent Update

- `BetaManagedAgentsBedrockSessionAgentUpdate object`

  Mid-session agent configuration update. Only `tools` and `mcp_servers` are updatable. Full replacement: the provided array becomes the new value. To preserve existing entries, GET the session, modify the array, and POST it back.

  - `mcp_servers: optional array of BetaManagedAgentsGatewayMCPServerParams or null`

    Replacement MCP server list. Full replacement: the provided array becomes the new value. Send an empty array or null to clear; omit to preserve.

    - `BetaManagedAgentsAWSAgentCoreGatewayMCPServerParams object`

      MCP server connection through an Amazon Bedrock AgentCore gateway.

      - `type: "aws_agentcore_gateway"`

      - `gateway_arn: string`

        ARN of the gateway. Each server of an agent names a different gateway.

        minLength: 1, maxLength: 2048, pattern: ^arn:aws:bedrock-agentcore:[a-z]{2}(-[a-z]+)+-[0-9]:[0-9]{12}:gateway/([0-9a-z]-?){1,48}-[0-9a-z]{10}$

      - `name: string`

        Unique name for this server, referenced by mcp_toolset configurations. 1-255 characters.

        minLength: 1, maxLength: 255

  - `tools: optional array of BetaManagedAgentsBedrockAgentToolParams or null`

    Replacement tool list. Full replacement: the provided array becomes the new value. Send an empty array or null to clear; omit to preserve. `web_fetch` and `web_search` are not supported on Amazon Bedrock: a `configs` entry that names either fails with a 400 error.

    - `BetaManagedAgentsAgentToolset20260401Params object`

      Configuration for built-in agent tools. Use this to enable or disable groups of tools available to the agent.

      - `type: "agent_toolset_20260401"`

      - `configs: optional array of BetaManagedAgentsAgentToolConfigParams`

        Per-tool configuration overrides.

        - `BetaManagedAgentsBashToolConfigParams object`

          Configuration override for the bash tool.

          - `type: optional "bash"`

          - `name: "bash"`

            Must be "bash".

          - `enabled: optional boolean or null`

            Whether this tool is enabled and available to Claude. Overrides the default_config setting.

          - `permission_policy: optional BetaManagedAgentsAlwaysAllowPolicy or BetaManagedAgentsAlwaysAskPolicy or BetaManagedAgentsAutoPolicy or null`

            Permission policy for this tool. Controls whether tool calls are auto-approved or require confirmation.

            - `BetaManagedAgentsAlwaysAllowPolicy object`

              Tool calls are automatically approved without user confirmation.

              - `type: "always_allow"`

            - `BetaManagedAgentsAlwaysAskPolicy object`

              Tool calls require user confirmation before execution.

              - `type: "always_ask"`

            - `BetaManagedAgentsAutoPolicy object`

              The server decides each tool call individually: it judges, from the tool, its input, and the session content so far, whether the call is safe to execute or high-risk, and evaluates it to allow when judged safe and to deny when judged high-risk. A call the server cannot reach a judgement on evaluates to ask, or for some causes to deny, for example when the organization is out of credits or has reached a spend limit.

              - `type: "auto"`

        - `BetaManagedAgentsEditToolConfigParams object`

          Configuration override for the edit tool.

          - `type: optional "edit"`

          - `name: "edit"`

            Must be "edit".

          - `enabled: optional boolean or null`

            Whether this tool is enabled and available to Claude. Overrides the default_config setting.

          - `permission_policy: optional BetaManagedAgentsAlwaysAllowPolicy or BetaManagedAgentsAlwaysAskPolicy or BetaManagedAgentsAutoPolicy or null`

            Permission policy for this tool. Controls whether tool calls are auto-approved or require confirmation.

            - `BetaManagedAgentsAlwaysAllowPolicy object`

              Tool calls are automatically approved without user confirmation.

            - `BetaManagedAgentsAlwaysAskPolicy object`

              Tool calls require user confirmation before execution.

            - `BetaManagedAgentsAutoPolicy object`

              The server decides each tool call individually: it judges, from the tool, its input, and the session content so far, whether the call is safe to execute or high-risk, and evaluates it to allow when judged safe and to deny when judged high-risk. A call the server cannot reach a judgement on evaluates to ask, or for some causes to deny, for example when the organization is out of credits or has reached a spend limit.

        - `BetaManagedAgentsReadToolConfigParams object`

          Configuration override for the read tool.

          - `type: optional "read"`

          - `name: "read"`

            Must be "read".

          - `enabled: optional boolean or null`

            Whether this tool is enabled and available to Claude. Overrides the default_config setting.

          - `permission_policy: optional BetaManagedAgentsAlwaysAllowPolicy or BetaManagedAgentsAlwaysAskPolicy or BetaManagedAgentsAutoPolicy or null`

            Permission policy for this tool. Controls whether tool calls are auto-approved or require confirmation.

            - `BetaManagedAgentsAlwaysAllowPolicy object`

              Tool calls are automatically approved without user confirmation.

            - `BetaManagedAgentsAlwaysAskPolicy object`

              Tool calls require user confirmation before execution.

            - `BetaManagedAgentsAutoPolicy object`

              The server decides each tool call individually: it judges, from the tool, its input, and the session content so far, whether the call is safe to execute or high-risk, and evaluates it to allow when judged safe and to deny when judged high-risk. A call the server cannot reach a judgement on evaluates to ask, or for some causes to deny, for example when the organization is out of credits or has reached a spend limit.

        - `BetaManagedAgentsWriteToolConfigParams object`

          Configuration override for the write tool.

          - `type: optional "write"`

          - `name: "write"`

            Must be "write".

          - `enabled: optional boolean or null`

            Whether this tool is enabled and available to Claude. Overrides the default_config setting.

          - `permission_policy: optional BetaManagedAgentsAlwaysAllowPolicy or BetaManagedAgentsAlwaysAskPolicy or BetaManagedAgentsAutoPolicy or null`

            Permission policy for this tool. Controls whether tool calls are auto-approved or require confirmation.

            - `BetaManagedAgentsAlwaysAllowPolicy object`

              Tool calls are automatically approved without user confirmation.

            - `BetaManagedAgentsAlwaysAskPolicy object`

              Tool calls require user confirmation before execution.

            - `BetaManagedAgentsAutoPolicy object`

              The server decides each tool call individually: it judges, from the tool, its input, and the session content so far, whether the call is safe to execute or high-risk, and evaluates it to allow when judged safe and to deny when judged high-risk. A call the server cannot reach a judgement on evaluates to ask, or for some causes to deny, for example when the organization is out of credits or has reached a spend limit.

        - `BetaManagedAgentsGlobToolConfigParams object`

          Configuration override for the glob tool.

          - `type: optional "glob"`

          - `name: "glob"`

            Must be "glob".

          - `enabled: optional boolean or null`

            Whether this tool is enabled and available to Claude. Overrides the default_config setting.

          - `permission_policy: optional BetaManagedAgentsAlwaysAllowPolicy or BetaManagedAgentsAlwaysAskPolicy or BetaManagedAgentsAutoPolicy or null`

            Permission policy for this tool. Controls whether tool calls are auto-approved or require confirmation.

            - `BetaManagedAgentsAlwaysAllowPolicy object`

              Tool calls are automatically approved without user confirmation.

            - `BetaManagedAgentsAlwaysAskPolicy object`

              Tool calls require user confirmation before execution.

            - `BetaManagedAgentsAutoPolicy object`

              The server decides each tool call individually: it judges, from the tool, its input, and the session content so far, whether the call is safe to execute or high-risk, and evaluates it to allow when judged safe and to deny when judged high-risk. A call the server cannot reach a judgement on evaluates to ask, or for some causes to deny, for example when the organization is out of credits or has reached a spend limit.

        - `BetaManagedAgentsGrepToolConfigParams object`

          Configuration override for the grep tool.

          - `type: optional "grep"`

          - `name: "grep"`

            Must be "grep".

          - `enabled: optional boolean or null`

            Whether this tool is enabled and available to Claude. Overrides the default_config setting.

          - `permission_policy: optional BetaManagedAgentsAlwaysAllowPolicy or BetaManagedAgentsAlwaysAskPolicy or BetaManagedAgentsAutoPolicy or null`

            Permission policy for this tool. Controls whether tool calls are auto-approved or require confirmation.

            - `BetaManagedAgentsAlwaysAllowPolicy object`

              Tool calls are automatically approved without user confirmation.

            - `BetaManagedAgentsAlwaysAskPolicy object`

              Tool calls require user confirmation before execution.

            - `BetaManagedAgentsAutoPolicy object`

              The server decides each tool call individually: it judges, from the tool, its input, and the session content so far, whether the call is safe to execute or high-risk, and evaluates it to allow when judged safe and to deny when judged high-risk. A call the server cannot reach a judgement on evaluates to ask, or for some causes to deny, for example when the organization is out of credits or has reached a spend limit.

        - `BetaManagedAgentsWebFetchToolConfigParams object`

          Configuration override for the web_fetch tool.

          - `type: optional "web_fetch"`

          - `name: "web_fetch"`

            Must be "web_fetch".

          - `allowed_domains: optional array of string`

            Only fetch URLs whose host is one of these domains or a subdomain of one. Each entry is a plain hostname like "docs.example.com" (no scheme, port, or path). At most 64 entries; an empty list is rejected (omit the field instead). Cannot be combined with blocked_domains.

          - `blocked_domains: optional array of string`

            Never fetch URLs whose host is one of these domains or a subdomain of one. Each entry is a plain hostname like "ads.example.com" (no scheme, port, or path). At most 64 entries; an empty list is rejected (omit the field instead). Cannot be combined with allowed_domains.

          - `enabled: optional boolean or null`

            Whether this tool is enabled and available to Claude. Overrides the default_config setting.

          - `max_content_tokens: optional number or null`

            Maximum number of tokens of fetched text content to include in context per call. Does not apply to binary content such as PDFs.

            format: int32

          - `permission_policy: optional BetaManagedAgentsAlwaysAllowPolicy or BetaManagedAgentsAlwaysAskPolicy or BetaManagedAgentsAutoPolicy or null`

            Permission policy for this tool. Controls whether tool calls are auto-approved or require confirmation.

            - `BetaManagedAgentsAlwaysAllowPolicy object`

              Tool calls are automatically approved without user confirmation.

            - `BetaManagedAgentsAlwaysAskPolicy object`

              Tool calls require user confirmation before execution.

            - `BetaManagedAgentsAutoPolicy object`

              The server decides each tool call individually: it judges, from the tool, its input, and the session content so far, whether the call is safe to execute or high-risk, and evaluates it to allow when judged safe and to deny when judged high-risk. A call the server cannot reach a judgement on evaluates to ask, or for some causes to deny, for example when the organization is out of credits or has reached a spend limit.

          - `url_sources: optional BetaManagedAgentsWebFetchURLSourcesParams or null`

            Which sources contribute URLs the tool may fetch. Omit to allow every source.

            - `client_tool_results: optional BetaManagedAgentsWebFetchURLSourceToolFilterParams or null`

              Which custom tools' results contribute URLs that may be fetched: "all" (the default), "none", or an only or except list. Each name in a list must be a custom tool in the same tools array.

              - `BetaManagedAgentsWebFetchURLSourceShorthand = "all" or "none"`

                String form of a url_sources value that has no field other than its type: "all" means {"type": "all"} and "none" means {"type": "none"}.

                - `"all"`

                - `"none"`

              - `BetaManagedAgentsWebFetchURLSourceToolFilter = BetaManagedAgentsWebFetchURLSourceAll or BetaManagedAgentsWebFetchURLSourceNone or BetaManagedAgentsWebFetchURLSourceOnly or BetaManagedAgentsWebFetchURLSourceExcept`

                Which tools' results contribute URLs that may be fetched.

                - `BetaManagedAgentsWebFetchURLSourceAll object`

                  Every URL from this source may be fetched. This is the default.

                  - `type: "all"`

                - `BetaManagedAgentsWebFetchURLSourceNone object`

                  This source contributes no URLs that may be fetched.

                  - `type: "none"`

                - `BetaManagedAgentsWebFetchURLSourceOnly object`

                  Only the named tools' results contribute URLs that may be fetched.

                  - `type: "only"`

                  - `tools: array of BetaManagedAgentsWebFetchURLSourceToolReference`

                    The tools whose results contribute. Between 1 and 128 entries, each with a different name. An empty list is rejected; use "none" to allow no tool's results.

                    - `type: "tool_reference"`

                      Must be "tool_reference".

                    - `name: string`

                      Name of the tool. Compared exactly, so upper and lower case letters are different.

                      minLength: 1, maxLength: 128

                - `BetaManagedAgentsWebFetchURLSourceExcept object`

                  Every tool's results contribute URLs that may be fetched, except the named tools' results.

                  - `type: "except"`

                  - `tools: array of BetaManagedAgentsWebFetchURLSourceToolReference`

                    The tools whose results do not contribute. Between 1 and 128 entries, each with a different name. An empty list is rejected; use "all" to leave out no tool's results.

                    - `type: "tool_reference"`

                      Must be "tool_reference".

                    - `name: string`

                      Name of the tool. Compared exactly, so upper and lower case letters are different.

                      minLength: 1, maxLength: 128

            - `server_tool_results: optional BetaManagedAgentsWebFetchURLSourceToolFilterParams or null`

              Which of the web_search and web_fetch tools' results contribute URLs that may be fetched: "all" (the default), "none", or an only or except list. Each name in a list must be "web_search" or "web_fetch".

            - `user_input: optional BetaManagedAgentsWebFetchURLSourceUserInputParams or null`

              Whether URLs in the text of user messages may be fetched: "all" (the default) or "none".

              - `BetaManagedAgentsWebFetchURLSourceShorthand = "all" or "none"`

                String form of a url_sources value that has no field other than its type: "all" means {"type": "all"} and "none" means {"type": "none"}.

              - `BetaManagedAgentsWebFetchURLSourceUserInput = BetaManagedAgentsWebFetchURLSourceAll or BetaManagedAgentsWebFetchURLSourceNone`

                Whether URLs in the text of user messages may be fetched.

                - `BetaManagedAgentsWebFetchURLSourceAll object`

                  Every URL from this source may be fetched. This is the default.

                - `BetaManagedAgentsWebFetchURLSourceNone object`

                  This source contributes no URLs that may be fetched.

        - `BetaManagedAgentsWebSearchToolConfigParams object`

          Configuration override for the web_search tool.

          - `type: optional "web_search"`

          - `name: "web_search"`

            Must be "web_search".

          - `allowed_domains: optional array of string`

            Only return search results whose host is one of these domains or a subdomain of one. Each entry is a plain hostname like "docs.example.com" (no scheme or port; an optional path suffix is accepted). At most 64 entries; an empty list is rejected (omit the field instead). Cannot be combined with blocked_domains.

          - `blocked_domains: optional array of string`

            Never return search results whose host is one of these domains or a subdomain of one. Each entry is a plain hostname like "ads.example.com" (no scheme or port; an optional path suffix is accepted). At most 64 entries; an empty list is rejected (omit the field instead). Cannot be combined with allowed_domains.

          - `enabled: optional boolean or null`

            Whether this tool is enabled and available to Claude. Overrides the default_config setting.

          - `permission_policy: optional BetaManagedAgentsAlwaysAllowPolicy or BetaManagedAgentsAlwaysAskPolicy or BetaManagedAgentsAutoPolicy or null`

            Permission policy for this tool. Controls whether tool calls are auto-approved or require confirmation.

            - `BetaManagedAgentsAlwaysAllowPolicy object`

              Tool calls are automatically approved without user confirmation.

            - `BetaManagedAgentsAlwaysAskPolicy object`

              Tool calls require user confirmation before execution.

            - `BetaManagedAgentsAutoPolicy object`

              The server decides each tool call individually: it judges, from the tool, its input, and the session content so far, whether the call is safe to execute or high-risk, and evaluates it to allow when judged safe and to deny when judged high-risk. A call the server cannot reach a judgement on evaluates to ask, or for some causes to deny, for example when the organization is out of credits or has reached a spend limit.

          - `user_location: optional BetaManagedAgentsUserLocation or null`

            Approximate user location for search result localization.

            - `type: "approximate"`

              Location precision. Only "approximate" is supported.

            - `city: optional string or null`

              City name.

              minLength: 1, maxLength: 255

            - `country: optional string or null`

              Two-letter ISO 3166-1 country code, uppercase.

              pattern: ^[A-Z]{2}$

            - `region: optional string or null`

              Region or state name.

              minLength: 1, maxLength: 255

            - `timezone: optional string or null`

              IANA timezone identifier, e.g. "America/Los_Angeles".

              minLength: 1, maxLength: 255

      - `default_config: optional BetaManagedAgentsAgentToolsetDefaultConfigParams or null`

        Default configuration applied to all tools in this set.

        - `enabled: optional boolean or null`

          Whether tools are enabled and available to Claude by default. Defaults to true if not specified.

        - `permission_policy: optional BetaManagedAgentsAlwaysAllowPolicy or BetaManagedAgentsAlwaysAskPolicy or BetaManagedAgentsAutoPolicy or null`

          Default permission policy for tools. Controls whether tool calls are auto-approved or require confirmation.

          - `BetaManagedAgentsAlwaysAllowPolicy object`

            Tool calls are automatically approved without user confirmation.

          - `BetaManagedAgentsAlwaysAskPolicy object`

            Tool calls require user confirmation before execution.

          - `BetaManagedAgentsAutoPolicy object`

            The server decides each tool call individually: it judges, from the tool, its input, and the session content so far, whether the call is safe to execute or high-risk, and evaluates it to allow when judged safe and to deny when judged high-risk. A call the server cannot reach a judgement on evaluates to ask, or for some causes to deny, for example when the organization is out of credits or has reached a spend limit.

    - `BetaManagedAgentsMCPToolsetParams object`

      Configuration for tools from an MCP server defined in `mcp_servers`.

      - `type: "mcp_toolset"`

      - `mcp_server_name: string`

        Name of the MCP server. Must match a server name from the mcp_servers array. 1-255 characters.

        minLength: 1, maxLength: 255

      - `configs: optional array of BetaManagedAgentsMCPToolConfigParams`

        Per-tool configuration overrides.

        - `name: string`

          Name of the MCP tool to configure. 1-128 characters.

          minLength: 1, maxLength: 128

        - `enabled: optional boolean or null`

          Whether this tool is enabled. Overrides the `default_config` setting.

        - `permission_policy: optional BetaManagedAgentsAlwaysAllowPolicy or BetaManagedAgentsAlwaysAskPolicy or BetaManagedAgentsAutoPolicy or null`

          Permission policy for this tool. Overrides the `default_config` setting.

          - `BetaManagedAgentsAlwaysAllowPolicy object`

            Tool calls are automatically approved without user confirmation.

          - `BetaManagedAgentsAlwaysAskPolicy object`

            Tool calls require user confirmation before execution.

          - `BetaManagedAgentsAutoPolicy object`

            The server decides each tool call individually: it judges, from the tool, its input, and the session content so far, whether the call is safe to execute or high-risk, and evaluates it to allow when judged safe and to deny when judged high-risk. A call the server cannot reach a judgement on evaluates to ask, or for some causes to deny, for example when the organization is out of credits or has reached a spend limit.

      - `default_config: optional BetaManagedAgentsMCPToolsetDefaultConfigParams or null`

        Default configuration for all tools from this server.

        - `enabled: optional boolean or null`

          Whether tools are enabled by default. Defaults to true if not specified.

        - `permission_policy: optional BetaManagedAgentsAlwaysAllowPolicy or BetaManagedAgentsAlwaysAskPolicy or BetaManagedAgentsAutoPolicy or null`

          Default permission policy for tools from this server.

          - `BetaManagedAgentsAlwaysAllowPolicy object`

            Tool calls are automatically approved without user confirmation.

          - `BetaManagedAgentsAlwaysAskPolicy object`

            Tool calls require user confirmation before execution.

          - `BetaManagedAgentsAutoPolicy object`

            The server decides each tool call individually: it judges, from the tool, its input, and the session content so far, whether the call is safe to execute or high-risk, and evaluates it to allow when judged safe and to deny when judged high-risk. A call the server cannot reach a judgement on evaluates to ask, or for some causes to deny, for example when the organization is out of credits or has reached a spend limit.

    - `BetaManagedAgentsCustomToolParams object`

      A custom tool that the API client runs rather than the agent. Calls reach the client as `agent.custom_tool_use` events, and each event says what the client does next. The tool's `permission_policy` sets how the server decides each call: it allows the call (`always_allow`), asks for a `user.tool_confirmation` first (`always_ask`), or judges each call and can allow it, ask or refuse it (`auto`).

      - `type: "custom"`

      - `description: string`

        Description of what the tool does, shown to the agent to help it decide when to use the tool.

        minLength: 1

      - `input_schema: BetaManagedAgentsCustomToolInputSchema`

        JSON Schema defining the expected input parameters for the tool.

        - `type: "object"`

        - `properties: optional map[unknown] or null`

        - `required: optional array of string or null`

      - `name: string`

        Unique name for the tool. 1-128 characters; letters, digits, underscores, and hyphens.

        minLength: 1, maxLength: 128, pattern: ^[a-zA-Z0-9_-]{1,128}$

      - `permission_policy: optional BetaManagedAgentsAlwaysAllowPolicy or BetaManagedAgentsAlwaysAskPolicy or BetaManagedAgentsAutoPolicy or null`

        Permission policy for this tool, evaluated by the server for each call. The decision is in `evaluated_permission` on the call's `agent.custom_tool_use` event. On allow the client runs the tool and sends `user.custom_tool_result`. On ask the client first answers with `user.tool_confirmation` naming the event id and, if it allowed the call, runs the tool and sends `user.custom_tool_result` for the same id. On deny the client does not run the tool: the server closes the call with an error result itself, any result the client sends for that id has no effect, and the agent continues. Defaults to always_allow.

        - `BetaManagedAgentsAlwaysAllowPolicy object`

          Tool calls are automatically approved without user confirmation.

        - `BetaManagedAgentsAlwaysAskPolicy object`

          Tool calls require user confirmation before execution.

        - `BetaManagedAgentsAutoPolicy object`

          The server decides each tool call individually: it judges, from the tool, its input, and the session content so far, whether the call is safe to execute or high-risk, and evaluates it to allow when judged safe and to deny when judged high-risk. A call the server cannot reach a judgement on evaluates to ask, or for some causes to deny, for example when the organization is out of credits or has reached a spend limit.

    - `BetaManagedAgentsMemoryToolset20261030Params object`

      Gives an agent the memory tools, through which it reads and writes the memory stores attached to its session. An entry with `type` alone enables every memory tool with `always_allow`.

      A thread is offered a memory tool only if its own agent's entry enables it and the session has a `memory_store` resource. A writing tool also needs a store attached `read_write`.

      - `type: "memory_toolset_20261030"`

      - `configs: optional array of BetaManagedAgentsMemoryToolConfigParams or null`

        Per-tool configuration overrides. Null is treated as an empty array.

        - `type: optional BetaManagedAgentsMemoryToolName`

          Optional. Must equal `name`.

          - `"memory_list"`

          - `"memory_read"`

          - `"memory_search"`

          - `"memory_write"`

          - `"memory_str_replace"`

          - `"memory_append"`

          - `"memory_delete"`

        - `name: BetaManagedAgentsMemoryToolName`

          The memory tool this entry configures. At most one entry per tool.

        - `enabled: optional boolean or null`

          Whether this tool is enabled and available to Claude. Overrides the default_config setting.

        - `permission_policy: optional BetaManagedAgentsAlwaysAllowPolicy or BetaManagedAgentsAlwaysAskPolicy or BetaManagedAgentsAutoPolicy or null`

          Permission policy for this tool. Overrides the default_config setting.

          - `BetaManagedAgentsAlwaysAllowPolicy object`

            Tool calls are automatically approved without user confirmation.

          - `BetaManagedAgentsAlwaysAskPolicy object`

            Tool calls require user confirmation before execution.

          - `BetaManagedAgentsAutoPolicy object`

            The server decides each tool call individually: it judges, from the tool, its input, and the session content so far, whether the call is safe to execute or high-risk, and evaluates it to allow when judged safe and to deny when judged high-risk. A call the server cannot reach a judgement on evaluates to ask, or for some causes to deny, for example when the organization is out of credits or has reached a spend limit.

      - `default_config: optional BetaManagedAgentsAgentToolsetDefaultConfigParams or null`

        Default configuration applied to all tools in this set. Defaults: `enabled` true, `permission_policy` `always_allow`.

### Beta Managed Agents Bedrock Session Initial Event Params

- `BetaManagedAgentsBedrockSessionInitialEventParams = BetaManagedAgentsBedrockUserMessageEventParams`

  An event sent to the `session` immediately after it is created on Amazon Bedrock.

  - `BetaManagedAgentsBedrockUserMessageEventParams object`

    Parameters for sending a user message to the session.

    - `type: "user.message"`

    - `content: array of BetaManagedAgentsBedrockUserContentBlock`

      Array of content blocks for the user message.

      - `BetaManagedAgentsTextBlock object`

        Regular text content.

        - `type: "text"`

        - `text: string`

          The text content.

          minLength: 1

      - `BetaManagedAgentsBedrockImageBlock object`

        Image content, specified directly as base64 data. Amazon Bedrock does not take an image by URL or by file ID.

        - `type: "image"`

        - `source: BetaManagedAgentsBedrockImageSource`

          The source of the image data.

          - `BetaManagedAgentsBase64ImageSource object`

            Base64-encoded image data.

            - `type: "base64"`

            - `data: string`

              Base64-encoded image data.

              minLength: 1

            - `media_type: string`

              MIME type of the image (e.g., "image/png", "image/jpeg", "image/gif", "image/webp").

              minLength: 1

      - `BetaManagedAgentsBedrockDocumentBlock object`

        Document content, specified directly as base64 data or as text. Amazon Bedrock does not take a document by URL or by file ID. A base64 document must be a PDF, with `media_type` set to `application/pdf`.

        - `type: "document"`

        - `source: BetaManagedAgentsBedrockDocumentSource`

          The source of the document data.

          - `BetaManagedAgentsBase64DocumentSource object`

            Base64-encoded document data.

            - `type: "base64"`

            - `data: string`

              Base64-encoded document data.

              minLength: 1

            - `media_type: string`

              MIME type of the document (e.g., "application/pdf").

              minLength: 1

          - `BetaManagedAgentsPlainTextDocumentSource object`

            Plain text document content.

            - `type: "text"`

            - `data: string`

              The plain text content.

              minLength: 1

            - `media_type: "text/plain"`

              MIME type of the text content. Must be "text/plain".

        - `context: optional string or null`

          Additional context about the document for the model.

        - `title: optional string or null`

          The title of the document.

### Beta Managed Agents Bedrock Session List Item

- `BetaManagedAgentsBedrockSessionListItem object`

  A Managed Agents `session` on Amazon Bedrock, as the list of sessions returns it. This type has only these fields. Of a session's resources, a list shows only the memory stores, each as its type tag and two IDs. To read the other fields, such as `metadata`, `stats`, the full `agent` and every resource in full, retrieve the session by its `id`.

  - `type: "session"`

  - `id: string`

    Unique identifier of the session.

    maxLength: 64, pattern: ^sesn_(local_)?01[1-9A-HJ-NP-Za-km-z]{22,}$

  - `agent: BetaManagedAgentsBedrockSessionListItemAgent`

    The ID and the version of the agent that the session was created from. Retrieve the session to read its copy of the agent.

    - `id: string`

      Unique identifier of the agent.

    - `version: number`

      Version of the agent the session was created from.

      format: int32

  - `archived_at: string or null`

    When the session was archived. Null if not archived.

    format: date-time

  - `created_at: string`

    When the session was created.

    format: date-time

  - `created_by_me: boolean`

    True when the caller that made this list request created the session. Otherwise false.

  - `resource_arn: string or null`

    ARN of the session itself, not of an IAM role. It never changes. Null for a session that was created without one.

    maxLength: 512

  - `resources: array of BetaManagedAgentsBedrockSessionListItemResource`

    The session's memory store resources, each as its type tag and two IDs. A list shows no other kind of resource: a session whose resources are all of other kinds has an empty list here. Retrieve the session to read every resource in full.

    - `BetaManagedAgentsBedrockSessionListItemMemoryStoreResource object`

      A memory store attached to a `session`, as the list of sessions on Amazon Bedrock returns it: the type tag and the two IDs only. Retrieve the session to read the resource's other fields.

      - `type: "memory_store"`

      - `id: string`

        Unique identifier of the resource.

        pattern: ^sesrsc_(local_)?01[1-9A-HJ-NP-Za-km-z]{22}$

      - `memory_store_id: string`

        ID of the attached memory store (`memstore_...`).

  - `status: "rescheduling" or "running" or "idle" or "terminated"`

    Current status of the session.

    - `"rescheduling"`

      Transient error occurred, retrying automatically.

    - `"running"`

      Agent is actively executing.

    - `"idle"`

      Agent is waiting for input, including user messages or tool confirmations. Sessions start in idle.

    - `"terminated"`

      Session has ended, either due to an error or completion.

  - `title: string or null`

    Human-readable session title. Null until set.

  - `updated_at: string`

    When the session was last updated.

    format: date-time

  - `usage: BetaManagedAgentsBedrockSessionListItemUsage or null`

    Cumulative token usage for the session. A list returns only `input_tokens` and `output_tokens`.

    - `input_tokens: optional number`

      Total input tokens consumed across all turns.

      format: int64

    - `output_tokens: optional number`

      Total output tokens generated across all turns.

      format: int64

### Beta Managed Agents Bedrock Session List Item Agent

- `BetaManagedAgentsBedrockSessionListItemAgent object`

  The agent of a `session` in the list of sessions on Amazon Bedrock: its ID and version only.

  - `id: string`

    Unique identifier of the agent.

  - `version: number`

    Version of the agent the session was created from.

    format: int32

### Beta Managed Agents Bedrock Session List Item Memory Store Resource

- `BetaManagedAgentsBedrockSessionListItemMemoryStoreResource object`

  A memory store attached to a `session`, as the list of sessions on Amazon Bedrock returns it: the type tag and the two IDs only. Retrieve the session to read the resource's other fields.

  - `type: "memory_store"`

  - `id: string`

    Unique identifier of the resource.

    pattern: ^sesrsc_(local_)?01[1-9A-HJ-NP-Za-km-z]{22}$

  - `memory_store_id: string`

    ID of the attached memory store (`memstore_...`).

### Beta Managed Agents Bedrock Session List Item Resource

- `BetaManagedAgentsBedrockSessionListItemResource = BetaManagedAgentsBedrockSessionListItemMemoryStoreResource`

  A resource of a `session`, as the list of sessions on Amazon Bedrock returns it.

  - `BetaManagedAgentsBedrockSessionListItemMemoryStoreResource object`

    A memory store attached to a `session`, as the list of sessions on Amazon Bedrock returns it: the type tag and the two IDs only. Retrieve the session to read the resource's other fields.

    - `type: "memory_store"`

    - `id: string`

      Unique identifier of the resource.

      pattern: ^sesrsc_(local_)?01[1-9A-HJ-NP-Za-km-z]{22}$

    - `memory_store_id: string`

      ID of the attached memory store (`memstore_...`).

### Beta Managed Agents Bedrock Session List Item Usage

- `BetaManagedAgentsBedrockSessionListItemUsage object`

  Cumulative token usage for a `session` in the list of sessions on Amazon Bedrock: the input and output token counts only. Retrieve the session to read the other counts.

  - `input_tokens: optional number`

    Total input tokens consumed across all turns.

    format: int64

  - `output_tokens: optional number`

    Total output tokens generated across all turns.

    format: int64

### Beta Managed Agents Bedrock Session Multiagent

- `BetaManagedAgentsBedrockSessionMultiagent = BetaManagedAgentsBedrockSessionMultiagentCoordinator`

  Resolved multiagent orchestration configuration as returned on a `session` on Amazon Bedrock.

  - `BetaManagedAgentsBedrockSessionMultiagentCoordinator object`

    Resolved coordinator topology with full agent definitions for each roster member.

    - `type: "coordinator"`

    - `agents: array of BetaManagedAgentsBedrockSessionRosterEntry`

      Full `agent` definitions the coordinator may spawn as session threads.

      - `BetaManagedAgentsBedrockSessionThreadAgent object`

        Resolved `agent` definition for a single `session_thread` on Amazon Bedrock. Snapshot of the agent at thread creation time. The multiagent roster is not repeated here; read it from the session's `agent`.

        - `type: "agent"`

        - `id: string`

          Unique identifier of the agent.

        - `description: string or null`

          Description of what the agent does. Null if unset.

        - `mcp_servers: array of BetaManagedAgentsGatewayMCPServer`

          MCP servers the agent connects to.

          - `BetaManagedAgentsAWSAgentCoreGatewayMCPServer object`

            MCP server connection through an Amazon Bedrock AgentCore gateway as returned in API responses.

            - `type: "aws_agentcore_gateway"`

            - `gateway_arn: string`

              ARN of the gateway.

            - `name: string`

              Unique name of this server, referenced by mcp_toolset configurations.

        - `model: BetaManagedAgentsModelConfig`

          Model the agent uses.

          - `id: BetaManagedAgentsModel`

            The model that will power your agent.

            See [models](https://docs.anthropic.com/en/docs/models-overview) for additional details and options.

            - `"claude-opus-5-6"`

              Powerful intelligence for coding, knowledge work, and long-running agents

            - `"claude-sonnet-5-6"`

              Efficient model for coding and agents

            - `"claude-fable-5-2"`

              Built for the most ambitious work in coding, enterprise workflows, and the sciences

            - `"claude-haiku-5-5"`

              Fastest model for high-volume, real-time tasks

            - `"claude-sonnet-5-5"`

              Efficient model for coding and agents

            - `"claude-opus-5-5"`

              Powerful intelligence for coding, knowledge work, and long-running agents

            - `"claude-fable-5-1"`

              Frontier intelligence for ambitious tasks across coding, scientific discovery, and enterprise workflows

            - `"claude-sonnet-5"`

              Efficient model for coding and agents

            - `"claude-fable-5"`

              Next generation of intelligence for the hardest knowledge work and coding problems

            - `"claude-opus-5"`

              Powerful intelligence for long-running agents and coding

            - `"claude-opus-4-8"`

              Powerful intelligence for long-running agents and coding

            - `"claude-opus-4-7"`

              Powerful intelligence for long-running agents and coding

            - `"claude-opus-4-6"`

              Powerful intelligence for long-running agents and coding

            - `"claude-sonnet-4-6"`

              Best combination of speed and intelligence

            - `"claude-haiku-4-5"`

            - `"claude-haiku-4-5-20251001"`

            - `"claude-opus-4-5"`

              **Deprecated**: Will reach end-of-life on January 22, 2027. Please migrate to claude-opus-5-5. Visit https://docs.anthropic.com/en/docs/resources/model-deprecations for more information.

              Powerful intelligence for long-running agents and coding

            - `"claude-opus-4-5-20251101"`

              **Deprecated**: Will reach end-of-life on January 22, 2027. Please migrate to claude-opus-5-5. Visit https://docs.anthropic.com/en/docs/resources/model-deprecations for more information.

              Powerful intelligence for long-running agents and coding

            - `string`

          - `effort: optional BetaManagedAgentsEffortLow or BetaManagedAgentsEffortMedium or BetaManagedAgentsEffortHigh or 2 more`

            How hard Claude works on each inference call. One of `low`, `medium`, `high`, `xhigh`, `max`. Always present; resolved to the per-model default at save time when not supplied.

            - `BetaManagedAgentsEffortLow object`

              Low effort. Favors latency over reasoning depth.

              - `type: "low"`

            - `BetaManagedAgentsEffortMedium object`

              Medium effort. Balances latency and reasoning depth.

              - `type: "medium"`

            - `BetaManagedAgentsEffortHigh object`

              High effort. Favors reasoning depth.

              - `type: "high"`

            - `BetaManagedAgentsEffortXHigh object`

              Extra-high effort. Not all models accept this level.

              - `type: "xhigh"`

            - `BetaManagedAgentsEffortMax object`

              Maximum effort. Favors reasoning depth over latency.

              - `type: "max"`

          - `inference_geo: optional string`

            Geographic region for model inference. When unset, requests fall through to the workspace's default_inference_geo.

          - `speed: optional "standard" or "fast"`

            Inference speed mode. `fast` provides significantly faster output token generation at premium pricing. Defaults to `standard`. Not all models support `fast`; invalid combinations are rejected at create time.

            - `"standard"`

            - `"fast"`

        - `name: string`

          Human-readable name of the agent.

        - `skills: array of BetaManagedAgentsSandboxSkill`

          Folders of skills available to the agent, with `{session_id}` filled in.

          - `BetaManagedAgentsSandboxPathSkill object`

            A folder in the session's sandbox that contains skills, as returned in API responses.

            - `type: "sandbox_path"`

            - `path: string`

              Absolute path of the folder.

          - `BetaManagedAgentsS3MountSkill object`

            An S3 folder that contains skills, as returned in API responses.

            - `type: "s3_mount"`

            - `mount_path: string`

              Where the folder is mounted in the sandbox.

            - `region: string`

              AWS Region of the bucket.

            - `s3_uri: string`

              The S3 folder, with exactly one trailing `/`. `{session_id}` is returned as written.

        - `system: string or null`

          System prompt. Null if unset.

        - `tools: array of BetaManagedAgentsBedrockAgentTool`

          Tool configurations available to the agent.

          - `BetaManagedAgentsAgentToolset20260401 object`

            - `type: "agent_toolset_20260401"`

            - `configs: array of BetaManagedAgentsAgentToolConfig`

              - `BetaManagedAgentsBashToolConfig object`

                Configuration for the bash tool.

                - `type: "bash"`

                - `enabled: boolean`

                - `name: "bash"`

                - `permission_policy: BetaManagedAgentsAlwaysAllowPolicy or BetaManagedAgentsAlwaysAskPolicy or BetaManagedAgentsAutoPolicy`

                  Permission policy for tool execution.

                  - `BetaManagedAgentsAlwaysAllowPolicy object`

                    Tool calls are automatically approved without user confirmation.

                    - `type: "always_allow"`

                  - `BetaManagedAgentsAlwaysAskPolicy object`

                    Tool calls require user confirmation before execution.

                    - `type: "always_ask"`

                  - `BetaManagedAgentsAutoPolicy object`

                    The server decides each tool call individually: it judges, from the tool, its input, and the session content so far, whether the call is safe to execute or high-risk, and evaluates it to allow when judged safe and to deny when judged high-risk. A call the server cannot reach a judgement on evaluates to ask, or for some causes to deny, for example when the organization is out of credits or has reached a spend limit.

                    - `type: "auto"`

              - `BetaManagedAgentsEditToolConfig object`

                Configuration for the edit tool.

                - `type: "edit"`

                - `enabled: boolean`

                - `name: "edit"`

                - `permission_policy: BetaManagedAgentsAlwaysAllowPolicy or BetaManagedAgentsAlwaysAskPolicy or BetaManagedAgentsAutoPolicy`

                  Permission policy for tool execution.

                  - `BetaManagedAgentsAlwaysAllowPolicy object`

                    Tool calls are automatically approved without user confirmation.

                  - `BetaManagedAgentsAlwaysAskPolicy object`

                    Tool calls require user confirmation before execution.

                  - `BetaManagedAgentsAutoPolicy object`

                    The server decides each tool call individually: it judges, from the tool, its input, and the session content so far, whether the call is safe to execute or high-risk, and evaluates it to allow when judged safe and to deny when judged high-risk. A call the server cannot reach a judgement on evaluates to ask, or for some causes to deny, for example when the organization is out of credits or has reached a spend limit.

              - `BetaManagedAgentsReadToolConfig object`

                Configuration for the read tool.

                - `type: "read"`

                - `enabled: boolean`

                - `name: "read"`

                - `permission_policy: BetaManagedAgentsAlwaysAllowPolicy or BetaManagedAgentsAlwaysAskPolicy or BetaManagedAgentsAutoPolicy`

                  Permission policy for tool execution.

                  - `BetaManagedAgentsAlwaysAllowPolicy object`

                    Tool calls are automatically approved without user confirmation.

                  - `BetaManagedAgentsAlwaysAskPolicy object`

                    Tool calls require user confirmation before execution.

                  - `BetaManagedAgentsAutoPolicy object`

                    The server decides each tool call individually: it judges, from the tool, its input, and the session content so far, whether the call is safe to execute or high-risk, and evaluates it to allow when judged safe and to deny when judged high-risk. A call the server cannot reach a judgement on evaluates to ask, or for some causes to deny, for example when the organization is out of credits or has reached a spend limit.

              - `BetaManagedAgentsWriteToolConfig object`

                Configuration for the write tool.

                - `type: "write"`

                - `enabled: boolean`

                - `name: "write"`

                - `permission_policy: BetaManagedAgentsAlwaysAllowPolicy or BetaManagedAgentsAlwaysAskPolicy or BetaManagedAgentsAutoPolicy`

                  Permission policy for tool execution.

                  - `BetaManagedAgentsAlwaysAllowPolicy object`

                    Tool calls are automatically approved without user confirmation.

                  - `BetaManagedAgentsAlwaysAskPolicy object`

                    Tool calls require user confirmation before execution.

                  - `BetaManagedAgentsAutoPolicy object`

                    The server decides each tool call individually: it judges, from the tool, its input, and the session content so far, whether the call is safe to execute or high-risk, and evaluates it to allow when judged safe and to deny when judged high-risk. A call the server cannot reach a judgement on evaluates to ask, or for some causes to deny, for example when the organization is out of credits or has reached a spend limit.

              - `BetaManagedAgentsGlobToolConfig object`

                Configuration for the glob tool.

                - `type: "glob"`

                - `enabled: boolean`

                - `name: "glob"`

                - `permission_policy: BetaManagedAgentsAlwaysAllowPolicy or BetaManagedAgentsAlwaysAskPolicy or BetaManagedAgentsAutoPolicy`

                  Permission policy for tool execution.

                  - `BetaManagedAgentsAlwaysAllowPolicy object`

                    Tool calls are automatically approved without user confirmation.

                  - `BetaManagedAgentsAlwaysAskPolicy object`

                    Tool calls require user confirmation before execution.

                  - `BetaManagedAgentsAutoPolicy object`

                    The server decides each tool call individually: it judges, from the tool, its input, and the session content so far, whether the call is safe to execute or high-risk, and evaluates it to allow when judged safe and to deny when judged high-risk. A call the server cannot reach a judgement on evaluates to ask, or for some causes to deny, for example when the organization is out of credits or has reached a spend limit.

              - `BetaManagedAgentsGrepToolConfig object`

                Configuration for the grep tool.

                - `type: "grep"`

                - `enabled: boolean`

                - `name: "grep"`

                - `permission_policy: BetaManagedAgentsAlwaysAllowPolicy or BetaManagedAgentsAlwaysAskPolicy or BetaManagedAgentsAutoPolicy`

                  Permission policy for tool execution.

                  - `BetaManagedAgentsAlwaysAllowPolicy object`

                    Tool calls are automatically approved without user confirmation.

                  - `BetaManagedAgentsAlwaysAskPolicy object`

                    Tool calls require user confirmation before execution.

                  - `BetaManagedAgentsAutoPolicy object`

                    The server decides each tool call individually: it judges, from the tool, its input, and the session content so far, whether the call is safe to execute or high-risk, and evaluates it to allow when judged safe and to deny when judged high-risk. A call the server cannot reach a judgement on evaluates to ask, or for some causes to deny, for example when the organization is out of credits or has reached a spend limit.

              - `BetaManagedAgentsWebFetchToolConfig object`

                Configuration for the web_fetch tool.

                - `type: "web_fetch"`

                - `enabled: boolean`

                - `name: "web_fetch"`

                - `permission_policy: BetaManagedAgentsAlwaysAllowPolicy or BetaManagedAgentsAlwaysAskPolicy or BetaManagedAgentsAutoPolicy`

                  Permission policy for tool execution.

                  - `BetaManagedAgentsAlwaysAllowPolicy object`

                    Tool calls are automatically approved without user confirmation.

                  - `BetaManagedAgentsAlwaysAskPolicy object`

                    Tool calls require user confirmation before execution.

                  - `BetaManagedAgentsAutoPolicy object`

                    The server decides each tool call individually: it judges, from the tool, its input, and the session content so far, whether the call is safe to execute or high-risk, and evaluates it to allow when judged safe and to deny when judged high-risk. A call the server cannot reach a judgement on evaluates to ask, or for some causes to deny, for example when the organization is out of credits or has reached a spend limit.

                - `url_sources: BetaManagedAgentsWebFetchURLSources or null`

                  Which sources contribute URLs the tool may fetch, always in the object form. Null when not set, which allows every source.

                  - `client_tool_results: BetaManagedAgentsWebFetchURLSourceToolFilter or null`

                    Which custom tools' results contribute URLs that may be fetched. Null when not set, which allows every custom tool's results.

                    - `BetaManagedAgentsWebFetchURLSourceAll object`

                      Every URL from this source may be fetched. This is the default.

                      - `type: "all"`

                    - `BetaManagedAgentsWebFetchURLSourceNone object`

                      This source contributes no URLs that may be fetched.

                      - `type: "none"`

                    - `BetaManagedAgentsWebFetchURLSourceOnly object`

                      Only the named tools' results contribute URLs that may be fetched.

                      - `type: "only"`

                      - `tools: array of BetaManagedAgentsWebFetchURLSourceToolReference`

                        The tools whose results contribute. Between 1 and 128 entries, each with a different name. An empty list is rejected; use "none" to allow no tool's results.

                        - `type: "tool_reference"`

                          Must be "tool_reference".

                        - `name: string`

                          Name of the tool. Compared exactly, so upper and lower case letters are different.

                          minLength: 1, maxLength: 128

                    - `BetaManagedAgentsWebFetchURLSourceExcept object`

                      Every tool's results contribute URLs that may be fetched, except the named tools' results.

                      - `type: "except"`

                      - `tools: array of BetaManagedAgentsWebFetchURLSourceToolReference`

                        The tools whose results do not contribute. Between 1 and 128 entries, each with a different name. An empty list is rejected; use "all" to leave out no tool's results.

                        - `type: "tool_reference"`

                          Must be "tool_reference".

                        - `name: string`

                          Name of the tool. Compared exactly, so upper and lower case letters are different.

                          minLength: 1, maxLength: 128

                  - `server_tool_results: BetaManagedAgentsWebFetchURLSourceToolFilter or null`

                    Which of the web_search and web_fetch tools' results contribute URLs that may be fetched. Null when not set, which allows both.

                  - `user_input: BetaManagedAgentsWebFetchURLSourceUserInput or null`

                    Whether URLs in the text of user messages may be fetched. Null when not set, which allows them.

                    - `BetaManagedAgentsWebFetchURLSourceAll object`

                      Every URL from this source may be fetched. This is the default.

                    - `BetaManagedAgentsWebFetchURLSourceNone object`

                      This source contributes no URLs that may be fetched.

                - `allowed_domains: optional array of string`

                - `blocked_domains: optional array of string`

                - `max_content_tokens: optional number or null`

                  format: int32

              - `BetaManagedAgentsWebSearchToolConfig object`

                Configuration for the web_search tool.

                - `type: "web_search"`

                - `enabled: boolean`

                - `name: "web_search"`

                - `permission_policy: BetaManagedAgentsAlwaysAllowPolicy or BetaManagedAgentsAlwaysAskPolicy or BetaManagedAgentsAutoPolicy`

                  Permission policy for tool execution.

                  - `BetaManagedAgentsAlwaysAllowPolicy object`

                    Tool calls are automatically approved without user confirmation.

                  - `BetaManagedAgentsAlwaysAskPolicy object`

                    Tool calls require user confirmation before execution.

                  - `BetaManagedAgentsAutoPolicy object`

                    The server decides each tool call individually: it judges, from the tool, its input, and the session content so far, whether the call is safe to execute or high-risk, and evaluates it to allow when judged safe and to deny when judged high-risk. A call the server cannot reach a judgement on evaluates to ask, or for some causes to deny, for example when the organization is out of credits or has reached a spend limit.

                - `allowed_domains: optional array of string`

                - `blocked_domains: optional array of string`

                - `user_location: optional BetaManagedAgentsUserLocation or null`

                  Approximate user location for search result localization.

                  - `type: "approximate"`

                    Location precision. Only "approximate" is supported.

                  - `city: optional string or null`

                    City name.

                    minLength: 1, maxLength: 255

                  - `country: optional string or null`

                    Two-letter ISO 3166-1 country code, uppercase.

                    pattern: ^[A-Z]{2}$

                  - `region: optional string or null`

                    Region or state name.

                    minLength: 1, maxLength: 255

                  - `timezone: optional string or null`

                    IANA timezone identifier, e.g. "America/Los_Angeles".

                    minLength: 1, maxLength: 255

            - `default_config: BetaManagedAgentsAgentToolsetDefaultConfig`

              Resolved default configuration for agent tools.

              - `enabled: boolean`

              - `permission_policy: BetaManagedAgentsAlwaysAllowPolicy or BetaManagedAgentsAlwaysAskPolicy or BetaManagedAgentsAutoPolicy`

                Permission policy for tool execution.

                - `BetaManagedAgentsAlwaysAllowPolicy object`

                  Tool calls are automatically approved without user confirmation.

                - `BetaManagedAgentsAlwaysAskPolicy object`

                  Tool calls require user confirmation before execution.

                - `BetaManagedAgentsAutoPolicy object`

                  The server decides each tool call individually: it judges, from the tool, its input, and the session content so far, whether the call is safe to execute or high-risk, and evaluates it to allow when judged safe and to deny when judged high-risk. A call the server cannot reach a judgement on evaluates to ask, or for some causes to deny, for example when the organization is out of credits or has reached a spend limit.

          - `BetaManagedAgentsMCPToolset object`

            - `type: "mcp_toolset"`

            - `configs: array of BetaManagedAgentsMCPToolConfig`

              - `enabled: boolean`

              - `name: string`

              - `permission_policy: BetaManagedAgentsAlwaysAllowPolicy or BetaManagedAgentsAlwaysAskPolicy or BetaManagedAgentsAutoPolicy`

                Permission policy for tool execution.

                - `BetaManagedAgentsAlwaysAllowPolicy object`

                  Tool calls are automatically approved without user confirmation.

                - `BetaManagedAgentsAlwaysAskPolicy object`

                  Tool calls require user confirmation before execution.

                - `BetaManagedAgentsAutoPolicy object`

                  The server decides each tool call individually: it judges, from the tool, its input, and the session content so far, whether the call is safe to execute or high-risk, and evaluates it to allow when judged safe and to deny when judged high-risk. A call the server cannot reach a judgement on evaluates to ask, or for some causes to deny, for example when the organization is out of credits or has reached a spend limit.

            - `default_config: BetaManagedAgentsMCPToolsetDefaultConfig`

              Resolved default configuration for all tools from an MCP server.

              - `enabled: boolean`

              - `permission_policy: BetaManagedAgentsAlwaysAllowPolicy or BetaManagedAgentsAlwaysAskPolicy or BetaManagedAgentsAutoPolicy`

                Permission policy for tool execution.

                - `BetaManagedAgentsAlwaysAllowPolicy object`

                  Tool calls are automatically approved without user confirmation.

                - `BetaManagedAgentsAlwaysAskPolicy object`

                  Tool calls require user confirmation before execution.

                - `BetaManagedAgentsAutoPolicy object`

                  The server decides each tool call individually: it judges, from the tool, its input, and the session content so far, whether the call is safe to execute or high-risk, and evaluates it to allow when judged safe and to deny when judged high-risk. A call the server cannot reach a judgement on evaluates to ask, or for some causes to deny, for example when the organization is out of credits or has reached a spend limit.

            - `mcp_server_name: string`

          - `BetaManagedAgentsCustomTool object`

            A custom tool as returned in API responses.

            - `type: "custom"`

            - `description: string`

            - `input_schema: BetaManagedAgentsCustomToolInputSchema`

              JSON Schema for custom tool input parameters.

              - `type: "object"`

              - `properties: optional map[unknown] or null`

              - `required: optional array of string or null`

            - `name: string`

            - `permission_policy: optional BetaManagedAgentsAlwaysAllowPolicy or BetaManagedAgentsAlwaysAskPolicy or BetaManagedAgentsAutoPolicy`

              Permission policy for this tool. Can be absent when none was set, which means always_allow.

              - `BetaManagedAgentsAlwaysAllowPolicy object`

                Tool calls are automatically approved without user confirmation.

              - `BetaManagedAgentsAlwaysAskPolicy object`

                Tool calls require user confirmation before execution.

              - `BetaManagedAgentsAutoPolicy object`

                The server decides each tool call individually: it judges, from the tool, its input, and the session content so far, whether the call is safe to execute or high-risk, and evaluates it to allow when judged safe and to deny when judged high-risk. A call the server cannot reach a judgement on evaluates to ask, or for some causes to deny, for example when the organization is out of credits or has reached a spend limit.

          - `BetaManagedAgentsMemoryToolset20261030 object`

            The memory toolset of an agent, with every default filled in.

            - `type: "memory_toolset_20261030"`

            - `configs: array of BetaManagedAgentsMemoryToolConfig`

              The entries the request sent, in its order. Empty if it sent none.

              - `type: BetaManagedAgentsMemoryToolName`

                The same value as `name`.

                - `"memory_list"`

                - `"memory_read"`

                - `"memory_search"`

                - `"memory_write"`

                - `"memory_str_replace"`

                - `"memory_append"`

                - `"memory_delete"`

              - `enabled: boolean`

              - `name: BetaManagedAgentsMemoryToolName`

                Memory tool identifier. `memory_list`, `memory_read` and `memory_search` read. `memory_write`, `memory_str_replace`, `memory_append` and `memory_delete` write.

              - `permission_policy: BetaManagedAgentsAlwaysAllowPolicy or BetaManagedAgentsAlwaysAskPolicy or BetaManagedAgentsAutoPolicy`

                Permission policy for tool execution.

                - `BetaManagedAgentsAlwaysAllowPolicy object`

                  Tool calls are automatically approved without user confirmation.

                - `BetaManagedAgentsAlwaysAskPolicy object`

                  Tool calls require user confirmation before execution.

                - `BetaManagedAgentsAutoPolicy object`

                  The server decides each tool call individually: it judges, from the tool, its input, and the session content so far, whether the call is safe to execute or high-risk, and evaluates it to allow when judged safe and to deny when judged high-risk. A call the server cannot reach a judgement on evaluates to ask, or for some causes to deny, for example when the organization is out of credits or has reached a spend limit.

            - `default_config: BetaManagedAgentsAgentToolsetDefaultConfig`

              Resolved default configuration for agent tools.

        - `version: number`

          Version of the agent the snapshot was taken from.

          format: int32

### Beta Managed Agents Bedrock Session Multiagent Coordinator

- `BetaManagedAgentsBedrockSessionMultiagentCoordinator object`

  Resolved coordinator topology with full agent definitions for each roster member.

  - `type: "coordinator"`

  - `agents: array of BetaManagedAgentsBedrockSessionRosterEntry`

    Full `agent` definitions the coordinator may spawn as session threads.

    - `BetaManagedAgentsBedrockSessionThreadAgent object`

      Resolved `agent` definition for a single `session_thread` on Amazon Bedrock. Snapshot of the agent at thread creation time. The multiagent roster is not repeated here; read it from the session's `agent`.

      - `type: "agent"`

      - `id: string`

        Unique identifier of the agent.

      - `description: string or null`

        Description of what the agent does. Null if unset.

      - `mcp_servers: array of BetaManagedAgentsGatewayMCPServer`

        MCP servers the agent connects to.

        - `BetaManagedAgentsAWSAgentCoreGatewayMCPServer object`

          MCP server connection through an Amazon Bedrock AgentCore gateway as returned in API responses.

          - `type: "aws_agentcore_gateway"`

          - `gateway_arn: string`

            ARN of the gateway.

          - `name: string`

            Unique name of this server, referenced by mcp_toolset configurations.

      - `model: BetaManagedAgentsModelConfig`

        Model the agent uses.

        - `id: BetaManagedAgentsModel`

          The model that will power your agent.

          See [models](https://docs.anthropic.com/en/docs/models-overview) for additional details and options.

          - `"claude-opus-5-6"`

            Powerful intelligence for coding, knowledge work, and long-running agents

          - `"claude-sonnet-5-6"`

            Efficient model for coding and agents

          - `"claude-fable-5-2"`

            Built for the most ambitious work in coding, enterprise workflows, and the sciences

          - `"claude-haiku-5-5"`

            Fastest model for high-volume, real-time tasks

          - `"claude-sonnet-5-5"`

            Efficient model for coding and agents

          - `"claude-opus-5-5"`

            Powerful intelligence for coding, knowledge work, and long-running agents

          - `"claude-fable-5-1"`

            Frontier intelligence for ambitious tasks across coding, scientific discovery, and enterprise workflows

          - `"claude-sonnet-5"`

            Efficient model for coding and agents

          - `"claude-fable-5"`

            Next generation of intelligence for the hardest knowledge work and coding problems

          - `"claude-opus-5"`

            Powerful intelligence for long-running agents and coding

          - `"claude-opus-4-8"`

            Powerful intelligence for long-running agents and coding

          - `"claude-opus-4-7"`

            Powerful intelligence for long-running agents and coding

          - `"claude-opus-4-6"`

            Powerful intelligence for long-running agents and coding

          - `"claude-sonnet-4-6"`

            Best combination of speed and intelligence

          - `"claude-haiku-4-5"`

          - `"claude-haiku-4-5-20251001"`

          - `"claude-opus-4-5"`

            **Deprecated**: Will reach end-of-life on January 22, 2027. Please migrate to claude-opus-5-5. Visit https://docs.anthropic.com/en/docs/resources/model-deprecations for more information.

            Powerful intelligence for long-running agents and coding

          - `"claude-opus-4-5-20251101"`

            **Deprecated**: Will reach end-of-life on January 22, 2027. Please migrate to claude-opus-5-5. Visit https://docs.anthropic.com/en/docs/resources/model-deprecations for more information.

            Powerful intelligence for long-running agents and coding

          - `string`

        - `effort: optional BetaManagedAgentsEffortLow or BetaManagedAgentsEffortMedium or BetaManagedAgentsEffortHigh or 2 more`

          How hard Claude works on each inference call. One of `low`, `medium`, `high`, `xhigh`, `max`. Always present; resolved to the per-model default at save time when not supplied.

          - `BetaManagedAgentsEffortLow object`

            Low effort. Favors latency over reasoning depth.

            - `type: "low"`

          - `BetaManagedAgentsEffortMedium object`

            Medium effort. Balances latency and reasoning depth.

            - `type: "medium"`

          - `BetaManagedAgentsEffortHigh object`

            High effort. Favors reasoning depth.

            - `type: "high"`

          - `BetaManagedAgentsEffortXHigh object`

            Extra-high effort. Not all models accept this level.

            - `type: "xhigh"`

          - `BetaManagedAgentsEffortMax object`

            Maximum effort. Favors reasoning depth over latency.

            - `type: "max"`

        - `inference_geo: optional string`

          Geographic region for model inference. When unset, requests fall through to the workspace's default_inference_geo.

        - `speed: optional "standard" or "fast"`

          Inference speed mode. `fast` provides significantly faster output token generation at premium pricing. Defaults to `standard`. Not all models support `fast`; invalid combinations are rejected at create time.

          - `"standard"`

          - `"fast"`

      - `name: string`

        Human-readable name of the agent.

      - `skills: array of BetaManagedAgentsSandboxSkill`

        Folders of skills available to the agent, with `{session_id}` filled in.

        - `BetaManagedAgentsSandboxPathSkill object`

          A folder in the session's sandbox that contains skills, as returned in API responses.

          - `type: "sandbox_path"`

          - `path: string`

            Absolute path of the folder.

        - `BetaManagedAgentsS3MountSkill object`

          An S3 folder that contains skills, as returned in API responses.

          - `type: "s3_mount"`

          - `mount_path: string`

            Where the folder is mounted in the sandbox.

          - `region: string`

            AWS Region of the bucket.

          - `s3_uri: string`

            The S3 folder, with exactly one trailing `/`. `{session_id}` is returned as written.

      - `system: string or null`

        System prompt. Null if unset.

      - `tools: array of BetaManagedAgentsBedrockAgentTool`

        Tool configurations available to the agent.

        - `BetaManagedAgentsAgentToolset20260401 object`

          - `type: "agent_toolset_20260401"`

          - `configs: array of BetaManagedAgentsAgentToolConfig`

            - `BetaManagedAgentsBashToolConfig object`

              Configuration for the bash tool.

              - `type: "bash"`

              - `enabled: boolean`

              - `name: "bash"`

              - `permission_policy: BetaManagedAgentsAlwaysAllowPolicy or BetaManagedAgentsAlwaysAskPolicy or BetaManagedAgentsAutoPolicy`

                Permission policy for tool execution.

                - `BetaManagedAgentsAlwaysAllowPolicy object`

                  Tool calls are automatically approved without user confirmation.

                  - `type: "always_allow"`

                - `BetaManagedAgentsAlwaysAskPolicy object`

                  Tool calls require user confirmation before execution.

                  - `type: "always_ask"`

                - `BetaManagedAgentsAutoPolicy object`

                  The server decides each tool call individually: it judges, from the tool, its input, and the session content so far, whether the call is safe to execute or high-risk, and evaluates it to allow when judged safe and to deny when judged high-risk. A call the server cannot reach a judgement on evaluates to ask, or for some causes to deny, for example when the organization is out of credits or has reached a spend limit.

                  - `type: "auto"`

            - `BetaManagedAgentsEditToolConfig object`

              Configuration for the edit tool.

              - `type: "edit"`

              - `enabled: boolean`

              - `name: "edit"`

              - `permission_policy: BetaManagedAgentsAlwaysAllowPolicy or BetaManagedAgentsAlwaysAskPolicy or BetaManagedAgentsAutoPolicy`

                Permission policy for tool execution.

                - `BetaManagedAgentsAlwaysAllowPolicy object`

                  Tool calls are automatically approved without user confirmation.

                - `BetaManagedAgentsAlwaysAskPolicy object`

                  Tool calls require user confirmation before execution.

                - `BetaManagedAgentsAutoPolicy object`

                  The server decides each tool call individually: it judges, from the tool, its input, and the session content so far, whether the call is safe to execute or high-risk, and evaluates it to allow when judged safe and to deny when judged high-risk. A call the server cannot reach a judgement on evaluates to ask, or for some causes to deny, for example when the organization is out of credits or has reached a spend limit.

            - `BetaManagedAgentsReadToolConfig object`

              Configuration for the read tool.

              - `type: "read"`

              - `enabled: boolean`

              - `name: "read"`

              - `permission_policy: BetaManagedAgentsAlwaysAllowPolicy or BetaManagedAgentsAlwaysAskPolicy or BetaManagedAgentsAutoPolicy`

                Permission policy for tool execution.

                - `BetaManagedAgentsAlwaysAllowPolicy object`

                  Tool calls are automatically approved without user confirmation.

                - `BetaManagedAgentsAlwaysAskPolicy object`

                  Tool calls require user confirmation before execution.

                - `BetaManagedAgentsAutoPolicy object`

                  The server decides each tool call individually: it judges, from the tool, its input, and the session content so far, whether the call is safe to execute or high-risk, and evaluates it to allow when judged safe and to deny when judged high-risk. A call the server cannot reach a judgement on evaluates to ask, or for some causes to deny, for example when the organization is out of credits or has reached a spend limit.

            - `BetaManagedAgentsWriteToolConfig object`

              Configuration for the write tool.

              - `type: "write"`

              - `enabled: boolean`

              - `name: "write"`

              - `permission_policy: BetaManagedAgentsAlwaysAllowPolicy or BetaManagedAgentsAlwaysAskPolicy or BetaManagedAgentsAutoPolicy`

                Permission policy for tool execution.

                - `BetaManagedAgentsAlwaysAllowPolicy object`

                  Tool calls are automatically approved without user confirmation.

                - `BetaManagedAgentsAlwaysAskPolicy object`

                  Tool calls require user confirmation before execution.

                - `BetaManagedAgentsAutoPolicy object`

                  The server decides each tool call individually: it judges, from the tool, its input, and the session content so far, whether the call is safe to execute or high-risk, and evaluates it to allow when judged safe and to deny when judged high-risk. A call the server cannot reach a judgement on evaluates to ask, or for some causes to deny, for example when the organization is out of credits or has reached a spend limit.

            - `BetaManagedAgentsGlobToolConfig object`

              Configuration for the glob tool.

              - `type: "glob"`

              - `enabled: boolean`

              - `name: "glob"`

              - `permission_policy: BetaManagedAgentsAlwaysAllowPolicy or BetaManagedAgentsAlwaysAskPolicy or BetaManagedAgentsAutoPolicy`

                Permission policy for tool execution.

                - `BetaManagedAgentsAlwaysAllowPolicy object`

                  Tool calls are automatically approved without user confirmation.

                - `BetaManagedAgentsAlwaysAskPolicy object`

                  Tool calls require user confirmation before execution.

                - `BetaManagedAgentsAutoPolicy object`

                  The server decides each tool call individually: it judges, from the tool, its input, and the session content so far, whether the call is safe to execute or high-risk, and evaluates it to allow when judged safe and to deny when judged high-risk. A call the server cannot reach a judgement on evaluates to ask, or for some causes to deny, for example when the organization is out of credits or has reached a spend limit.

            - `BetaManagedAgentsGrepToolConfig object`

              Configuration for the grep tool.

              - `type: "grep"`

              - `enabled: boolean`

              - `name: "grep"`

              - `permission_policy: BetaManagedAgentsAlwaysAllowPolicy or BetaManagedAgentsAlwaysAskPolicy or BetaManagedAgentsAutoPolicy`

                Permission policy for tool execution.

                - `BetaManagedAgentsAlwaysAllowPolicy object`

                  Tool calls are automatically approved without user confirmation.

                - `BetaManagedAgentsAlwaysAskPolicy object`

                  Tool calls require user confirmation before execution.

                - `BetaManagedAgentsAutoPolicy object`

                  The server decides each tool call individually: it judges, from the tool, its input, and the session content so far, whether the call is safe to execute or high-risk, and evaluates it to allow when judged safe and to deny when judged high-risk. A call the server cannot reach a judgement on evaluates to ask, or for some causes to deny, for example when the organization is out of credits or has reached a spend limit.

            - `BetaManagedAgentsWebFetchToolConfig object`

              Configuration for the web_fetch tool.

              - `type: "web_fetch"`

              - `enabled: boolean`

              - `name: "web_fetch"`

              - `permission_policy: BetaManagedAgentsAlwaysAllowPolicy or BetaManagedAgentsAlwaysAskPolicy or BetaManagedAgentsAutoPolicy`

                Permission policy for tool execution.

                - `BetaManagedAgentsAlwaysAllowPolicy object`

                  Tool calls are automatically approved without user confirmation.

                - `BetaManagedAgentsAlwaysAskPolicy object`

                  Tool calls require user confirmation before execution.

                - `BetaManagedAgentsAutoPolicy object`

                  The server decides each tool call individually: it judges, from the tool, its input, and the session content so far, whether the call is safe to execute or high-risk, and evaluates it to allow when judged safe and to deny when judged high-risk. A call the server cannot reach a judgement on evaluates to ask, or for some causes to deny, for example when the organization is out of credits or has reached a spend limit.

              - `url_sources: BetaManagedAgentsWebFetchURLSources or null`

                Which sources contribute URLs the tool may fetch, always in the object form. Null when not set, which allows every source.

                - `client_tool_results: BetaManagedAgentsWebFetchURLSourceToolFilter or null`

                  Which custom tools' results contribute URLs that may be fetched. Null when not set, which allows every custom tool's results.

                  - `BetaManagedAgentsWebFetchURLSourceAll object`

                    Every URL from this source may be fetched. This is the default.

                    - `type: "all"`

                  - `BetaManagedAgentsWebFetchURLSourceNone object`

                    This source contributes no URLs that may be fetched.

                    - `type: "none"`

                  - `BetaManagedAgentsWebFetchURLSourceOnly object`

                    Only the named tools' results contribute URLs that may be fetched.

                    - `type: "only"`

                    - `tools: array of BetaManagedAgentsWebFetchURLSourceToolReference`

                      The tools whose results contribute. Between 1 and 128 entries, each with a different name. An empty list is rejected; use "none" to allow no tool's results.

                      - `type: "tool_reference"`

                        Must be "tool_reference".

                      - `name: string`

                        Name of the tool. Compared exactly, so upper and lower case letters are different.

                        minLength: 1, maxLength: 128

                  - `BetaManagedAgentsWebFetchURLSourceExcept object`

                    Every tool's results contribute URLs that may be fetched, except the named tools' results.

                    - `type: "except"`

                    - `tools: array of BetaManagedAgentsWebFetchURLSourceToolReference`

                      The tools whose results do not contribute. Between 1 and 128 entries, each with a different name. An empty list is rejected; use "all" to leave out no tool's results.

                      - `type: "tool_reference"`

                        Must be "tool_reference".

                      - `name: string`

                        Name of the tool. Compared exactly, so upper and lower case letters are different.

                        minLength: 1, maxLength: 128

                - `server_tool_results: BetaManagedAgentsWebFetchURLSourceToolFilter or null`

                  Which of the web_search and web_fetch tools' results contribute URLs that may be fetched. Null when not set, which allows both.

                - `user_input: BetaManagedAgentsWebFetchURLSourceUserInput or null`

                  Whether URLs in the text of user messages may be fetched. Null when not set, which allows them.

                  - `BetaManagedAgentsWebFetchURLSourceAll object`

                    Every URL from this source may be fetched. This is the default.

                  - `BetaManagedAgentsWebFetchURLSourceNone object`

                    This source contributes no URLs that may be fetched.

              - `allowed_domains: optional array of string`

              - `blocked_domains: optional array of string`

              - `max_content_tokens: optional number or null`

                format: int32

            - `BetaManagedAgentsWebSearchToolConfig object`

              Configuration for the web_search tool.

              - `type: "web_search"`

              - `enabled: boolean`

              - `name: "web_search"`

              - `permission_policy: BetaManagedAgentsAlwaysAllowPolicy or BetaManagedAgentsAlwaysAskPolicy or BetaManagedAgentsAutoPolicy`

                Permission policy for tool execution.

                - `BetaManagedAgentsAlwaysAllowPolicy object`

                  Tool calls are automatically approved without user confirmation.

                - `BetaManagedAgentsAlwaysAskPolicy object`

                  Tool calls require user confirmation before execution.

                - `BetaManagedAgentsAutoPolicy object`

                  The server decides each tool call individually: it judges, from the tool, its input, and the session content so far, whether the call is safe to execute or high-risk, and evaluates it to allow when judged safe and to deny when judged high-risk. A call the server cannot reach a judgement on evaluates to ask, or for some causes to deny, for example when the organization is out of credits or has reached a spend limit.

              - `allowed_domains: optional array of string`

              - `blocked_domains: optional array of string`

              - `user_location: optional BetaManagedAgentsUserLocation or null`

                Approximate user location for search result localization.

                - `type: "approximate"`

                  Location precision. Only "approximate" is supported.

                - `city: optional string or null`

                  City name.

                  minLength: 1, maxLength: 255

                - `country: optional string or null`

                  Two-letter ISO 3166-1 country code, uppercase.

                  pattern: ^[A-Z]{2}$

                - `region: optional string or null`

                  Region or state name.

                  minLength: 1, maxLength: 255

                - `timezone: optional string or null`

                  IANA timezone identifier, e.g. "America/Los_Angeles".

                  minLength: 1, maxLength: 255

          - `default_config: BetaManagedAgentsAgentToolsetDefaultConfig`

            Resolved default configuration for agent tools.

            - `enabled: boolean`

            - `permission_policy: BetaManagedAgentsAlwaysAllowPolicy or BetaManagedAgentsAlwaysAskPolicy or BetaManagedAgentsAutoPolicy`

              Permission policy for tool execution.

              - `BetaManagedAgentsAlwaysAllowPolicy object`

                Tool calls are automatically approved without user confirmation.

              - `BetaManagedAgentsAlwaysAskPolicy object`

                Tool calls require user confirmation before execution.

              - `BetaManagedAgentsAutoPolicy object`

                The server decides each tool call individually: it judges, from the tool, its input, and the session content so far, whether the call is safe to execute or high-risk, and evaluates it to allow when judged safe and to deny when judged high-risk. A call the server cannot reach a judgement on evaluates to ask, or for some causes to deny, for example when the organization is out of credits or has reached a spend limit.

        - `BetaManagedAgentsMCPToolset object`

          - `type: "mcp_toolset"`

          - `configs: array of BetaManagedAgentsMCPToolConfig`

            - `enabled: boolean`

            - `name: string`

            - `permission_policy: BetaManagedAgentsAlwaysAllowPolicy or BetaManagedAgentsAlwaysAskPolicy or BetaManagedAgentsAutoPolicy`

              Permission policy for tool execution.

              - `BetaManagedAgentsAlwaysAllowPolicy object`

                Tool calls are automatically approved without user confirmation.

              - `BetaManagedAgentsAlwaysAskPolicy object`

                Tool calls require user confirmation before execution.

              - `BetaManagedAgentsAutoPolicy object`

                The server decides each tool call individually: it judges, from the tool, its input, and the session content so far, whether the call is safe to execute or high-risk, and evaluates it to allow when judged safe and to deny when judged high-risk. A call the server cannot reach a judgement on evaluates to ask, or for some causes to deny, for example when the organization is out of credits or has reached a spend limit.

          - `default_config: BetaManagedAgentsMCPToolsetDefaultConfig`

            Resolved default configuration for all tools from an MCP server.

            - `enabled: boolean`

            - `permission_policy: BetaManagedAgentsAlwaysAllowPolicy or BetaManagedAgentsAlwaysAskPolicy or BetaManagedAgentsAutoPolicy`

              Permission policy for tool execution.

              - `BetaManagedAgentsAlwaysAllowPolicy object`

                Tool calls are automatically approved without user confirmation.

              - `BetaManagedAgentsAlwaysAskPolicy object`

                Tool calls require user confirmation before execution.

              - `BetaManagedAgentsAutoPolicy object`

                The server decides each tool call individually: it judges, from the tool, its input, and the session content so far, whether the call is safe to execute or high-risk, and evaluates it to allow when judged safe and to deny when judged high-risk. A call the server cannot reach a judgement on evaluates to ask, or for some causes to deny, for example when the organization is out of credits or has reached a spend limit.

          - `mcp_server_name: string`

        - `BetaManagedAgentsCustomTool object`

          A custom tool as returned in API responses.

          - `type: "custom"`

          - `description: string`

          - `input_schema: BetaManagedAgentsCustomToolInputSchema`

            JSON Schema for custom tool input parameters.

            - `type: "object"`

            - `properties: optional map[unknown] or null`

            - `required: optional array of string or null`

          - `name: string`

          - `permission_policy: optional BetaManagedAgentsAlwaysAllowPolicy or BetaManagedAgentsAlwaysAskPolicy or BetaManagedAgentsAutoPolicy`

            Permission policy for this tool. Can be absent when none was set, which means always_allow.

            - `BetaManagedAgentsAlwaysAllowPolicy object`

              Tool calls are automatically approved without user confirmation.

            - `BetaManagedAgentsAlwaysAskPolicy object`

              Tool calls require user confirmation before execution.

            - `BetaManagedAgentsAutoPolicy object`

              The server decides each tool call individually: it judges, from the tool, its input, and the session content so far, whether the call is safe to execute or high-risk, and evaluates it to allow when judged safe and to deny when judged high-risk. A call the server cannot reach a judgement on evaluates to ask, or for some causes to deny, for example when the organization is out of credits or has reached a spend limit.

        - `BetaManagedAgentsMemoryToolset20261030 object`

          The memory toolset of an agent, with every default filled in.

          - `type: "memory_toolset_20261030"`

          - `configs: array of BetaManagedAgentsMemoryToolConfig`

            The entries the request sent, in its order. Empty if it sent none.

            - `type: BetaManagedAgentsMemoryToolName`

              The same value as `name`.

              - `"memory_list"`

              - `"memory_read"`

              - `"memory_search"`

              - `"memory_write"`

              - `"memory_str_replace"`

              - `"memory_append"`

              - `"memory_delete"`

            - `enabled: boolean`

            - `name: BetaManagedAgentsMemoryToolName`

              Memory tool identifier. `memory_list`, `memory_read` and `memory_search` read. `memory_write`, `memory_str_replace`, `memory_append` and `memory_delete` write.

            - `permission_policy: BetaManagedAgentsAlwaysAllowPolicy or BetaManagedAgentsAlwaysAskPolicy or BetaManagedAgentsAutoPolicy`

              Permission policy for tool execution.

              - `BetaManagedAgentsAlwaysAllowPolicy object`

                Tool calls are automatically approved without user confirmation.

              - `BetaManagedAgentsAlwaysAskPolicy object`

                Tool calls require user confirmation before execution.

              - `BetaManagedAgentsAutoPolicy object`

                The server decides each tool call individually: it judges, from the tool, its input, and the session content so far, whether the call is safe to execute or high-risk, and evaluates it to allow when judged safe and to deny when judged high-risk. A call the server cannot reach a judgement on evaluates to ask, or for some causes to deny, for example when the organization is out of credits or has reached a spend limit.

          - `default_config: BetaManagedAgentsAgentToolsetDefaultConfig`

            Resolved default configuration for agent tools.

      - `version: number`

        Version of the agent the snapshot was taken from.

        format: int32

### Beta Managed Agents Bedrock Session Resource

- `BetaManagedAgentsBedrockSessionResource = BetaManagedAgentsBedrockMemoryStoreResource or BetaManagedAgentsS3MountResource or BetaManagedAgentsS3ObjectResource or BetaManagedAgentsSandboxPathResource`

  A resource of a session's sandbox on Amazon Bedrock, as returned in API responses.

  - `BetaManagedAgentsBedrockMemoryStoreResource object`

    A memory store attached to an agent session on Amazon Bedrock. `name` and `description` are copied from the memory store when the session is created.

    - `type: "memory_store"`

    - `id: string`

      Unique identifier of the resource.

      pattern: ^sesrsc_(local_)?01[1-9A-HJ-NP-Za-km-z]{22}$

    - `access: "read_write" or "read_only"`

      Access mode for the store. `read_write` if the request didn't set it.

      - `"read_write"`

      - `"read_only"`

    - `created_at: string`

      When the resource was created.

      format: date-time

    - `description: string`

      Description of the memory store when the session was created. Empty string when the store has none.

    - `instructions: string or null`

      Per-attachment guidance for the agent on how to use this store. Null if unset.

    - `memory_store_id: string`

      ID of the attached memory store (`memstore_...`).

    - `name: string`

      Display name of the memory store when the session was created.

    - `updated_at: string`

      When the resource was last updated.

      format: date-time

  - `BetaManagedAgentsS3MountResource object`

    An S3 folder mounted into the session's sandbox.

    - `type: "s3_mount"`

    - `id: string`

      Unique identifier of the resource.

      pattern: ^sesrsc_(local_)?01[1-9A-HJ-NP-Za-km-z]{22}$

    - `created_at: string`

      When the resource was created.

      format: date-time

    - `description: string or null`

      What the folder holds. Null if unset.

    - `instructions: string or null`

      How the agent should use the folder. Null if unset.

    - `is_output: boolean`

      Whether the agent writes finished work here.

    - `mount_as: "read_write" or "read_only"`

      The mode the folder is mounted in each time the sandbox starts, as set when the session was created. It does not report the folder's current mode.

      - `"read_write"`

      - `"read_only"`

    - `mount_path: string`

      Where the folder is mounted in the sandbox.

    - `region: string`

      AWS Region of the bucket.

    - `s3_uri: string`

      The S3 folder, with `{session_id}` filled in and exactly one trailing `/`.

    - `updated_at: string`

      When the resource was last updated.

      format: date-time

  - `BetaManagedAgentsS3ObjectResource object`

    One S3 object copied into the session's sandbox.

    - `type: "s3_object"`

    - `id: string`

      Unique identifier of the resource.

      pattern: ^sesrsc_(local_)?01[1-9A-HJ-NP-Za-km-z]{22}$

    - `created_at: string`

      When the resource was created.

      format: date-time

    - `description: string or null`

      What the file holds. Null if unset.

    - `instructions: string or null`

      How the agent should use the file. Null if unset.

    - `mount_path: string`

      Full path of the copied file in the sandbox.

    - `region: string`

      AWS Region of the bucket.

    - `s3_uri: string`

      The S3 object, with `{session_id}` filled in.

    - `updated_at: string`

      When the resource was last updated.

      format: date-time

  - `BetaManagedAgentsSandboxPathResource object`

    A folder or file that the session's sandbox already holds.

    - `type: "sandbox_path"`

    - `id: string`

      Unique identifier of the resource.

      pattern: ^sesrsc_(local_)?01[1-9A-HJ-NP-Za-km-z]{22}$

    - `created_at: string`

      When the resource was created.

      format: date-time

    - `description: string or null`

      What the path holds. Null if unset.

    - `instructions: string or null`

      How the agent should use the path. Null if unset.

    - `is_output: boolean`

      Whether the agent writes finished work here.

    - `path: string`

      Absolute path of the folder or file.

    - `updated_at: string`

      When the resource was last updated.

      format: date-time

### Beta Managed Agents Bedrock Session Resource Params

- `BetaManagedAgentsBedrockSessionResourceParams = BetaManagedAgentsMemoryStoreResourceParam or BetaManagedAgentsS3MountResourceParams or BetaManagedAgentsS3ObjectResourceParams or BetaManagedAgentsSandboxPathResourceParams`

  A resource for a session's sandbox on Amazon Bedrock. With any type but `memory_store`, the session's agent must have the `read` tool enabled, or the create-session request fails with a 400 error.

  - `BetaManagedAgentsMemoryStoreResourceParam object`

    Parameters for attaching a memory store to an agent session.

    - `type: "memory_store"`

    - `memory_store_id: string`

      The memory store ID (memstore_...). Must belong to the caller's organization and workspace.

      pattern: ^memstore_[a-zA-Z0-9_]+$

    - `access: optional "read_write" or "read_only" or null`

      Access mode for the mounted store. Defaults to read_write. read_only mounts the store as a read-only filesystem.

      - `"read_write"`

      - `"read_only"`

    - `instructions: optional string or null`

      Per-attachment guidance for the agent on how to use this store. Rendered into the memory section of the system prompt. Max 4096 chars.

      maxLength: 4096

  - `BetaManagedAgentsS3MountResourceParams object`

    An S3 folder to mount into the session's sandbox. It is mounted each time the sandbox starts. If S3 folders and files are not turned on for your account, the create-session request fails with a 400 error: ask your AWS contact. The session's `environment_id` must name an AgentCore Runtime on platform version V2, or an endpoint of one, and that runtime's image must be able to mount S3 folders (the Claude Managed Agents for Amazon Bedrock guide shows how to build one). Otherwise the create-session request fails with a 400 error, or every start of the sandbox fails with `s3_mount_error`. The session's agent must have the `read` tool enabled.

    - `type: "s3_mount"`

    - `mount_as: "read_write" or "read_only"`

      The mode the folder is mounted in each time the sandbox starts. Required, so no folder starts writable unless you ask for it. In a `read_write` folder a tool can create, replace and delete files, but cannot append to or rename them. A save that appends, renames or changes a file in place fails and can leave the file empty, so a tool should build the file elsewhere and copy it in.

      This is only the starting mode. Code in the sandbox may be able to mount the folder again in the other mode, and can call S3 directly as the execution role of the sandbox that `environment_id` names. That role is not the one in `execution_identity`. To keep a folder read-only, give the sandbox's execution role no write access to it.

      In either mode, the sandbox's execution role must be able to list and read the folder. A folder that it can write but not read can mount while it is empty, and then fail at every start with `s3_access_denied_error` once it holds a file.

      - `"read_write"`

      - `"read_only"`

    - `mount_path: string`

      Where the folder is mounted in the sandbox: a path under `/mnt/` of letters, digits, `.`, `_`, `-` and `/`, with no empty, "." or ".." segment and no trailing `/`. Up to 1024 characters, and up to 255 characters in each segment. A segment is the text between two `/`, or the text after the last `/`. Not `/mnt/workspace` or anything under it.

      maxLength: 1024, pattern: ^/mnt(/[A-Za-z0-9._-]+)+$

    - `region: string`

      AWS Region of the bucket, such as `us-east-1`.

      minLength: 1, maxLength: 32, pattern: ^[a-z]{2}(-[a-z]+)+-[0-9]+$

    - `s3_uri: string`

      The S3 folder, as `s3://bucket/folder/` with one or more folder names. Up to 1024 characters, with any `{session_id}` filled in. The bucket must be a general purpose bucket. Use the bucket's name, not an access point alias. A folder name can be the template variable `{session_id}`. Send those characters as written: the service replaces them with the session's ID when the session is created.

      maxLength: 1024, pattern: ^s3://[a-z0-9][a-z0-9.-]{1,61}[a-z0-9](/(\{session_id\}|[A-Za-z0-9][A-Za-z0-9._-]{0,254}))+/?$

    - `description: optional string or null`

      What the folder holds. Given to the model as context. Up to 1024 characters.

      maxLength: 1024

    - `instructions: optional string or null`

      How the agent should use the folder. Given to the model as context. Up to 4096 characters.

      maxLength: 4096

    - `is_output: optional boolean or null`

      Whether the agent writes finished work here. If true, the model is told to put finished work there. Defaults to false, which null also selects. Needs `mount_as` to be `read_write`.

  - `BetaManagedAgentsS3ObjectResourceParams object`

    One S3 object to copy into the session's sandbox. It is copied when the sandbox first starts, and again at a later start only if the copy is gone. To keep a changed file, have the agent save it in an `s3_mount` folder mounted `read_write`. An object can be up to 100 MB, and the objects of one session up to 250 MB in all, where 1 MB is 1,000,000 bytes. If S3 folders and files are not turned on for your account, the create-session request fails with a 400 error: ask your AWS contact. The session's `environment_id` must name an AgentCore Runtime on platform version V2, or an endpoint of one, and that runtime's image must support S3 folders and files (the Claude Managed Agents for Amazon Bedrock guide shows how to build one). Otherwise the create-session request fails with a 400 error, or every start of the sandbox fails with `s3_copy_error`. The session's agent must have the `read` tool enabled. The sandbox's execution role must be able to read the object. That role is not the one in `execution_identity`.

    - `type: "s3_object"`

    - `mount_path: string`

      Full path of the copied file, its name included: a path under `/mnt/` of letters, digits, `.`, `_`, `-` and `/`, with no empty, "." or ".." segment and no trailing `/`. Up to 1024 characters, and up to 255 characters in each segment. A segment is the text between two `/`, or the text after the last `/`. Not `/mnt/workspace` itself; a path under it is accepted. The copy fails with `s3_copy_error` if the session's tools cannot write there, so use a path they can write to, such as one under `/mnt/workspace`. It fails with `mount_path_conflict_error` if the path is on storage shared between sessions.

      maxLength: 1024, pattern: ^/mnt(/[A-Za-z0-9._-]+)+$

    - `region: string`

      AWS Region of the bucket, such as `us-east-1`.

      minLength: 1, maxLength: 32, pattern: ^[a-z]{2}(-[a-z]+)+-[0-9]+$

    - `s3_uri: string`

      The S3 object, as `s3://bucket/name` or `s3://bucket/folder/name`, with no trailing `/`. Up to 1024 bytes in total, with any `{session_id}` filled in, and up to 255 bytes in each name after the bucket. The bucket must be a general purpose bucket. Use the bucket's name, not an access point alias.

      Each folder name must begin with an ASCII letter or digit and hold only ASCII letters, digits, `.`, `_` and `-`.

      The object's own name is accepted if it follows the same rule. Other names can fail with a 400 error, as `Q3 report.xlsx` does, and a retry does not help. Copy the object to a name that follows the rule, and send that name. For more on object names, see the Claude Managed Agents for Amazon Bedrock guide.

      Any name after the bucket can instead be exactly the template variable `{session_id}`, with no other text in that name. Send those characters as written: the service replaces them with the session's ID when the session is created.

      maxLength: 1024, pattern: ^s3://[a-z0-9][a-z0-9.-]{1,61}[a-z0-9]/((\{session_id\}|[A-Za-z0-9][A-Za-z0-9._-]{0,254})/)*(\{session_id\}|[^\x00-\x20\x22-\x25\x2A\x2D\x2F\x3C\x3E\x3F\x5B-\x5E\x60\x7B-\x9F][^\x00-\x1F\x22-\x25\x2A\x2F\x3C\x3E\x3F\x5B-\x5E\x60\x7B-\x9F]{0,254})$

    - `description: optional string or null`

      What the file holds. Given to the model as context. Up to 1024 characters.

      maxLength: 1024

    - `instructions: optional string or null`

      How the agent should use the file. Given to the model as context. Up to 4096 characters.

      maxLength: 4096

  - `BetaManagedAgentsSandboxPathResourceParams object`

    A folder or file that the session's sandbox already holds. Nothing is mounted, and the path is not checked to exist. The session's agent must have the `read` tool enabled.

    - `type: "sandbox_path"`

    - `path: string`

      Absolute path of the folder or file. Up to 1024 printable ASCII characters, with no ".." segment and no template variable.

      minLength: 1, maxLength: 1024, pattern: ^/[\x20-\x7E]*$

    - `description: optional string or null`

      What the path holds. Given to the model as context. Up to 1024 characters.

      maxLength: 1024

    - `instructions: optional string or null`

      How the agent should use the path. Given to the model as context. Up to 4096 characters.

      maxLength: 4096

    - `is_output: optional boolean or null`

      Whether the agent writes finished work here. If true, the model is told to put finished work there. Defaults to false, which null also selects.

### Beta Managed Agents Bedrock Session Roster Entry

- `BetaManagedAgentsBedrockSessionRosterEntry = BetaManagedAgentsBedrockSessionThreadAgent`

  A session-resolved multiagent roster entry.

  - `BetaManagedAgentsBedrockSessionThreadAgent object`

    Resolved `agent` definition for a single `session_thread` on Amazon Bedrock. Snapshot of the agent at thread creation time. The multiagent roster is not repeated here; read it from the session's `agent`.

    - `type: "agent"`

    - `id: string`

      Unique identifier of the agent.

    - `description: string or null`

      Description of what the agent does. Null if unset.

    - `mcp_servers: array of BetaManagedAgentsGatewayMCPServer`

      MCP servers the agent connects to.

      - `BetaManagedAgentsAWSAgentCoreGatewayMCPServer object`

        MCP server connection through an Amazon Bedrock AgentCore gateway as returned in API responses.

        - `type: "aws_agentcore_gateway"`

        - `gateway_arn: string`

          ARN of the gateway.

        - `name: string`

          Unique name of this server, referenced by mcp_toolset configurations.

    - `model: BetaManagedAgentsModelConfig`

      Model the agent uses.

      - `id: BetaManagedAgentsModel`

        The model that will power your agent.

        See [models](https://docs.anthropic.com/en/docs/models-overview) for additional details and options.

        - `"claude-opus-5-6"`

          Powerful intelligence for coding, knowledge work, and long-running agents

        - `"claude-sonnet-5-6"`

          Efficient model for coding and agents

        - `"claude-fable-5-2"`

          Built for the most ambitious work in coding, enterprise workflows, and the sciences

        - `"claude-haiku-5-5"`

          Fastest model for high-volume, real-time tasks

        - `"claude-sonnet-5-5"`

          Efficient model for coding and agents

        - `"claude-opus-5-5"`

          Powerful intelligence for coding, knowledge work, and long-running agents

        - `"claude-fable-5-1"`

          Frontier intelligence for ambitious tasks across coding, scientific discovery, and enterprise workflows

        - `"claude-sonnet-5"`

          Efficient model for coding and agents

        - `"claude-fable-5"`

          Next generation of intelligence for the hardest knowledge work and coding problems

        - `"claude-opus-5"`

          Powerful intelligence for long-running agents and coding

        - `"claude-opus-4-8"`

          Powerful intelligence for long-running agents and coding

        - `"claude-opus-4-7"`

          Powerful intelligence for long-running agents and coding

        - `"claude-opus-4-6"`

          Powerful intelligence for long-running agents and coding

        - `"claude-sonnet-4-6"`

          Best combination of speed and intelligence

        - `"claude-haiku-4-5"`

        - `"claude-haiku-4-5-20251001"`

        - `"claude-opus-4-5"`

          **Deprecated**: Will reach end-of-life on January 22, 2027. Please migrate to claude-opus-5-5. Visit https://docs.anthropic.com/en/docs/resources/model-deprecations for more information.

          Powerful intelligence for long-running agents and coding

        - `"claude-opus-4-5-20251101"`

          **Deprecated**: Will reach end-of-life on January 22, 2027. Please migrate to claude-opus-5-5. Visit https://docs.anthropic.com/en/docs/resources/model-deprecations for more information.

          Powerful intelligence for long-running agents and coding

        - `string`

      - `effort: optional BetaManagedAgentsEffortLow or BetaManagedAgentsEffortMedium or BetaManagedAgentsEffortHigh or 2 more`

        How hard Claude works on each inference call. One of `low`, `medium`, `high`, `xhigh`, `max`. Always present; resolved to the per-model default at save time when not supplied.

        - `BetaManagedAgentsEffortLow object`

          Low effort. Favors latency over reasoning depth.

          - `type: "low"`

        - `BetaManagedAgentsEffortMedium object`

          Medium effort. Balances latency and reasoning depth.

          - `type: "medium"`

        - `BetaManagedAgentsEffortHigh object`

          High effort. Favors reasoning depth.

          - `type: "high"`

        - `BetaManagedAgentsEffortXHigh object`

          Extra-high effort. Not all models accept this level.

          - `type: "xhigh"`

        - `BetaManagedAgentsEffortMax object`

          Maximum effort. Favors reasoning depth over latency.

          - `type: "max"`

      - `inference_geo: optional string`

        Geographic region for model inference. When unset, requests fall through to the workspace's default_inference_geo.

      - `speed: optional "standard" or "fast"`

        Inference speed mode. `fast` provides significantly faster output token generation at premium pricing. Defaults to `standard`. Not all models support `fast`; invalid combinations are rejected at create time.

        - `"standard"`

        - `"fast"`

    - `name: string`

      Human-readable name of the agent.

    - `skills: array of BetaManagedAgentsSandboxSkill`

      Folders of skills available to the agent, with `{session_id}` filled in.

      - `BetaManagedAgentsSandboxPathSkill object`

        A folder in the session's sandbox that contains skills, as returned in API responses.

        - `type: "sandbox_path"`

        - `path: string`

          Absolute path of the folder.

      - `BetaManagedAgentsS3MountSkill object`

        An S3 folder that contains skills, as returned in API responses.

        - `type: "s3_mount"`

        - `mount_path: string`

          Where the folder is mounted in the sandbox.

        - `region: string`

          AWS Region of the bucket.

        - `s3_uri: string`

          The S3 folder, with exactly one trailing `/`. `{session_id}` is returned as written.

    - `system: string or null`

      System prompt. Null if unset.

    - `tools: array of BetaManagedAgentsBedrockAgentTool`

      Tool configurations available to the agent.

      - `BetaManagedAgentsAgentToolset20260401 object`

        - `type: "agent_toolset_20260401"`

        - `configs: array of BetaManagedAgentsAgentToolConfig`

          - `BetaManagedAgentsBashToolConfig object`

            Configuration for the bash tool.

            - `type: "bash"`

            - `enabled: boolean`

            - `name: "bash"`

            - `permission_policy: BetaManagedAgentsAlwaysAllowPolicy or BetaManagedAgentsAlwaysAskPolicy or BetaManagedAgentsAutoPolicy`

              Permission policy for tool execution.

              - `BetaManagedAgentsAlwaysAllowPolicy object`

                Tool calls are automatically approved without user confirmation.

                - `type: "always_allow"`

              - `BetaManagedAgentsAlwaysAskPolicy object`

                Tool calls require user confirmation before execution.

                - `type: "always_ask"`

              - `BetaManagedAgentsAutoPolicy object`

                The server decides each tool call individually: it judges, from the tool, its input, and the session content so far, whether the call is safe to execute or high-risk, and evaluates it to allow when judged safe and to deny when judged high-risk. A call the server cannot reach a judgement on evaluates to ask, or for some causes to deny, for example when the organization is out of credits or has reached a spend limit.

                - `type: "auto"`

          - `BetaManagedAgentsEditToolConfig object`

            Configuration for the edit tool.

            - `type: "edit"`

            - `enabled: boolean`

            - `name: "edit"`

            - `permission_policy: BetaManagedAgentsAlwaysAllowPolicy or BetaManagedAgentsAlwaysAskPolicy or BetaManagedAgentsAutoPolicy`

              Permission policy for tool execution.

              - `BetaManagedAgentsAlwaysAllowPolicy object`

                Tool calls are automatically approved without user confirmation.

              - `BetaManagedAgentsAlwaysAskPolicy object`

                Tool calls require user confirmation before execution.

              - `BetaManagedAgentsAutoPolicy object`

                The server decides each tool call individually: it judges, from the tool, its input, and the session content so far, whether the call is safe to execute or high-risk, and evaluates it to allow when judged safe and to deny when judged high-risk. A call the server cannot reach a judgement on evaluates to ask, or for some causes to deny, for example when the organization is out of credits or has reached a spend limit.

          - `BetaManagedAgentsReadToolConfig object`

            Configuration for the read tool.

            - `type: "read"`

            - `enabled: boolean`

            - `name: "read"`

            - `permission_policy: BetaManagedAgentsAlwaysAllowPolicy or BetaManagedAgentsAlwaysAskPolicy or BetaManagedAgentsAutoPolicy`

              Permission policy for tool execution.

              - `BetaManagedAgentsAlwaysAllowPolicy object`

                Tool calls are automatically approved without user confirmation.

              - `BetaManagedAgentsAlwaysAskPolicy object`

                Tool calls require user confirmation before execution.

              - `BetaManagedAgentsAutoPolicy object`

                The server decides each tool call individually: it judges, from the tool, its input, and the session content so far, whether the call is safe to execute or high-risk, and evaluates it to allow when judged safe and to deny when judged high-risk. A call the server cannot reach a judgement on evaluates to ask, or for some causes to deny, for example when the organization is out of credits or has reached a spend limit.

          - `BetaManagedAgentsWriteToolConfig object`

            Configuration for the write tool.

            - `type: "write"`

            - `enabled: boolean`

            - `name: "write"`

            - `permission_policy: BetaManagedAgentsAlwaysAllowPolicy or BetaManagedAgentsAlwaysAskPolicy or BetaManagedAgentsAutoPolicy`

              Permission policy for tool execution.

              - `BetaManagedAgentsAlwaysAllowPolicy object`

                Tool calls are automatically approved without user confirmation.

              - `BetaManagedAgentsAlwaysAskPolicy object`

                Tool calls require user confirmation before execution.

              - `BetaManagedAgentsAutoPolicy object`

                The server decides each tool call individually: it judges, from the tool, its input, and the session content so far, whether the call is safe to execute or high-risk, and evaluates it to allow when judged safe and to deny when judged high-risk. A call the server cannot reach a judgement on evaluates to ask, or for some causes to deny, for example when the organization is out of credits or has reached a spend limit.

          - `BetaManagedAgentsGlobToolConfig object`

            Configuration for the glob tool.

            - `type: "glob"`

            - `enabled: boolean`

            - `name: "glob"`

            - `permission_policy: BetaManagedAgentsAlwaysAllowPolicy or BetaManagedAgentsAlwaysAskPolicy or BetaManagedAgentsAutoPolicy`

              Permission policy for tool execution.

              - `BetaManagedAgentsAlwaysAllowPolicy object`

                Tool calls are automatically approved without user confirmation.

              - `BetaManagedAgentsAlwaysAskPolicy object`

                Tool calls require user confirmation before execution.

              - `BetaManagedAgentsAutoPolicy object`

                The server decides each tool call individually: it judges, from the tool, its input, and the session content so far, whether the call is safe to execute or high-risk, and evaluates it to allow when judged safe and to deny when judged high-risk. A call the server cannot reach a judgement on evaluates to ask, or for some causes to deny, for example when the organization is out of credits or has reached a spend limit.

          - `BetaManagedAgentsGrepToolConfig object`

            Configuration for the grep tool.

            - `type: "grep"`

            - `enabled: boolean`

            - `name: "grep"`

            - `permission_policy: BetaManagedAgentsAlwaysAllowPolicy or BetaManagedAgentsAlwaysAskPolicy or BetaManagedAgentsAutoPolicy`

              Permission policy for tool execution.

              - `BetaManagedAgentsAlwaysAllowPolicy object`

                Tool calls are automatically approved without user confirmation.

              - `BetaManagedAgentsAlwaysAskPolicy object`

                Tool calls require user confirmation before execution.

              - `BetaManagedAgentsAutoPolicy object`

                The server decides each tool call individually: it judges, from the tool, its input, and the session content so far, whether the call is safe to execute or high-risk, and evaluates it to allow when judged safe and to deny when judged high-risk. A call the server cannot reach a judgement on evaluates to ask, or for some causes to deny, for example when the organization is out of credits or has reached a spend limit.

          - `BetaManagedAgentsWebFetchToolConfig object`

            Configuration for the web_fetch tool.

            - `type: "web_fetch"`

            - `enabled: boolean`

            - `name: "web_fetch"`

            - `permission_policy: BetaManagedAgentsAlwaysAllowPolicy or BetaManagedAgentsAlwaysAskPolicy or BetaManagedAgentsAutoPolicy`

              Permission policy for tool execution.

              - `BetaManagedAgentsAlwaysAllowPolicy object`

                Tool calls are automatically approved without user confirmation.

              - `BetaManagedAgentsAlwaysAskPolicy object`

                Tool calls require user confirmation before execution.

              - `BetaManagedAgentsAutoPolicy object`

                The server decides each tool call individually: it judges, from the tool, its input, and the session content so far, whether the call is safe to execute or high-risk, and evaluates it to allow when judged safe and to deny when judged high-risk. A call the server cannot reach a judgement on evaluates to ask, or for some causes to deny, for example when the organization is out of credits or has reached a spend limit.

            - `url_sources: BetaManagedAgentsWebFetchURLSources or null`

              Which sources contribute URLs the tool may fetch, always in the object form. Null when not set, which allows every source.

              - `client_tool_results: BetaManagedAgentsWebFetchURLSourceToolFilter or null`

                Which custom tools' results contribute URLs that may be fetched. Null when not set, which allows every custom tool's results.

                - `BetaManagedAgentsWebFetchURLSourceAll object`

                  Every URL from this source may be fetched. This is the default.

                  - `type: "all"`

                - `BetaManagedAgentsWebFetchURLSourceNone object`

                  This source contributes no URLs that may be fetched.

                  - `type: "none"`

                - `BetaManagedAgentsWebFetchURLSourceOnly object`

                  Only the named tools' results contribute URLs that may be fetched.

                  - `type: "only"`

                  - `tools: array of BetaManagedAgentsWebFetchURLSourceToolReference`

                    The tools whose results contribute. Between 1 and 128 entries, each with a different name. An empty list is rejected; use "none" to allow no tool's results.

                    - `type: "tool_reference"`

                      Must be "tool_reference".

                    - `name: string`

                      Name of the tool. Compared exactly, so upper and lower case letters are different.

                      minLength: 1, maxLength: 128

                - `BetaManagedAgentsWebFetchURLSourceExcept object`

                  Every tool's results contribute URLs that may be fetched, except the named tools' results.

                  - `type: "except"`

                  - `tools: array of BetaManagedAgentsWebFetchURLSourceToolReference`

                    The tools whose results do not contribute. Between 1 and 128 entries, each with a different name. An empty list is rejected; use "all" to leave out no tool's results.

                    - `type: "tool_reference"`

                      Must be "tool_reference".

                    - `name: string`

                      Name of the tool. Compared exactly, so upper and lower case letters are different.

                      minLength: 1, maxLength: 128

              - `server_tool_results: BetaManagedAgentsWebFetchURLSourceToolFilter or null`

                Which of the web_search and web_fetch tools' results contribute URLs that may be fetched. Null when not set, which allows both.

              - `user_input: BetaManagedAgentsWebFetchURLSourceUserInput or null`

                Whether URLs in the text of user messages may be fetched. Null when not set, which allows them.

                - `BetaManagedAgentsWebFetchURLSourceAll object`

                  Every URL from this source may be fetched. This is the default.

                - `BetaManagedAgentsWebFetchURLSourceNone object`

                  This source contributes no URLs that may be fetched.

            - `allowed_domains: optional array of string`

            - `blocked_domains: optional array of string`

            - `max_content_tokens: optional number or null`

              format: int32

          - `BetaManagedAgentsWebSearchToolConfig object`

            Configuration for the web_search tool.

            - `type: "web_search"`

            - `enabled: boolean`

            - `name: "web_search"`

            - `permission_policy: BetaManagedAgentsAlwaysAllowPolicy or BetaManagedAgentsAlwaysAskPolicy or BetaManagedAgentsAutoPolicy`

              Permission policy for tool execution.

              - `BetaManagedAgentsAlwaysAllowPolicy object`

                Tool calls are automatically approved without user confirmation.

              - `BetaManagedAgentsAlwaysAskPolicy object`

                Tool calls require user confirmation before execution.

              - `BetaManagedAgentsAutoPolicy object`

                The server decides each tool call individually: it judges, from the tool, its input, and the session content so far, whether the call is safe to execute or high-risk, and evaluates it to allow when judged safe and to deny when judged high-risk. A call the server cannot reach a judgement on evaluates to ask, or for some causes to deny, for example when the organization is out of credits or has reached a spend limit.

            - `allowed_domains: optional array of string`

            - `blocked_domains: optional array of string`

            - `user_location: optional BetaManagedAgentsUserLocation or null`

              Approximate user location for search result localization.

              - `type: "approximate"`

                Location precision. Only "approximate" is supported.

              - `city: optional string or null`

                City name.

                minLength: 1, maxLength: 255

              - `country: optional string or null`

                Two-letter ISO 3166-1 country code, uppercase.

                pattern: ^[A-Z]{2}$

              - `region: optional string or null`

                Region or state name.

                minLength: 1, maxLength: 255

              - `timezone: optional string or null`

                IANA timezone identifier, e.g. "America/Los_Angeles".

                minLength: 1, maxLength: 255

        - `default_config: BetaManagedAgentsAgentToolsetDefaultConfig`

          Resolved default configuration for agent tools.

          - `enabled: boolean`

          - `permission_policy: BetaManagedAgentsAlwaysAllowPolicy or BetaManagedAgentsAlwaysAskPolicy or BetaManagedAgentsAutoPolicy`

            Permission policy for tool execution.

            - `BetaManagedAgentsAlwaysAllowPolicy object`

              Tool calls are automatically approved without user confirmation.

            - `BetaManagedAgentsAlwaysAskPolicy object`

              Tool calls require user confirmation before execution.

            - `BetaManagedAgentsAutoPolicy object`

              The server decides each tool call individually: it judges, from the tool, its input, and the session content so far, whether the call is safe to execute or high-risk, and evaluates it to allow when judged safe and to deny when judged high-risk. A call the server cannot reach a judgement on evaluates to ask, or for some causes to deny, for example when the organization is out of credits or has reached a spend limit.

      - `BetaManagedAgentsMCPToolset object`

        - `type: "mcp_toolset"`

        - `configs: array of BetaManagedAgentsMCPToolConfig`

          - `enabled: boolean`

          - `name: string`

          - `permission_policy: BetaManagedAgentsAlwaysAllowPolicy or BetaManagedAgentsAlwaysAskPolicy or BetaManagedAgentsAutoPolicy`

            Permission policy for tool execution.

            - `BetaManagedAgentsAlwaysAllowPolicy object`

              Tool calls are automatically approved without user confirmation.

            - `BetaManagedAgentsAlwaysAskPolicy object`

              Tool calls require user confirmation before execution.

            - `BetaManagedAgentsAutoPolicy object`

              The server decides each tool call individually: it judges, from the tool, its input, and the session content so far, whether the call is safe to execute or high-risk, and evaluates it to allow when judged safe and to deny when judged high-risk. A call the server cannot reach a judgement on evaluates to ask, or for some causes to deny, for example when the organization is out of credits or has reached a spend limit.

        - `default_config: BetaManagedAgentsMCPToolsetDefaultConfig`

          Resolved default configuration for all tools from an MCP server.

          - `enabled: boolean`

          - `permission_policy: BetaManagedAgentsAlwaysAllowPolicy or BetaManagedAgentsAlwaysAskPolicy or BetaManagedAgentsAutoPolicy`

            Permission policy for tool execution.

            - `BetaManagedAgentsAlwaysAllowPolicy object`

              Tool calls are automatically approved without user confirmation.

            - `BetaManagedAgentsAlwaysAskPolicy object`

              Tool calls require user confirmation before execution.

            - `BetaManagedAgentsAutoPolicy object`

              The server decides each tool call individually: it judges, from the tool, its input, and the session content so far, whether the call is safe to execute or high-risk, and evaluates it to allow when judged safe and to deny when judged high-risk. A call the server cannot reach a judgement on evaluates to ask, or for some causes to deny, for example when the organization is out of credits or has reached a spend limit.

        - `mcp_server_name: string`

      - `BetaManagedAgentsCustomTool object`

        A custom tool as returned in API responses.

        - `type: "custom"`

        - `description: string`

        - `input_schema: BetaManagedAgentsCustomToolInputSchema`

          JSON Schema for custom tool input parameters.

          - `type: "object"`

          - `properties: optional map[unknown] or null`

          - `required: optional array of string or null`

        - `name: string`

        - `permission_policy: optional BetaManagedAgentsAlwaysAllowPolicy or BetaManagedAgentsAlwaysAskPolicy or BetaManagedAgentsAutoPolicy`

          Permission policy for this tool. Can be absent when none was set, which means always_allow.

          - `BetaManagedAgentsAlwaysAllowPolicy object`

            Tool calls are automatically approved without user confirmation.

          - `BetaManagedAgentsAlwaysAskPolicy object`

            Tool calls require user confirmation before execution.

          - `BetaManagedAgentsAutoPolicy object`

            The server decides each tool call individually: it judges, from the tool, its input, and the session content so far, whether the call is safe to execute or high-risk, and evaluates it to allow when judged safe and to deny when judged high-risk. A call the server cannot reach a judgement on evaluates to ask, or for some causes to deny, for example when the organization is out of credits or has reached a spend limit.

      - `BetaManagedAgentsMemoryToolset20261030 object`

        The memory toolset of an agent, with every default filled in.

        - `type: "memory_toolset_20261030"`

        - `configs: array of BetaManagedAgentsMemoryToolConfig`

          The entries the request sent, in its order. Empty if it sent none.

          - `type: BetaManagedAgentsMemoryToolName`

            The same value as `name`.

            - `"memory_list"`

            - `"memory_read"`

            - `"memory_search"`

            - `"memory_write"`

            - `"memory_str_replace"`

            - `"memory_append"`

            - `"memory_delete"`

          - `enabled: boolean`

          - `name: BetaManagedAgentsMemoryToolName`

            Memory tool identifier. `memory_list`, `memory_read` and `memory_search` read. `memory_write`, `memory_str_replace`, `memory_append` and `memory_delete` write.

          - `permission_policy: BetaManagedAgentsAlwaysAllowPolicy or BetaManagedAgentsAlwaysAskPolicy or BetaManagedAgentsAutoPolicy`

            Permission policy for tool execution.

            - `BetaManagedAgentsAlwaysAllowPolicy object`

              Tool calls are automatically approved without user confirmation.

            - `BetaManagedAgentsAlwaysAskPolicy object`

              Tool calls require user confirmation before execution.

            - `BetaManagedAgentsAutoPolicy object`

              The server decides each tool call individually: it judges, from the tool, its input, and the session content so far, whether the call is safe to execute or high-risk, and evaluates it to allow when judged safe and to deny when judged high-risk. A call the server cannot reach a judgement on evaluates to ask, or for some causes to deny, for example when the organization is out of credits or has reached a spend limit.

        - `default_config: BetaManagedAgentsAgentToolsetDefaultConfig`

          Resolved default configuration for agent tools.

    - `version: number`

      Version of the agent the snapshot was taken from.

      format: int32

### Beta Managed Agents Bedrock Session Thread Agent

- `BetaManagedAgentsBedrockSessionThreadAgent object`

  Resolved `agent` definition for a single `session_thread` on Amazon Bedrock. Snapshot of the agent at thread creation time. The multiagent roster is not repeated here; read it from the session's `agent`.

  - `type: "agent"`

  - `id: string`

    Unique identifier of the agent.

  - `description: string or null`

    Description of what the agent does. Null if unset.

  - `mcp_servers: array of BetaManagedAgentsGatewayMCPServer`

    MCP servers the agent connects to.

    - `BetaManagedAgentsAWSAgentCoreGatewayMCPServer object`

      MCP server connection through an Amazon Bedrock AgentCore gateway as returned in API responses.

      - `type: "aws_agentcore_gateway"`

      - `gateway_arn: string`

        ARN of the gateway.

      - `name: string`

        Unique name of this server, referenced by mcp_toolset configurations.

  - `model: BetaManagedAgentsModelConfig`

    Model the agent uses.

    - `id: BetaManagedAgentsModel`

      The model that will power your agent.

      See [models](https://docs.anthropic.com/en/docs/models-overview) for additional details and options.

      - `"claude-opus-5-6"`

        Powerful intelligence for coding, knowledge work, and long-running agents

      - `"claude-sonnet-5-6"`

        Efficient model for coding and agents

      - `"claude-fable-5-2"`

        Built for the most ambitious work in coding, enterprise workflows, and the sciences

      - `"claude-haiku-5-5"`

        Fastest model for high-volume, real-time tasks

      - `"claude-sonnet-5-5"`

        Efficient model for coding and agents

      - `"claude-opus-5-5"`

        Powerful intelligence for coding, knowledge work, and long-running agents

      - `"claude-fable-5-1"`

        Frontier intelligence for ambitious tasks across coding, scientific discovery, and enterprise workflows

      - `"claude-sonnet-5"`

        Efficient model for coding and agents

      - `"claude-fable-5"`

        Next generation of intelligence for the hardest knowledge work and coding problems

      - `"claude-opus-5"`

        Powerful intelligence for long-running agents and coding

      - `"claude-opus-4-8"`

        Powerful intelligence for long-running agents and coding

      - `"claude-opus-4-7"`

        Powerful intelligence for long-running agents and coding

      - `"claude-opus-4-6"`

        Powerful intelligence for long-running agents and coding

      - `"claude-sonnet-4-6"`

        Best combination of speed and intelligence

      - `"claude-haiku-4-5"`

      - `"claude-haiku-4-5-20251001"`

      - `"claude-opus-4-5"`

        **Deprecated**: Will reach end-of-life on January 22, 2027. Please migrate to claude-opus-5-5. Visit https://docs.anthropic.com/en/docs/resources/model-deprecations for more information.

        Powerful intelligence for long-running agents and coding

      - `"claude-opus-4-5-20251101"`

        **Deprecated**: Will reach end-of-life on January 22, 2027. Please migrate to claude-opus-5-5. Visit https://docs.anthropic.com/en/docs/resources/model-deprecations for more information.

        Powerful intelligence for long-running agents and coding

      - `string`

    - `effort: optional BetaManagedAgentsEffortLow or BetaManagedAgentsEffortMedium or BetaManagedAgentsEffortHigh or 2 more`

      How hard Claude works on each inference call. One of `low`, `medium`, `high`, `xhigh`, `max`. Always present; resolved to the per-model default at save time when not supplied.

      - `BetaManagedAgentsEffortLow object`

        Low effort. Favors latency over reasoning depth.

        - `type: "low"`

      - `BetaManagedAgentsEffortMedium object`

        Medium effort. Balances latency and reasoning depth.

        - `type: "medium"`

      - `BetaManagedAgentsEffortHigh object`

        High effort. Favors reasoning depth.

        - `type: "high"`

      - `BetaManagedAgentsEffortXHigh object`

        Extra-high effort. Not all models accept this level.

        - `type: "xhigh"`

      - `BetaManagedAgentsEffortMax object`

        Maximum effort. Favors reasoning depth over latency.

        - `type: "max"`

    - `inference_geo: optional string`

      Geographic region for model inference. When unset, requests fall through to the workspace's default_inference_geo.

    - `speed: optional "standard" or "fast"`

      Inference speed mode. `fast` provides significantly faster output token generation at premium pricing. Defaults to `standard`. Not all models support `fast`; invalid combinations are rejected at create time.

      - `"standard"`

      - `"fast"`

  - `name: string`

    Human-readable name of the agent.

  - `skills: array of BetaManagedAgentsSandboxSkill`

    Folders of skills available to the agent, with `{session_id}` filled in.

    - `BetaManagedAgentsSandboxPathSkill object`

      A folder in the session's sandbox that contains skills, as returned in API responses.

      - `type: "sandbox_path"`

      - `path: string`

        Absolute path of the folder.

    - `BetaManagedAgentsS3MountSkill object`

      An S3 folder that contains skills, as returned in API responses.

      - `type: "s3_mount"`

      - `mount_path: string`

        Where the folder is mounted in the sandbox.

      - `region: string`

        AWS Region of the bucket.

      - `s3_uri: string`

        The S3 folder, with exactly one trailing `/`. `{session_id}` is returned as written.

  - `system: string or null`

    System prompt. Null if unset.

  - `tools: array of BetaManagedAgentsBedrockAgentTool`

    Tool configurations available to the agent.

    - `BetaManagedAgentsAgentToolset20260401 object`

      - `type: "agent_toolset_20260401"`

      - `configs: array of BetaManagedAgentsAgentToolConfig`

        - `BetaManagedAgentsBashToolConfig object`

          Configuration for the bash tool.

          - `type: "bash"`

          - `enabled: boolean`

          - `name: "bash"`

          - `permission_policy: BetaManagedAgentsAlwaysAllowPolicy or BetaManagedAgentsAlwaysAskPolicy or BetaManagedAgentsAutoPolicy`

            Permission policy for tool execution.

            - `BetaManagedAgentsAlwaysAllowPolicy object`

              Tool calls are automatically approved without user confirmation.

              - `type: "always_allow"`

            - `BetaManagedAgentsAlwaysAskPolicy object`

              Tool calls require user confirmation before execution.

              - `type: "always_ask"`

            - `BetaManagedAgentsAutoPolicy object`

              The server decides each tool call individually: it judges, from the tool, its input, and the session content so far, whether the call is safe to execute or high-risk, and evaluates it to allow when judged safe and to deny when judged high-risk. A call the server cannot reach a judgement on evaluates to ask, or for some causes to deny, for example when the organization is out of credits or has reached a spend limit.

              - `type: "auto"`

        - `BetaManagedAgentsEditToolConfig object`

          Configuration for the edit tool.

          - `type: "edit"`

          - `enabled: boolean`

          - `name: "edit"`

          - `permission_policy: BetaManagedAgentsAlwaysAllowPolicy or BetaManagedAgentsAlwaysAskPolicy or BetaManagedAgentsAutoPolicy`

            Permission policy for tool execution.

            - `BetaManagedAgentsAlwaysAllowPolicy object`

              Tool calls are automatically approved without user confirmation.

            - `BetaManagedAgentsAlwaysAskPolicy object`

              Tool calls require user confirmation before execution.

            - `BetaManagedAgentsAutoPolicy object`

              The server decides each tool call individually: it judges, from the tool, its input, and the session content so far, whether the call is safe to execute or high-risk, and evaluates it to allow when judged safe and to deny when judged high-risk. A call the server cannot reach a judgement on evaluates to ask, or for some causes to deny, for example when the organization is out of credits or has reached a spend limit.

        - `BetaManagedAgentsReadToolConfig object`

          Configuration for the read tool.

          - `type: "read"`

          - `enabled: boolean`

          - `name: "read"`

          - `permission_policy: BetaManagedAgentsAlwaysAllowPolicy or BetaManagedAgentsAlwaysAskPolicy or BetaManagedAgentsAutoPolicy`

            Permission policy for tool execution.

            - `BetaManagedAgentsAlwaysAllowPolicy object`

              Tool calls are automatically approved without user confirmation.

            - `BetaManagedAgentsAlwaysAskPolicy object`

              Tool calls require user confirmation before execution.

            - `BetaManagedAgentsAutoPolicy object`

              The server decides each tool call individually: it judges, from the tool, its input, and the session content so far, whether the call is safe to execute or high-risk, and evaluates it to allow when judged safe and to deny when judged high-risk. A call the server cannot reach a judgement on evaluates to ask, or for some causes to deny, for example when the organization is out of credits or has reached a spend limit.

        - `BetaManagedAgentsWriteToolConfig object`

          Configuration for the write tool.

          - `type: "write"`

          - `enabled: boolean`

          - `name: "write"`

          - `permission_policy: BetaManagedAgentsAlwaysAllowPolicy or BetaManagedAgentsAlwaysAskPolicy or BetaManagedAgentsAutoPolicy`

            Permission policy for tool execution.

            - `BetaManagedAgentsAlwaysAllowPolicy object`

              Tool calls are automatically approved without user confirmation.

            - `BetaManagedAgentsAlwaysAskPolicy object`

              Tool calls require user confirmation before execution.

            - `BetaManagedAgentsAutoPolicy object`

              The server decides each tool call individually: it judges, from the tool, its input, and the session content so far, whether the call is safe to execute or high-risk, and evaluates it to allow when judged safe and to deny when judged high-risk. A call the server cannot reach a judgement on evaluates to ask, or for some causes to deny, for example when the organization is out of credits or has reached a spend limit.

        - `BetaManagedAgentsGlobToolConfig object`

          Configuration for the glob tool.

          - `type: "glob"`

          - `enabled: boolean`

          - `name: "glob"`

          - `permission_policy: BetaManagedAgentsAlwaysAllowPolicy or BetaManagedAgentsAlwaysAskPolicy or BetaManagedAgentsAutoPolicy`

            Permission policy for tool execution.

            - `BetaManagedAgentsAlwaysAllowPolicy object`

              Tool calls are automatically approved without user confirmation.

            - `BetaManagedAgentsAlwaysAskPolicy object`

              Tool calls require user confirmation before execution.

            - `BetaManagedAgentsAutoPolicy object`

              The server decides each tool call individually: it judges, from the tool, its input, and the session content so far, whether the call is safe to execute or high-risk, and evaluates it to allow when judged safe and to deny when judged high-risk. A call the server cannot reach a judgement on evaluates to ask, or for some causes to deny, for example when the organization is out of credits or has reached a spend limit.

        - `BetaManagedAgentsGrepToolConfig object`

          Configuration for the grep tool.

          - `type: "grep"`

          - `enabled: boolean`

          - `name: "grep"`

          - `permission_policy: BetaManagedAgentsAlwaysAllowPolicy or BetaManagedAgentsAlwaysAskPolicy or BetaManagedAgentsAutoPolicy`

            Permission policy for tool execution.

            - `BetaManagedAgentsAlwaysAllowPolicy object`

              Tool calls are automatically approved without user confirmation.

            - `BetaManagedAgentsAlwaysAskPolicy object`

              Tool calls require user confirmation before execution.

            - `BetaManagedAgentsAutoPolicy object`

              The server decides each tool call individually: it judges, from the tool, its input, and the session content so far, whether the call is safe to execute or high-risk, and evaluates it to allow when judged safe and to deny when judged high-risk. A call the server cannot reach a judgement on evaluates to ask, or for some causes to deny, for example when the organization is out of credits or has reached a spend limit.

        - `BetaManagedAgentsWebFetchToolConfig object`

          Configuration for the web_fetch tool.

          - `type: "web_fetch"`

          - `enabled: boolean`

          - `name: "web_fetch"`

          - `permission_policy: BetaManagedAgentsAlwaysAllowPolicy or BetaManagedAgentsAlwaysAskPolicy or BetaManagedAgentsAutoPolicy`

            Permission policy for tool execution.

            - `BetaManagedAgentsAlwaysAllowPolicy object`

              Tool calls are automatically approved without user confirmation.

            - `BetaManagedAgentsAlwaysAskPolicy object`

              Tool calls require user confirmation before execution.

            - `BetaManagedAgentsAutoPolicy object`

              The server decides each tool call individually: it judges, from the tool, its input, and the session content so far, whether the call is safe to execute or high-risk, and evaluates it to allow when judged safe and to deny when judged high-risk. A call the server cannot reach a judgement on evaluates to ask, or for some causes to deny, for example when the organization is out of credits or has reached a spend limit.

          - `url_sources: BetaManagedAgentsWebFetchURLSources or null`

            Which sources contribute URLs the tool may fetch, always in the object form. Null when not set, which allows every source.

            - `client_tool_results: BetaManagedAgentsWebFetchURLSourceToolFilter or null`

              Which custom tools' results contribute URLs that may be fetched. Null when not set, which allows every custom tool's results.

              - `BetaManagedAgentsWebFetchURLSourceAll object`

                Every URL from this source may be fetched. This is the default.

                - `type: "all"`

              - `BetaManagedAgentsWebFetchURLSourceNone object`

                This source contributes no URLs that may be fetched.

                - `type: "none"`

              - `BetaManagedAgentsWebFetchURLSourceOnly object`

                Only the named tools' results contribute URLs that may be fetched.

                - `type: "only"`

                - `tools: array of BetaManagedAgentsWebFetchURLSourceToolReference`

                  The tools whose results contribute. Between 1 and 128 entries, each with a different name. An empty list is rejected; use "none" to allow no tool's results.

                  - `type: "tool_reference"`

                    Must be "tool_reference".

                  - `name: string`

                    Name of the tool. Compared exactly, so upper and lower case letters are different.

                    minLength: 1, maxLength: 128

              - `BetaManagedAgentsWebFetchURLSourceExcept object`

                Every tool's results contribute URLs that may be fetched, except the named tools' results.

                - `type: "except"`

                - `tools: array of BetaManagedAgentsWebFetchURLSourceToolReference`

                  The tools whose results do not contribute. Between 1 and 128 entries, each with a different name. An empty list is rejected; use "all" to leave out no tool's results.

                  - `type: "tool_reference"`

                    Must be "tool_reference".

                  - `name: string`

                    Name of the tool. Compared exactly, so upper and lower case letters are different.

                    minLength: 1, maxLength: 128

            - `server_tool_results: BetaManagedAgentsWebFetchURLSourceToolFilter or null`

              Which of the web_search and web_fetch tools' results contribute URLs that may be fetched. Null when not set, which allows both.

            - `user_input: BetaManagedAgentsWebFetchURLSourceUserInput or null`

              Whether URLs in the text of user messages may be fetched. Null when not set, which allows them.

              - `BetaManagedAgentsWebFetchURLSourceAll object`

                Every URL from this source may be fetched. This is the default.

              - `BetaManagedAgentsWebFetchURLSourceNone object`

                This source contributes no URLs that may be fetched.

          - `allowed_domains: optional array of string`

          - `blocked_domains: optional array of string`

          - `max_content_tokens: optional number or null`

            format: int32

        - `BetaManagedAgentsWebSearchToolConfig object`

          Configuration for the web_search tool.

          - `type: "web_search"`

          - `enabled: boolean`

          - `name: "web_search"`

          - `permission_policy: BetaManagedAgentsAlwaysAllowPolicy or BetaManagedAgentsAlwaysAskPolicy or BetaManagedAgentsAutoPolicy`

            Permission policy for tool execution.

            - `BetaManagedAgentsAlwaysAllowPolicy object`

              Tool calls are automatically approved without user confirmation.

            - `BetaManagedAgentsAlwaysAskPolicy object`

              Tool calls require user confirmation before execution.

            - `BetaManagedAgentsAutoPolicy object`

              The server decides each tool call individually: it judges, from the tool, its input, and the session content so far, whether the call is safe to execute or high-risk, and evaluates it to allow when judged safe and to deny when judged high-risk. A call the server cannot reach a judgement on evaluates to ask, or for some causes to deny, for example when the organization is out of credits or has reached a spend limit.

          - `allowed_domains: optional array of string`

          - `blocked_domains: optional array of string`

          - `user_location: optional BetaManagedAgentsUserLocation or null`

            Approximate user location for search result localization.

            - `type: "approximate"`

              Location precision. Only "approximate" is supported.

            - `city: optional string or null`

              City name.

              minLength: 1, maxLength: 255

            - `country: optional string or null`

              Two-letter ISO 3166-1 country code, uppercase.

              pattern: ^[A-Z]{2}$

            - `region: optional string or null`

              Region or state name.

              minLength: 1, maxLength: 255

            - `timezone: optional string or null`

              IANA timezone identifier, e.g. "America/Los_Angeles".

              minLength: 1, maxLength: 255

      - `default_config: BetaManagedAgentsAgentToolsetDefaultConfig`

        Resolved default configuration for agent tools.

        - `enabled: boolean`

        - `permission_policy: BetaManagedAgentsAlwaysAllowPolicy or BetaManagedAgentsAlwaysAskPolicy or BetaManagedAgentsAutoPolicy`

          Permission policy for tool execution.

          - `BetaManagedAgentsAlwaysAllowPolicy object`

            Tool calls are automatically approved without user confirmation.

          - `BetaManagedAgentsAlwaysAskPolicy object`

            Tool calls require user confirmation before execution.

          - `BetaManagedAgentsAutoPolicy object`

            The server decides each tool call individually: it judges, from the tool, its input, and the session content so far, whether the call is safe to execute or high-risk, and evaluates it to allow when judged safe and to deny when judged high-risk. A call the server cannot reach a judgement on evaluates to ask, or for some causes to deny, for example when the organization is out of credits or has reached a spend limit.

    - `BetaManagedAgentsMCPToolset object`

      - `type: "mcp_toolset"`

      - `configs: array of BetaManagedAgentsMCPToolConfig`

        - `enabled: boolean`

        - `name: string`

        - `permission_policy: BetaManagedAgentsAlwaysAllowPolicy or BetaManagedAgentsAlwaysAskPolicy or BetaManagedAgentsAutoPolicy`

          Permission policy for tool execution.

          - `BetaManagedAgentsAlwaysAllowPolicy object`

            Tool calls are automatically approved without user confirmation.

          - `BetaManagedAgentsAlwaysAskPolicy object`

            Tool calls require user confirmation before execution.

          - `BetaManagedAgentsAutoPolicy object`

            The server decides each tool call individually: it judges, from the tool, its input, and the session content so far, whether the call is safe to execute or high-risk, and evaluates it to allow when judged safe and to deny when judged high-risk. A call the server cannot reach a judgement on evaluates to ask, or for some causes to deny, for example when the organization is out of credits or has reached a spend limit.

      - `default_config: BetaManagedAgentsMCPToolsetDefaultConfig`

        Resolved default configuration for all tools from an MCP server.

        - `enabled: boolean`

        - `permission_policy: BetaManagedAgentsAlwaysAllowPolicy or BetaManagedAgentsAlwaysAskPolicy or BetaManagedAgentsAutoPolicy`

          Permission policy for tool execution.

          - `BetaManagedAgentsAlwaysAllowPolicy object`

            Tool calls are automatically approved without user confirmation.

          - `BetaManagedAgentsAlwaysAskPolicy object`

            Tool calls require user confirmation before execution.

          - `BetaManagedAgentsAutoPolicy object`

            The server decides each tool call individually: it judges, from the tool, its input, and the session content so far, whether the call is safe to execute or high-risk, and evaluates it to allow when judged safe and to deny when judged high-risk. A call the server cannot reach a judgement on evaluates to ask, or for some causes to deny, for example when the organization is out of credits or has reached a spend limit.

      - `mcp_server_name: string`

    - `BetaManagedAgentsCustomTool object`

      A custom tool as returned in API responses.

      - `type: "custom"`

      - `description: string`

      - `input_schema: BetaManagedAgentsCustomToolInputSchema`

        JSON Schema for custom tool input parameters.

        - `type: "object"`

        - `properties: optional map[unknown] or null`

        - `required: optional array of string or null`

      - `name: string`

      - `permission_policy: optional BetaManagedAgentsAlwaysAllowPolicy or BetaManagedAgentsAlwaysAskPolicy or BetaManagedAgentsAutoPolicy`

        Permission policy for this tool. Can be absent when none was set, which means always_allow.

        - `BetaManagedAgentsAlwaysAllowPolicy object`

          Tool calls are automatically approved without user confirmation.

        - `BetaManagedAgentsAlwaysAskPolicy object`

          Tool calls require user confirmation before execution.

        - `BetaManagedAgentsAutoPolicy object`

          The server decides each tool call individually: it judges, from the tool, its input, and the session content so far, whether the call is safe to execute or high-risk, and evaluates it to allow when judged safe and to deny when judged high-risk. A call the server cannot reach a judgement on evaluates to ask, or for some causes to deny, for example when the organization is out of credits or has reached a spend limit.

    - `BetaManagedAgentsMemoryToolset20261030 object`

      The memory toolset of an agent, with every default filled in.

      - `type: "memory_toolset_20261030"`

      - `configs: array of BetaManagedAgentsMemoryToolConfig`

        The entries the request sent, in its order. Empty if it sent none.

        - `type: BetaManagedAgentsMemoryToolName`

          The same value as `name`.

          - `"memory_list"`

          - `"memory_read"`

          - `"memory_search"`

          - `"memory_write"`

          - `"memory_str_replace"`

          - `"memory_append"`

          - `"memory_delete"`

        - `enabled: boolean`

        - `name: BetaManagedAgentsMemoryToolName`

          Memory tool identifier. `memory_list`, `memory_read` and `memory_search` read. `memory_write`, `memory_str_replace`, `memory_append` and `memory_delete` write.

        - `permission_policy: BetaManagedAgentsAlwaysAllowPolicy or BetaManagedAgentsAlwaysAskPolicy or BetaManagedAgentsAutoPolicy`

          Permission policy for tool execution.

          - `BetaManagedAgentsAlwaysAllowPolicy object`

            Tool calls are automatically approved without user confirmation.

          - `BetaManagedAgentsAlwaysAskPolicy object`

            Tool calls require user confirmation before execution.

          - `BetaManagedAgentsAutoPolicy object`

            The server decides each tool call individually: it judges, from the tool, its input, and the session content so far, whether the call is safe to execute or high-risk, and evaluates it to allow when judged safe and to deny when judged high-risk. A call the server cannot reach a judgement on evaluates to ask, or for some causes to deny, for example when the organization is out of credits or has reached a spend limit.

      - `default_config: BetaManagedAgentsAgentToolsetDefaultConfig`

        Resolved default configuration for agent tools.

  - `version: number`

    Version of the agent the snapshot was taken from.

    format: int32

### Beta Managed Agents Bedrock Session Updated Event

- `BetaManagedAgentsBedrockSessionUpdatedEvent object`

  Emitted when a session update changed at least one field. The new configuration applies from the next turn.

  - `type: "session.updated"`

  - `id: string`

    Unique identifier for this event.

    pattern: ^sevt_(local_)?01[1-9A-HJ-NP-Za-km-z]{22}$

  - `processed_at: string`

    Timestamp when the update was applied.

    format: date-time

  - `sent_by: BetaManagedAgentsCallerIdentity or null`

    The caller that made the update. Null when none was recorded.

    - `BetaManagedAgentsPersonActor object`

      A person who signed in through an identity provider.

      - `type: "person_actor"`

      - `issuer: string`

        The person's identity provider.

        maxLength: 512

      - `subject: string`

        The person's subject at that identity provider.

        maxLength: 1024

    - `BetaManagedAgentsRoleActor object`

      An IAM role.

      - `type: "role_actor"`

      - `arn: string`

        The IAM role's ARN.

        maxLength: 768

      - `role_id: string`

        The IAM role's unique ID.

        maxLength: 128

    - `BetaManagedAgentsIAMUserActor object`

      An IAM user.

      - `type: "iam_user_actor"`

      - `arn: string`

        The IAM user's ARN at the time of the request. Renaming the user changes its ARN and not its ID.

        maxLength: 768

      - `iam_user_id: string`

        The IAM user's unique ID.

        maxLength: 128

    - `BetaManagedAgentsRootUserActor object`

      The root user of an AWS account.

      - `type: "root_user_actor"`

      - `arn: string`

        The root user's ARN.

        maxLength: 768

  - `agent: optional BetaManagedAgentsBedrockSessionAgent`

    The session's effective agent configuration after the update. Present only when the update changed `agent` (tools or mcp_servers); when present it is the full materialised snapshot, not a diff.

    - `type: "agent"`

    - `id: string`

      Unique identifier of the agent.

    - `description: string or null`

      Description of what the agent does. Null if unset.

    - `mcp_servers: array of BetaManagedAgentsGatewayMCPServer`

      MCP servers the agent connects to.

      - `BetaManagedAgentsAWSAgentCoreGatewayMCPServer object`

        MCP server connection through an Amazon Bedrock AgentCore gateway as returned in API responses.

        - `type: "aws_agentcore_gateway"`

        - `gateway_arn: string`

          ARN of the gateway.

        - `name: string`

          Unique name of this server, referenced by mcp_toolset configurations.

    - `model: BetaManagedAgentsModelConfig`

      Model the agent uses.

      - `id: BetaManagedAgentsModel`

        The model that will power your agent.

        See [models](https://docs.anthropic.com/en/docs/models-overview) for additional details and options.

        - `"claude-opus-5-6"`

          Powerful intelligence for coding, knowledge work, and long-running agents

        - `"claude-sonnet-5-6"`

          Efficient model for coding and agents

        - `"claude-fable-5-2"`

          Built for the most ambitious work in coding, enterprise workflows, and the sciences

        - `"claude-haiku-5-5"`

          Fastest model for high-volume, real-time tasks

        - `"claude-sonnet-5-5"`

          Efficient model for coding and agents

        - `"claude-opus-5-5"`

          Powerful intelligence for coding, knowledge work, and long-running agents

        - `"claude-fable-5-1"`

          Frontier intelligence for ambitious tasks across coding, scientific discovery, and enterprise workflows

        - `"claude-sonnet-5"`

          Efficient model for coding and agents

        - `"claude-fable-5"`

          Next generation of intelligence for the hardest knowledge work and coding problems

        - `"claude-opus-5"`

          Powerful intelligence for long-running agents and coding

        - `"claude-opus-4-8"`

          Powerful intelligence for long-running agents and coding

        - `"claude-opus-4-7"`

          Powerful intelligence for long-running agents and coding

        - `"claude-opus-4-6"`

          Powerful intelligence for long-running agents and coding

        - `"claude-sonnet-4-6"`

          Best combination of speed and intelligence

        - `"claude-haiku-4-5"`

        - `"claude-haiku-4-5-20251001"`

        - `"claude-opus-4-5"`

          **Deprecated**: Will reach end-of-life on January 22, 2027. Please migrate to claude-opus-5-5. Visit https://docs.anthropic.com/en/docs/resources/model-deprecations for more information.

          Powerful intelligence for long-running agents and coding

        - `"claude-opus-4-5-20251101"`

          **Deprecated**: Will reach end-of-life on January 22, 2027. Please migrate to claude-opus-5-5. Visit https://docs.anthropic.com/en/docs/resources/model-deprecations for more information.

          Powerful intelligence for long-running agents and coding

        - `string`

      - `effort: optional BetaManagedAgentsEffortLow or BetaManagedAgentsEffortMedium or BetaManagedAgentsEffortHigh or 2 more`

        How hard Claude works on each inference call. One of `low`, `medium`, `high`, `xhigh`, `max`. Always present; resolved to the per-model default at save time when not supplied.

        - `BetaManagedAgentsEffortLow object`

          Low effort. Favors latency over reasoning depth.

          - `type: "low"`

        - `BetaManagedAgentsEffortMedium object`

          Medium effort. Balances latency and reasoning depth.

          - `type: "medium"`

        - `BetaManagedAgentsEffortHigh object`

          High effort. Favors reasoning depth.

          - `type: "high"`

        - `BetaManagedAgentsEffortXHigh object`

          Extra-high effort. Not all models accept this level.

          - `type: "xhigh"`

        - `BetaManagedAgentsEffortMax object`

          Maximum effort. Favors reasoning depth over latency.

          - `type: "max"`

      - `inference_geo: optional string`

        Geographic region for model inference. When unset, requests fall through to the workspace's default_inference_geo.

      - `speed: optional "standard" or "fast"`

        Inference speed mode. `fast` provides significantly faster output token generation at premium pricing. Defaults to `standard`. Not all models support `fast`; invalid combinations are rejected at create time.

        - `"standard"`

        - `"fast"`

    - `multiagent: BetaManagedAgentsBedrockSessionMultiagent or null`

      Resolved multiagent orchestration configuration. Null when the agent is single-threaded.

      - `BetaManagedAgentsBedrockSessionMultiagentCoordinator object`

        Resolved coordinator topology with full agent definitions for each roster member.

        - `type: "coordinator"`

        - `agents: array of BetaManagedAgentsBedrockSessionRosterEntry`

          Full `agent` definitions the coordinator may spawn as session threads.

          - `BetaManagedAgentsBedrockSessionThreadAgent object`

            Resolved `agent` definition for a single `session_thread` on Amazon Bedrock. Snapshot of the agent at thread creation time. The multiagent roster is not repeated here; read it from the session's `agent`.

            - `type: "agent"`

            - `id: string`

              Unique identifier of the agent.

            - `description: string or null`

              Description of what the agent does. Null if unset.

            - `mcp_servers: array of BetaManagedAgentsGatewayMCPServer`

              MCP servers the agent connects to.

              - `BetaManagedAgentsAWSAgentCoreGatewayMCPServer object`

                MCP server connection through an Amazon Bedrock AgentCore gateway as returned in API responses.

            - `model: BetaManagedAgentsModelConfig`

              Model the agent uses.

            - `name: string`

              Human-readable name of the agent.

            - `skills: array of BetaManagedAgentsSandboxSkill`

              Folders of skills available to the agent, with `{session_id}` filled in.

              - `BetaManagedAgentsSandboxPathSkill object`

                A folder in the session's sandbox that contains skills, as returned in API responses.

                - `type: "sandbox_path"`

                - `path: string`

                  Absolute path of the folder.

              - `BetaManagedAgentsS3MountSkill object`

                An S3 folder that contains skills, as returned in API responses.

                - `type: "s3_mount"`

                - `mount_path: string`

                  Where the folder is mounted in the sandbox.

                - `region: string`

                  AWS Region of the bucket.

                - `s3_uri: string`

                  The S3 folder, with exactly one trailing `/`. `{session_id}` is returned as written.

            - `system: string or null`

              System prompt. Null if unset.

            - `tools: array of BetaManagedAgentsBedrockAgentTool`

              Tool configurations available to the agent.

              - `BetaManagedAgentsAgentToolset20260401 object`

                - `type: "agent_toolset_20260401"`

                - `configs: array of BetaManagedAgentsAgentToolConfig`

                  - `BetaManagedAgentsBashToolConfig object`

                    Configuration for the bash tool.

                    - `type: "bash"`

                    - `enabled: boolean`

                    - `name: "bash"`

                    - `permission_policy: BetaManagedAgentsAlwaysAllowPolicy or BetaManagedAgentsAlwaysAskPolicy or BetaManagedAgentsAutoPolicy`

                      Permission policy for tool execution.

                      - `BetaManagedAgentsAlwaysAllowPolicy object`

                        Tool calls are automatically approved without user confirmation.

                        - `type: "always_allow"`

                      - `BetaManagedAgentsAlwaysAskPolicy object`

                        Tool calls require user confirmation before execution.

                        - `type: "always_ask"`

                      - `BetaManagedAgentsAutoPolicy object`

                        The server decides each tool call individually: it judges, from the tool, its input, and the session content so far, whether the call is safe to execute or high-risk, and evaluates it to allow when judged safe and to deny when judged high-risk. A call the server cannot reach a judgement on evaluates to ask, or for some causes to deny, for example when the organization is out of credits or has reached a spend limit.

                        - `type: "auto"`

                  - `BetaManagedAgentsEditToolConfig object`

                    Configuration for the edit tool.

                    - `type: "edit"`

                    - `enabled: boolean`

                    - `name: "edit"`

                    - `permission_policy: BetaManagedAgentsAlwaysAllowPolicy or BetaManagedAgentsAlwaysAskPolicy or BetaManagedAgentsAutoPolicy`

                      Permission policy for tool execution.

                      - `BetaManagedAgentsAlwaysAllowPolicy object`

                        Tool calls are automatically approved without user confirmation.

                      - `BetaManagedAgentsAlwaysAskPolicy object`

                        Tool calls require user confirmation before execution.

                      - `BetaManagedAgentsAutoPolicy object`

                        The server decides each tool call individually: it judges, from the tool, its input, and the session content so far, whether the call is safe to execute or high-risk, and evaluates it to allow when judged safe and to deny when judged high-risk. A call the server cannot reach a judgement on evaluates to ask, or for some causes to deny, for example when the organization is out of credits or has reached a spend limit.

                  - `BetaManagedAgentsReadToolConfig object`

                    Configuration for the read tool.

                    - `type: "read"`

                    - `enabled: boolean`

                    - `name: "read"`

                    - `permission_policy: BetaManagedAgentsAlwaysAllowPolicy or BetaManagedAgentsAlwaysAskPolicy or BetaManagedAgentsAutoPolicy`

                      Permission policy for tool execution.

                      - `BetaManagedAgentsAlwaysAllowPolicy object`

                        Tool calls are automatically approved without user confirmation.

                      - `BetaManagedAgentsAlwaysAskPolicy object`

                        Tool calls require user confirmation before execution.

                      - `BetaManagedAgentsAutoPolicy object`

                        The server decides each tool call individually: it judges, from the tool, its input, and the session content so far, whether the call is safe to execute or high-risk, and evaluates it to allow when judged safe and to deny when judged high-risk. A call the server cannot reach a judgement on evaluates to ask, or for some causes to deny, for example when the organization is out of credits or has reached a spend limit.

                  - `BetaManagedAgentsWriteToolConfig object`

                    Configuration for the write tool.

                    - `type: "write"`

                    - `enabled: boolean`

                    - `name: "write"`

                    - `permission_policy: BetaManagedAgentsAlwaysAllowPolicy or BetaManagedAgentsAlwaysAskPolicy or BetaManagedAgentsAutoPolicy`

                      Permission policy for tool execution.

                      - `BetaManagedAgentsAlwaysAllowPolicy object`

                        Tool calls are automatically approved without user confirmation.

                      - `BetaManagedAgentsAlwaysAskPolicy object`

                        Tool calls require user confirmation before execution.

                      - `BetaManagedAgentsAutoPolicy object`

                        The server decides each tool call individually: it judges, from the tool, its input, and the session content so far, whether the call is safe to execute or high-risk, and evaluates it to allow when judged safe and to deny when judged high-risk. A call the server cannot reach a judgement on evaluates to ask, or for some causes to deny, for example when the organization is out of credits or has reached a spend limit.

                  - `BetaManagedAgentsGlobToolConfig object`

                    Configuration for the glob tool.

                    - `type: "glob"`

                    - `enabled: boolean`

                    - `name: "glob"`

                    - `permission_policy: BetaManagedAgentsAlwaysAllowPolicy or BetaManagedAgentsAlwaysAskPolicy or BetaManagedAgentsAutoPolicy`

                      Permission policy for tool execution.

                      - `BetaManagedAgentsAlwaysAllowPolicy object`

                        Tool calls are automatically approved without user confirmation.

                      - `BetaManagedAgentsAlwaysAskPolicy object`

                        Tool calls require user confirmation before execution.

                      - `BetaManagedAgentsAutoPolicy object`

                        The server decides each tool call individually: it judges, from the tool, its input, and the session content so far, whether the call is safe to execute or high-risk, and evaluates it to allow when judged safe and to deny when judged high-risk. A call the server cannot reach a judgement on evaluates to ask, or for some causes to deny, for example when the organization is out of credits or has reached a spend limit.

                  - `BetaManagedAgentsGrepToolConfig object`

                    Configuration for the grep tool.

                    - `type: "grep"`

                    - `enabled: boolean`

                    - `name: "grep"`

                    - `permission_policy: BetaManagedAgentsAlwaysAllowPolicy or BetaManagedAgentsAlwaysAskPolicy or BetaManagedAgentsAutoPolicy`

                      Permission policy for tool execution.

                      - `BetaManagedAgentsAlwaysAllowPolicy object`

                        Tool calls are automatically approved without user confirmation.

                      - `BetaManagedAgentsAlwaysAskPolicy object`

                        Tool calls require user confirmation before execution.

                      - `BetaManagedAgentsAutoPolicy object`

                        The server decides each tool call individually: it judges, from the tool, its input, and the session content so far, whether the call is safe to execute or high-risk, and evaluates it to allow when judged safe and to deny when judged high-risk. A call the server cannot reach a judgement on evaluates to ask, or for some causes to deny, for example when the organization is out of credits or has reached a spend limit.

                  - `BetaManagedAgentsWebFetchToolConfig object`

                    Configuration for the web_fetch tool.

                    - `type: "web_fetch"`

                    - `enabled: boolean`

                    - `name: "web_fetch"`

                    - `permission_policy: BetaManagedAgentsAlwaysAllowPolicy or BetaManagedAgentsAlwaysAskPolicy or BetaManagedAgentsAutoPolicy`

                      Permission policy for tool execution.

                      - `BetaManagedAgentsAlwaysAllowPolicy object`

                        Tool calls are automatically approved without user confirmation.

                      - `BetaManagedAgentsAlwaysAskPolicy object`

                        Tool calls require user confirmation before execution.

                      - `BetaManagedAgentsAutoPolicy object`

                        The server decides each tool call individually: it judges, from the tool, its input, and the session content so far, whether the call is safe to execute or high-risk, and evaluates it to allow when judged safe and to deny when judged high-risk. A call the server cannot reach a judgement on evaluates to ask, or for some causes to deny, for example when the organization is out of credits or has reached a spend limit.

                    - `url_sources: BetaManagedAgentsWebFetchURLSources or null`

                      Which sources contribute URLs the tool may fetch, always in the object form. Null when not set, which allows every source.

                      - `client_tool_results: BetaManagedAgentsWebFetchURLSourceToolFilter or null`

                        Which custom tools' results contribute URLs that may be fetched. Null when not set, which allows every custom tool's results.

                        - `BetaManagedAgentsWebFetchURLSourceAll object`

                          Every URL from this source may be fetched. This is the default.

                          - `type: "all"`

                        - `BetaManagedAgentsWebFetchURLSourceNone object`

                          This source contributes no URLs that may be fetched.

                          - `type: "none"`

                        - `BetaManagedAgentsWebFetchURLSourceOnly object`

                          Only the named tools' results contribute URLs that may be fetched.

                          - `type: "only"`

                          - `tools: array of BetaManagedAgentsWebFetchURLSourceToolReference`

                            The tools whose results contribute. Between 1 and 128 entries, each with a different name. An empty list is rejected; use "none" to allow no tool's results.

                            - `type: "tool_reference"`

                              Must be "tool_reference".

                            - `name: string`

                              Name of the tool. Compared exactly, so upper and lower case letters are different.

                              minLength: 1, maxLength: 128

                        - `BetaManagedAgentsWebFetchURLSourceExcept object`

                          Every tool's results contribute URLs that may be fetched, except the named tools' results.

                          - `type: "except"`

                          - `tools: array of BetaManagedAgentsWebFetchURLSourceToolReference`

                            The tools whose results do not contribute. Between 1 and 128 entries, each with a different name. An empty list is rejected; use "all" to leave out no tool's results.

                            - `type: "tool_reference"`

                              Must be "tool_reference".

                            - `name: string`

                              Name of the tool. Compared exactly, so upper and lower case letters are different.

                              minLength: 1, maxLength: 128

                      - `server_tool_results: BetaManagedAgentsWebFetchURLSourceToolFilter or null`

                        Which of the web_search and web_fetch tools' results contribute URLs that may be fetched. Null when not set, which allows both.

                      - `user_input: BetaManagedAgentsWebFetchURLSourceUserInput or null`

                        Whether URLs in the text of user messages may be fetched. Null when not set, which allows them.

                        - `BetaManagedAgentsWebFetchURLSourceAll object`

                          Every URL from this source may be fetched. This is the default.

                        - `BetaManagedAgentsWebFetchURLSourceNone object`

                          This source contributes no URLs that may be fetched.

                    - `allowed_domains: optional array of string`

                    - `blocked_domains: optional array of string`

                    - `max_content_tokens: optional number or null`

                      format: int32

                  - `BetaManagedAgentsWebSearchToolConfig object`

                    Configuration for the web_search tool.

                    - `type: "web_search"`

                    - `enabled: boolean`

                    - `name: "web_search"`

                    - `permission_policy: BetaManagedAgentsAlwaysAllowPolicy or BetaManagedAgentsAlwaysAskPolicy or BetaManagedAgentsAutoPolicy`

                      Permission policy for tool execution.

                      - `BetaManagedAgentsAlwaysAllowPolicy object`

                        Tool calls are automatically approved without user confirmation.

                      - `BetaManagedAgentsAlwaysAskPolicy object`

                        Tool calls require user confirmation before execution.

                      - `BetaManagedAgentsAutoPolicy object`

                        The server decides each tool call individually: it judges, from the tool, its input, and the session content so far, whether the call is safe to execute or high-risk, and evaluates it to allow when judged safe and to deny when judged high-risk. A call the server cannot reach a judgement on evaluates to ask, or for some causes to deny, for example when the organization is out of credits or has reached a spend limit.

                    - `allowed_domains: optional array of string`

                    - `blocked_domains: optional array of string`

                    - `user_location: optional BetaManagedAgentsUserLocation or null`

                      Approximate user location for search result localization.

                      - `type: "approximate"`

                        Location precision. Only "approximate" is supported.

                      - `city: optional string or null`

                        City name.

                        minLength: 1, maxLength: 255

                      - `country: optional string or null`

                        Two-letter ISO 3166-1 country code, uppercase.

                        pattern: ^[A-Z]{2}$

                      - `region: optional string or null`

                        Region or state name.

                        minLength: 1, maxLength: 255

                      - `timezone: optional string or null`

                        IANA timezone identifier, e.g. "America/Los_Angeles".

                        minLength: 1, maxLength: 255

                - `default_config: BetaManagedAgentsAgentToolsetDefaultConfig`

                  Resolved default configuration for agent tools.

                  - `enabled: boolean`

                  - `permission_policy: BetaManagedAgentsAlwaysAllowPolicy or BetaManagedAgentsAlwaysAskPolicy or BetaManagedAgentsAutoPolicy`

                    Permission policy for tool execution.

                    - `BetaManagedAgentsAlwaysAllowPolicy object`

                      Tool calls are automatically approved without user confirmation.

                    - `BetaManagedAgentsAlwaysAskPolicy object`

                      Tool calls require user confirmation before execution.

                    - `BetaManagedAgentsAutoPolicy object`

                      The server decides each tool call individually: it judges, from the tool, its input, and the session content so far, whether the call is safe to execute or high-risk, and evaluates it to allow when judged safe and to deny when judged high-risk. A call the server cannot reach a judgement on evaluates to ask, or for some causes to deny, for example when the organization is out of credits or has reached a spend limit.

              - `BetaManagedAgentsMCPToolset object`

                - `type: "mcp_toolset"`

                - `configs: array of BetaManagedAgentsMCPToolConfig`

                  - `enabled: boolean`

                  - `name: string`

                  - `permission_policy: BetaManagedAgentsAlwaysAllowPolicy or BetaManagedAgentsAlwaysAskPolicy or BetaManagedAgentsAutoPolicy`

                    Permission policy for tool execution.

                    - `BetaManagedAgentsAlwaysAllowPolicy object`

                      Tool calls are automatically approved without user confirmation.

                    - `BetaManagedAgentsAlwaysAskPolicy object`

                      Tool calls require user confirmation before execution.

                    - `BetaManagedAgentsAutoPolicy object`

                      The server decides each tool call individually: it judges, from the tool, its input, and the session content so far, whether the call is safe to execute or high-risk, and evaluates it to allow when judged safe and to deny when judged high-risk. A call the server cannot reach a judgement on evaluates to ask, or for some causes to deny, for example when the organization is out of credits or has reached a spend limit.

                - `default_config: BetaManagedAgentsMCPToolsetDefaultConfig`

                  Resolved default configuration for all tools from an MCP server.

                  - `enabled: boolean`

                  - `permission_policy: BetaManagedAgentsAlwaysAllowPolicy or BetaManagedAgentsAlwaysAskPolicy or BetaManagedAgentsAutoPolicy`

                    Permission policy for tool execution.

                    - `BetaManagedAgentsAlwaysAllowPolicy object`

                      Tool calls are automatically approved without user confirmation.

                    - `BetaManagedAgentsAlwaysAskPolicy object`

                      Tool calls require user confirmation before execution.

                    - `BetaManagedAgentsAutoPolicy object`

                      The server decides each tool call individually: it judges, from the tool, its input, and the session content so far, whether the call is safe to execute or high-risk, and evaluates it to allow when judged safe and to deny when judged high-risk. A call the server cannot reach a judgement on evaluates to ask, or for some causes to deny, for example when the organization is out of credits or has reached a spend limit.

                - `mcp_server_name: string`

              - `BetaManagedAgentsCustomTool object`

                A custom tool as returned in API responses.

                - `type: "custom"`

                - `description: string`

                - `input_schema: BetaManagedAgentsCustomToolInputSchema`

                  JSON Schema for custom tool input parameters.

                  - `type: "object"`

                  - `properties: optional map[unknown] or null`

                  - `required: optional array of string or null`

                - `name: string`

                - `permission_policy: optional BetaManagedAgentsAlwaysAllowPolicy or BetaManagedAgentsAlwaysAskPolicy or BetaManagedAgentsAutoPolicy`

                  Permission policy for this tool. Can be absent when none was set, which means always_allow.

                  - `BetaManagedAgentsAlwaysAllowPolicy object`

                    Tool calls are automatically approved without user confirmation.

                  - `BetaManagedAgentsAlwaysAskPolicy object`

                    Tool calls require user confirmation before execution.

                  - `BetaManagedAgentsAutoPolicy object`

                    The server decides each tool call individually: it judges, from the tool, its input, and the session content so far, whether the call is safe to execute or high-risk, and evaluates it to allow when judged safe and to deny when judged high-risk. A call the server cannot reach a judgement on evaluates to ask, or for some causes to deny, for example when the organization is out of credits or has reached a spend limit.

              - `BetaManagedAgentsMemoryToolset20261030 object`

                The memory toolset of an agent, with every default filled in.

                - `type: "memory_toolset_20261030"`

                - `configs: array of BetaManagedAgentsMemoryToolConfig`

                  The entries the request sent, in its order. Empty if it sent none.

                  - `type: BetaManagedAgentsMemoryToolName`

                    The same value as `name`.

                    - `"memory_list"`

                    - `"memory_read"`

                    - `"memory_search"`

                    - `"memory_write"`

                    - `"memory_str_replace"`

                    - `"memory_append"`

                    - `"memory_delete"`

                  - `enabled: boolean`

                  - `name: BetaManagedAgentsMemoryToolName`

                    Memory tool identifier. `memory_list`, `memory_read` and `memory_search` read. `memory_write`, `memory_str_replace`, `memory_append` and `memory_delete` write.

                  - `permission_policy: BetaManagedAgentsAlwaysAllowPolicy or BetaManagedAgentsAlwaysAskPolicy or BetaManagedAgentsAutoPolicy`

                    Permission policy for tool execution.

                    - `BetaManagedAgentsAlwaysAllowPolicy object`

                      Tool calls are automatically approved without user confirmation.

                    - `BetaManagedAgentsAlwaysAskPolicy object`

                      Tool calls require user confirmation before execution.

                    - `BetaManagedAgentsAutoPolicy object`

                      The server decides each tool call individually: it judges, from the tool, its input, and the session content so far, whether the call is safe to execute or high-risk, and evaluates it to allow when judged safe and to deny when judged high-risk. A call the server cannot reach a judgement on evaluates to ask, or for some causes to deny, for example when the organization is out of credits or has reached a spend limit.

                - `default_config: BetaManagedAgentsAgentToolsetDefaultConfig`

                  Resolved default configuration for agent tools.

            - `version: number`

              Version of the agent the snapshot was taken from.

              format: int32

    - `name: string`

      Human-readable name of the agent.

    - `skills: array of BetaManagedAgentsSandboxSkill`

      Folders of skills available to the agent, with `{session_id}` filled in.

      - `BetaManagedAgentsSandboxPathSkill object`

        A folder in the session's sandbox that contains skills, as returned in API responses.

      - `BetaManagedAgentsS3MountSkill object`

        An S3 folder that contains skills, as returned in API responses.

    - `system: string or null`

      System prompt. Null if unset.

    - `tools: array of BetaManagedAgentsBedrockAgentTool`

      Tool configurations available to the agent.

      - `BetaManagedAgentsAgentToolset20260401 object`

      - `BetaManagedAgentsMCPToolset object`

      - `BetaManagedAgentsCustomTool object`

        A custom tool as returned in API responses.

      - `BetaManagedAgentsMemoryToolset20261030 object`

        The memory toolset of an agent, with every default filled in.

    - `version: number`

      Version of the agent the session was created from.

      format: int32

  - `budget: optional BetaManagedAgentsBudgetLimit or null`

    The session's budget after the update: the new budget when set or replaced, or null when the update removed it. Present only when the update changed the budget.

    - `type: "limit"`

    - `max_list_cost: BetaMonetaryAmount`

      Maximum list cost the session may accrue. List price is used regardless of any negotiated discount, so the cap fires at or before the actual charge.

      - `amount: string`

        Amount in minor units of the currency, as an integer decimal string with no leading zeros: "2500" is $25.00 and "50" is fifty cents. A string rather than a number so no float rounding is ever applied.

        maxLength: 19, pattern: ^(0|[1-9]\d*)$

      - `currency: BetaCurrency`

        Uppercase ISO-4217 currency code. `USD` is the only currency currently supported; the accepted set is closed and grows only when a new currency is priced.

  - `metadata: optional map[string]`

    The session's full metadata after the update, when this field has entries. If the field is absent or `{}`, the metadata did not change or was cleared. To get the metadata, read the session.

  - `title: optional string`

    The session's new title. Present only when the update changed it.

### Beta Managed Agents Bedrock System Message Event

- `BetaManagedAgentsBedrockSystemMessageEvent object`

  A mid-conversation system message event. Carries system-role content that is appended to the session as a `role: "system"` turn.

  - `type: "system.message"`

  - `id: string`

    Unique identifier for this event.

    pattern: ^sevt_(local_)?01[1-9A-HJ-NP-Za-km-z]{22}$

  - `content: array of BetaManagedAgentsSystemContentBlock`

    System content blocks. Text-only.

    - `type: "text"`

    - `text: string`

      The text content.

      minLength: 1

  - `sent_by: BetaManagedAgentsCallerIdentity or null`

    The caller that sent this event. Null when no sender was recorded.

    - `BetaManagedAgentsPersonActor object`

      A person who signed in through an identity provider.

      - `type: "person_actor"`

      - `issuer: string`

        The person's identity provider.

        maxLength: 512

      - `subject: string`

        The person's subject at that identity provider.

        maxLength: 1024

    - `BetaManagedAgentsRoleActor object`

      An IAM role.

      - `type: "role_actor"`

      - `arn: string`

        The IAM role's ARN.

        maxLength: 768

      - `role_id: string`

        The IAM role's unique ID.

        maxLength: 128

    - `BetaManagedAgentsIAMUserActor object`

      An IAM user.

      - `type: "iam_user_actor"`

      - `arn: string`

        The IAM user's ARN at the time of the request. Renaming the user changes its ARN and not its ID.

        maxLength: 768

      - `iam_user_id: string`

        The IAM user's unique ID.

        maxLength: 128

    - `BetaManagedAgentsRootUserActor object`

      The root user of an AWS account.

      - `type: "root_user_actor"`

      - `arn: string`

        The root user's ARN.

        maxLength: 768

  - `processed_at: optional string`

    Timestamp when this system message was processed. Omitted while the event is queued.

    format: date-time

### Beta Managed Agents S3 Mount Resource

- `BetaManagedAgentsS3MountResource object`

  An S3 folder mounted into the session's sandbox.

  - `type: "s3_mount"`

  - `id: string`

    Unique identifier of the resource.

    pattern: ^sesrsc_(local_)?01[1-9A-HJ-NP-Za-km-z]{22}$

  - `created_at: string`

    When the resource was created.

    format: date-time

  - `description: string or null`

    What the folder holds. Null if unset.

  - `instructions: string or null`

    How the agent should use the folder. Null if unset.

  - `is_output: boolean`

    Whether the agent writes finished work here.

  - `mount_as: "read_write" or "read_only"`

    The mode the folder is mounted in each time the sandbox starts, as set when the session was created. It does not report the folder's current mode.

    - `"read_write"`

    - `"read_only"`

  - `mount_path: string`

    Where the folder is mounted in the sandbox.

  - `region: string`

    AWS Region of the bucket.

  - `s3_uri: string`

    The S3 folder, with `{session_id}` filled in and exactly one trailing `/`.

  - `updated_at: string`

    When the resource was last updated.

    format: date-time

### Beta Managed Agents S3 Mount Resource Params

- `BetaManagedAgentsS3MountResourceParams object`

  An S3 folder to mount into the session's sandbox. It is mounted each time the sandbox starts. If S3 folders and files are not turned on for your account, the create-session request fails with a 400 error: ask your AWS contact. The session's `environment_id` must name an AgentCore Runtime on platform version V2, or an endpoint of one, and that runtime's image must be able to mount S3 folders (the Claude Managed Agents for Amazon Bedrock guide shows how to build one). Otherwise the create-session request fails with a 400 error, or every start of the sandbox fails with `s3_mount_error`. The session's agent must have the `read` tool enabled.

  - `type: "s3_mount"`

  - `mount_as: "read_write" or "read_only"`

    The mode the folder is mounted in each time the sandbox starts. Required, so no folder starts writable unless you ask for it. In a `read_write` folder a tool can create, replace and delete files, but cannot append to or rename them. A save that appends, renames or changes a file in place fails and can leave the file empty, so a tool should build the file elsewhere and copy it in.

    This is only the starting mode. Code in the sandbox may be able to mount the folder again in the other mode, and can call S3 directly as the execution role of the sandbox that `environment_id` names. That role is not the one in `execution_identity`. To keep a folder read-only, give the sandbox's execution role no write access to it.

    In either mode, the sandbox's execution role must be able to list and read the folder. A folder that it can write but not read can mount while it is empty, and then fail at every start with `s3_access_denied_error` once it holds a file.

    - `"read_write"`

    - `"read_only"`

  - `mount_path: string`

    Where the folder is mounted in the sandbox: a path under `/mnt/` of letters, digits, `.`, `_`, `-` and `/`, with no empty, "." or ".." segment and no trailing `/`. Up to 1024 characters, and up to 255 characters in each segment. A segment is the text between two `/`, or the text after the last `/`. Not `/mnt/workspace` or anything under it.

    maxLength: 1024, pattern: ^/mnt(/[A-Za-z0-9._-]+)+$

  - `region: string`

    AWS Region of the bucket, such as `us-east-1`.

    minLength: 1, maxLength: 32, pattern: ^[a-z]{2}(-[a-z]+)+-[0-9]+$

  - `s3_uri: string`

    The S3 folder, as `s3://bucket/folder/` with one or more folder names. Up to 1024 characters, with any `{session_id}` filled in. The bucket must be a general purpose bucket. Use the bucket's name, not an access point alias. A folder name can be the template variable `{session_id}`. Send those characters as written: the service replaces them with the session's ID when the session is created.

    maxLength: 1024, pattern: ^s3://[a-z0-9][a-z0-9.-]{1,61}[a-z0-9](/(\{session_id\}|[A-Za-z0-9][A-Za-z0-9._-]{0,254}))+/?$

  - `description: optional string or null`

    What the folder holds. Given to the model as context. Up to 1024 characters.

    maxLength: 1024

  - `instructions: optional string or null`

    How the agent should use the folder. Given to the model as context. Up to 4096 characters.

    maxLength: 4096

  - `is_output: optional boolean or null`

    Whether the agent writes finished work here. If true, the model is told to put finished work there. Defaults to false, which null also selects. Needs `mount_as` to be `read_write`.

### Beta Managed Agents S3 Object Resource

- `BetaManagedAgentsS3ObjectResource object`

  One S3 object copied into the session's sandbox.

  - `type: "s3_object"`

  - `id: string`

    Unique identifier of the resource.

    pattern: ^sesrsc_(local_)?01[1-9A-HJ-NP-Za-km-z]{22}$

  - `created_at: string`

    When the resource was created.

    format: date-time

  - `description: string or null`

    What the file holds. Null if unset.

  - `instructions: string or null`

    How the agent should use the file. Null if unset.

  - `mount_path: string`

    Full path of the copied file in the sandbox.

  - `region: string`

    AWS Region of the bucket.

  - `s3_uri: string`

    The S3 object, with `{session_id}` filled in.

  - `updated_at: string`

    When the resource was last updated.

    format: date-time

### Beta Managed Agents S3 Object Resource Params

- `BetaManagedAgentsS3ObjectResourceParams object`

  One S3 object to copy into the session's sandbox. It is copied when the sandbox first starts, and again at a later start only if the copy is gone. To keep a changed file, have the agent save it in an `s3_mount` folder mounted `read_write`. An object can be up to 100 MB, and the objects of one session up to 250 MB in all, where 1 MB is 1,000,000 bytes. If S3 folders and files are not turned on for your account, the create-session request fails with a 400 error: ask your AWS contact. The session's `environment_id` must name an AgentCore Runtime on platform version V2, or an endpoint of one, and that runtime's image must support S3 folders and files (the Claude Managed Agents for Amazon Bedrock guide shows how to build one). Otherwise the create-session request fails with a 400 error, or every start of the sandbox fails with `s3_copy_error`. The session's agent must have the `read` tool enabled. The sandbox's execution role must be able to read the object. That role is not the one in `execution_identity`.

  - `type: "s3_object"`

  - `mount_path: string`

    Full path of the copied file, its name included: a path under `/mnt/` of letters, digits, `.`, `_`, `-` and `/`, with no empty, "." or ".." segment and no trailing `/`. Up to 1024 characters, and up to 255 characters in each segment. A segment is the text between two `/`, or the text after the last `/`. Not `/mnt/workspace` itself; a path under it is accepted. The copy fails with `s3_copy_error` if the session's tools cannot write there, so use a path they can write to, such as one under `/mnt/workspace`. It fails with `mount_path_conflict_error` if the path is on storage shared between sessions.

    maxLength: 1024, pattern: ^/mnt(/[A-Za-z0-9._-]+)+$

  - `region: string`

    AWS Region of the bucket, such as `us-east-1`.

    minLength: 1, maxLength: 32, pattern: ^[a-z]{2}(-[a-z]+)+-[0-9]+$

  - `s3_uri: string`

    The S3 object, as `s3://bucket/name` or `s3://bucket/folder/name`, with no trailing `/`. Up to 1024 bytes in total, with any `{session_id}` filled in, and up to 255 bytes in each name after the bucket. The bucket must be a general purpose bucket. Use the bucket's name, not an access point alias.

    Each folder name must begin with an ASCII letter or digit and hold only ASCII letters, digits, `.`, `_` and `-`.

    The object's own name is accepted if it follows the same rule. Other names can fail with a 400 error, as `Q3 report.xlsx` does, and a retry does not help. Copy the object to a name that follows the rule, and send that name. For more on object names, see the Claude Managed Agents for Amazon Bedrock guide.

    Any name after the bucket can instead be exactly the template variable `{session_id}`, with no other text in that name. Send those characters as written: the service replaces them with the session's ID when the session is created.

    maxLength: 1024, pattern: ^s3://[a-z0-9][a-z0-9.-]{1,61}[a-z0-9]/((\{session_id\}|[A-Za-z0-9][A-Za-z0-9._-]{0,254})/)*(\{session_id\}|[^\x00-\x20\x22-\x25\x2A\x2D\x2F\x3C\x3E\x3F\x5B-\x5E\x60\x7B-\x9F][^\x00-\x1F\x22-\x25\x2A\x2F\x3C\x3E\x3F\x5B-\x5E\x60\x7B-\x9F]{0,254})$

  - `description: optional string or null`

    What the file holds. Given to the model as context. Up to 1024 characters.

    maxLength: 1024

  - `instructions: optional string or null`

    How the agent should use the file. Given to the model as context. Up to 4096 characters.

    maxLength: 4096

### Beta Managed Agents Sandbox Path Resource

- `BetaManagedAgentsSandboxPathResource object`

  A folder or file that the session's sandbox already holds.

  - `type: "sandbox_path"`

  - `id: string`

    Unique identifier of the resource.

    pattern: ^sesrsc_(local_)?01[1-9A-HJ-NP-Za-km-z]{22}$

  - `created_at: string`

    When the resource was created.

    format: date-time

  - `description: string or null`

    What the path holds. Null if unset.

  - `instructions: string or null`

    How the agent should use the path. Null if unset.

  - `is_output: boolean`

    Whether the agent writes finished work here.

  - `path: string`

    Absolute path of the folder or file.

  - `updated_at: string`

    When the resource was last updated.

    format: date-time

### Beta Managed Agents Sandbox Path Resource Params

- `BetaManagedAgentsSandboxPathResourceParams object`

  A folder or file that the session's sandbox already holds. Nothing is mounted, and the path is not checked to exist. The session's agent must have the `read` tool enabled.

  - `type: "sandbox_path"`

  - `path: string`

    Absolute path of the folder or file. Up to 1024 printable ASCII characters, with no ".." segment and no template variable.

    minLength: 1, maxLength: 1024, pattern: ^/[\x20-\x7E]*$

  - `description: optional string or null`

    What the path holds. Given to the model as context. Up to 1024 characters.

    maxLength: 1024

  - `instructions: optional string or null`

    How the agent should use the path. Given to the model as context. Up to 4096 characters.

    maxLength: 4096

  - `is_output: optional boolean or null`

    Whether the agent writes finished work here. If true, the model is told to put finished work there. Defaults to false, which null also selects.

## Sessions › Events

### List Events

**GET** `/anthropic/v1/sessions/{session_id}/events`

Lists the session's events. The result of a built-in tool call can be a `user.tool_result` event or an `agent.tool_result` event, so handle both.

#### Path parameters

- `session_id: string`

  Session ID to list events for.

#### Query parameters

- `"created_at[gt]": optional string`

  Return events created after this time (exclusive). Compared against the event's `processed_at` value.

  format: date-time

- `"created_at[gte]": optional string`

  Return events created at or after this time (inclusive). Compared against the event's `processed_at` value.

  format: date-time

- `"created_at[lt]": optional string`

  Return events created before this time (exclusive). Compared against the event's `processed_at` value.

  format: date-time

- `"created_at[lte]": optional string`

  Return events created at or before this time (inclusive). Compared against the event's `processed_at` value.

  format: date-time

- `limit: optional number`

  Maximum results per page. Default 1000, maximum 1000.

  format: int32, maximum: 1000

- `order: optional "asc" or "desc"`

  Sort direction for results, ordered by the event's `processed_at`. Defaults to `asc` (chronological).

  - `"asc"`

  - `"desc"`

- `page: optional string`

  Opaque pagination cursor from a previous response's `next_page`.

- `"types[]": optional array of BetaManagedAgentsBedrockSessionEventType`

  Filter by event type. Values match the `type` field on returned events (for example, `user.message` or `agent.tool_use`). Omit to return all event types. If the service does not support MCP elicitation, a request that names `agent.mcp_elicitation` or `user.mcp_elicitation_response` fails with a 400 error. Send the request again without those types.

  - `"user.message"`

  - `"user.interrupt"`

  - `"user.tool_confirmation"`

  - `"user.custom_tool_result"`

  - `"user.define_outcome"`

  - `"user.tool_result"`

  - `"system.message"`

  - `"agent.custom_tool_use"`

  - `"agent.message"`

  - `"agent.thinking"`

  - `"agent.mcp_tool_use"`

  - `"agent.mcp_tool_result"`

  - `"agent.tool_use"`

  - `"agent.tool_result"`

  - `"agent.thread_message_received"`

  - `"agent.thread_message_sent"`

  - `"agent.thread_context_compacted"`

  - `"session.error"`

  - `"session.status_rescheduled"`

  - `"session.status_running"`

  - `"session.status_idle"`

  - `"session.status_terminated"`

  - `"session.thread_created"`

  - `"session.thread_status_running"`

  - `"session.thread_status_idle"`

  - `"session.thread_status_terminated"`

  - `"session.thread_status_rescheduled"`

  - `"session.updated"`

  - `"session.usage"`

  - `"agent.mcp_elicitation"`

  - `"user.mcp_elicitation_response"`

  - `"span.model_request_start"`

  - `"span.model_request_end"`

  - `"span.outcome_evaluation_start"`

  - `"span.outcome_evaluation_ongoing"`

  - `"span.outcome_evaluation_end"`

#### Headers

- `"anthropic-version": optional string`

  The version of the Claude API you want to use.

  Read more about versioning and our version history [here](https://platform.claude.com/docs/en/api/versioning?sdk=http).

- `"anthropic-beta": optional array of AnthropicBeta`

  This endpoint is in beta: requests must send `managed-agents-2026-04-01` in this header.

  - `string`

  - `"computer-use-2024-10-22"`

  - `"computer-use-2025-01-24"`

  - `"output-128k-2025-02-19"`

  - `"mcp-client-2025-04-04"`

  - `"mcp-client-2025-11-20"`

  - `"dev-full-thinking-2025-05-14"`

  - `"interleaved-thinking-2025-05-14"`

  - `"code-execution-2025-05-22"`

  - `"context-1m-2025-08-07"`

  - `"context-management-2025-06-27"`

  - `"model-context-window-exceeded-2025-08-26"`

  - `"fast-mode-2026-02-01"`

  - `"output-300k-2026-03-24"`

  - `"user-profiles-2026-03-24"`

  - `"user-profiles-2026-08-18"`

  - `"user-profiles-2026-09-04"`

  - `"advisor-tool-2026-03-01"`

  - `"managed-agents-2026-04-01"`

  - `"dreaming-2026-04-21"`

  - `"thinking-token-count-2026-05-13"`

  - `"server-side-fallback-2026-06-01"`

  - `"server-side-fallback-2026-07-01"`

  - `"fallback-credit-2026-06-01"`

  - `"fallback-credit-2026-07-01"`

  - `"agent-memory-2026-07-22"`

  - `"mid-conversation-tool-changes-2026-07-01"`

  - `"compact-2026-01-12"`

  - `"computer-use-2025-11-24"`

  - `"mcp-tunnels-2026-06-22"`

  - `"structured-outputs-2025-11-13"`

  - `"task-budgets-2026-03-13"`

  - `"thinking-display-updates-2026-08-18"`

  - `"mid-conversation-output-config-2026-07-01"`

  - `"thinking-binding-controls-2026-08-01"`

  - `"mid-conversation-system-clear-at-2026-08-21"`

  - `"compact-2026-09-04"`

  - `"inline-tools-2026-09-15"`

  - `"mcp-client-2026-09-15"`

  - `"ce-plugins-2026-09-01"`

  - `"spend-limit-reads-2026-09-26"`

  - `"telemetry-destinations-2026-08-11"`

  - `"webhooks-2026-10-07"`

  - `"admin-user-sign-out-2026-10-08"`

  - `"message-threads-2026-08-12"`

  - `"analytics-usage-cost-2026-08-24"`

  - `"experimental-claude-tag-2026-10-21"`

  - `"admin-ip-allowlist-2026-10-22"`

  - `"ce-claude-code-managed-settings-2026-10-06"`

  - `"ce-connectors-2026-09-16"`

  - `"ce-project-tags-2026-10-09"`

  - `"efs-2026-10-01"`

  - `"google-managed-data-controls-2026-09-01"`

  - `"mcp-client-2026-11-21"`

  - `"platform-efs-attestation-2026-11-05"`

  - `"resumption-2026-10-08"`

  - `"thinking-display-titles-2026-12-01"`

  - `"user-profiles-billing-2026-10-01"`

#### Returns

- `data: array of BetaManagedAgentsBedrockSessionEvent`

  Events for the session, ordered by `processed_at`.

  - `BetaManagedAgentsBedrockUserMessageEvent object`

    A user message event in the session conversation.

    - `type: "user.message"`

    - `id: string`

      Unique identifier for this event.

      pattern: ^sevt_(local_)?01[1-9A-HJ-NP-Za-km-z]{22}$

    - `content: array of BetaManagedAgentsTextBlock or BetaManagedAgentsImageBlock or BetaManagedAgentsDocumentBlock or BetaManagedAgentsRedactedBlock`

      Array of content blocks comprising the user message.

      - `BetaManagedAgentsTextBlock object`

        Regular text content.

        - `type: "text"`

        - `text: string`

          The text content.

          minLength: 1

      - `BetaManagedAgentsImageBlock object`

        Image content specified directly as base64 data or as a reference via a URL.

        - `type: "image"`

        - `source: BetaManagedAgentsBase64ImageSource or BetaManagedAgentsURLImageSource or BetaManagedAgentsFileImageSource`

          The source of the image data.

          - `BetaManagedAgentsBase64ImageSource object`

            Base64-encoded image data.

            - `type: "base64"`

            - `data: string`

              Base64-encoded image data.

              minLength: 1

            - `media_type: string`

              MIME type of the image (e.g., "image/png", "image/jpeg", "image/gif", "image/webp").

              minLength: 1

          - `BetaManagedAgentsURLImageSource object`

            Image referenced by URL.

            - `type: "url"`

            - `url: string`

              URL of the image to fetch.

              minLength: 1

          - `BetaManagedAgentsFileImageSource object`

            Image referenced by file ID.

            - `type: "file"`

            - `file_id: string`

              ID of a previously uploaded file.

              minLength: 1

      - `BetaManagedAgentsDocumentBlock object`

        Document content, either specified directly as base64 data, as text, or as a reference via a URL.

        - `type: "document"`

        - `source: BetaManagedAgentsBase64DocumentSource or BetaManagedAgentsPlainTextDocumentSource or BetaManagedAgentsURLDocumentSource or BetaManagedAgentsFileDocumentSource`

          The source of the document data.

          - `BetaManagedAgentsBase64DocumentSource object`

            Base64-encoded document data.

            - `type: "base64"`

            - `data: string`

              Base64-encoded document data.

              minLength: 1

            - `media_type: string`

              MIME type of the document (e.g., "application/pdf").

              minLength: 1

          - `BetaManagedAgentsPlainTextDocumentSource object`

            Plain text document content.

            - `type: "text"`

            - `data: string`

              The plain text content.

              minLength: 1

            - `media_type: "text/plain"`

              MIME type of the text content. Must be "text/plain".

          - `BetaManagedAgentsURLDocumentSource object`

            Document referenced by URL.

            - `type: "url"`

            - `url: string`

              URL of the document to fetch.

              minLength: 1

          - `BetaManagedAgentsFileDocumentSource object`

            Document referenced by file ID.

            - `type: "file"`

            - `file_id: string`

              ID of a previously uploaded file.

              minLength: 1

        - `context: optional string or null`

          Additional context about the document for the model.

        - `title: optional string or null`

          The title of the document.

      - `BetaManagedAgentsRedactedBlock object`

        Placeholder for content withheld by Anthropic model policy.

        - `type: "redacted"`

    - `sent_by: BetaManagedAgentsCallerIdentity or null`

      The caller that sent this event. Null when no sender was recorded.

      - `BetaManagedAgentsPersonActor object`

        A person who signed in through an identity provider.

        - `type: "person_actor"`

        - `issuer: string`

          The person's identity provider.

          maxLength: 512

        - `subject: string`

          The person's subject at that identity provider.

          maxLength: 1024

      - `BetaManagedAgentsRoleActor object`

        An IAM role.

        - `type: "role_actor"`

        - `arn: string`

          The IAM role's ARN.

          maxLength: 768

        - `role_id: string`

          The IAM role's unique ID.

          maxLength: 128

      - `BetaManagedAgentsIAMUserActor object`

        An IAM user.

        - `type: "iam_user_actor"`

        - `arn: string`

          The IAM user's ARN at the time of the request. Renaming the user changes its ARN and not its ID.

          maxLength: 768

        - `iam_user_id: string`

          The IAM user's unique ID.

          maxLength: 128

      - `BetaManagedAgentsRootUserActor object`

        The root user of an AWS account.

        - `type: "root_user_actor"`

        - `arn: string`

          The root user's ARN.

          maxLength: 768

    - `processed_at: optional string`

      Timestamp when the agent finished processing this message. Omitted while the event is queued.

      format: date-time

  - `BetaManagedAgentsBedrockUserInterruptEvent object`

    An interrupt event that pauses agent execution and returns control to the user.

    - `type: "user.interrupt"`

    - `id: string`

      Unique identifier for this event.

      pattern: ^sevt_(local_)?01[1-9A-HJ-NP-Za-km-z]{22}$

    - `sent_by: BetaManagedAgentsCallerIdentity or null`

      The caller that sent this event. Null when no sender was recorded.

    - `processed_at: optional string`

      Timestamp when the interrupt was processed. Omitted while the event is queued.

      format: date-time

    - `session_thread_id: optional string`

      If absent, interrupts every non-archived thread in a multiagent session (or the primary alone in a single-agent session). If present, interrupts only the named thread.

      pattern: ^sthr_(local_)?01[1-9A-HJ-NP-Za-km-z]{22}$

  - `BetaManagedAgentsBedrockUserToolConfirmationEvent object`

    A tool confirmation event that approves or denies a pending tool execution.

    - `type: "user.tool_confirmation"`

    - `id: string`

      Unique identifier for this event.

      pattern: ^sevt_(local_)?01[1-9A-HJ-NP-Za-km-z]{22}$

    - `result: "allow" or "deny"`

      The confirmation result: 'allow' or 'deny'.

      - `"allow"`

      - `"deny"`

    - `sent_by: BetaManagedAgentsCallerIdentity or null`

      The caller that sent this event. Null when no sender was recorded.

    - `tool_use_id: string`

      The id of the `agent.tool_use`, `agent.mcp_tool_use` or `agent.custom_tool_use` event this confirmation answers. That event has `evaluated_permission` `ask`. A `session.status_idle` event's `stop_reason.event_ids` field can also list the id, but that event can come much later, or never.

      pattern: ^(sevt_|toolu_)[A-Za-z0-9_-]+$

    - `deny_message: optional string`

      Message providing context for a 'deny' decision.

    - `processed_at: optional string`

      Timestamp when the confirmation was processed. Omitted while the event is queued.

      format: date-time

    - `session_thread_id: optional string`

      Set by the server to the subagent thread this confirmation was routed to. Omitted when it was routed to the primary thread.

      pattern: ^sthr_(local_)?01[1-9A-HJ-NP-Za-km-z]{22}$

  - `BetaManagedAgentsBedrockUserCustomToolResultEvent object`

    Event sent by the client providing the result of a custom tool execution.

    - `type: "user.custom_tool_result"`

    - `id: string`

      Unique identifier for this event.

      pattern: ^sevt_(local_)?01[1-9A-HJ-NP-Za-km-z]{22}$

    - `custom_tool_use_id: string`

      The id of the `agent.custom_tool_use` event this result corresponds to. A `session.status_idle` event's `stop_reason.event_ids` field can also list the id, but that event can come much later, or never.

    - `sent_by: BetaManagedAgentsCallerIdentity or null`

      The caller that sent this event. Null when no sender was recorded.

    - `content: optional array of BetaManagedAgentsTextBlock or BetaManagedAgentsImageBlock or BetaManagedAgentsDocumentBlock or BetaManagedAgentsSearchResultBlock`

      The result content returned by the tool.

      - `BetaManagedAgentsTextBlock object`

        Regular text content.

      - `BetaManagedAgentsImageBlock object`

        Image content specified directly as base64 data or as a reference via a URL.

      - `BetaManagedAgentsDocumentBlock object`

        Document content, either specified directly as base64 data, as text, or as a reference via a URL.

      - `BetaManagedAgentsSearchResultBlock object`

        A block containing a web search result.

        - `type: "search_result"`

        - `citations: BetaManagedAgentsSearchResultCitations`

          Citation settings for this search result.

          - `enabled: boolean`

            Whether citations are enabled for this search result.

        - `content: array of BetaManagedAgentsSearchResultContent`

          Array of text content blocks from the search result.

          - `type: "text"`

          - `text: string`

            The text content.

            minLength: 1

        - `source: string`

          The URL source of the search result.

          minLength: 1

        - `title: string`

          The title of the search result.

          minLength: 1

    - `is_error: optional boolean`

      Whether the tool execution resulted in an error.

    - `processed_at: optional string`

      Timestamp when this result was processed. Omitted while the event is queued.

      format: date-time

    - `session_thread_id: optional string`

      Set by the server to the subagent thread this result was routed to. Omitted when it was routed to the primary thread.

      pattern: ^sthr_(local_)?01[1-9A-HJ-NP-Za-km-z]{22}$

  - `BetaManagedAgentsBedrockUserDefineOutcomeEvent object`

    A stored `user.define_outcome` event. It holds the server-generated `outcome_id` that the `span.outcome_evaluation_*` events reference. Amazon Bedrock does not support outcomes: a request that sends this event fails with a 400 error. When the error has details, `error.details.error_code` is `feature_unsupported_on_platform`.

    - `type: "user.define_outcome"`

    - `id: string`

      Unique identifier for this event.

      pattern: ^sevt_(local_)?01[1-9A-HJ-NP-Za-km-z]{22}$

    - `description: string`

      What the agent should produce. Copied from the input event.

    - `max_iterations: number or null`

      Evaluate-then-revise cycles before giving up. Null when the input event set none.

      format: int32

    - `outcome_id: string`

      Server-generated `outc_` ID for this outcome. Referenced by `span.outcome_evaluation_*` events and the session's `outcome_evaluations` list.

      pattern: ^outc_(local_)?01[1-9A-HJ-NP-Za-km-z]{22}$

    - `processed_at: string`

      The arrival time while the outcome waits, then the time the server processed the event.

      format: date-time

    - `rubric: BetaManagedAgentsFileRubric or BetaManagedAgentsTextRubric`

      How to grade the outcome.

      - `BetaManagedAgentsFileRubric object`

        Rubric referenced by a file uploaded via the Files API.

        - `type: "file"`

        - `file_id: string`

          ID of the rubric file.

      - `BetaManagedAgentsTextRubric object`

        Rubric content provided inline as text.

        - `type: "text"`

        - `content: string`

          Rubric content. Plain text or markdown — the grader treats it as freeform text.

    - `sent_by: BetaManagedAgentsCallerIdentity or null`

      The caller that sent this event. Null when no sender was recorded.

  - `BetaManagedAgentsUserToolResultEvent object`

    Event sent by the client providing the result of an agent-toolset tool execution. Only valid on `self_hosted` environments, where sandbox-routed tools are executed by the client rather than the server.

    - `type: "user.tool_result"`

    - `id: string`

      Unique identifier for this event.

    - `tool_use_id: string`

      The id of the `agent.tool_use` event this result corresponds to, which can be found in the last `session.status_idle` [event's](https://platform.claude.com/docs/en/api/beta/sessions/events/list?sdk=http#beta_managed_agents_session_requires_action.event_ids) `stop_reason.event_ids` field. If the session has `async_tools` enabled, the session may never enter the idle state, so watch for `agent.tool_use` events and not session status. Run a call only if its `evaluated_permission` is `allow`, or after a `user.tool_confirmation` allows it.

    - `content: optional array of BetaManagedAgentsTextBlock or BetaManagedAgentsImageBlock or BetaManagedAgentsDocumentBlock or BetaManagedAgentsSearchResultBlock`

      The result content returned by the tool.

      - `BetaManagedAgentsTextBlock object`

        Regular text content.

      - `BetaManagedAgentsImageBlock object`

        Image content specified directly as base64 data or as a reference via a URL.

      - `BetaManagedAgentsDocumentBlock object`

        Document content, either specified directly as base64 data, as text, or as a reference via a URL.

      - `BetaManagedAgentsSearchResultBlock object`

        A block containing a web search result.

    - `is_error: optional boolean or null`

      Whether the tool execution resulted in an error.

    - `processed_at: optional string or null`

      Timestamp when this result was processed.

      format: date-time

    - `session_thread_id: optional string or null`

      Set by the server to the subagent thread this result was routed to. Omitted when it was routed to the primary thread.

  - `BetaManagedAgentsBedrockSystemMessageEvent object`

    A mid-conversation system message event. Carries system-role content that is appended to the session as a `role: "system"` turn.

    - `type: "system.message"`

    - `id: string`

      Unique identifier for this event.

      pattern: ^sevt_(local_)?01[1-9A-HJ-NP-Za-km-z]{22}$

    - `content: array of BetaManagedAgentsSystemContentBlock`

      System content blocks. Text-only.

      - `type: "text"`

      - `text: string`

        The text content.

        minLength: 1

    - `sent_by: BetaManagedAgentsCallerIdentity or null`

      The caller that sent this event. Null when no sender was recorded.

    - `processed_at: optional string`

      Timestamp when this system message was processed. Omitted while the event is queued.

      format: date-time

  - `BetaManagedAgentsAgentCustomToolUseEvent object`

    Event emitted when the agent calls a custom tool. When `evaluated_permission` is present, act on it as soon as this event arrives, without waiting for `session.status_idle`: on `allow`, run the tool and send `user.custom_tool_result`; on `ask`, send `user.tool_confirmation`; on `deny`, do not run the tool. The session stays `running` while it has other work to do, so an idle event for this call can come much later, or never. When `evaluated_permission` is absent, no decision is shown and the server may have refused the call: run it only once a `session.status_idle` lists its id in `stop_reason.event_ids`, even if that takes a long time or never happens. In either case, the server can close a call before the client answers it, for example at an interrupt: a result for this event's id that the client did not send then appears on the thread that made the call. The call is then over: do not start the tool, stop it if it is running, and send nothing more for this id.

    - `type: "agent.custom_tool_use"`

    - `id: string`

      Unique identifier for this event.

    - `input: map[unknown]`

      Input parameters for the tool call.

    - `name: string`

      Name of the custom tool being called.

    - `processed_at: string`

      Timestamp when this tool use was processed.

      format: date-time

    - `evaluated_permission: optional BetaManagedAgentsAgentEvaluatedPermission`

      The server's permission decision for this call. allow: the call waits for the client to run the tool and send `user.custom_tool_result`. ask: the call waits for a `user.tool_confirmation` naming this event's id; if the client allows the call, it then runs the tool and sends `user.custom_tool_result` for the same id, and no new `agent.custom_tool_use` event comes for it. deny: the call is not for the client to run; the server closes it with an error result itself, and any result the client sends for this id has no effect. Can be absent, for example on events recorded before custom tools carried a permission policy. An absent value is not a decision, and the server may have refused the call: run such a call only once a `session.status_idle` lists its id in `stop_reason.event_ids`. If `evaluated_permission` is present, do not wait for an idle event.

      - `"allow"`

      - `"ask"`

      - `"deny"`

    - `evaluation: optional BetaManagedAgentsAgentToolEvaluation`

      Which resolved permission_policy produced evaluated_permission: always_allow, always_ask, or auto (with the server's per-invocation judgement). Absent when evaluated_permission is absent, and when the server refused the call before any policy applied (for example, the tool was removed from the session); such a refusal has evaluated_permission deny.

      - `BetaManagedAgentsAgentToolEvaluationAlwaysAllow object`

        The resolved permission_policy was always_allow; accompanies evaluated_permission "allow".

        - `type: "always_allow"`

      - `BetaManagedAgentsAgentToolEvaluationAlwaysAsk object`

        The resolved permission_policy was always_ask; accompanies evaluated_permission "ask".

        - `type: "always_ask"`

      - `BetaManagedAgentsAgentToolEvaluationAuto object`

        The resolved permission_policy was auto: the server judged this invocation individually.

        - `type: "auto"`

        - `evaluated_permission: BetaManagedAgentsAgentAutoEvaluatedPermission`

          The server's judgement for this invocation.

          - `BetaManagedAgentsAgentAutoEvaluatedPermissionAllow object`

            The server judged the invocation safe to execute without client approval.

            - `type: "allow"`

          - `BetaManagedAgentsAgentAutoEvaluatedPermissionAsk object`

            The server reached no judgement; the invocation is held for client approval.

            - `type: "ask"`

            - `reason_code: string`

              The judgement's grounds in registry-bound terms, for client branching and audit rather than end-user display. Open registry; currently "indeterminate" (no judgement was reached). Clients must tolerate values outside this set.

              maxLength: 64

          - `BetaManagedAgentsAgentAutoEvaluatedPermissionDeny object`

            The server judged the invocation high-risk, or reached no judgement and did not hold it for client approval (for example, because the organization is out of credits or has reached a spend limit): it is not executed, and an error tool result is appended in its place.

            - `type: "deny"`

            - `reason_code: string`

              The judgement's grounds in registry-bound terms. Open registry; currently "high_risk" (judged high-risk; the call does not run) and "indeterminate" (no judgement was reached; the call does not run). Clients must tolerate values outside this set.

              maxLength: 64

    - `session_thread_id: optional string or null`

      When set, this event was cross-posted from a subagent's thread to surface its custom tool use on the primary thread's stream. Empty on the thread's own events. Informational only: the server routes the matching `user.custom_tool_result` by `custom_tool_use_id`, so clients do not send it back.

  - `BetaManagedAgentsAgentMessageEvent object`

    An agent response event in the session conversation.

    - `type: "agent.message"`

    - `id: string`

      Unique identifier for this event.

    - `content: array of BetaManagedAgentsTextBlock or BetaManagedAgentsRedactedBlock`

      Array of text blocks comprising the agent response.

      - `BetaManagedAgentsTextBlock object`

        Regular text content.

      - `BetaManagedAgentsRedactedBlock object`

        Placeholder for content withheld by Anthropic model policy.

    - `processed_at: string`

      Timestamp when this response was generated.

      format: date-time

  - `BetaManagedAgentsAgentThinkingEvent object`

    Indicates the agent is making forward progress via extended thinking. A progress signal, not a content carrier.

    - `type: "agent.thinking"`

    - `id: string`

      Unique identifier for this event.

    - `processed_at: string`

      Timestamp when this thinking was produced.

      format: date-time

  - `BetaManagedAgentsAgentMCPToolUseEvent object`

    Event emitted when the agent invokes a tool provided by an MCP server.

    - `type: "agent.mcp_tool_use"`

    - `id: string`

      Unique identifier for this event.

    - `input: map[unknown]`

      Input parameters for the tool call.

    - `mcp_server_name: string`

      Name of the MCP server providing the tool.

    - `name: string`

      Name of the MCP tool being used.

    - `processed_at: string`

      Timestamp when this event was processed.

      format: date-time

    - `evaluated_permission: optional BetaManagedAgentsAgentEvaluatedPermission`

      The evaluated permission policy for this tool invocation.

    - `evaluation: optional BetaManagedAgentsAgentToolEvaluation`

      Which resolved permission_policy produced evaluated_permission: always_allow, always_ask, or auto (with the server's per-invocation judgement). Absent only when the server refused the call before any policy applied (for example, the named tool is not enabled in the session); such a refusal has evaluated_permission deny. An event recorded before this field existed reads as the arm its evaluated_permission implies (always_allow for allow, always_ask for ask).

    - `session_thread_id: optional string or null`

      When set, this event was cross-posted from a subagent's thread to surface its permission request on the primary thread's stream. Empty on the thread's own events. Informational only: the server routes the matching `user.tool_confirmation` by `tool_use_id`, so clients do not send it back.

  - `BetaManagedAgentsBedrockAgentMCPToolResultEvent object`

    Event representing the result of an MCP tool execution.

    - `type: "agent.mcp_tool_result"`

    - `id: string`

      Unique identifier for this event.

      pattern: ^sevt_(local_)?01[1-9A-HJ-NP-Za-km-z]{22}$

    - `content: array of BetaManagedAgentsTextBlock or BetaManagedAgentsImageBlock or BetaManagedAgentsDocumentBlock or BetaManagedAgentsSearchResultBlock`

      The result content returned by the tool.

      - `BetaManagedAgentsTextBlock object`

        Regular text content.

      - `BetaManagedAgentsImageBlock object`

        Image content specified directly as base64 data or as a reference via a URL.

      - `BetaManagedAgentsDocumentBlock object`

        Document content, either specified directly as base64 data, as text, or as a reference via a URL.

      - `BetaManagedAgentsSearchResultBlock object`

        A block containing a web search result.

    - `is_error: boolean`

      Whether the tool execution resulted in an error.

    - `mcp_tool_use_id: string`

      The id of the `agent.mcp_tool_use` event this result corresponds to.

      pattern: ^sevt_(local_)?01[1-9A-HJ-NP-Za-km-z]{22}$

    - `processed_at: string or null`

      Timestamp when this event was processed. Null while the result is queued.

      format: date-time

  - `BetaManagedAgentsAgentToolUseEvent object`

    Event emitted when the agent invokes a built-in agent tool.

    - `type: "agent.tool_use"`

    - `id: string`

      Unique identifier for this event.

    - `input: map[unknown]`

      Input parameters for the tool call.

    - `name: string`

      Name of the agent tool being used.

    - `processed_at: string`

      Timestamp when this event was processed.

      format: date-time

    - `evaluated_permission: optional BetaManagedAgentsAgentEvaluatedPermission`

      The evaluated permission policy for this tool invocation.

    - `evaluation: optional BetaManagedAgentsAgentToolEvaluation`

      Which resolved permission_policy produced evaluated_permission: always_allow, always_ask, or auto (with the server's per-invocation judgement). Absent only when the server refused the call before any policy applied (for example, the named tool is not enabled in the session); such a refusal has evaluated_permission deny. An event recorded before this field existed reads as the arm its evaluated_permission implies (always_allow for allow, always_ask for ask).

    - `session_thread_id: optional string or null`

      When set, this event was cross-posted from a subagent's thread to surface its permission request on the primary thread's stream. Empty on the thread's own events. Informational only: the server routes the matching `user.tool_confirmation` or `user.tool_result` by `tool_use_id`, so clients do not send it back.

  - `BetaManagedAgentsBedrockAgentToolResultEvent object`

    The result of a tool call that the service ran or ended itself, such as a memory tool call, or a built-in tool call that was interrupted or denied. A call that goes to the sandbox normally gets a `user.tool_result` event instead, even when the sandbox does not start or stops answering. Clients cannot send either event.

    - `type: "agent.tool_result"`

    - `id: string`

      Unique identifier for this event.

      pattern: ^sevt_(local_)?01[1-9A-HJ-NP-Za-km-z]{22}$

    - `content: array of BetaManagedAgentsTextBlock or BetaManagedAgentsImageBlock or BetaManagedAgentsDocumentBlock or BetaManagedAgentsSearchResultBlock`

      The result content returned by the tool.

      - `BetaManagedAgentsTextBlock object`

        Regular text content.

      - `BetaManagedAgentsImageBlock object`

        Image content specified directly as base64 data or as a reference via a URL.

      - `BetaManagedAgentsDocumentBlock object`

        Document content, either specified directly as base64 data, as text, or as a reference via a URL.

      - `BetaManagedAgentsSearchResultBlock object`

        A block containing a web search result.

    - `is_error: boolean`

      Whether the tool execution resulted in an error.

    - `processed_at: string or null`

      Timestamp when this event was processed. Null while the result is queued.

      format: date-time

    - `tool_use_id: string`

      The id of the `agent.tool_use` event this result corresponds to.

      pattern: ^sevt_(local_)?01[1-9A-HJ-NP-Za-km-z]{22}$

  - `BetaManagedAgentsAgentThreadMessageReceivedEvent object`

    Delivery event written to the target thread's input stream when an agent-to-agent message arrives.

    - `type: "agent.thread_message_received"`

    - `id: string`

      Unique identifier for this event.

    - `content: array of BetaManagedAgentsTextBlock or BetaManagedAgentsImageBlock or BetaManagedAgentsDocumentBlock or BetaManagedAgentsRedactedBlock`

      Message content blocks.

      - `BetaManagedAgentsTextBlock object`

        Regular text content.

      - `BetaManagedAgentsImageBlock object`

        Image content specified directly as base64 data or as a reference via a URL.

      - `BetaManagedAgentsDocumentBlock object`

        Document content, either specified directly as base64 data, as text, or as a reference via a URL.

      - `BetaManagedAgentsRedactedBlock object`

        Placeholder for content withheld by Anthropic model policy.

    - `from_session_thread_id: string`

      Public `sthr_` ID of the thread that sent the message.

    - `processed_at: string`

      Timestamp when the message was received.

      format: date-time

    - `from_agent_name: optional string or null`

      Name of the callable agent this message came from. Absent when received from the primary agent.

  - `BetaManagedAgentsAgentThreadMessageSentEvent object`

    Observability event emitted to the sender's output stream when an agent-to-agent message is sent.

    - `type: "agent.thread_message_sent"`

    - `id: string`

      Unique identifier for this event.

    - `content: array of BetaManagedAgentsTextBlock or BetaManagedAgentsImageBlock or BetaManagedAgentsDocumentBlock or BetaManagedAgentsRedactedBlock`

      Message content blocks.

      - `BetaManagedAgentsTextBlock object`

        Regular text content.

      - `BetaManagedAgentsImageBlock object`

        Image content specified directly as base64 data or as a reference via a URL.

      - `BetaManagedAgentsDocumentBlock object`

        Document content, either specified directly as base64 data, as text, or as a reference via a URL.

      - `BetaManagedAgentsRedactedBlock object`

        Placeholder for content withheld by Anthropic model policy.

    - `processed_at: string`

      Timestamp when the message was sent.

      format: date-time

    - `to_session_thread_id: string`

      Public `sthr_` ID of the thread the message was sent to.

    - `to_agent_name: optional string or null`

      Name of the callable agent this message was sent to. Absent when sent to the primary agent.

  - `BetaManagedAgentsAgentThreadContextCompactedEvent object`

    Indicates that context compaction (summarization) occurred during the session.

    - `type: "agent.thread_context_compacted"`

    - `id: string`

      Unique identifier for this event.

    - `processed_at: string`

      Timestamp when compaction was processed.

      format: date-time

  - `BetaManagedAgentsBedrockSessionErrorEvent object`

    An error event indicating a problem occurred during session execution.

    - `type: "session.error"`

    - `id: string`

      Unique identifier for this event.

      pattern: ^sevt_(local_)?01[1-9A-HJ-NP-Za-km-z]{22}$

    - `error: BetaManagedAgentsUnknownErrorObject or BetaManagedAgentsModelOverloadedErrorObject or BetaManagedAgentsModelRateLimitedErrorObject or 11 more`

      - `BetaManagedAgentsUnknownErrorObject object`

        An unknown or unexpected error occurred during session execution. A fallback variant; clients that don't recognize a new error code can match on `retry_status` and `message` alone.

        - `type: "unknown_error"`

        - `message: string`

          Human-readable error description.

        - `retry_status: BetaManagedAgentsRetryStatusRetrying or BetaManagedAgentsRetryStatusExhausted or BetaManagedAgentsRetryStatusTerminal`

          What the client should do next.

          - `BetaManagedAgentsRetryStatusRetrying object`

            The server is retrying automatically. Client should wait; the same error type may fire again as retrying, then once as exhausted when the retry budget runs out.

            - `type: "retrying"`

          - `BetaManagedAgentsRetryStatusExhausted object`

            This turn is dead and the session returns to idle. Client may send a new prompt. User messages that the agent has not yet read stay queued for a later turn. If the session has `async_tools` enabled, it can stay `running` with no time limit. The client can send a new prompt before it goes idle, which can end open tool calls. It can also go idle with `requires_action` if a tool call still waits on the client.

            - `type: "exhausted"`

          - `BetaManagedAgentsRetryStatusTerminal object`

            The session encountered a terminal error and will transition to `terminated` state.

            - `type: "terminal"`

      - `BetaManagedAgentsModelOverloadedErrorObject object`

        The model is currently overloaded. Emitted after automatic retries are exhausted.

        - `type: "model_overloaded_error"`

        - `message: string`

          Human-readable error description.

        - `retry_status: BetaManagedAgentsRetryStatusRetrying or BetaManagedAgentsRetryStatusExhausted or BetaManagedAgentsRetryStatusTerminal`

          What the client should do next.

          - `BetaManagedAgentsRetryStatusRetrying object`

            The server is retrying automatically. Client should wait; the same error type may fire again as retrying, then once as exhausted when the retry budget runs out.

          - `BetaManagedAgentsRetryStatusExhausted object`

            This turn is dead and the session returns to idle. Client may send a new prompt. User messages that the agent has not yet read stay queued for a later turn. If the session has `async_tools` enabled, it can stay `running` with no time limit. The client can send a new prompt before it goes idle, which can end open tool calls. It can also go idle with `requires_action` if a tool call still waits on the client.

          - `BetaManagedAgentsRetryStatusTerminal object`

            The session encountered a terminal error and will transition to `terminated` state.

      - `BetaManagedAgentsModelRateLimitedErrorObject object`

        The model request was rate-limited.

        - `type: "model_rate_limited_error"`

        - `message: string`

          Human-readable error description.

        - `retry_status: BetaManagedAgentsRetryStatusRetrying or BetaManagedAgentsRetryStatusExhausted or BetaManagedAgentsRetryStatusTerminal`

          What the client should do next.

          - `BetaManagedAgentsRetryStatusRetrying object`

            The server is retrying automatically. Client should wait; the same error type may fire again as retrying, then once as exhausted when the retry budget runs out.

          - `BetaManagedAgentsRetryStatusExhausted object`

            This turn is dead and the session returns to idle. Client may send a new prompt. User messages that the agent has not yet read stay queued for a later turn. If the session has `async_tools` enabled, it can stay `running` with no time limit. The client can send a new prompt before it goes idle, which can end open tool calls. It can also go idle with `requires_action` if a tool call still waits on the client.

          - `BetaManagedAgentsRetryStatusTerminal object`

            The session encountered a terminal error and will transition to `terminated` state.

      - `BetaManagedAgentsModelRequestFailedErrorObject object`

        A model request failed for a reason other than overload or rate-limiting.

        - `type: "model_request_failed_error"`

        - `message: string`

          Human-readable error description.

        - `retry_status: BetaManagedAgentsRetryStatusRetrying or BetaManagedAgentsRetryStatusExhausted or BetaManagedAgentsRetryStatusTerminal`

          What the client should do next.

          - `BetaManagedAgentsRetryStatusRetrying object`

            The server is retrying automatically. Client should wait; the same error type may fire again as retrying, then once as exhausted when the retry budget runs out.

          - `BetaManagedAgentsRetryStatusExhausted object`

            This turn is dead and the session returns to idle. Client may send a new prompt. User messages that the agent has not yet read stay queued for a later turn. If the session has `async_tools` enabled, it can stay `running` with no time limit. The client can send a new prompt before it goes idle, which can end open tool calls. It can also go idle with `requires_action` if a tool call still waits on the client.

          - `BetaManagedAgentsRetryStatusTerminal object`

            The session encountered a terminal error and will transition to `terminated` state.

      - `BetaManagedAgentsMCPConnectionFailedErrorObject object`

        Failed to connect to an MCP server.

        - `type: "mcp_connection_failed_error"`

        - `mcp_server_name: string`

          Name of the MCP server that failed to connect.

        - `message: string`

          Human-readable error description.

        - `retry_status: BetaManagedAgentsRetryStatusRetrying or BetaManagedAgentsRetryStatusExhausted or BetaManagedAgentsRetryStatusTerminal`

          What the client should do next.

          - `BetaManagedAgentsRetryStatusRetrying object`

            The server is retrying automatically. Client should wait; the same error type may fire again as retrying, then once as exhausted when the retry budget runs out.

          - `BetaManagedAgentsRetryStatusExhausted object`

            This turn is dead and the session returns to idle. Client may send a new prompt. User messages that the agent has not yet read stay queued for a later turn. If the session has `async_tools` enabled, it can stay `running` with no time limit. The client can send a new prompt before it goes idle, which can end open tool calls. It can also go idle with `requires_action` if a tool call still waits on the client.

          - `BetaManagedAgentsRetryStatusTerminal object`

            The session encountered a terminal error and will transition to `terminated` state.

      - `BetaManagedAgentsMCPAuthenticationFailedErrorObject object`

        Authentication to an MCP server failed.

        - `type: "mcp_authentication_failed_error"`

        - `mcp_server_name: string`

          Name of the MCP server that failed authentication.

        - `message: string`

          Human-readable error description.

        - `retry_status: BetaManagedAgentsRetryStatusRetrying or BetaManagedAgentsRetryStatusExhausted or BetaManagedAgentsRetryStatusTerminal`

          What the client should do next.

          - `BetaManagedAgentsRetryStatusRetrying object`

            The server is retrying automatically. Client should wait; the same error type may fire again as retrying, then once as exhausted when the retry budget runs out.

          - `BetaManagedAgentsRetryStatusExhausted object`

            This turn is dead and the session returns to idle. Client may send a new prompt. User messages that the agent has not yet read stay queued for a later turn. If the session has `async_tools` enabled, it can stay `running` with no time limit. The client can send a new prompt before it goes idle, which can end open tool calls. It can also go idle with `requires_action` if a tool call still waits on the client.

          - `BetaManagedAgentsRetryStatusTerminal object`

            The session encountered a terminal error and will transition to `terminated` state.

      - `BetaManagedAgentsToolUseLimitReachedErrorObject object`

        The turn stopped at one of two limits on tool use, not because a request failed. One limit is on tool-use rounds (one model response that calls tools, plus running those tools, is one round). The other is on model responses in a row that each request a single tool call and are cut off by the model's output or context limit before the call is complete. None of those calls runs. `message` states the limit that applied. The thread goes idle with `stop_reason: retries_exhausted` (a child thread then terminates); the next `user.message` starts a new turn. If the session has `async_tools` enabled, the thread can stay `running` first. It can also go idle with `requires_action`, without terminating, if a tool call still waits on the client.

        - `type: "tool_use_limit_reached_error"`

        - `message: string`

          Human-readable error description.

        - `retry_status: BetaManagedAgentsRetryStatusRetrying or BetaManagedAgentsRetryStatusExhausted or BetaManagedAgentsRetryStatusTerminal`

          What the client should do next.

          - `BetaManagedAgentsRetryStatusRetrying object`

            The server is retrying automatically. Client should wait; the same error type may fire again as retrying, then once as exhausted when the retry budget runs out.

          - `BetaManagedAgentsRetryStatusExhausted object`

            This turn is dead and the session returns to idle. Client may send a new prompt. User messages that the agent has not yet read stay queued for a later turn. If the session has `async_tools` enabled, it can stay `running` with no time limit. The client can send a new prompt before it goes idle, which can end open tool calls. It can also go idle with `requires_action` if a tool call still waits on the client.

          - `BetaManagedAgentsRetryStatusTerminal object`

            The session encountered a terminal error and will transition to `terminated` state.

      - `BetaManagedAgentsCompactionLimitReachedErrorObject object`

        The turn stopped because the context was compacted the maximum number of times in a row without the model producing a message or a tool call, not because a request failed. The thread goes idle with `stop_reason: retries_exhausted` (a child thread then terminates); the next `user.message` starts a new turn. If the session has `async_tools` enabled, the thread can stay `running` first. It can also go idle with `requires_action`, without terminating, if a tool call still waits on the client.

        - `type: "compaction_limit_reached_error"`

        - `message: string`

          Human-readable error description.

        - `retry_status: BetaManagedAgentsRetryStatusRetrying or BetaManagedAgentsRetryStatusExhausted or BetaManagedAgentsRetryStatusTerminal`

          What the client should do next.

          - `BetaManagedAgentsRetryStatusRetrying object`

            The server is retrying automatically. Client should wait; the same error type may fire again as retrying, then once as exhausted when the retry budget runs out.

          - `BetaManagedAgentsRetryStatusExhausted object`

            This turn is dead and the session returns to idle. Client may send a new prompt. User messages that the agent has not yet read stay queued for a later turn. If the session has `async_tools` enabled, it can stay `running` with no time limit. The client can send a new prompt before it goes idle, which can end open tool calls. It can also go idle with `requires_action` if a tool call still waits on the client.

          - `BetaManagedAgentsRetryStatusTerminal object`

            The session encountered a terminal error and will transition to `terminated` state.

      - `BetaManagedAgentsS3AccessDeniedErrorObject object`

        S3 refused the sandbox's execution role, or the bucket does not belong to the account that created the session. No tool runs in the sandbox until it starts successfully.

        - `type: "s3_access_denied_error"`

        - `message: string`

          Human-readable error description.

        - `path: string or null`

          The `mount_path` of the entry that failed. Null when it could not be identified.

        - `retry_status: BetaManagedAgentsRetryStatusRetrying or BetaManagedAgentsRetryStatusExhausted or BetaManagedAgentsRetryStatusTerminal`

          What the client should do next. Always `exhausted`. Fix the cause before trying again. This error can end a running turn with the stop reason `retries_exhausted`. To retry, send a new message, which tries the mounts and copies again. Messages the session already accepted are kept, so do not send them again. If the session is already idle, it keeps its stop reason, and no `session.status_idle` event follows.

          - `BetaManagedAgentsRetryStatusRetrying object`

            The server is retrying automatically. Client should wait; the same error type may fire again as retrying, then once as exhausted when the retry budget runs out.

          - `BetaManagedAgentsRetryStatusExhausted object`

            This turn is dead and the session returns to idle. Client may send a new prompt. User messages that the agent has not yet read stay queued for a later turn. If the session has `async_tools` enabled, it can stay `running` with no time limit. The client can send a new prompt before it goes idle, which can end open tool calls. It can also go idle with `requires_action` if a tool call still waits on the client.

          - `BetaManagedAgentsRetryStatusTerminal object`

            The session encountered a terminal error and will transition to `terminated` state.

      - `BetaManagedAgentsS3NotFoundErrorObject object`

        The bucket of a mount, or the object of a copy, does not exist. No tool runs in the sandbox until it starts successfully.

        - `type: "s3_not_found_error"`

        - `message: string`

          Human-readable error description.

        - `path: string or null`

          The `mount_path` of the entry that failed. Null when it could not be identified.

        - `retry_status: BetaManagedAgentsRetryStatusRetrying or BetaManagedAgentsRetryStatusExhausted or BetaManagedAgentsRetryStatusTerminal`

          What the client should do next. Always `exhausted`. Fix the cause before trying again. This error can end a running turn with the stop reason `retries_exhausted`. To retry, send a new message, which tries the mounts and copies again. Messages the session already accepted are kept, so do not send them again. If the session is already idle, it keeps its stop reason, and no `session.status_idle` event follows.

          - `BetaManagedAgentsRetryStatusRetrying object`

            The server is retrying automatically. Client should wait; the same error type may fire again as retrying, then once as exhausted when the retry budget runs out.

          - `BetaManagedAgentsRetryStatusExhausted object`

            This turn is dead and the session returns to idle. Client may send a new prompt. User messages that the agent has not yet read stay queued for a later turn. If the session has `async_tools` enabled, it can stay `running` with no time limit. The client can send a new prompt before it goes idle, which can end open tool calls. It can also go idle with `requires_action` if a tool call still waits on the client.

          - `BetaManagedAgentsRetryStatusTerminal object`

            The session encountered a terminal error and will transition to `terminated` state.

      - `BetaManagedAgentsS3MountErrorObject object`

        A mount failed, and no more specific error type describes the cause. It can also be sent, with a null `path`, when the sandbox is not ready in time. No tool runs in the sandbox until it starts successfully.

        - `type: "s3_mount_error"`

        - `message: string`

          Human-readable error description.

        - `path: string or null`

          The `mount_path` of the entry that failed. Null when it could not be identified.

        - `retry_status: BetaManagedAgentsRetryStatusRetrying or BetaManagedAgentsRetryStatusExhausted or BetaManagedAgentsRetryStatusTerminal`

          What the client should do next. Always `exhausted`. Fix the cause, if there is one, before trying again. This error can end a running turn with the stop reason `retries_exhausted`. To retry, send a new message, which tries the mounts and copies again. Messages the session already accepted are kept, so do not send them again. If the session is already idle, it keeps its stop reason, and no `session.status_idle` event follows. If the sandbox stopped while a tool call was running and the retry fails too, create a new session.

          - `BetaManagedAgentsRetryStatusRetrying object`

            The server is retrying automatically. Client should wait; the same error type may fire again as retrying, then once as exhausted when the retry budget runs out.

          - `BetaManagedAgentsRetryStatusExhausted object`

            This turn is dead and the session returns to idle. Client may send a new prompt. User messages that the agent has not yet read stay queued for a later turn. If the session has `async_tools` enabled, it can stay `running` with no time limit. The client can send a new prompt before it goes idle, which can end open tool calls. It can also go idle with `requires_action` if a tool call still waits on the client.

          - `BetaManagedAgentsRetryStatusTerminal object`

            The session encountered a terminal error and will transition to `terminated` state.

      - `BetaManagedAgentsS3CopyErrorObject object`

        A copy failed, and no more specific error type describes the cause. An object over the `s3_object` size limits is one such cause. No tool runs in the sandbox until it starts successfully.

        - `type: "s3_copy_error"`

        - `message: string`

          Human-readable error description.

        - `path: string or null`

          The `mount_path` of the entry that failed. Null when it could not be identified.

        - `retry_status: BetaManagedAgentsRetryStatusRetrying or BetaManagedAgentsRetryStatusExhausted or BetaManagedAgentsRetryStatusTerminal`

          What the client should do next. Always `exhausted`. Fix the cause before trying again. This error can end a running turn with the stop reason `retries_exhausted`. To retry, send a new message, which tries the mounts and copies again. Messages the session already accepted are kept, so do not send them again. If the session is already idle, it keeps its stop reason, and no `session.status_idle` event follows.

          - `BetaManagedAgentsRetryStatusRetrying object`

            The server is retrying automatically. Client should wait; the same error type may fire again as retrying, then once as exhausted when the retry budget runs out.

          - `BetaManagedAgentsRetryStatusExhausted object`

            This turn is dead and the session returns to idle. Client may send a new prompt. User messages that the agent has not yet read stay queued for a later turn. If the session has `async_tools` enabled, it can stay `running` with no time limit. The client can send a new prompt before it goes idle, which can end open tool calls. It can also go idle with `requires_action` if a tool call still waits on the client.

          - `BetaManagedAgentsRetryStatusTerminal object`

            The session encountered a terminal error and will transition to `terminated` state.

      - `BetaManagedAgentsMountPathConflictErrorObject object`

        The `mount_path` of an `s3_mount` or `s3_object` is at, above, or under a mount the sandbox already holds. An `s3_object` under storage kept for this session alone, such as AgentCore session storage, is not a conflict. A retry cannot clear the conflict: create a new session with another path, or change the sandbox.

        - `type: "mount_path_conflict_error"`

        - `message: string`

          Human-readable error description.

        - `path: string or null`

          The `mount_path` of the entry that failed. Null when it could not be identified.

        - `retry_status: BetaManagedAgentsRetryStatusRetrying or BetaManagedAgentsRetryStatusExhausted or BetaManagedAgentsRetryStatusTerminal`

          What the client should do next. Always `exhausted`. Create a new session with another path, or change the sandbox. This error can end a running turn with the stop reason `retries_exhausted`. If the session is already idle, it keeps its stop reason, and no `session.status_idle` event follows.

          - `BetaManagedAgentsRetryStatusRetrying object`

            The server is retrying automatically. Client should wait; the same error type may fire again as retrying, then once as exhausted when the retry budget runs out.

          - `BetaManagedAgentsRetryStatusExhausted object`

            This turn is dead and the session returns to idle. Client may send a new prompt. User messages that the agent has not yet read stay queued for a later turn. If the session has `async_tools` enabled, it can stay `running` with no time limit. The client can send a new prompt before it goes idle, which can end open tool calls. It can also go idle with `requires_action` if a tool call still waits on the client.

          - `BetaManagedAgentsRetryStatusTerminal object`

            The session encountered a terminal error and will transition to `terminated` state.

      - `BetaManagedAgentsWorkingDirectoryErrorObject object`

        `working_directory` does not exist, and the user the session's tools run as may not create it. A retry cannot clear it: create a new session with another path, or change the sandbox.

        - `type: "working_directory_error"`

        - `message: string`

          Human-readable error description.

        - `path: string or null`

          The session's `working_directory`. Null when it could not be identified.

        - `retry_status: BetaManagedAgentsRetryStatusRetrying or BetaManagedAgentsRetryStatusExhausted or BetaManagedAgentsRetryStatusTerminal`

          What the client should do next. Always `exhausted`. Create a new session with another path, or change the sandbox. This error can end a running turn with the stop reason `retries_exhausted`. If the session is already idle, it keeps its stop reason, and no `session.status_idle` event follows.

          - `BetaManagedAgentsRetryStatusRetrying object`

            The server is retrying automatically. Client should wait; the same error type may fire again as retrying, then once as exhausted when the retry budget runs out.

          - `BetaManagedAgentsRetryStatusExhausted object`

            This turn is dead and the session returns to idle. Client may send a new prompt. User messages that the agent has not yet read stay queued for a later turn. If the session has `async_tools` enabled, it can stay `running` with no time limit. The client can send a new prompt before it goes idle, which can end open tool calls. It can also go idle with `requires_action` if a tool call still waits on the client.

          - `BetaManagedAgentsRetryStatusTerminal object`

            The session encountered a terminal error and will transition to `terminated` state.

    - `processed_at: string`

      Timestamp when the error occurred.

      format: date-time

  - `BetaManagedAgentsSessionStatusRescheduledEvent object`

    Indicates the session is recovering from an error state and is rescheduled for execution.

    - `type: "session.status_rescheduled"`

    - `id: string`

      Unique identifier for this event.

    - `processed_at: string`

      Timestamp of status change.

      format: date-time

  - `BetaManagedAgentsSessionStatusRunningEvent object`

    Indicates the session is actively running and the agent is working.

    - `type: "session.status_running"`

    - `id: string`

      Unique identifier for this event.

    - `processed_at: string`

      Timestamp of status change.

      format: date-time

  - `BetaManagedAgentsSessionStatusIdleEvent object`

    Indicates the agent has paused and is awaiting user input.

    - `type: "session.status_idle"`

    - `id: string`

      Unique identifier for this event.

    - `processed_at: string`

      Timestamp of status change.

      format: date-time

    - `stop_details: BetaManagedAgentsSessionRefusalStopDetails or null`

      Structured information about why the session stopped. `null` when there is nothing more to report.

      - `type: "refusal"`

      - `category: "cyber" or "bio" or "frontier_llm" or 3 more or null`

        The policy category that triggered the refusal, or `null` when there is no named category. New values can be added over time.

        - `"cyber"`

        - `"bio"`

        - `"frontier_llm"`

        - `"reasoning_extraction"`

        - `"general_harms"`

        - `"cryptanalysis"`

      - `explanation: string or null`

        Human-readable explanation of the refusal, or `null` when none is available. The wording can change, so do not parse it.

    - `stop_reason: BetaManagedAgentsSessionEndTurn or BetaManagedAgentsSessionRequiresAction or BetaManagedAgentsSessionRetriesExhausted or 2 more`

      - `BetaManagedAgentsSessionEndTurn object`

        The agent completed its turn naturally and is ready for the next user message.

        - `type: "end_turn"`

      - `BetaManagedAgentsSessionRequiresAction object`

        The agent is idle waiting on one or more blocking user-input events (tool confirmation, custom tool result, etc.). Resolving all of them transitions the session back to running. If the session has `async_tools` enabled, it can also go back to running after some of them are resolved, after an accepted `user.message`, or with no input from the client.

        - `type: "requires_action"`

        - `event_ids: array of string`

          The ids of events the agent is blocked on. Resolving fewer than all re-emits `session.status_idle` with the remainder. If the session has `async_tools` enabled, it can go to `running` first, and the next idle event can list other ids. Several idle events can list the same id, so execute each call only once.

      - `BetaManagedAgentsSessionRetriesExhausted object`

        The turn ended because repeated errors exhausted the retry budget or an error escalated to `retry_status: 'exhausted'`.

        - `type: "retries_exhausted"`

      - `BetaManagedAgentsSessionBudgetReached object`

        The agent stopped because the session's tracked list cost reached its budget, or because its usage includes a model with no list price (which the budget cannot measure). Raise the budget to continue — or, if raising is rejected because a model has no list price, remove the budget.

        - `type: "budget_reached"`

      - `BetaManagedAgentsSessionRefusal object`

        The turn ended because the model's response was refused, for example by a safety classifier.

        - `type: "refusal"`

  - `BetaManagedAgentsSessionStatusTerminatedEvent object`

    Indicates the session has terminated, either due to an error or completion.

    - `type: "session.status_terminated"`

    - `id: string`

      Unique identifier for this event.

    - `processed_at: string`

      Timestamp of status change.

      format: date-time

  - `BetaManagedAgentsSessionThreadCreatedEvent object`

    Emitted when a child thread is created. Written to the parent thread's output stream so clients observing the session see child creation.

    - `type: "session.thread_created"`

    - `id: string`

      Unique identifier for this event.

    - `agent_name: string`

      Name of the callable agent the thread runs.

    - `processed_at: string`

      Timestamp when the thread was created.

      format: date-time

    - `session_thread_id: string`

      Public `sthr_` ID of the newly created thread.

    - `workflow_run_id: string or null`

      Identifier of the workflow run that created the thread, or `null` for any other thread.

  - `BetaManagedAgentsSessionThreadStatusRunningEvent object`

    A session thread has begun executing. Emitted on the thread's own stream and cross-posted to the primary stream for child threads.

    - `type: "session.thread_status_running"`

    - `id: string`

      Unique identifier for this event.

    - `agent_name: string`

      Name of the agent the thread runs.

    - `processed_at: string`

      Timestamp of the status transition.

      format: date-time

    - `session_thread_id: string`

      Public sthr_ ID of the thread that started running.

  - `BetaManagedAgentsSessionThreadStatusIdleEvent object`

    A session thread has yielded and is awaiting input. Emitted on the thread's own stream and cross-posted to the primary stream for child threads.

    - `type: "session.thread_status_idle"`

    - `id: string`

      Unique identifier for this event.

    - `agent_name: string`

      Name of the agent the thread runs.

    - `processed_at: string`

      Timestamp of the status transition.

      format: date-time

    - `session_thread_id: string`

      Public sthr_ ID of the thread that went idle.

    - `stop_details: BetaManagedAgentsSessionRefusalStopDetails or null`

      Structured information about why the thread stopped. `null` when there is nothing more to report.

    - `stop_reason: BetaManagedAgentsSessionEndTurn or BetaManagedAgentsSessionRequiresAction or BetaManagedAgentsSessionRetriesExhausted or 2 more`

      - `BetaManagedAgentsSessionEndTurn object`

        The agent completed its turn naturally and is ready for the next user message.

      - `BetaManagedAgentsSessionRequiresAction object`

        The agent is idle waiting on one or more blocking user-input events (tool confirmation, custom tool result, etc.). Resolving all of them transitions the session back to running. If the session has `async_tools` enabled, it can also go back to running after some of them are resolved, after an accepted `user.message`, or with no input from the client.

      - `BetaManagedAgentsSessionRetriesExhausted object`

        The turn ended because repeated errors exhausted the retry budget or an error escalated to `retry_status: 'exhausted'`.

      - `BetaManagedAgentsSessionBudgetReached object`

        The agent stopped because the session's tracked list cost reached its budget, or because its usage includes a model with no list price (which the budget cannot measure). Raise the budget to continue — or, if raising is rejected because a model has no list price, remove the budget.

      - `BetaManagedAgentsSessionRefusal object`

        The turn ended because the model's response was refused, for example by a safety classifier.

  - `BetaManagedAgentsSessionThreadStatusTerminatedEvent object`

    A session thread has terminated and will accept no further input. Emitted on the thread's own stream and cross-posted to the primary stream for child threads.

    - `type: "session.thread_status_terminated"`

    - `id: string`

      Unique identifier for this event.

    - `agent_name: string`

      Name of the agent the thread runs.

    - `processed_at: string`

      Timestamp of the status transition.

      format: date-time

    - `session_thread_id: string`

      Public sthr_ ID of the thread that terminated.

  - `BetaManagedAgentsSessionThreadStatusRescheduledEvent object`

    A session thread hit a transient error and is retrying automatically. Emitted on the thread's own stream and cross-posted to the primary stream for child threads.

    - `type: "session.thread_status_rescheduled"`

    - `id: string`

      Unique identifier for this event.

    - `agent_name: string`

      Name of the agent the thread runs.

    - `processed_at: string`

      Timestamp of the status transition.

      format: date-time

    - `session_thread_id: string`

      Public sthr_ ID of the thread that is retrying.

  - `BetaManagedAgentsBedrockSessionUpdatedEvent object`

    Emitted when a session update changed at least one field. The new configuration applies from the next turn.

    - `type: "session.updated"`

    - `id: string`

      Unique identifier for this event.

      pattern: ^sevt_(local_)?01[1-9A-HJ-NP-Za-km-z]{22}$

    - `processed_at: string`

      Timestamp when the update was applied.

      format: date-time

    - `sent_by: BetaManagedAgentsCallerIdentity or null`

      The caller that made the update. Null when none was recorded.

    - `agent: optional BetaManagedAgentsBedrockSessionAgent`

      The session's effective agent configuration after the update. Present only when the update changed `agent` (tools or mcp_servers); when present it is the full materialised snapshot, not a diff.

      - `type: "agent"`

      - `id: string`

        Unique identifier of the agent.

      - `description: string or null`

        Description of what the agent does. Null if unset.

      - `mcp_servers: array of BetaManagedAgentsGatewayMCPServer`

        MCP servers the agent connects to.

        - `BetaManagedAgentsAWSAgentCoreGatewayMCPServer object`

          MCP server connection through an Amazon Bedrock AgentCore gateway as returned in API responses.

          - `type: "aws_agentcore_gateway"`

          - `gateway_arn: string`

            ARN of the gateway.

          - `name: string`

            Unique name of this server, referenced by mcp_toolset configurations.

      - `model: BetaManagedAgentsModelConfig`

        Model the agent uses.

        - `id: BetaManagedAgentsModel`

          The model that will power your agent.

          See [models](https://docs.anthropic.com/en/docs/models-overview) for additional details and options.

          - `"claude-opus-5-6"`

            Powerful intelligence for coding, knowledge work, and long-running agents

          - `"claude-sonnet-5-6"`

            Efficient model for coding and agents

          - `"claude-fable-5-2"`

            Built for the most ambitious work in coding, enterprise workflows, and the sciences

          - `"claude-haiku-5-5"`

            Fastest model for high-volume, real-time tasks

          - `"claude-sonnet-5-5"`

            Efficient model for coding and agents

          - `"claude-opus-5-5"`

            Powerful intelligence for coding, knowledge work, and long-running agents

          - `"claude-fable-5-1"`

            Frontier intelligence for ambitious tasks across coding, scientific discovery, and enterprise workflows

          - `"claude-sonnet-5"`

            Efficient model for coding and agents

          - `"claude-fable-5"`

            Next generation of intelligence for the hardest knowledge work and coding problems

          - `"claude-opus-5"`

            Powerful intelligence for long-running agents and coding

          - `"claude-opus-4-8"`

            Powerful intelligence for long-running agents and coding

          - `"claude-opus-4-7"`

            Powerful intelligence for long-running agents and coding

          - `"claude-opus-4-6"`

            Powerful intelligence for long-running agents and coding

          - `"claude-sonnet-4-6"`

            Best combination of speed and intelligence

          - `"claude-haiku-4-5"`

          - `"claude-haiku-4-5-20251001"`

          - `"claude-opus-4-5"`

            **Deprecated**: Will reach end-of-life on January 22, 2027. Please migrate to claude-opus-5-5. Visit https://docs.anthropic.com/en/docs/resources/model-deprecations for more information.

            Powerful intelligence for long-running agents and coding

          - `"claude-opus-4-5-20251101"`

            **Deprecated**: Will reach end-of-life on January 22, 2027. Please migrate to claude-opus-5-5. Visit https://docs.anthropic.com/en/docs/resources/model-deprecations for more information.

            Powerful intelligence for long-running agents and coding

          - `string`

        - `effort: optional BetaManagedAgentsEffortLow or BetaManagedAgentsEffortMedium or BetaManagedAgentsEffortHigh or 2 more`

          How hard Claude works on each inference call. One of `low`, `medium`, `high`, `xhigh`, `max`. Always present; resolved to the per-model default at save time when not supplied.

          - `BetaManagedAgentsEffortLow object`

            Low effort. Favors latency over reasoning depth.

            - `type: "low"`

          - `BetaManagedAgentsEffortMedium object`

            Medium effort. Balances latency and reasoning depth.

            - `type: "medium"`

          - `BetaManagedAgentsEffortHigh object`

            High effort. Favors reasoning depth.

            - `type: "high"`

          - `BetaManagedAgentsEffortXHigh object`

            Extra-high effort. Not all models accept this level.

            - `type: "xhigh"`

          - `BetaManagedAgentsEffortMax object`

            Maximum effort. Favors reasoning depth over latency.

            - `type: "max"`

        - `inference_geo: optional string`

          Geographic region for model inference. When unset, requests fall through to the workspace's default_inference_geo.

        - `speed: optional "standard" or "fast"`

          Inference speed mode. `fast` provides significantly faster output token generation at premium pricing. Defaults to `standard`. Not all models support `fast`; invalid combinations are rejected at create time.

          - `"standard"`

          - `"fast"`

      - `multiagent: BetaManagedAgentsBedrockSessionMultiagent or null`

        Resolved multiagent orchestration configuration. Null when the agent is single-threaded.

        - `BetaManagedAgentsBedrockSessionMultiagentCoordinator object`

          Resolved coordinator topology with full agent definitions for each roster member.

          - `type: "coordinator"`

          - `agents: array of BetaManagedAgentsBedrockSessionRosterEntry`

            Full `agent` definitions the coordinator may spawn as session threads.

            - `BetaManagedAgentsBedrockSessionThreadAgent object`

              Resolved `agent` definition for a single `session_thread` on Amazon Bedrock. Snapshot of the agent at thread creation time. The multiagent roster is not repeated here; read it from the session's `agent`.

              - `type: "agent"`

              - `id: string`

                Unique identifier of the agent.

              - `description: string or null`

                Description of what the agent does. Null if unset.

              - `mcp_servers: array of BetaManagedAgentsGatewayMCPServer`

                MCP servers the agent connects to.

                - `BetaManagedAgentsAWSAgentCoreGatewayMCPServer object`

                  MCP server connection through an Amazon Bedrock AgentCore gateway as returned in API responses.

              - `model: BetaManagedAgentsModelConfig`

                Model the agent uses.

              - `name: string`

                Human-readable name of the agent.

              - `skills: array of BetaManagedAgentsSandboxSkill`

                Folders of skills available to the agent, with `{session_id}` filled in.

                - `BetaManagedAgentsSandboxPathSkill object`

                  A folder in the session's sandbox that contains skills, as returned in API responses.

                  - `type: "sandbox_path"`

                  - `path: string`

                    Absolute path of the folder.

                - `BetaManagedAgentsS3MountSkill object`

                  An S3 folder that contains skills, as returned in API responses.

                  - `type: "s3_mount"`

                  - `mount_path: string`

                    Where the folder is mounted in the sandbox.

                  - `region: string`

                    AWS Region of the bucket.

                  - `s3_uri: string`

                    The S3 folder, with exactly one trailing `/`. `{session_id}` is returned as written.

              - `system: string or null`

                System prompt. Null if unset.

              - `tools: array of BetaManagedAgentsBedrockAgentTool`

                Tool configurations available to the agent.

                - `BetaManagedAgentsAgentToolset20260401 object`

                  - `type: "agent_toolset_20260401"`

                  - `configs: array of BetaManagedAgentsAgentToolConfig`

                    - `BetaManagedAgentsBashToolConfig object`

                      Configuration for the bash tool.

                      - `type: "bash"`

                      - `enabled: boolean`

                      - `name: "bash"`

                      - `permission_policy: BetaManagedAgentsAlwaysAllowPolicy or BetaManagedAgentsAlwaysAskPolicy or BetaManagedAgentsAutoPolicy`

                        Permission policy for tool execution.

                        - `BetaManagedAgentsAlwaysAllowPolicy object`

                          Tool calls are automatically approved without user confirmation.

                          - `type: "always_allow"`

                        - `BetaManagedAgentsAlwaysAskPolicy object`

                          Tool calls require user confirmation before execution.

                          - `type: "always_ask"`

                        - `BetaManagedAgentsAutoPolicy object`

                          The server decides each tool call individually: it judges, from the tool, its input, and the session content so far, whether the call is safe to execute or high-risk, and evaluates it to allow when judged safe and to deny when judged high-risk. A call the server cannot reach a judgement on evaluates to ask, or for some causes to deny, for example when the organization is out of credits or has reached a spend limit.

                          - `type: "auto"`

                    - `BetaManagedAgentsEditToolConfig object`

                      Configuration for the edit tool.

                      - `type: "edit"`

                      - `enabled: boolean`

                      - `name: "edit"`

                      - `permission_policy: BetaManagedAgentsAlwaysAllowPolicy or BetaManagedAgentsAlwaysAskPolicy or BetaManagedAgentsAutoPolicy`

                        Permission policy for tool execution.

                        - `BetaManagedAgentsAlwaysAllowPolicy object`

                          Tool calls are automatically approved without user confirmation.

                        - `BetaManagedAgentsAlwaysAskPolicy object`

                          Tool calls require user confirmation before execution.

                        - `BetaManagedAgentsAutoPolicy object`

                          The server decides each tool call individually: it judges, from the tool, its input, and the session content so far, whether the call is safe to execute or high-risk, and evaluates it to allow when judged safe and to deny when judged high-risk. A call the server cannot reach a judgement on evaluates to ask, or for some causes to deny, for example when the organization is out of credits or has reached a spend limit.

                    - `BetaManagedAgentsReadToolConfig object`

                      Configuration for the read tool.

                      - `type: "read"`

                      - `enabled: boolean`

                      - `name: "read"`

                      - `permission_policy: BetaManagedAgentsAlwaysAllowPolicy or BetaManagedAgentsAlwaysAskPolicy or BetaManagedAgentsAutoPolicy`

                        Permission policy for tool execution.

                        - `BetaManagedAgentsAlwaysAllowPolicy object`

                          Tool calls are automatically approved without user confirmation.

                        - `BetaManagedAgentsAlwaysAskPolicy object`

                          Tool calls require user confirmation before execution.

                        - `BetaManagedAgentsAutoPolicy object`

                          The server decides each tool call individually: it judges, from the tool, its input, and the session content so far, whether the call is safe to execute or high-risk, and evaluates it to allow when judged safe and to deny when judged high-risk. A call the server cannot reach a judgement on evaluates to ask, or for some causes to deny, for example when the organization is out of credits or has reached a spend limit.

                    - `BetaManagedAgentsWriteToolConfig object`

                      Configuration for the write tool.

                      - `type: "write"`

                      - `enabled: boolean`

                      - `name: "write"`

                      - `permission_policy: BetaManagedAgentsAlwaysAllowPolicy or BetaManagedAgentsAlwaysAskPolicy or BetaManagedAgentsAutoPolicy`

                        Permission policy for tool execution.

                        - `BetaManagedAgentsAlwaysAllowPolicy object`

                          Tool calls are automatically approved without user confirmation.

                        - `BetaManagedAgentsAlwaysAskPolicy object`

                          Tool calls require user confirmation before execution.

                        - `BetaManagedAgentsAutoPolicy object`

                          The server decides each tool call individually: it judges, from the tool, its input, and the session content so far, whether the call is safe to execute or high-risk, and evaluates it to allow when judged safe and to deny when judged high-risk. A call the server cannot reach a judgement on evaluates to ask, or for some causes to deny, for example when the organization is out of credits or has reached a spend limit.

                    - `BetaManagedAgentsGlobToolConfig object`

                      Configuration for the glob tool.

                      - `type: "glob"`

                      - `enabled: boolean`

                      - `name: "glob"`

                      - `permission_policy: BetaManagedAgentsAlwaysAllowPolicy or BetaManagedAgentsAlwaysAskPolicy or BetaManagedAgentsAutoPolicy`

                        Permission policy for tool execution.

                        - `BetaManagedAgentsAlwaysAllowPolicy object`

                          Tool calls are automatically approved without user confirmation.

                        - `BetaManagedAgentsAlwaysAskPolicy object`

                          Tool calls require user confirmation before execution.

                        - `BetaManagedAgentsAutoPolicy object`

                          The server decides each tool call individually: it judges, from the tool, its input, and the session content so far, whether the call is safe to execute or high-risk, and evaluates it to allow when judged safe and to deny when judged high-risk. A call the server cannot reach a judgement on evaluates to ask, or for some causes to deny, for example when the organization is out of credits or has reached a spend limit.

                    - `BetaManagedAgentsGrepToolConfig object`

                      Configuration for the grep tool.

                      - `type: "grep"`

                      - `enabled: boolean`

                      - `name: "grep"`

                      - `permission_policy: BetaManagedAgentsAlwaysAllowPolicy or BetaManagedAgentsAlwaysAskPolicy or BetaManagedAgentsAutoPolicy`

                        Permission policy for tool execution.

                        - `BetaManagedAgentsAlwaysAllowPolicy object`

                          Tool calls are automatically approved without user confirmation.

                        - `BetaManagedAgentsAlwaysAskPolicy object`

                          Tool calls require user confirmation before execution.

                        - `BetaManagedAgentsAutoPolicy object`

                          The server decides each tool call individually: it judges, from the tool, its input, and the session content so far, whether the call is safe to execute or high-risk, and evaluates it to allow when judged safe and to deny when judged high-risk. A call the server cannot reach a judgement on evaluates to ask, or for some causes to deny, for example when the organization is out of credits or has reached a spend limit.

                    - `BetaManagedAgentsWebFetchToolConfig object`

                      Configuration for the web_fetch tool.

                      - `type: "web_fetch"`

                      - `enabled: boolean`

                      - `name: "web_fetch"`

                      - `permission_policy: BetaManagedAgentsAlwaysAllowPolicy or BetaManagedAgentsAlwaysAskPolicy or BetaManagedAgentsAutoPolicy`

                        Permission policy for tool execution.

                        - `BetaManagedAgentsAlwaysAllowPolicy object`

                          Tool calls are automatically approved without user confirmation.

                        - `BetaManagedAgentsAlwaysAskPolicy object`

                          Tool calls require user confirmation before execution.

                        - `BetaManagedAgentsAutoPolicy object`

                          The server decides each tool call individually: it judges, from the tool, its input, and the session content so far, whether the call is safe to execute or high-risk, and evaluates it to allow when judged safe and to deny when judged high-risk. A call the server cannot reach a judgement on evaluates to ask, or for some causes to deny, for example when the organization is out of credits or has reached a spend limit.

                      - `url_sources: BetaManagedAgentsWebFetchURLSources or null`

                        Which sources contribute URLs the tool may fetch, always in the object form. Null when not set, which allows every source.

                        - `client_tool_results: BetaManagedAgentsWebFetchURLSourceToolFilter or null`

                          Which custom tools' results contribute URLs that may be fetched. Null when not set, which allows every custom tool's results.

                          - `BetaManagedAgentsWebFetchURLSourceAll object`

                            Every URL from this source may be fetched. This is the default.

                            - `type: "all"`

                          - `BetaManagedAgentsWebFetchURLSourceNone object`

                            This source contributes no URLs that may be fetched.

                            - `type: "none"`

                          - `BetaManagedAgentsWebFetchURLSourceOnly object`

                            Only the named tools' results contribute URLs that may be fetched.

                            - `type: "only"`

                            - `tools: array of BetaManagedAgentsWebFetchURLSourceToolReference`

                              The tools whose results contribute. Between 1 and 128 entries, each with a different name. An empty list is rejected; use "none" to allow no tool's results.

                              - `type: "tool_reference"`

                                Must be "tool_reference".

                              - `name: string`

                                Name of the tool. Compared exactly, so upper and lower case letters are different.

                                minLength: 1, maxLength: 128

                          - `BetaManagedAgentsWebFetchURLSourceExcept object`

                            Every tool's results contribute URLs that may be fetched, except the named tools' results.

                            - `type: "except"`

                            - `tools: array of BetaManagedAgentsWebFetchURLSourceToolReference`

                              The tools whose results do not contribute. Between 1 and 128 entries, each with a different name. An empty list is rejected; use "all" to leave out no tool's results.

                              - `type: "tool_reference"`

                                Must be "tool_reference".

                              - `name: string`

                                Name of the tool. Compared exactly, so upper and lower case letters are different.

                                minLength: 1, maxLength: 128

                        - `server_tool_results: BetaManagedAgentsWebFetchURLSourceToolFilter or null`

                          Which of the web_search and web_fetch tools' results contribute URLs that may be fetched. Null when not set, which allows both.

                        - `user_input: BetaManagedAgentsWebFetchURLSourceUserInput or null`

                          Whether URLs in the text of user messages may be fetched. Null when not set, which allows them.

                          - `BetaManagedAgentsWebFetchURLSourceAll object`

                            Every URL from this source may be fetched. This is the default.

                          - `BetaManagedAgentsWebFetchURLSourceNone object`

                            This source contributes no URLs that may be fetched.

                      - `allowed_domains: optional array of string`

                      - `blocked_domains: optional array of string`

                      - `max_content_tokens: optional number or null`

                        format: int32

                    - `BetaManagedAgentsWebSearchToolConfig object`

                      Configuration for the web_search tool.

                      - `type: "web_search"`

                      - `enabled: boolean`

                      - `name: "web_search"`

                      - `permission_policy: BetaManagedAgentsAlwaysAllowPolicy or BetaManagedAgentsAlwaysAskPolicy or BetaManagedAgentsAutoPolicy`

                        Permission policy for tool execution.

                        - `BetaManagedAgentsAlwaysAllowPolicy object`

                          Tool calls are automatically approved without user confirmation.

                        - `BetaManagedAgentsAlwaysAskPolicy object`

                          Tool calls require user confirmation before execution.

                        - `BetaManagedAgentsAutoPolicy object`

                          The server decides each tool call individually: it judges, from the tool, its input, and the session content so far, whether the call is safe to execute or high-risk, and evaluates it to allow when judged safe and to deny when judged high-risk. A call the server cannot reach a judgement on evaluates to ask, or for some causes to deny, for example when the organization is out of credits or has reached a spend limit.

                      - `allowed_domains: optional array of string`

                      - `blocked_domains: optional array of string`

                      - `user_location: optional BetaManagedAgentsUserLocation or null`

                        Approximate user location for search result localization.

                        - `type: "approximate"`

                          Location precision. Only "approximate" is supported.

                        - `city: optional string or null`

                          City name.

                          minLength: 1, maxLength: 255

                        - `country: optional string or null`

                          Two-letter ISO 3166-1 country code, uppercase.

                          pattern: ^[A-Z]{2}$

                        - `region: optional string or null`

                          Region or state name.

                          minLength: 1, maxLength: 255

                        - `timezone: optional string or null`

                          IANA timezone identifier, e.g. "America/Los_Angeles".

                          minLength: 1, maxLength: 255

                  - `default_config: BetaManagedAgentsAgentToolsetDefaultConfig`

                    Resolved default configuration for agent tools.

                    - `enabled: boolean`

                    - `permission_policy: BetaManagedAgentsAlwaysAllowPolicy or BetaManagedAgentsAlwaysAskPolicy or BetaManagedAgentsAutoPolicy`

                      Permission policy for tool execution.

                      - `BetaManagedAgentsAlwaysAllowPolicy object`

                        Tool calls are automatically approved without user confirmation.

                      - `BetaManagedAgentsAlwaysAskPolicy object`

                        Tool calls require user confirmation before execution.

                      - `BetaManagedAgentsAutoPolicy object`

                        The server decides each tool call individually: it judges, from the tool, its input, and the session content so far, whether the call is safe to execute or high-risk, and evaluates it to allow when judged safe and to deny when judged high-risk. A call the server cannot reach a judgement on evaluates to ask, or for some causes to deny, for example when the organization is out of credits or has reached a spend limit.

                - `BetaManagedAgentsMCPToolset object`

                  - `type: "mcp_toolset"`

                  - `configs: array of BetaManagedAgentsMCPToolConfig`

                    - `enabled: boolean`

                    - `name: string`

                    - `permission_policy: BetaManagedAgentsAlwaysAllowPolicy or BetaManagedAgentsAlwaysAskPolicy or BetaManagedAgentsAutoPolicy`

                      Permission policy for tool execution.

                      - `BetaManagedAgentsAlwaysAllowPolicy object`

                        Tool calls are automatically approved without user confirmation.

                      - `BetaManagedAgentsAlwaysAskPolicy object`

                        Tool calls require user confirmation before execution.

                      - `BetaManagedAgentsAutoPolicy object`

                        The server decides each tool call individually: it judges, from the tool, its input, and the session content so far, whether the call is safe to execute or high-risk, and evaluates it to allow when judged safe and to deny when judged high-risk. A call the server cannot reach a judgement on evaluates to ask, or for some causes to deny, for example when the organization is out of credits or has reached a spend limit.

                  - `default_config: BetaManagedAgentsMCPToolsetDefaultConfig`

                    Resolved default configuration for all tools from an MCP server.

                    - `enabled: boolean`

                    - `permission_policy: BetaManagedAgentsAlwaysAllowPolicy or BetaManagedAgentsAlwaysAskPolicy or BetaManagedAgentsAutoPolicy`

                      Permission policy for tool execution.

                      - `BetaManagedAgentsAlwaysAllowPolicy object`

                        Tool calls are automatically approved without user confirmation.

                      - `BetaManagedAgentsAlwaysAskPolicy object`

                        Tool calls require user confirmation before execution.

                      - `BetaManagedAgentsAutoPolicy object`

                        The server decides each tool call individually: it judges, from the tool, its input, and the session content so far, whether the call is safe to execute or high-risk, and evaluates it to allow when judged safe and to deny when judged high-risk. A call the server cannot reach a judgement on evaluates to ask, or for some causes to deny, for example when the organization is out of credits or has reached a spend limit.

                  - `mcp_server_name: string`

                - `BetaManagedAgentsCustomTool object`

                  A custom tool as returned in API responses.

                  - `type: "custom"`

                  - `description: string`

                  - `input_schema: BetaManagedAgentsCustomToolInputSchema`

                    JSON Schema for custom tool input parameters.

                    - `type: "object"`

                    - `properties: optional map[unknown] or null`

                    - `required: optional array of string or null`

                  - `name: string`

                  - `permission_policy: optional BetaManagedAgentsAlwaysAllowPolicy or BetaManagedAgentsAlwaysAskPolicy or BetaManagedAgentsAutoPolicy`

                    Permission policy for this tool. Can be absent when none was set, which means always_allow.

                    - `BetaManagedAgentsAlwaysAllowPolicy object`

                      Tool calls are automatically approved without user confirmation.

                    - `BetaManagedAgentsAlwaysAskPolicy object`

                      Tool calls require user confirmation before execution.

                    - `BetaManagedAgentsAutoPolicy object`

                      The server decides each tool call individually: it judges, from the tool, its input, and the session content so far, whether the call is safe to execute or high-risk, and evaluates it to allow when judged safe and to deny when judged high-risk. A call the server cannot reach a judgement on evaluates to ask, or for some causes to deny, for example when the organization is out of credits or has reached a spend limit.

                - `BetaManagedAgentsMemoryToolset20261030 object`

                  The memory toolset of an agent, with every default filled in.

                  - `type: "memory_toolset_20261030"`

                  - `configs: array of BetaManagedAgentsMemoryToolConfig`

                    The entries the request sent, in its order. Empty if it sent none.

                    - `type: BetaManagedAgentsMemoryToolName`

                      The same value as `name`.

                      - `"memory_list"`

                      - `"memory_read"`

                      - `"memory_search"`

                      - `"memory_write"`

                      - `"memory_str_replace"`

                      - `"memory_append"`

                      - `"memory_delete"`

                    - `enabled: boolean`

                    - `name: BetaManagedAgentsMemoryToolName`

                      Memory tool identifier. `memory_list`, `memory_read` and `memory_search` read. `memory_write`, `memory_str_replace`, `memory_append` and `memory_delete` write.

                    - `permission_policy: BetaManagedAgentsAlwaysAllowPolicy or BetaManagedAgentsAlwaysAskPolicy or BetaManagedAgentsAutoPolicy`

                      Permission policy for tool execution.

                      - `BetaManagedAgentsAlwaysAllowPolicy object`

                        Tool calls are automatically approved without user confirmation.

                      - `BetaManagedAgentsAlwaysAskPolicy object`

                        Tool calls require user confirmation before execution.

                      - `BetaManagedAgentsAutoPolicy object`

                        The server decides each tool call individually: it judges, from the tool, its input, and the session content so far, whether the call is safe to execute or high-risk, and evaluates it to allow when judged safe and to deny when judged high-risk. A call the server cannot reach a judgement on evaluates to ask, or for some causes to deny, for example when the organization is out of credits or has reached a spend limit.

                  - `default_config: BetaManagedAgentsAgentToolsetDefaultConfig`

                    Resolved default configuration for agent tools.

              - `version: number`

                Version of the agent the snapshot was taken from.

                format: int32

      - `name: string`

        Human-readable name of the agent.

      - `skills: array of BetaManagedAgentsSandboxSkill`

        Folders of skills available to the agent, with `{session_id}` filled in.

        - `BetaManagedAgentsSandboxPathSkill object`

          A folder in the session's sandbox that contains skills, as returned in API responses.

        - `BetaManagedAgentsS3MountSkill object`

          An S3 folder that contains skills, as returned in API responses.

      - `system: string or null`

        System prompt. Null if unset.

      - `tools: array of BetaManagedAgentsBedrockAgentTool`

        Tool configurations available to the agent.

        - `BetaManagedAgentsAgentToolset20260401 object`

        - `BetaManagedAgentsMCPToolset object`

        - `BetaManagedAgentsCustomTool object`

          A custom tool as returned in API responses.

        - `BetaManagedAgentsMemoryToolset20261030 object`

          The memory toolset of an agent, with every default filled in.

      - `version: number`

        Version of the agent the session was created from.

        format: int32

    - `budget: optional BetaManagedAgentsBudgetLimit or null`

      The session's budget after the update: the new budget when set or replaced, or null when the update removed it. Present only when the update changed the budget.

      - `type: "limit"`

      - `max_list_cost: BetaMonetaryAmount`

        Maximum list cost the session may accrue. List price is used regardless of any negotiated discount, so the cap fires at or before the actual charge.

        - `amount: string`

          Amount in minor units of the currency, as an integer decimal string with no leading zeros: "2500" is $25.00 and "50" is fifty cents. A string rather than a number so no float rounding is ever applied.

          maxLength: 19, pattern: ^(0|[1-9]\d*)$

        - `currency: BetaCurrency`

          Uppercase ISO-4217 currency code. `USD` is the only currency currently supported; the accepted set is closed and grows only when a new currency is priced.

    - `metadata: optional map[string]`

      The session's full metadata after the update, when this field has entries. If the field is absent or `{}`, the metadata did not change or was cleared. To get the metadata, read the session.

    - `title: optional string`

      The session's new title. Present only when the update changed it.

  - `BetaManagedAgentsSessionDeletedEvent object`

    Emitted when a session has been deleted. Terminates any active event stream — no further events will be emitted for this session.

    - `type: "session.deleted"`

    - `id: string`

      Unique identifier for this event.

    - `processed_at: string`

      Timestamp when the session was deleted.

      format: date-time

  - `BetaManagedAgentsSessionUsageEvent object`

    Periodic snapshot of the session's cumulative usage and tracked list cost.

    - `type: "session.usage"`

    - `id: string`

      Unique identifier for this event.

    - `processed_at: string`

      Timestamp when the snapshot was taken.

      format: date-time

    - `usage: BetaManagedAgentsSessionUsageSnapshot`

      The session's cumulative usage at the snapshot time.

      - `active_seconds: optional number`

        Cumulative time in seconds during which the session had at least one thread in running status. Overlapping activity from concurrent threads is counted once. This is the duration the session's runtime cost is priced on.

        format: double

      - `cache_creation: optional BetaManagedAgentsCacheCreationUsage`

        Tokens used to create prompt cache entries, broken down by cache TTL.

        - `ephemeral_1h_input_tokens: optional number`

          Tokens used to create 1-hour ephemeral cache entries.

          format: int64

        - `ephemeral_5m_input_tokens: optional number`

          Tokens used to create 5-minute ephemeral cache entries.

          format: int64

      - `cache_read_input_tokens: optional number`

        Total tokens read from prompt cache.

        format: int64

      - `input_tokens: optional number`

        Total input tokens consumed across all turns.

        format: int64

      - `list_cost: optional BetaMonetaryAmount`

        Cumulative list cost of the session across all turns, priced at public list rates.

      - `output_tokens: optional number`

        Total output tokens generated across all turns.

        format: int64

      - `server_tool_use: optional BetaManagedAgentsServerToolUsage`

        Cumulative server-executed tool usage across all turns.

        - `web_fetch_requests: optional number`

          Number of server-executed web fetch requests.

          format: int32

        - `web_search_requests: optional number`

          Number of server-executed web search requests.

          format: int32

    - `budget: optional BetaManagedAgentsBudgetLimit or null`

      The session's configured budget at the snapshot time, or null when the session has no budget.

  - `BetaManagedAgentsBedrockAgentMCPElicitationEvent object`

    An MCP server needs a person to act before it can finish a tool call, for example to sign in or give consent at a link. MCP calls this an elicitation. The person is the one who signed in through an identity provider and created the session: the `person_actor` in the session's `created_by`. The service sends this event only on a session that a person created and whose agent names a gateway that takes the person's token. On any other session, for example one whose `created_by` is a `role_actor`, a tool call whose MCP server asks ends with an error result.

    Show the request to the person, then send a `user.mcp_elicitation_response` event. Until then, or until a `user.interrupt` reaches the thread, the call waits. Such an interrupt ends the tool call with an error result, and the service applies no answer after it. The wait has no default answer and no time limit, but you can answer only while the session accepts events: a terminated or archived session accepts none. If the person needs a new link, send `accept`. A new link comes only if the MCP server asks again.

    Act on this event when it arrives. Do not wait for `session.status_idle`, which comes only when every thread is idle. The `session.thread_status_idle` event of the waiting thread has `stop_reason.type` `requires_action`, and its `stop_reason.event_ids` holds this event's id.

    - `type: "agent.mcp_elicitation"`

    - `id: string`

      Identifier for this event. A child thread's event has two copies, one in each stream, with the same id. A `user.mcp_elicitation_response` names it in `mcp_elicitation_id`.

      pattern: ^sevt_(local_)?01[1-9A-HJ-NP-Za-km-z]{22}$

    - `mcp_server_name: string`

      Name of the MCP server that asks. It is the same name as on the `agent.mcp_tool_use` event of the waiting call, and it names an entry of `mcp_servers` on the agent whose thread made the call.

    - `mcp_tool_use_id: string`

      The id of the `agent.mcp_tool_use` event of the waiting call. That event has the tool's name. If a child thread made the call, that event may be in the child thread's stream and not in the primary thread's stream. On the primary thread's copy of this event, `session_thread_id` names that thread.

      pattern: ^sevt_(local_)?01[1-9A-HJ-NP-Za-km-z]{22}$

    - `processed_at: string`

      Timestamp when this event was processed.

      format: date-time

    - `request: BetaManagedAgentsBedrockMCPElicitationRequest`

      What the MCP server asks the person to do.

      - `BetaManagedAgentsBedrockMCPElicitationURLRequest object`

        A link that the MCP server asks the person to open. The MCP server writes both the link and the message, and the service checks the form of the link and its host, not the page that it leads to. Every AWS account shares that host, so the host does not show who made the link or where it leads. Treat the link and the message as untrusted content from the MCP server. Show the person the whole link and which MCP server asks (`mcp_server_name` on the `agent.mcp_elicitation` event). Do not fetch or open the link until the person chooses to. Open it in a browser view that neither your application nor a model can read.

        - `type: "url"`

        - `message: string`

          Plain text from the MCP server, at most 10,000 characters. Empty when the MCP server gave none. The service takes the link out of this text: a word that holds the link's host reads `[link removed]`, and the whole text reads `[link removed]` when another word holds a part of the link that can be secret. Show it as plain text. Do not turn any address in it into a clickable link.

        - `url: string or null`

          The link, an `https` address of at most 8,192 bytes on the host `bedrock-agentcore.{region}.amazonaws.com`, where `{region}` is the AWS Region in the gateway's `gateway_arn`, with no port, user name or password. Only the person who created the session can read it. Every other caller gets null: to get the link, your application must read this event while signed in as that person.

    - `session_thread_id: string or null`

      The id of the child thread that made the call. It has a value only on the copy of this event in the primary thread's stream. Null on the child thread's own stream, and when the primary thread made the call. Both copies have the same `id`, so answer once.

      pattern: ^sthr_(local_)?01[1-9A-HJ-NP-Za-km-z]{22}$

  - `BetaManagedAgentsBedrockUserMCPElicitationResponseEvent object`

    An answer to an `agent.mcp_elicitation`, as the service returns it. The event list holds only the answer that the service applied. The response to your send-events request holds this event for every answer, even for an answer that the service did not apply.

    - `type: "user.mcp_elicitation_response"`

    - `id: string`

      Unique identifier for this event.

      pattern: ^sevt_(local_)?01[1-9A-HJ-NP-Za-km-z]{22}$

    - `mcp_elicitation_id: string`

      The id of the `agent.mcp_elicitation` event that this answers.

      pattern: ^sevt_(local_)?01[1-9A-HJ-NP-Za-km-z]{22}$

    - `processed_at: string or null`

      Timestamp when the service applied the answer. Null until then, so it is always null in the response to your send-events request.

      format: date-time

    - `response: BetaManagedAgentsBedrockMCPElicitationResponse`

      The answer. More types can be added: if you read a type that you do not recognize, treat the elicitation as answered.

      - `BetaManagedAgentsBedrockMCPElicitationAccept object`

        Send this in any of three cases: your application has completed the consent (see the parameters of `user.mcp_elicitation_response`), the person has already given the same consent at a different link, or the person needs a new link. The service then makes the tool call again with the same input, and writes no second `agent.mcp_tool_use` event. If the tool is by then removed or disabled, or the `mcp_servers` entry of that name has changed, the service does not make the call, and the tool call ends with an error result. If the first call already changed something, that change can happen twice. `accept` does not show that the consent succeeded: only the MCP server knows that, and it can ask again with a new `agent.mcp_elicitation`.

        - `type: "accept"`

      - `BetaManagedAgentsBedrockMCPElicitationDecline object`

        The person said no. The tool call ends with an error result.

        - `type: "decline"`

      - `BetaManagedAgentsBedrockMCPElicitationCancel object`

        The person left without choosing. The tool call ends with an error result.

        - `type: "cancel"`

    - `sent_by: BetaManagedAgentsCallerIdentity or null`

      The caller that sent this event. Null when no sender was recorded.

    - `session_thread_id: string or null`

      The id of the child thread that waited. Null if the primary thread made the call. It can also be null in the response to your send-events request, for an answer that the service did not apply. This event is in the primary thread's stream.

      pattern: ^sthr_(local_)?01[1-9A-HJ-NP-Za-km-z]{22}$

  - `BetaManagedAgentsSpanModelRequestStartEvent object`

    Emitted when a model request is initiated by the agent.

    - `type: "span.model_request_start"`

    - `id: string`

      Unique identifier for this event.

    - `processed_at: string`

      Timestamp when the model request started.

      format: date-time

  - `BetaManagedAgentsSpanModelRequestEndEvent object`

    Emitted when a model request completes.

    - `type: "span.model_request_end"`

    - `id: string`

      Unique identifier for this event.

    - `is_error: boolean or null`

      Whether the model request resulted in an error.

    - `model_request_start_id: string`

      The id of the corresponding `span.model_request_start` event.

    - `model_usage: BetaManagedAgentsSpanModelUsage`

      Token usage for this model request.

      - `cache_creation_input_tokens: number`

        Tokens used to create prompt cache in this request.

        format: int32

      - `cache_read_input_tokens: number`

        Tokens read from prompt cache in this request.

        format: int32

      - `input_tokens: number`

        Input tokens consumed by this request.

        format: int32

      - `output_tokens: number`

        Output tokens generated by this request.

        format: int32

      - `speed: optional "standard" or "fast" or null`

        Inference speed tier this request actually ran at. Mirrors `usage.speed` on /v1/messages. Only present when the fast-mode beta is active.

        - `"standard"`

        - `"fast"`

    - `processed_at: string`

      Timestamp when the model request completed.

      format: date-time

  - `BetaManagedAgentsSpanOutcomeEvaluationStartEvent object`

    Emitted when an outcome evaluation cycle begins.

    - `type: "span.outcome_evaluation_start"`

    - `id: string`

      Unique identifier for this event.

    - `iteration: number`

      0-indexed revision cycle. 0 is the first evaluation; 1 is the re-evaluation after the first revision; etc.

      format: int32

    - `outcome_id: string`

      The `outc_` ID of the outcome being evaluated.

    - `processed_at: string`

      Timestamp when outcome evaluation started.

      format: date-time

  - `BetaManagedAgentsSpanOutcomeEvaluationOngoingEvent object`

    Periodic heartbeat emitted while an outcome evaluation cycle is in progress. Distinguishes 'evaluation is actively running' from 'evaluation is stuck' between the corresponding `span.outcome_evaluation_start` and `span.outcome_evaluation_end` events.

    - `type: "span.outcome_evaluation_ongoing"`

    - `id: string`

      Unique identifier for this event.

    - `iteration: number`

      0-indexed revision cycle, matching the corresponding `span.outcome_evaluation_start`.

      format: int32

    - `outcome_id: string`

      The `outc_` ID of the outcome being evaluated.

    - `processed_at: string`

      Timestamp when this heartbeat was emitted.

      format: date-time

  - `BetaManagedAgentsSpanOutcomeEvaluationEndEvent object`

    Emitted when an outcome evaluation cycle completes. Carries the verdict and aggregate token usage. A verdict of `needs_revision` means another evaluation cycle follows; `satisfied`, `max_iterations_reached`, `failed`, or `interrupted` are terminal — no further evaluation cycles follow.

    - `type: "span.outcome_evaluation_end"`

    - `id: string`

      Unique identifier for this event.

    - `explanation: string`

      Human-readable explanation of the verdict. For `needs_revision`, describes which criteria failed and why.

    - `iteration: number`

      0-indexed revision cycle, matching the corresponding `span.outcome_evaluation_start`.

      format: int32

    - `outcome_evaluation_start_id: string`

      The id of the corresponding `span.outcome_evaluation_start` event.

    - `outcome_id: string`

      The `outc_` ID of the outcome being evaluated.

    - `processed_at: string`

      Timestamp when outcome evaluation ended.

      format: date-time

    - `result: string`

      Evaluation verdict. 'satisfied': criteria met, session goes idle. 'needs_revision': criteria not met, another revision cycle follows. 'max_iterations_reached': evaluation budget exhausted with criteria still unmet — one final acknowledgment turn follows before the session goes idle, but no further evaluation runs. 'failed': grader determined the rubric does not apply to the deliverables. 'interrupted': user sent an interrupt while evaluation was in progress.

    - `usage: BetaManagedAgentsSpanModelUsage`

      Aggregate token usage for this evaluation cycle. Sums across all grader model requests within the cycle.

- `next_page: optional string`

  Opaque cursor for the next page. Omitted when there are no more results.

  pattern: ^page_[A-Za-z0-9_-]+$

#### Example

```bash
curl https://bedrock.$AWS_REGION.amazonaws.com/anthropic/v1/sessions/$SESSION_ID/events \
    -H 'anthropic-version: 2026-10-21' \
    -H 'anthropic-beta: managed-agents-2026-04-01' \
    --aws-sigv4 "aws:amz:$AWS_REGION:bedrock" \
    --user "$AWS_ACCESS_KEY_ID:$AWS_SECRET_ACCESS_KEY" \
    -H "x-amz-security-token: $AWS_SESSION_TOKEN"
```

##### Response (200)

```json
{
  "data": [
    {
      "id": "sevt_011CZkZGPp1iBcp4kaQSihUm",
      "content": [
        {
          "text": "Summarize claim 2291.",
          "type": "text"
        }
      ],
      "sent_by": {
        "arn": "arn:aws:iam::111122223333:role/ExampleRole",
        "role_id": "AROAEXAMPLEID",
        "type": "role_actor"
      },
      "type": "user.message",
      "processed_at": "2026-03-15T10:00:00Z"
    }
  ],
  "next_page": "page_N"
}
```

### Send Events

**POST** `/anthropic/v1/sessions/{session_id}/events`

Sends events to the session. Unless it holds only `user.interrupt` events, the request tries to start the session's sandbox if none is running. In a session that has an `s3_mount` or `s3_object` resource, the request does not wait for the sandbox: if the sandbox does not start, the request still succeeds. In such a session, `session.error` events report a failed mount or copy, or a `working_directory` that cannot be created, and can report other causes. Messages the session accepted are kept if the sandbox does not start, so do not send them again. In a session with no S3 resource and no S3 skills folder, the request can wait for the sandbox and fail if it does not start.

#### Path parameters

- `session_id: string`

  Session ID to send events to.

#### Headers

- `"anthropic-version": optional string`

  The version of the Claude API you want to use.

  Read more about versioning and our version history [here](https://platform.claude.com/docs/en/api/versioning?sdk=http).

- `"anthropic-beta": optional array of AnthropicBeta`

  This endpoint is in beta: requests must send `managed-agents-2026-04-01` in this header.

  - `string`

  - `"computer-use-2024-10-22"`

  - `"computer-use-2025-01-24"`

  - `"output-128k-2025-02-19"`

  - `"mcp-client-2025-04-04"`

  - `"mcp-client-2025-11-20"`

  - `"dev-full-thinking-2025-05-14"`

  - `"interleaved-thinking-2025-05-14"`

  - `"code-execution-2025-05-22"`

  - `"context-1m-2025-08-07"`

  - `"context-management-2025-06-27"`

  - `"model-context-window-exceeded-2025-08-26"`

  - `"fast-mode-2026-02-01"`

  - `"output-300k-2026-03-24"`

  - `"user-profiles-2026-03-24"`

  - `"user-profiles-2026-08-18"`

  - `"user-profiles-2026-09-04"`

  - `"advisor-tool-2026-03-01"`

  - `"managed-agents-2026-04-01"`

  - `"dreaming-2026-04-21"`

  - `"thinking-token-count-2026-05-13"`

  - `"server-side-fallback-2026-06-01"`

  - `"server-side-fallback-2026-07-01"`

  - `"fallback-credit-2026-06-01"`

  - `"fallback-credit-2026-07-01"`

  - `"agent-memory-2026-07-22"`

  - `"mid-conversation-tool-changes-2026-07-01"`

  - `"compact-2026-01-12"`

  - `"computer-use-2025-11-24"`

  - `"mcp-tunnels-2026-06-22"`

  - `"structured-outputs-2025-11-13"`

  - `"task-budgets-2026-03-13"`

  - `"thinking-display-updates-2026-08-18"`

  - `"mid-conversation-output-config-2026-07-01"`

  - `"thinking-binding-controls-2026-08-01"`

  - `"mid-conversation-system-clear-at-2026-08-21"`

  - `"compact-2026-09-04"`

  - `"inline-tools-2026-09-15"`

  - `"mcp-client-2026-09-15"`

  - `"ce-plugins-2026-09-01"`

  - `"spend-limit-reads-2026-09-26"`

  - `"telemetry-destinations-2026-08-11"`

  - `"webhooks-2026-10-07"`

  - `"admin-user-sign-out-2026-10-08"`

  - `"message-threads-2026-08-12"`

  - `"analytics-usage-cost-2026-08-24"`

  - `"experimental-claude-tag-2026-10-21"`

  - `"admin-ip-allowlist-2026-10-22"`

  - `"ce-claude-code-managed-settings-2026-10-06"`

  - `"ce-connectors-2026-09-16"`

  - `"ce-project-tags-2026-10-09"`

  - `"efs-2026-10-01"`

  - `"google-managed-data-controls-2026-09-01"`

  - `"mcp-client-2026-11-21"`

  - `"platform-efs-attestation-2026-11-05"`

  - `"resumption-2026-10-08"`

  - `"thinking-display-titles-2026-12-01"`

  - `"user-profiles-billing-2026-10-01"`

#### Body parameters

- `events: array of BetaManagedAgentsBedrockEventParams`

  Events to send to the `session`, applied in order. Maximum 1000 events.

  - `BetaManagedAgentsBedrockUserMessageEventParams object`

    Parameters for sending a user message to the session.

    - `type: "user.message"`

    - `content: array of BetaManagedAgentsBedrockUserContentBlock`

      Array of content blocks for the user message.

      - `BetaManagedAgentsTextBlock object`

        Regular text content.

        - `type: "text"`

        - `text: string`

          The text content.

          minLength: 1

      - `BetaManagedAgentsBedrockImageBlock object`

        Image content, specified directly as base64 data. Amazon Bedrock does not take an image by URL or by file ID.

        - `type: "image"`

        - `source: BetaManagedAgentsBedrockImageSource`

          The source of the image data.

          - `BetaManagedAgentsBase64ImageSource object`

            Base64-encoded image data.

            - `type: "base64"`

            - `data: string`

              Base64-encoded image data.

              minLength: 1

            - `media_type: string`

              MIME type of the image (e.g., "image/png", "image/jpeg", "image/gif", "image/webp").

              minLength: 1

      - `BetaManagedAgentsBedrockDocumentBlock object`

        Document content, specified directly as base64 data or as text. Amazon Bedrock does not take a document by URL or by file ID. A base64 document must be a PDF, with `media_type` set to `application/pdf`.

        - `type: "document"`

        - `source: BetaManagedAgentsBedrockDocumentSource`

          The source of the document data.

          - `BetaManagedAgentsBase64DocumentSource object`

            Base64-encoded document data.

            - `type: "base64"`

            - `data: string`

              Base64-encoded document data.

              minLength: 1

            - `media_type: string`

              MIME type of the document (e.g., "application/pdf").

              minLength: 1

          - `BetaManagedAgentsPlainTextDocumentSource object`

            Plain text document content.

            - `type: "text"`

            - `data: string`

              The plain text content.

              minLength: 1

            - `media_type: "text/plain"`

              MIME type of the text content. Must be "text/plain".

        - `context: optional string or null`

          Additional context about the document for the model.

        - `title: optional string or null`

          The title of the document.

  - `BetaManagedAgentsUserInterruptEventParams object`

    Parameters for sending an interrupt to pause the agent.

    - `type: "user.interrupt"`

    - `session_thread_id: optional string or null`

      If absent, interrupts every non-archived thread in a multiagent session (or the primary alone in a single-agent session). If present, interrupts only the named thread.

  - `BetaManagedAgentsUserToolConfirmationEventParams object`

    Parameters for confirming or denying a tool execution request.

    - `type: "user.tool_confirmation"`

    - `result: "allow" or "deny"`

      The confirmation result: 'allow' or 'deny'.

      - `"allow"`

      - `"deny"`

    - `tool_use_id: string`

      The id of the `agent.tool_use`, `agent.mcp_tool_use` or `agent.custom_tool_use` event this confirmation answers. That event has `evaluated_permission` `ask`. Answer as soon as it arrives. A `session.status_idle` [event's](https://platform.claude.com/docs/en/api/beta/sessions/events/list?sdk=http#beta_managed_agents_session_requires_action.event_ids) `stop_reason.event_ids` field can also list the id, but that event can come much later, or never.

      minLength: 1, maxLength: 128

    - `deny_message: optional string or null`

      Optional message providing context for a 'deny' decision. Only allowed when result is 'deny'.

      maxLength: 10000

  - `BetaManagedAgentsUserCustomToolResultEventParams object`

    Parameters for providing the result of a custom tool execution.

    - `type: "user.custom_tool_result"`

    - `custom_tool_use_id: string`

      The id of the `agent.custom_tool_use` event this result corresponds to. A `session.status_idle` [event's](https://platform.claude.com/docs/en/api/beta/sessions/events/list?sdk=http#beta_managed_agents_session_requires_action.event_ids) `stop_reason.event_ids` field can also list the id, but that event can come much later, or never.

      minLength: 1, maxLength: 128

    - `content: optional array of BetaManagedAgentsTextBlock or BetaManagedAgentsImageBlock or BetaManagedAgentsDocumentBlock or BetaManagedAgentsSearchResultBlock`

      The result content returned by the tool.

      - `BetaManagedAgentsTextBlock object`

        Regular text content.

      - `BetaManagedAgentsImageBlock object`

        Image content specified directly as base64 data or as a reference via a URL.

        - `type: "image"`

        - `source: BetaManagedAgentsBase64ImageSource or BetaManagedAgentsURLImageSource or BetaManagedAgentsFileImageSource`

          The source of the image data.

          - `BetaManagedAgentsBase64ImageSource object`

            Base64-encoded image data.

          - `BetaManagedAgentsURLImageSource object`

            Image referenced by URL.

            - `type: "url"`

            - `url: string`

              URL of the image to fetch.

              minLength: 1

          - `BetaManagedAgentsFileImageSource object`

            Image referenced by file ID.

            - `type: "file"`

            - `file_id: string`

              ID of a previously uploaded file.

              minLength: 1

      - `BetaManagedAgentsDocumentBlock object`

        Document content, either specified directly as base64 data, as text, or as a reference via a URL.

        - `type: "document"`

        - `source: BetaManagedAgentsBase64DocumentSource or BetaManagedAgentsPlainTextDocumentSource or BetaManagedAgentsURLDocumentSource or BetaManagedAgentsFileDocumentSource`

          The source of the document data.

          - `BetaManagedAgentsBase64DocumentSource object`

            Base64-encoded document data.

          - `BetaManagedAgentsPlainTextDocumentSource object`

            Plain text document content.

          - `BetaManagedAgentsURLDocumentSource object`

            Document referenced by URL.

            - `type: "url"`

            - `url: string`

              URL of the document to fetch.

              minLength: 1

          - `BetaManagedAgentsFileDocumentSource object`

            Document referenced by file ID.

            - `type: "file"`

            - `file_id: string`

              ID of a previously uploaded file.

              minLength: 1

        - `context: optional string or null`

          Additional context about the document for the model.

        - `title: optional string or null`

          The title of the document.

      - `BetaManagedAgentsSearchResultBlock object`

        A block containing a web search result.

        - `type: "search_result"`

        - `citations: BetaManagedAgentsSearchResultCitations`

          Citation settings for this search result.

          - `enabled: boolean`

            Whether citations are enabled for this search result.

        - `content: array of BetaManagedAgentsSearchResultContent`

          Array of text content blocks from the search result.

          - `type: "text"`

          - `text: string`

            The text content.

            minLength: 1

        - `source: string`

          The URL source of the search result.

          minLength: 1

        - `title: string`

          The title of the search result.

          minLength: 1

    - `is_error: optional boolean or null`

      Whether the tool execution resulted in an error.

  - `BetaManagedAgentsSystemMessageEventParams object`

    Privileged context for the accompanying turn and all subsequent turns, appended to the session's system context as a `role: "system"` turn rather than replacing the top-level system prompt. At most one per request: it must be the final event and immediately follow the `user.message`, `user.tool_result`, or `user.custom_tool_result` it accompanies. Only supported on models that accept mid-conversation system messages.

    - `type: "system.message"`

    - `content: array of BetaManagedAgentsSystemContentBlock`

      System content blocks to append. Text-only.

      - `type: "text"`

      - `text: string`

        The text content.

        minLength: 1

  - `BetaManagedAgentsBedrockUserMCPElicitationResponseEventParams object`

    Parameters for answering an `agent.mcp_elicitation` event. Your application must send it while signed in as the person who created the session. Signing in at the link does not complete a consent: after it, the browser returns to your application, and your application reports that return on a route that AWS defines, with the credentials of whoever is signed in to your application in that browser.

    Send `accept` after that step, or in the other cases that `accept` lists. Amazon Bedrock can also send `accept` after that step, as the person. A second answer has no effect, so your application can always send its own. Send `decline` if the person says no, and `cancel` if the person leaves without choosing. An answer, an interrupt, an archive or a delete does not disable the link or take back a consent.

    The service applies only the first answer. A 200 response does not show that the service applied your answer. On a session that accepts events, a repeated answer gets a 200 response, and so does an answer after the call has ended. To find the applied answer, look in the session's event list, not a child thread's, for an event with this `mcp_elicitation_id`. If there is none, the elicitation still waits only if its id is in `stop_reason.event_ids` of the latest status event of a thread that is not `terminated`.

    A send-events request that holds this event can also hold other `user.mcp_elicitation_response` events and `user.interrupt` events, and fails with a 400 error if it holds any other type. Events apply in the order sent, so an `accept` followed by a `user.interrupt` that reaches the thread makes no tool call. If the service does not support MCP elicitation, a request that holds this event fails with a 400 error.

    - `type: "user.mcp_elicitation_response"`

    - `mcp_elicitation_id: string`

      The id of the `agent.mcp_elicitation` event to answer. 1-128 characters, starting with `sevt_`. An id that matches no such event in the session fails with a 400 error. When the error has details, `error.details.error_code` is `mcp_elicitation_not_found`.

      minLength: 1, maxLength: 128, pattern: ^sevt_

    - `response: BetaManagedAgentsBedrockMCPElicitationResponse`

      The answer, as an object with `type` set to `accept`, `decline` or `cancel`, for example `{"type": "accept"}`.

      - `BetaManagedAgentsBedrockMCPElicitationAccept object`

        Send this in any of three cases: your application has completed the consent (see the parameters of `user.mcp_elicitation_response`), the person has already given the same consent at a different link, or the person needs a new link. The service then makes the tool call again with the same input, and writes no second `agent.mcp_tool_use` event. If the tool is by then removed or disabled, or the `mcp_servers` entry of that name has changed, the service does not make the call, and the tool call ends with an error result. If the first call already changed something, that change can happen twice. `accept` does not show that the consent succeeded: only the MCP server knows that, and it can ask again with a new `agent.mcp_elicitation`.

        - `type: "accept"`

      - `BetaManagedAgentsBedrockMCPElicitationDecline object`

        The person said no. The tool call ends with an error result.

        - `type: "decline"`

      - `BetaManagedAgentsBedrockMCPElicitationCancel object`

        The person left without choosing. The tool call ends with an error result.

        - `type: "cancel"`

#### Returns

- `BetaManagedAgentsSendBedrockSessionEvents object`

  Events that were successfully sent to the session.

  - `data: array of BetaManagedAgentsBedrockInputEvent`

    Sent events

    - `BetaManagedAgentsBedrockUserMessageEvent object`

      A user message event in the session conversation.

      - `type: "user.message"`

      - `id: string`

        Unique identifier for this event.

        pattern: ^sevt_(local_)?01[1-9A-HJ-NP-Za-km-z]{22}$

      - `content: array of BetaManagedAgentsTextBlock or BetaManagedAgentsImageBlock or BetaManagedAgentsDocumentBlock or BetaManagedAgentsRedactedBlock`

        Array of content blocks comprising the user message.

        - `BetaManagedAgentsTextBlock object`

          Regular text content.

          - `type: "text"`

          - `text: string`

            The text content.

            minLength: 1

        - `BetaManagedAgentsImageBlock object`

          Image content specified directly as base64 data or as a reference via a URL.

          - `type: "image"`

          - `source: BetaManagedAgentsBase64ImageSource or BetaManagedAgentsURLImageSource or BetaManagedAgentsFileImageSource`

            The source of the image data.

            - `BetaManagedAgentsBase64ImageSource object`

              Base64-encoded image data.

              - `type: "base64"`

              - `data: string`

                Base64-encoded image data.

                minLength: 1

              - `media_type: string`

                MIME type of the image (e.g., "image/png", "image/jpeg", "image/gif", "image/webp").

                minLength: 1

            - `BetaManagedAgentsURLImageSource object`

              Image referenced by URL.

              - `type: "url"`

              - `url: string`

                URL of the image to fetch.

                minLength: 1

            - `BetaManagedAgentsFileImageSource object`

              Image referenced by file ID.

              - `type: "file"`

              - `file_id: string`

                ID of a previously uploaded file.

                minLength: 1

        - `BetaManagedAgentsDocumentBlock object`

          Document content, either specified directly as base64 data, as text, or as a reference via a URL.

          - `type: "document"`

          - `source: BetaManagedAgentsBase64DocumentSource or BetaManagedAgentsPlainTextDocumentSource or BetaManagedAgentsURLDocumentSource or BetaManagedAgentsFileDocumentSource`

            The source of the document data.

            - `BetaManagedAgentsBase64DocumentSource object`

              Base64-encoded document data.

              - `type: "base64"`

              - `data: string`

                Base64-encoded document data.

                minLength: 1

              - `media_type: string`

                MIME type of the document (e.g., "application/pdf").

                minLength: 1

            - `BetaManagedAgentsPlainTextDocumentSource object`

              Plain text document content.

              - `type: "text"`

              - `data: string`

                The plain text content.

                minLength: 1

              - `media_type: "text/plain"`

                MIME type of the text content. Must be "text/plain".

            - `BetaManagedAgentsURLDocumentSource object`

              Document referenced by URL.

              - `type: "url"`

              - `url: string`

                URL of the document to fetch.

                minLength: 1

            - `BetaManagedAgentsFileDocumentSource object`

              Document referenced by file ID.

              - `type: "file"`

              - `file_id: string`

                ID of a previously uploaded file.

                minLength: 1

          - `context: optional string or null`

            Additional context about the document for the model.

          - `title: optional string or null`

            The title of the document.

        - `BetaManagedAgentsRedactedBlock object`

          Placeholder for content withheld by Anthropic model policy.

          - `type: "redacted"`

      - `sent_by: BetaManagedAgentsCallerIdentity or null`

        The caller that sent this event. Null when no sender was recorded.

        - `BetaManagedAgentsPersonActor object`

          A person who signed in through an identity provider.

          - `type: "person_actor"`

          - `issuer: string`

            The person's identity provider.

            maxLength: 512

          - `subject: string`

            The person's subject at that identity provider.

            maxLength: 1024

        - `BetaManagedAgentsRoleActor object`

          An IAM role.

          - `type: "role_actor"`

          - `arn: string`

            The IAM role's ARN.

            maxLength: 768

          - `role_id: string`

            The IAM role's unique ID.

            maxLength: 128

        - `BetaManagedAgentsIAMUserActor object`

          An IAM user.

          - `type: "iam_user_actor"`

          - `arn: string`

            The IAM user's ARN at the time of the request. Renaming the user changes its ARN and not its ID.

            maxLength: 768

          - `iam_user_id: string`

            The IAM user's unique ID.

            maxLength: 128

        - `BetaManagedAgentsRootUserActor object`

          The root user of an AWS account.

          - `type: "root_user_actor"`

          - `arn: string`

            The root user's ARN.

            maxLength: 768

      - `processed_at: optional string`

        Timestamp when the agent finished processing this message. Omitted while the event is queued.

        format: date-time

    - `BetaManagedAgentsBedrockUserInterruptEvent object`

      An interrupt event that pauses agent execution and returns control to the user.

      - `type: "user.interrupt"`

      - `id: string`

        Unique identifier for this event.

        pattern: ^sevt_(local_)?01[1-9A-HJ-NP-Za-km-z]{22}$

      - `sent_by: BetaManagedAgentsCallerIdentity or null`

        The caller that sent this event. Null when no sender was recorded.

      - `processed_at: optional string`

        Timestamp when the interrupt was processed. Omitted while the event is queued.

        format: date-time

      - `session_thread_id: optional string`

        If absent, interrupts every non-archived thread in a multiagent session (or the primary alone in a single-agent session). If present, interrupts only the named thread.

        pattern: ^sthr_(local_)?01[1-9A-HJ-NP-Za-km-z]{22}$

    - `BetaManagedAgentsBedrockUserToolConfirmationEvent object`

      A tool confirmation event that approves or denies a pending tool execution.

      - `type: "user.tool_confirmation"`

      - `id: string`

        Unique identifier for this event.

        pattern: ^sevt_(local_)?01[1-9A-HJ-NP-Za-km-z]{22}$

      - `result: "allow" or "deny"`

        The confirmation result: 'allow' or 'deny'.

        - `"allow"`

        - `"deny"`

      - `sent_by: BetaManagedAgentsCallerIdentity or null`

        The caller that sent this event. Null when no sender was recorded.

      - `tool_use_id: string`

        The id of the `agent.tool_use`, `agent.mcp_tool_use` or `agent.custom_tool_use` event this confirmation answers. That event has `evaluated_permission` `ask`. A `session.status_idle` event's `stop_reason.event_ids` field can also list the id, but that event can come much later, or never.

        pattern: ^(sevt_|toolu_)[A-Za-z0-9_-]+$

      - `deny_message: optional string`

        Message providing context for a 'deny' decision.

      - `processed_at: optional string`

        Timestamp when the confirmation was processed. Omitted while the event is queued.

        format: date-time

      - `session_thread_id: optional string`

        Set by the server to the subagent thread this confirmation was routed to. Omitted when it was routed to the primary thread.

        pattern: ^sthr_(local_)?01[1-9A-HJ-NP-Za-km-z]{22}$

    - `BetaManagedAgentsBedrockUserCustomToolResultEvent object`

      Event sent by the client providing the result of a custom tool execution.

      - `type: "user.custom_tool_result"`

      - `id: string`

        Unique identifier for this event.

        pattern: ^sevt_(local_)?01[1-9A-HJ-NP-Za-km-z]{22}$

      - `custom_tool_use_id: string`

        The id of the `agent.custom_tool_use` event this result corresponds to. A `session.status_idle` event's `stop_reason.event_ids` field can also list the id, but that event can come much later, or never.

      - `sent_by: BetaManagedAgentsCallerIdentity or null`

        The caller that sent this event. Null when no sender was recorded.

      - `content: optional array of BetaManagedAgentsTextBlock or BetaManagedAgentsImageBlock or BetaManagedAgentsDocumentBlock or BetaManagedAgentsSearchResultBlock`

        The result content returned by the tool.

        - `BetaManagedAgentsTextBlock object`

          Regular text content.

        - `BetaManagedAgentsImageBlock object`

          Image content specified directly as base64 data or as a reference via a URL.

        - `BetaManagedAgentsDocumentBlock object`

          Document content, either specified directly as base64 data, as text, or as a reference via a URL.

        - `BetaManagedAgentsSearchResultBlock object`

          A block containing a web search result.

          - `type: "search_result"`

          - `citations: BetaManagedAgentsSearchResultCitations`

            Citation settings for this search result.

            - `enabled: boolean`

              Whether citations are enabled for this search result.

          - `content: array of BetaManagedAgentsSearchResultContent`

            Array of text content blocks from the search result.

            - `type: "text"`

            - `text: string`

              The text content.

              minLength: 1

          - `source: string`

            The URL source of the search result.

            minLength: 1

          - `title: string`

            The title of the search result.

            minLength: 1

      - `is_error: optional boolean`

        Whether the tool execution resulted in an error.

      - `processed_at: optional string`

        Timestamp when this result was processed. Omitted while the event is queued.

        format: date-time

      - `session_thread_id: optional string`

        Set by the server to the subagent thread this result was routed to. Omitted when it was routed to the primary thread.

        pattern: ^sthr_(local_)?01[1-9A-HJ-NP-Za-km-z]{22}$

    - `BetaManagedAgentsBedrockSystemMessageEvent object`

      A mid-conversation system message event. Carries system-role content that is appended to the session as a `role: "system"` turn.

      - `type: "system.message"`

      - `id: string`

        Unique identifier for this event.

        pattern: ^sevt_(local_)?01[1-9A-HJ-NP-Za-km-z]{22}$

      - `content: array of BetaManagedAgentsSystemContentBlock`

        System content blocks. Text-only.

        - `type: "text"`

        - `text: string`

          The text content.

          minLength: 1

      - `sent_by: BetaManagedAgentsCallerIdentity or null`

        The caller that sent this event. Null when no sender was recorded.

      - `processed_at: optional string`

        Timestamp when this system message was processed. Omitted while the event is queued.

        format: date-time

    - `BetaManagedAgentsBedrockUserMCPElicitationResponseEvent object`

      An answer to an `agent.mcp_elicitation`, as the service returns it. The event list holds only the answer that the service applied. The response to your send-events request holds this event for every answer, even for an answer that the service did not apply.

      - `type: "user.mcp_elicitation_response"`

      - `id: string`

        Unique identifier for this event.

        pattern: ^sevt_(local_)?01[1-9A-HJ-NP-Za-km-z]{22}$

      - `mcp_elicitation_id: string`

        The id of the `agent.mcp_elicitation` event that this answers.

        pattern: ^sevt_(local_)?01[1-9A-HJ-NP-Za-km-z]{22}$

      - `processed_at: string or null`

        Timestamp when the service applied the answer. Null until then, so it is always null in the response to your send-events request.

        format: date-time

      - `response: BetaManagedAgentsBedrockMCPElicitationResponse`

        The answer. More types can be added: if you read a type that you do not recognize, treat the elicitation as answered.

        - `BetaManagedAgentsBedrockMCPElicitationAccept object`

          Send this in any of three cases: your application has completed the consent (see the parameters of `user.mcp_elicitation_response`), the person has already given the same consent at a different link, or the person needs a new link. The service then makes the tool call again with the same input, and writes no second `agent.mcp_tool_use` event. If the tool is by then removed or disabled, or the `mcp_servers` entry of that name has changed, the service does not make the call, and the tool call ends with an error result. If the first call already changed something, that change can happen twice. `accept` does not show that the consent succeeded: only the MCP server knows that, and it can ask again with a new `agent.mcp_elicitation`.

          - `type: "accept"`

        - `BetaManagedAgentsBedrockMCPElicitationDecline object`

          The person said no. The tool call ends with an error result.

          - `type: "decline"`

        - `BetaManagedAgentsBedrockMCPElicitationCancel object`

          The person left without choosing. The tool call ends with an error result.

          - `type: "cancel"`

      - `sent_by: BetaManagedAgentsCallerIdentity or null`

        The caller that sent this event. Null when no sender was recorded.

      - `session_thread_id: string or null`

        The id of the child thread that waited. Null if the primary thread made the call. It can also be null in the response to your send-events request, for an answer that the service did not apply. This event is in the primary thread's stream.

        pattern: ^sthr_(local_)?01[1-9A-HJ-NP-Za-km-z]{22}$

#### Example

```bash
curl https://bedrock.$AWS_REGION.amazonaws.com/anthropic/v1/sessions/$SESSION_ID/events \
    -H 'Content-Type: application/json' \
    -H 'anthropic-version: 2026-10-21' \
    -H 'anthropic-beta: managed-agents-2026-04-01' \
    --aws-sigv4 "aws:amz:$AWS_REGION:bedrock" \
    --user "$AWS_ACCESS_KEY_ID:$AWS_SECRET_ACCESS_KEY" \
    -H "x-amz-security-token: $AWS_SESSION_TOKEN" \
    -d '{
          "events": [
            {
              "content": [
                {
                  "text": "Summarize claim 2291.",
                  "type": "text"
                }
              ],
              "type": "user.message"
            }
          ]
        }'
```

##### Response (200)

```json
{
  "data": [
    {
      "id": "sevt_011CZkZGPp1iBcp4kaQSihUm",
      "content": [
        {
          "text": "Summarize claim 2291.",
          "type": "text"
        }
      ],
      "sent_by": {
        "arn": "arn:aws:iam::111122223333:role/ExampleRole",
        "role_id": "AROAEXAMPLEID",
        "type": "role_actor"
      },
      "type": "user.message",
      "processed_at": "2026-03-15T10:00:00Z"
    }
  ]
}
```

### Stream Events

**GET** `/anthropic/v1/sessions/{session_id}/events/stream`

Streams the session's events. The result of a built-in tool call can be a `user.tool_result` event or an `agent.tool_result` event, so handle both.

#### Path parameters

- `session_id: string`

  Session ID to stream events from.

#### Query parameters

- `"event_deltas[]": optional array of BetaManagedAgentsBedrockDeltaType`

  When set, this connection also receives streaming deltas (`event_start`, `event_delta`) while an event is being produced, before the event itself arrives. Deltas are best-effort; when the final event is produced it carries the complete content. A model request that ends early (an error or interrupt) produces no final event — its terminal `span.model_request_end` closes the preview. Accepts one or more event types to preview and may be repeated: `agent.message` streams `content_delta` fragments; `agent.thinking` is start-only — a signal that the agent has begun extended thinking, concluded by the `agent.thinking` event itself. Only previews of the requested event types are sent.

  - `"agent.message"`

  - `"agent.thinking"`

#### Headers

- `"anthropic-version": optional string`

  The version of the Claude API you want to use.

  Read more about versioning and our version history [here](https://platform.claude.com/docs/en/api/versioning?sdk=http).

- `"anthropic-beta": optional array of AnthropicBeta`

  This endpoint is in beta: requests must send `managed-agents-2026-04-01` in this header.

  - `string`

  - `"computer-use-2024-10-22"`

  - `"computer-use-2025-01-24"`

  - `"output-128k-2025-02-19"`

  - `"mcp-client-2025-04-04"`

  - `"mcp-client-2025-11-20"`

  - `"dev-full-thinking-2025-05-14"`

  - `"interleaved-thinking-2025-05-14"`

  - `"code-execution-2025-05-22"`

  - `"context-1m-2025-08-07"`

  - `"context-management-2025-06-27"`

  - `"model-context-window-exceeded-2025-08-26"`

  - `"fast-mode-2026-02-01"`

  - `"output-300k-2026-03-24"`

  - `"user-profiles-2026-03-24"`

  - `"user-profiles-2026-08-18"`

  - `"user-profiles-2026-09-04"`

  - `"advisor-tool-2026-03-01"`

  - `"managed-agents-2026-04-01"`

  - `"dreaming-2026-04-21"`

  - `"thinking-token-count-2026-05-13"`

  - `"server-side-fallback-2026-06-01"`

  - `"server-side-fallback-2026-07-01"`

  - `"fallback-credit-2026-06-01"`

  - `"fallback-credit-2026-07-01"`

  - `"agent-memory-2026-07-22"`

  - `"mid-conversation-tool-changes-2026-07-01"`

  - `"compact-2026-01-12"`

  - `"computer-use-2025-11-24"`

  - `"mcp-tunnels-2026-06-22"`

  - `"structured-outputs-2025-11-13"`

  - `"task-budgets-2026-03-13"`

  - `"thinking-display-updates-2026-08-18"`

  - `"mid-conversation-output-config-2026-07-01"`

  - `"thinking-binding-controls-2026-08-01"`

  - `"mid-conversation-system-clear-at-2026-08-21"`

  - `"compact-2026-09-04"`

  - `"inline-tools-2026-09-15"`

  - `"mcp-client-2026-09-15"`

  - `"ce-plugins-2026-09-01"`

  - `"spend-limit-reads-2026-09-26"`

  - `"telemetry-destinations-2026-08-11"`

  - `"webhooks-2026-10-07"`

  - `"admin-user-sign-out-2026-10-08"`

  - `"message-threads-2026-08-12"`

  - `"analytics-usage-cost-2026-08-24"`

  - `"experimental-claude-tag-2026-10-21"`

  - `"admin-ip-allowlist-2026-10-22"`

  - `"ce-claude-code-managed-settings-2026-10-06"`

  - `"ce-connectors-2026-09-16"`

  - `"ce-project-tags-2026-10-09"`

  - `"efs-2026-10-01"`

  - `"google-managed-data-controls-2026-09-01"`

  - `"mcp-client-2026-11-21"`

  - `"platform-efs-attestation-2026-11-05"`

  - `"resumption-2026-10-08"`

  - `"thinking-display-titles-2026-12-01"`

  - `"user-profiles-billing-2026-10-01"`

#### Returns

- `BetaManagedAgentsStreamBedrockSessionEvents = BetaManagedAgentsBedrockUserMessageEvent or BetaManagedAgentsBedrockUserInterruptEvent or BetaManagedAgentsBedrockUserToolConfirmationEvent or 36 more`

  Server-sent event in the session stream.

  - `BetaManagedAgentsBedrockUserMessageEvent object`

    A user message event in the session conversation.

    - `type: "user.message"`

    - `id: string`

      Unique identifier for this event.

      pattern: ^sevt_(local_)?01[1-9A-HJ-NP-Za-km-z]{22}$

    - `content: array of BetaManagedAgentsTextBlock or BetaManagedAgentsImageBlock or BetaManagedAgentsDocumentBlock or BetaManagedAgentsRedactedBlock`

      Array of content blocks comprising the user message.

      - `BetaManagedAgentsTextBlock object`

        Regular text content.

        - `type: "text"`

        - `text: string`

          The text content.

          minLength: 1

      - `BetaManagedAgentsImageBlock object`

        Image content specified directly as base64 data or as a reference via a URL.

        - `type: "image"`

        - `source: BetaManagedAgentsBase64ImageSource or BetaManagedAgentsURLImageSource or BetaManagedAgentsFileImageSource`

          The source of the image data.

          - `BetaManagedAgentsBase64ImageSource object`

            Base64-encoded image data.

            - `type: "base64"`

            - `data: string`

              Base64-encoded image data.

              minLength: 1

            - `media_type: string`

              MIME type of the image (e.g., "image/png", "image/jpeg", "image/gif", "image/webp").

              minLength: 1

          - `BetaManagedAgentsURLImageSource object`

            Image referenced by URL.

            - `type: "url"`

            - `url: string`

              URL of the image to fetch.

              minLength: 1

          - `BetaManagedAgentsFileImageSource object`

            Image referenced by file ID.

            - `type: "file"`

            - `file_id: string`

              ID of a previously uploaded file.

              minLength: 1

      - `BetaManagedAgentsDocumentBlock object`

        Document content, either specified directly as base64 data, as text, or as a reference via a URL.

        - `type: "document"`

        - `source: BetaManagedAgentsBase64DocumentSource or BetaManagedAgentsPlainTextDocumentSource or BetaManagedAgentsURLDocumentSource or BetaManagedAgentsFileDocumentSource`

          The source of the document data.

          - `BetaManagedAgentsBase64DocumentSource object`

            Base64-encoded document data.

            - `type: "base64"`

            - `data: string`

              Base64-encoded document data.

              minLength: 1

            - `media_type: string`

              MIME type of the document (e.g., "application/pdf").

              minLength: 1

          - `BetaManagedAgentsPlainTextDocumentSource object`

            Plain text document content.

            - `type: "text"`

            - `data: string`

              The plain text content.

              minLength: 1

            - `media_type: "text/plain"`

              MIME type of the text content. Must be "text/plain".

          - `BetaManagedAgentsURLDocumentSource object`

            Document referenced by URL.

            - `type: "url"`

            - `url: string`

              URL of the document to fetch.

              minLength: 1

          - `BetaManagedAgentsFileDocumentSource object`

            Document referenced by file ID.

            - `type: "file"`

            - `file_id: string`

              ID of a previously uploaded file.

              minLength: 1

        - `context: optional string or null`

          Additional context about the document for the model.

        - `title: optional string or null`

          The title of the document.

      - `BetaManagedAgentsRedactedBlock object`

        Placeholder for content withheld by Anthropic model policy.

        - `type: "redacted"`

    - `sent_by: BetaManagedAgentsCallerIdentity or null`

      The caller that sent this event. Null when no sender was recorded.

      - `BetaManagedAgentsPersonActor object`

        A person who signed in through an identity provider.

        - `type: "person_actor"`

        - `issuer: string`

          The person's identity provider.

          maxLength: 512

        - `subject: string`

          The person's subject at that identity provider.

          maxLength: 1024

      - `BetaManagedAgentsRoleActor object`

        An IAM role.

        - `type: "role_actor"`

        - `arn: string`

          The IAM role's ARN.

          maxLength: 768

        - `role_id: string`

          The IAM role's unique ID.

          maxLength: 128

      - `BetaManagedAgentsIAMUserActor object`

        An IAM user.

        - `type: "iam_user_actor"`

        - `arn: string`

          The IAM user's ARN at the time of the request. Renaming the user changes its ARN and not its ID.

          maxLength: 768

        - `iam_user_id: string`

          The IAM user's unique ID.

          maxLength: 128

      - `BetaManagedAgentsRootUserActor object`

        The root user of an AWS account.

        - `type: "root_user_actor"`

        - `arn: string`

          The root user's ARN.

          maxLength: 768

    - `processed_at: optional string`

      Timestamp when the agent finished processing this message. Omitted while the event is queued.

      format: date-time

  - `BetaManagedAgentsBedrockUserInterruptEvent object`

    An interrupt event that pauses agent execution and returns control to the user.

    - `type: "user.interrupt"`

    - `id: string`

      Unique identifier for this event.

      pattern: ^sevt_(local_)?01[1-9A-HJ-NP-Za-km-z]{22}$

    - `sent_by: BetaManagedAgentsCallerIdentity or null`

      The caller that sent this event. Null when no sender was recorded.

    - `processed_at: optional string`

      Timestamp when the interrupt was processed. Omitted while the event is queued.

      format: date-time

    - `session_thread_id: optional string`

      If absent, interrupts every non-archived thread in a multiagent session (or the primary alone in a single-agent session). If present, interrupts only the named thread.

      pattern: ^sthr_(local_)?01[1-9A-HJ-NP-Za-km-z]{22}$

  - `BetaManagedAgentsBedrockUserToolConfirmationEvent object`

    A tool confirmation event that approves or denies a pending tool execution.

    - `type: "user.tool_confirmation"`

    - `id: string`

      Unique identifier for this event.

      pattern: ^sevt_(local_)?01[1-9A-HJ-NP-Za-km-z]{22}$

    - `result: "allow" or "deny"`

      The confirmation result: 'allow' or 'deny'.

      - `"allow"`

      - `"deny"`

    - `sent_by: BetaManagedAgentsCallerIdentity or null`

      The caller that sent this event. Null when no sender was recorded.

    - `tool_use_id: string`

      The id of the `agent.tool_use`, `agent.mcp_tool_use` or `agent.custom_tool_use` event this confirmation answers. That event has `evaluated_permission` `ask`. A `session.status_idle` event's `stop_reason.event_ids` field can also list the id, but that event can come much later, or never.

      pattern: ^(sevt_|toolu_)[A-Za-z0-9_-]+$

    - `deny_message: optional string`

      Message providing context for a 'deny' decision.

    - `processed_at: optional string`

      Timestamp when the confirmation was processed. Omitted while the event is queued.

      format: date-time

    - `session_thread_id: optional string`

      Set by the server to the subagent thread this confirmation was routed to. Omitted when it was routed to the primary thread.

      pattern: ^sthr_(local_)?01[1-9A-HJ-NP-Za-km-z]{22}$

  - `BetaManagedAgentsBedrockUserCustomToolResultEvent object`

    Event sent by the client providing the result of a custom tool execution.

    - `type: "user.custom_tool_result"`

    - `id: string`

      Unique identifier for this event.

      pattern: ^sevt_(local_)?01[1-9A-HJ-NP-Za-km-z]{22}$

    - `custom_tool_use_id: string`

      The id of the `agent.custom_tool_use` event this result corresponds to. A `session.status_idle` event's `stop_reason.event_ids` field can also list the id, but that event can come much later, or never.

    - `sent_by: BetaManagedAgentsCallerIdentity or null`

      The caller that sent this event. Null when no sender was recorded.

    - `content: optional array of BetaManagedAgentsTextBlock or BetaManagedAgentsImageBlock or BetaManagedAgentsDocumentBlock or BetaManagedAgentsSearchResultBlock`

      The result content returned by the tool.

      - `BetaManagedAgentsTextBlock object`

        Regular text content.

      - `BetaManagedAgentsImageBlock object`

        Image content specified directly as base64 data or as a reference via a URL.

      - `BetaManagedAgentsDocumentBlock object`

        Document content, either specified directly as base64 data, as text, or as a reference via a URL.

      - `BetaManagedAgentsSearchResultBlock object`

        A block containing a web search result.

        - `type: "search_result"`

        - `citations: BetaManagedAgentsSearchResultCitations`

          Citation settings for this search result.

          - `enabled: boolean`

            Whether citations are enabled for this search result.

        - `content: array of BetaManagedAgentsSearchResultContent`

          Array of text content blocks from the search result.

          - `type: "text"`

          - `text: string`

            The text content.

            minLength: 1

        - `source: string`

          The URL source of the search result.

          minLength: 1

        - `title: string`

          The title of the search result.

          minLength: 1

    - `is_error: optional boolean`

      Whether the tool execution resulted in an error.

    - `processed_at: optional string`

      Timestamp when this result was processed. Omitted while the event is queued.

      format: date-time

    - `session_thread_id: optional string`

      Set by the server to the subagent thread this result was routed to. Omitted when it was routed to the primary thread.

      pattern: ^sthr_(local_)?01[1-9A-HJ-NP-Za-km-z]{22}$

  - `BetaManagedAgentsBedrockUserDefineOutcomeEvent object`

    A stored `user.define_outcome` event. It holds the server-generated `outcome_id` that the `span.outcome_evaluation_*` events reference. Amazon Bedrock does not support outcomes: a request that sends this event fails with a 400 error. When the error has details, `error.details.error_code` is `feature_unsupported_on_platform`.

    - `type: "user.define_outcome"`

    - `id: string`

      Unique identifier for this event.

      pattern: ^sevt_(local_)?01[1-9A-HJ-NP-Za-km-z]{22}$

    - `description: string`

      What the agent should produce. Copied from the input event.

    - `max_iterations: number or null`

      Evaluate-then-revise cycles before giving up. Null when the input event set none.

      format: int32

    - `outcome_id: string`

      Server-generated `outc_` ID for this outcome. Referenced by `span.outcome_evaluation_*` events and the session's `outcome_evaluations` list.

      pattern: ^outc_(local_)?01[1-9A-HJ-NP-Za-km-z]{22}$

    - `processed_at: string`

      The arrival time while the outcome waits, then the time the server processed the event.

      format: date-time

    - `rubric: BetaManagedAgentsFileRubric or BetaManagedAgentsTextRubric`

      How to grade the outcome.

      - `BetaManagedAgentsFileRubric object`

        Rubric referenced by a file uploaded via the Files API.

        - `type: "file"`

        - `file_id: string`

          ID of the rubric file.

      - `BetaManagedAgentsTextRubric object`

        Rubric content provided inline as text.

        - `type: "text"`

        - `content: string`

          Rubric content. Plain text or markdown — the grader treats it as freeform text.

    - `sent_by: BetaManagedAgentsCallerIdentity or null`

      The caller that sent this event. Null when no sender was recorded.

  - `BetaManagedAgentsUserToolResultEvent object`

    Event sent by the client providing the result of an agent-toolset tool execution. Only valid on `self_hosted` environments, where sandbox-routed tools are executed by the client rather than the server.

    - `type: "user.tool_result"`

    - `id: string`

      Unique identifier for this event.

    - `tool_use_id: string`

      The id of the `agent.tool_use` event this result corresponds to, which can be found in the last `session.status_idle` [event's](https://platform.claude.com/docs/en/api/beta/sessions/events/list?sdk=http#beta_managed_agents_session_requires_action.event_ids) `stop_reason.event_ids` field. If the session has `async_tools` enabled, the session may never enter the idle state, so watch for `agent.tool_use` events and not session status. Run a call only if its `evaluated_permission` is `allow`, or after a `user.tool_confirmation` allows it.

    - `content: optional array of BetaManagedAgentsTextBlock or BetaManagedAgentsImageBlock or BetaManagedAgentsDocumentBlock or BetaManagedAgentsSearchResultBlock`

      The result content returned by the tool.

      - `BetaManagedAgentsTextBlock object`

        Regular text content.

      - `BetaManagedAgentsImageBlock object`

        Image content specified directly as base64 data or as a reference via a URL.

      - `BetaManagedAgentsDocumentBlock object`

        Document content, either specified directly as base64 data, as text, or as a reference via a URL.

      - `BetaManagedAgentsSearchResultBlock object`

        A block containing a web search result.

    - `is_error: optional boolean or null`

      Whether the tool execution resulted in an error.

    - `processed_at: optional string or null`

      Timestamp when this result was processed.

      format: date-time

    - `session_thread_id: optional string or null`

      Set by the server to the subagent thread this result was routed to. Omitted when it was routed to the primary thread.

  - `BetaManagedAgentsBedrockSystemMessageEvent object`

    A mid-conversation system message event. Carries system-role content that is appended to the session as a `role: "system"` turn.

    - `type: "system.message"`

    - `id: string`

      Unique identifier for this event.

      pattern: ^sevt_(local_)?01[1-9A-HJ-NP-Za-km-z]{22}$

    - `content: array of BetaManagedAgentsSystemContentBlock`

      System content blocks. Text-only.

      - `type: "text"`

      - `text: string`

        The text content.

        minLength: 1

    - `sent_by: BetaManagedAgentsCallerIdentity or null`

      The caller that sent this event. Null when no sender was recorded.

    - `processed_at: optional string`

      Timestamp when this system message was processed. Omitted while the event is queued.

      format: date-time

  - `BetaManagedAgentsAgentCustomToolUseEvent object`

    Event emitted when the agent calls a custom tool. When `evaluated_permission` is present, act on it as soon as this event arrives, without waiting for `session.status_idle`: on `allow`, run the tool and send `user.custom_tool_result`; on `ask`, send `user.tool_confirmation`; on `deny`, do not run the tool. The session stays `running` while it has other work to do, so an idle event for this call can come much later, or never. When `evaluated_permission` is absent, no decision is shown and the server may have refused the call: run it only once a `session.status_idle` lists its id in `stop_reason.event_ids`, even if that takes a long time or never happens. In either case, the server can close a call before the client answers it, for example at an interrupt: a result for this event's id that the client did not send then appears on the thread that made the call. The call is then over: do not start the tool, stop it if it is running, and send nothing more for this id.

    - `type: "agent.custom_tool_use"`

    - `id: string`

      Unique identifier for this event.

    - `input: map[unknown]`

      Input parameters for the tool call.

    - `name: string`

      Name of the custom tool being called.

    - `processed_at: string`

      Timestamp when this tool use was processed.

      format: date-time

    - `evaluated_permission: optional BetaManagedAgentsAgentEvaluatedPermission`

      The server's permission decision for this call. allow: the call waits for the client to run the tool and send `user.custom_tool_result`. ask: the call waits for a `user.tool_confirmation` naming this event's id; if the client allows the call, it then runs the tool and sends `user.custom_tool_result` for the same id, and no new `agent.custom_tool_use` event comes for it. deny: the call is not for the client to run; the server closes it with an error result itself, and any result the client sends for this id has no effect. Can be absent, for example on events recorded before custom tools carried a permission policy. An absent value is not a decision, and the server may have refused the call: run such a call only once a `session.status_idle` lists its id in `stop_reason.event_ids`. If `evaluated_permission` is present, do not wait for an idle event.

      - `"allow"`

      - `"ask"`

      - `"deny"`

    - `evaluation: optional BetaManagedAgentsAgentToolEvaluation`

      Which resolved permission_policy produced evaluated_permission: always_allow, always_ask, or auto (with the server's per-invocation judgement). Absent when evaluated_permission is absent, and when the server refused the call before any policy applied (for example, the tool was removed from the session); such a refusal has evaluated_permission deny.

      - `BetaManagedAgentsAgentToolEvaluationAlwaysAllow object`

        The resolved permission_policy was always_allow; accompanies evaluated_permission "allow".

        - `type: "always_allow"`

      - `BetaManagedAgentsAgentToolEvaluationAlwaysAsk object`

        The resolved permission_policy was always_ask; accompanies evaluated_permission "ask".

        - `type: "always_ask"`

      - `BetaManagedAgentsAgentToolEvaluationAuto object`

        The resolved permission_policy was auto: the server judged this invocation individually.

        - `type: "auto"`

        - `evaluated_permission: BetaManagedAgentsAgentAutoEvaluatedPermission`

          The server's judgement for this invocation.

          - `BetaManagedAgentsAgentAutoEvaluatedPermissionAllow object`

            The server judged the invocation safe to execute without client approval.

            - `type: "allow"`

          - `BetaManagedAgentsAgentAutoEvaluatedPermissionAsk object`

            The server reached no judgement; the invocation is held for client approval.

            - `type: "ask"`

            - `reason_code: string`

              The judgement's grounds in registry-bound terms, for client branching and audit rather than end-user display. Open registry; currently "indeterminate" (no judgement was reached). Clients must tolerate values outside this set.

              maxLength: 64

          - `BetaManagedAgentsAgentAutoEvaluatedPermissionDeny object`

            The server judged the invocation high-risk, or reached no judgement and did not hold it for client approval (for example, because the organization is out of credits or has reached a spend limit): it is not executed, and an error tool result is appended in its place.

            - `type: "deny"`

            - `reason_code: string`

              The judgement's grounds in registry-bound terms. Open registry; currently "high_risk" (judged high-risk; the call does not run) and "indeterminate" (no judgement was reached; the call does not run). Clients must tolerate values outside this set.

              maxLength: 64

    - `session_thread_id: optional string or null`

      When set, this event was cross-posted from a subagent's thread to surface its custom tool use on the primary thread's stream. Empty on the thread's own events. Informational only: the server routes the matching `user.custom_tool_result` by `custom_tool_use_id`, so clients do not send it back.

  - `BetaManagedAgentsAgentMessageEvent object`

    An agent response event in the session conversation.

    - `type: "agent.message"`

    - `id: string`

      Unique identifier for this event.

    - `content: array of BetaManagedAgentsTextBlock or BetaManagedAgentsRedactedBlock`

      Array of text blocks comprising the agent response.

      - `BetaManagedAgentsTextBlock object`

        Regular text content.

      - `BetaManagedAgentsRedactedBlock object`

        Placeholder for content withheld by Anthropic model policy.

    - `processed_at: string`

      Timestamp when this response was generated.

      format: date-time

  - `BetaManagedAgentsAgentThinkingEvent object`

    Indicates the agent is making forward progress via extended thinking. A progress signal, not a content carrier.

    - `type: "agent.thinking"`

    - `id: string`

      Unique identifier for this event.

    - `processed_at: string`

      Timestamp when this thinking was produced.

      format: date-time

  - `BetaManagedAgentsAgentMCPToolUseEvent object`

    Event emitted when the agent invokes a tool provided by an MCP server.

    - `type: "agent.mcp_tool_use"`

    - `id: string`

      Unique identifier for this event.

    - `input: map[unknown]`

      Input parameters for the tool call.

    - `mcp_server_name: string`

      Name of the MCP server providing the tool.

    - `name: string`

      Name of the MCP tool being used.

    - `processed_at: string`

      Timestamp when this event was processed.

      format: date-time

    - `evaluated_permission: optional BetaManagedAgentsAgentEvaluatedPermission`

      The evaluated permission policy for this tool invocation.

    - `evaluation: optional BetaManagedAgentsAgentToolEvaluation`

      Which resolved permission_policy produced evaluated_permission: always_allow, always_ask, or auto (with the server's per-invocation judgement). Absent only when the server refused the call before any policy applied (for example, the named tool is not enabled in the session); such a refusal has evaluated_permission deny. An event recorded before this field existed reads as the arm its evaluated_permission implies (always_allow for allow, always_ask for ask).

    - `session_thread_id: optional string or null`

      When set, this event was cross-posted from a subagent's thread to surface its permission request on the primary thread's stream. Empty on the thread's own events. Informational only: the server routes the matching `user.tool_confirmation` by `tool_use_id`, so clients do not send it back.

  - `BetaManagedAgentsBedrockAgentMCPToolResultEvent object`

    Event representing the result of an MCP tool execution.

    - `type: "agent.mcp_tool_result"`

    - `id: string`

      Unique identifier for this event.

      pattern: ^sevt_(local_)?01[1-9A-HJ-NP-Za-km-z]{22}$

    - `content: array of BetaManagedAgentsTextBlock or BetaManagedAgentsImageBlock or BetaManagedAgentsDocumentBlock or BetaManagedAgentsSearchResultBlock`

      The result content returned by the tool.

      - `BetaManagedAgentsTextBlock object`

        Regular text content.

      - `BetaManagedAgentsImageBlock object`

        Image content specified directly as base64 data or as a reference via a URL.

      - `BetaManagedAgentsDocumentBlock object`

        Document content, either specified directly as base64 data, as text, or as a reference via a URL.

      - `BetaManagedAgentsSearchResultBlock object`

        A block containing a web search result.

    - `is_error: boolean`

      Whether the tool execution resulted in an error.

    - `mcp_tool_use_id: string`

      The id of the `agent.mcp_tool_use` event this result corresponds to.

      pattern: ^sevt_(local_)?01[1-9A-HJ-NP-Za-km-z]{22}$

    - `processed_at: string or null`

      Timestamp when this event was processed. Null while the result is queued.

      format: date-time

  - `BetaManagedAgentsAgentToolUseEvent object`

    Event emitted when the agent invokes a built-in agent tool.

    - `type: "agent.tool_use"`

    - `id: string`

      Unique identifier for this event.

    - `input: map[unknown]`

      Input parameters for the tool call.

    - `name: string`

      Name of the agent tool being used.

    - `processed_at: string`

      Timestamp when this event was processed.

      format: date-time

    - `evaluated_permission: optional BetaManagedAgentsAgentEvaluatedPermission`

      The evaluated permission policy for this tool invocation.

    - `evaluation: optional BetaManagedAgentsAgentToolEvaluation`

      Which resolved permission_policy produced evaluated_permission: always_allow, always_ask, or auto (with the server's per-invocation judgement). Absent only when the server refused the call before any policy applied (for example, the named tool is not enabled in the session); such a refusal has evaluated_permission deny. An event recorded before this field existed reads as the arm its evaluated_permission implies (always_allow for allow, always_ask for ask).

    - `session_thread_id: optional string or null`

      When set, this event was cross-posted from a subagent's thread to surface its permission request on the primary thread's stream. Empty on the thread's own events. Informational only: the server routes the matching `user.tool_confirmation` or `user.tool_result` by `tool_use_id`, so clients do not send it back.

  - `BetaManagedAgentsBedrockAgentToolResultEvent object`

    The result of a tool call that the service ran or ended itself, such as a memory tool call, or a built-in tool call that was interrupted or denied. A call that goes to the sandbox normally gets a `user.tool_result` event instead, even when the sandbox does not start or stops answering. Clients cannot send either event.

    - `type: "agent.tool_result"`

    - `id: string`

      Unique identifier for this event.

      pattern: ^sevt_(local_)?01[1-9A-HJ-NP-Za-km-z]{22}$

    - `content: array of BetaManagedAgentsTextBlock or BetaManagedAgentsImageBlock or BetaManagedAgentsDocumentBlock or BetaManagedAgentsSearchResultBlock`

      The result content returned by the tool.

      - `BetaManagedAgentsTextBlock object`

        Regular text content.

      - `BetaManagedAgentsImageBlock object`

        Image content specified directly as base64 data or as a reference via a URL.

      - `BetaManagedAgentsDocumentBlock object`

        Document content, either specified directly as base64 data, as text, or as a reference via a URL.

      - `BetaManagedAgentsSearchResultBlock object`

        A block containing a web search result.

    - `is_error: boolean`

      Whether the tool execution resulted in an error.

    - `processed_at: string or null`

      Timestamp when this event was processed. Null while the result is queued.

      format: date-time

    - `tool_use_id: string`

      The id of the `agent.tool_use` event this result corresponds to.

      pattern: ^sevt_(local_)?01[1-9A-HJ-NP-Za-km-z]{22}$

  - `BetaManagedAgentsAgentThreadMessageReceivedEvent object`

    Delivery event written to the target thread's input stream when an agent-to-agent message arrives.

    - `type: "agent.thread_message_received"`

    - `id: string`

      Unique identifier for this event.

    - `content: array of BetaManagedAgentsTextBlock or BetaManagedAgentsImageBlock or BetaManagedAgentsDocumentBlock or BetaManagedAgentsRedactedBlock`

      Message content blocks.

      - `BetaManagedAgentsTextBlock object`

        Regular text content.

      - `BetaManagedAgentsImageBlock object`

        Image content specified directly as base64 data or as a reference via a URL.

      - `BetaManagedAgentsDocumentBlock object`

        Document content, either specified directly as base64 data, as text, or as a reference via a URL.

      - `BetaManagedAgentsRedactedBlock object`

        Placeholder for content withheld by Anthropic model policy.

    - `from_session_thread_id: string`

      Public `sthr_` ID of the thread that sent the message.

    - `processed_at: string`

      Timestamp when the message was received.

      format: date-time

    - `from_agent_name: optional string or null`

      Name of the callable agent this message came from. Absent when received from the primary agent.

  - `BetaManagedAgentsAgentThreadMessageSentEvent object`

    Observability event emitted to the sender's output stream when an agent-to-agent message is sent.

    - `type: "agent.thread_message_sent"`

    - `id: string`

      Unique identifier for this event.

    - `content: array of BetaManagedAgentsTextBlock or BetaManagedAgentsImageBlock or BetaManagedAgentsDocumentBlock or BetaManagedAgentsRedactedBlock`

      Message content blocks.

      - `BetaManagedAgentsTextBlock object`

        Regular text content.

      - `BetaManagedAgentsImageBlock object`

        Image content specified directly as base64 data or as a reference via a URL.

      - `BetaManagedAgentsDocumentBlock object`

        Document content, either specified directly as base64 data, as text, or as a reference via a URL.

      - `BetaManagedAgentsRedactedBlock object`

        Placeholder for content withheld by Anthropic model policy.

    - `processed_at: string`

      Timestamp when the message was sent.

      format: date-time

    - `to_session_thread_id: string`

      Public `sthr_` ID of the thread the message was sent to.

    - `to_agent_name: optional string or null`

      Name of the callable agent this message was sent to. Absent when sent to the primary agent.

  - `BetaManagedAgentsAgentThreadContextCompactedEvent object`

    Indicates that context compaction (summarization) occurred during the session.

    - `type: "agent.thread_context_compacted"`

    - `id: string`

      Unique identifier for this event.

    - `processed_at: string`

      Timestamp when compaction was processed.

      format: date-time

  - `BetaManagedAgentsBedrockSessionErrorEvent object`

    An error event indicating a problem occurred during session execution.

    - `type: "session.error"`

    - `id: string`

      Unique identifier for this event.

      pattern: ^sevt_(local_)?01[1-9A-HJ-NP-Za-km-z]{22}$

    - `error: BetaManagedAgentsUnknownErrorObject or BetaManagedAgentsModelOverloadedErrorObject or BetaManagedAgentsModelRateLimitedErrorObject or 11 more`

      - `BetaManagedAgentsUnknownErrorObject object`

        An unknown or unexpected error occurred during session execution. A fallback variant; clients that don't recognize a new error code can match on `retry_status` and `message` alone.

        - `type: "unknown_error"`

        - `message: string`

          Human-readable error description.

        - `retry_status: BetaManagedAgentsRetryStatusRetrying or BetaManagedAgentsRetryStatusExhausted or BetaManagedAgentsRetryStatusTerminal`

          What the client should do next.

          - `BetaManagedAgentsRetryStatusRetrying object`

            The server is retrying automatically. Client should wait; the same error type may fire again as retrying, then once as exhausted when the retry budget runs out.

            - `type: "retrying"`

          - `BetaManagedAgentsRetryStatusExhausted object`

            This turn is dead and the session returns to idle. Client may send a new prompt. User messages that the agent has not yet read stay queued for a later turn. If the session has `async_tools` enabled, it can stay `running` with no time limit. The client can send a new prompt before it goes idle, which can end open tool calls. It can also go idle with `requires_action` if a tool call still waits on the client.

            - `type: "exhausted"`

          - `BetaManagedAgentsRetryStatusTerminal object`

            The session encountered a terminal error and will transition to `terminated` state.

            - `type: "terminal"`

      - `BetaManagedAgentsModelOverloadedErrorObject object`

        The model is currently overloaded. Emitted after automatic retries are exhausted.

        - `type: "model_overloaded_error"`

        - `message: string`

          Human-readable error description.

        - `retry_status: BetaManagedAgentsRetryStatusRetrying or BetaManagedAgentsRetryStatusExhausted or BetaManagedAgentsRetryStatusTerminal`

          What the client should do next.

          - `BetaManagedAgentsRetryStatusRetrying object`

            The server is retrying automatically. Client should wait; the same error type may fire again as retrying, then once as exhausted when the retry budget runs out.

          - `BetaManagedAgentsRetryStatusExhausted object`

            This turn is dead and the session returns to idle. Client may send a new prompt. User messages that the agent has not yet read stay queued for a later turn. If the session has `async_tools` enabled, it can stay `running` with no time limit. The client can send a new prompt before it goes idle, which can end open tool calls. It can also go idle with `requires_action` if a tool call still waits on the client.

          - `BetaManagedAgentsRetryStatusTerminal object`

            The session encountered a terminal error and will transition to `terminated` state.

      - `BetaManagedAgentsModelRateLimitedErrorObject object`

        The model request was rate-limited.

        - `type: "model_rate_limited_error"`

        - `message: string`

          Human-readable error description.

        - `retry_status: BetaManagedAgentsRetryStatusRetrying or BetaManagedAgentsRetryStatusExhausted or BetaManagedAgentsRetryStatusTerminal`

          What the client should do next.

          - `BetaManagedAgentsRetryStatusRetrying object`

            The server is retrying automatically. Client should wait; the same error type may fire again as retrying, then once as exhausted when the retry budget runs out.

          - `BetaManagedAgentsRetryStatusExhausted object`

            This turn is dead and the session returns to idle. Client may send a new prompt. User messages that the agent has not yet read stay queued for a later turn. If the session has `async_tools` enabled, it can stay `running` with no time limit. The client can send a new prompt before it goes idle, which can end open tool calls. It can also go idle with `requires_action` if a tool call still waits on the client.

          - `BetaManagedAgentsRetryStatusTerminal object`

            The session encountered a terminal error and will transition to `terminated` state.

      - `BetaManagedAgentsModelRequestFailedErrorObject object`

        A model request failed for a reason other than overload or rate-limiting.

        - `type: "model_request_failed_error"`

        - `message: string`

          Human-readable error description.

        - `retry_status: BetaManagedAgentsRetryStatusRetrying or BetaManagedAgentsRetryStatusExhausted or BetaManagedAgentsRetryStatusTerminal`

          What the client should do next.

          - `BetaManagedAgentsRetryStatusRetrying object`

            The server is retrying automatically. Client should wait; the same error type may fire again as retrying, then once as exhausted when the retry budget runs out.

          - `BetaManagedAgentsRetryStatusExhausted object`

            This turn is dead and the session returns to idle. Client may send a new prompt. User messages that the agent has not yet read stay queued for a later turn. If the session has `async_tools` enabled, it can stay `running` with no time limit. The client can send a new prompt before it goes idle, which can end open tool calls. It can also go idle with `requires_action` if a tool call still waits on the client.

          - `BetaManagedAgentsRetryStatusTerminal object`

            The session encountered a terminal error and will transition to `terminated` state.

      - `BetaManagedAgentsMCPConnectionFailedErrorObject object`

        Failed to connect to an MCP server.

        - `type: "mcp_connection_failed_error"`

        - `mcp_server_name: string`

          Name of the MCP server that failed to connect.

        - `message: string`

          Human-readable error description.

        - `retry_status: BetaManagedAgentsRetryStatusRetrying or BetaManagedAgentsRetryStatusExhausted or BetaManagedAgentsRetryStatusTerminal`

          What the client should do next.

          - `BetaManagedAgentsRetryStatusRetrying object`

            The server is retrying automatically. Client should wait; the same error type may fire again as retrying, then once as exhausted when the retry budget runs out.

          - `BetaManagedAgentsRetryStatusExhausted object`

            This turn is dead and the session returns to idle. Client may send a new prompt. User messages that the agent has not yet read stay queued for a later turn. If the session has `async_tools` enabled, it can stay `running` with no time limit. The client can send a new prompt before it goes idle, which can end open tool calls. It can also go idle with `requires_action` if a tool call still waits on the client.

          - `BetaManagedAgentsRetryStatusTerminal object`

            The session encountered a terminal error and will transition to `terminated` state.

      - `BetaManagedAgentsMCPAuthenticationFailedErrorObject object`

        Authentication to an MCP server failed.

        - `type: "mcp_authentication_failed_error"`

        - `mcp_server_name: string`

          Name of the MCP server that failed authentication.

        - `message: string`

          Human-readable error description.

        - `retry_status: BetaManagedAgentsRetryStatusRetrying or BetaManagedAgentsRetryStatusExhausted or BetaManagedAgentsRetryStatusTerminal`

          What the client should do next.

          - `BetaManagedAgentsRetryStatusRetrying object`

            The server is retrying automatically. Client should wait; the same error type may fire again as retrying, then once as exhausted when the retry budget runs out.

          - `BetaManagedAgentsRetryStatusExhausted object`

            This turn is dead and the session returns to idle. Client may send a new prompt. User messages that the agent has not yet read stay queued for a later turn. If the session has `async_tools` enabled, it can stay `running` with no time limit. The client can send a new prompt before it goes idle, which can end open tool calls. It can also go idle with `requires_action` if a tool call still waits on the client.

          - `BetaManagedAgentsRetryStatusTerminal object`

            The session encountered a terminal error and will transition to `terminated` state.

      - `BetaManagedAgentsToolUseLimitReachedErrorObject object`

        The turn stopped at one of two limits on tool use, not because a request failed. One limit is on tool-use rounds (one model response that calls tools, plus running those tools, is one round). The other is on model responses in a row that each request a single tool call and are cut off by the model's output or context limit before the call is complete. None of those calls runs. `message` states the limit that applied. The thread goes idle with `stop_reason: retries_exhausted` (a child thread then terminates); the next `user.message` starts a new turn. If the session has `async_tools` enabled, the thread can stay `running` first. It can also go idle with `requires_action`, without terminating, if a tool call still waits on the client.

        - `type: "tool_use_limit_reached_error"`

        - `message: string`

          Human-readable error description.

        - `retry_status: BetaManagedAgentsRetryStatusRetrying or BetaManagedAgentsRetryStatusExhausted or BetaManagedAgentsRetryStatusTerminal`

          What the client should do next.

          - `BetaManagedAgentsRetryStatusRetrying object`

            The server is retrying automatically. Client should wait; the same error type may fire again as retrying, then once as exhausted when the retry budget runs out.

          - `BetaManagedAgentsRetryStatusExhausted object`

            This turn is dead and the session returns to idle. Client may send a new prompt. User messages that the agent has not yet read stay queued for a later turn. If the session has `async_tools` enabled, it can stay `running` with no time limit. The client can send a new prompt before it goes idle, which can end open tool calls. It can also go idle with `requires_action` if a tool call still waits on the client.

          - `BetaManagedAgentsRetryStatusTerminal object`

            The session encountered a terminal error and will transition to `terminated` state.

      - `BetaManagedAgentsCompactionLimitReachedErrorObject object`

        The turn stopped because the context was compacted the maximum number of times in a row without the model producing a message or a tool call, not because a request failed. The thread goes idle with `stop_reason: retries_exhausted` (a child thread then terminates); the next `user.message` starts a new turn. If the session has `async_tools` enabled, the thread can stay `running` first. It can also go idle with `requires_action`, without terminating, if a tool call still waits on the client.

        - `type: "compaction_limit_reached_error"`

        - `message: string`

          Human-readable error description.

        - `retry_status: BetaManagedAgentsRetryStatusRetrying or BetaManagedAgentsRetryStatusExhausted or BetaManagedAgentsRetryStatusTerminal`

          What the client should do next.

          - `BetaManagedAgentsRetryStatusRetrying object`

            The server is retrying automatically. Client should wait; the same error type may fire again as retrying, then once as exhausted when the retry budget runs out.

          - `BetaManagedAgentsRetryStatusExhausted object`

            This turn is dead and the session returns to idle. Client may send a new prompt. User messages that the agent has not yet read stay queued for a later turn. If the session has `async_tools` enabled, it can stay `running` with no time limit. The client can send a new prompt before it goes idle, which can end open tool calls. It can also go idle with `requires_action` if a tool call still waits on the client.

          - `BetaManagedAgentsRetryStatusTerminal object`

            The session encountered a terminal error and will transition to `terminated` state.

      - `BetaManagedAgentsS3AccessDeniedErrorObject object`

        S3 refused the sandbox's execution role, or the bucket does not belong to the account that created the session. No tool runs in the sandbox until it starts successfully.

        - `type: "s3_access_denied_error"`

        - `message: string`

          Human-readable error description.

        - `path: string or null`

          The `mount_path` of the entry that failed. Null when it could not be identified.

        - `retry_status: BetaManagedAgentsRetryStatusRetrying or BetaManagedAgentsRetryStatusExhausted or BetaManagedAgentsRetryStatusTerminal`

          What the client should do next. Always `exhausted`. Fix the cause before trying again. This error can end a running turn with the stop reason `retries_exhausted`. To retry, send a new message, which tries the mounts and copies again. Messages the session already accepted are kept, so do not send them again. If the session is already idle, it keeps its stop reason, and no `session.status_idle` event follows.

          - `BetaManagedAgentsRetryStatusRetrying object`

            The server is retrying automatically. Client should wait; the same error type may fire again as retrying, then once as exhausted when the retry budget runs out.

          - `BetaManagedAgentsRetryStatusExhausted object`

            This turn is dead and the session returns to idle. Client may send a new prompt. User messages that the agent has not yet read stay queued for a later turn. If the session has `async_tools` enabled, it can stay `running` with no time limit. The client can send a new prompt before it goes idle, which can end open tool calls. It can also go idle with `requires_action` if a tool call still waits on the client.

          - `BetaManagedAgentsRetryStatusTerminal object`

            The session encountered a terminal error and will transition to `terminated` state.

      - `BetaManagedAgentsS3NotFoundErrorObject object`

        The bucket of a mount, or the object of a copy, does not exist. No tool runs in the sandbox until it starts successfully.

        - `type: "s3_not_found_error"`

        - `message: string`

          Human-readable error description.

        - `path: string or null`

          The `mount_path` of the entry that failed. Null when it could not be identified.

        - `retry_status: BetaManagedAgentsRetryStatusRetrying or BetaManagedAgentsRetryStatusExhausted or BetaManagedAgentsRetryStatusTerminal`

          What the client should do next. Always `exhausted`. Fix the cause before trying again. This error can end a running turn with the stop reason `retries_exhausted`. To retry, send a new message, which tries the mounts and copies again. Messages the session already accepted are kept, so do not send them again. If the session is already idle, it keeps its stop reason, and no `session.status_idle` event follows.

          - `BetaManagedAgentsRetryStatusRetrying object`

            The server is retrying automatically. Client should wait; the same error type may fire again as retrying, then once as exhausted when the retry budget runs out.

          - `BetaManagedAgentsRetryStatusExhausted object`

            This turn is dead and the session returns to idle. Client may send a new prompt. User messages that the agent has not yet read stay queued for a later turn. If the session has `async_tools` enabled, it can stay `running` with no time limit. The client can send a new prompt before it goes idle, which can end open tool calls. It can also go idle with `requires_action` if a tool call still waits on the client.

          - `BetaManagedAgentsRetryStatusTerminal object`

            The session encountered a terminal error and will transition to `terminated` state.

      - `BetaManagedAgentsS3MountErrorObject object`

        A mount failed, and no more specific error type describes the cause. It can also be sent, with a null `path`, when the sandbox is not ready in time. No tool runs in the sandbox until it starts successfully.

        - `type: "s3_mount_error"`

        - `message: string`

          Human-readable error description.

        - `path: string or null`

          The `mount_path` of the entry that failed. Null when it could not be identified.

        - `retry_status: BetaManagedAgentsRetryStatusRetrying or BetaManagedAgentsRetryStatusExhausted or BetaManagedAgentsRetryStatusTerminal`

          What the client should do next. Always `exhausted`. Fix the cause, if there is one, before trying again. This error can end a running turn with the stop reason `retries_exhausted`. To retry, send a new message, which tries the mounts and copies again. Messages the session already accepted are kept, so do not send them again. If the session is already idle, it keeps its stop reason, and no `session.status_idle` event follows. If the sandbox stopped while a tool call was running and the retry fails too, create a new session.

          - `BetaManagedAgentsRetryStatusRetrying object`

            The server is retrying automatically. Client should wait; the same error type may fire again as retrying, then once as exhausted when the retry budget runs out.

          - `BetaManagedAgentsRetryStatusExhausted object`

            This turn is dead and the session returns to idle. Client may send a new prompt. User messages that the agent has not yet read stay queued for a later turn. If the session has `async_tools` enabled, it can stay `running` with no time limit. The client can send a new prompt before it goes idle, which can end open tool calls. It can also go idle with `requires_action` if a tool call still waits on the client.

          - `BetaManagedAgentsRetryStatusTerminal object`

            The session encountered a terminal error and will transition to `terminated` state.

      - `BetaManagedAgentsS3CopyErrorObject object`

        A copy failed, and no more specific error type describes the cause. An object over the `s3_object` size limits is one such cause. No tool runs in the sandbox until it starts successfully.

        - `type: "s3_copy_error"`

        - `message: string`

          Human-readable error description.

        - `path: string or null`

          The `mount_path` of the entry that failed. Null when it could not be identified.

        - `retry_status: BetaManagedAgentsRetryStatusRetrying or BetaManagedAgentsRetryStatusExhausted or BetaManagedAgentsRetryStatusTerminal`

          What the client should do next. Always `exhausted`. Fix the cause before trying again. This error can end a running turn with the stop reason `retries_exhausted`. To retry, send a new message, which tries the mounts and copies again. Messages the session already accepted are kept, so do not send them again. If the session is already idle, it keeps its stop reason, and no `session.status_idle` event follows.

          - `BetaManagedAgentsRetryStatusRetrying object`

            The server is retrying automatically. Client should wait; the same error type may fire again as retrying, then once as exhausted when the retry budget runs out.

          - `BetaManagedAgentsRetryStatusExhausted object`

            This turn is dead and the session returns to idle. Client may send a new prompt. User messages that the agent has not yet read stay queued for a later turn. If the session has `async_tools` enabled, it can stay `running` with no time limit. The client can send a new prompt before it goes idle, which can end open tool calls. It can also go idle with `requires_action` if a tool call still waits on the client.

          - `BetaManagedAgentsRetryStatusTerminal object`

            The session encountered a terminal error and will transition to `terminated` state.

      - `BetaManagedAgentsMountPathConflictErrorObject object`

        The `mount_path` of an `s3_mount` or `s3_object` is at, above, or under a mount the sandbox already holds. An `s3_object` under storage kept for this session alone, such as AgentCore session storage, is not a conflict. A retry cannot clear the conflict: create a new session with another path, or change the sandbox.

        - `type: "mount_path_conflict_error"`

        - `message: string`

          Human-readable error description.

        - `path: string or null`

          The `mount_path` of the entry that failed. Null when it could not be identified.

        - `retry_status: BetaManagedAgentsRetryStatusRetrying or BetaManagedAgentsRetryStatusExhausted or BetaManagedAgentsRetryStatusTerminal`

          What the client should do next. Always `exhausted`. Create a new session with another path, or change the sandbox. This error can end a running turn with the stop reason `retries_exhausted`. If the session is already idle, it keeps its stop reason, and no `session.status_idle` event follows.

          - `BetaManagedAgentsRetryStatusRetrying object`

            The server is retrying automatically. Client should wait; the same error type may fire again as retrying, then once as exhausted when the retry budget runs out.

          - `BetaManagedAgentsRetryStatusExhausted object`

            This turn is dead and the session returns to idle. Client may send a new prompt. User messages that the agent has not yet read stay queued for a later turn. If the session has `async_tools` enabled, it can stay `running` with no time limit. The client can send a new prompt before it goes idle, which can end open tool calls. It can also go idle with `requires_action` if a tool call still waits on the client.

          - `BetaManagedAgentsRetryStatusTerminal object`

            The session encountered a terminal error and will transition to `terminated` state.

      - `BetaManagedAgentsWorkingDirectoryErrorObject object`

        `working_directory` does not exist, and the user the session's tools run as may not create it. A retry cannot clear it: create a new session with another path, or change the sandbox.

        - `type: "working_directory_error"`

        - `message: string`

          Human-readable error description.

        - `path: string or null`

          The session's `working_directory`. Null when it could not be identified.

        - `retry_status: BetaManagedAgentsRetryStatusRetrying or BetaManagedAgentsRetryStatusExhausted or BetaManagedAgentsRetryStatusTerminal`

          What the client should do next. Always `exhausted`. Create a new session with another path, or change the sandbox. This error can end a running turn with the stop reason `retries_exhausted`. If the session is already idle, it keeps its stop reason, and no `session.status_idle` event follows.

          - `BetaManagedAgentsRetryStatusRetrying object`

            The server is retrying automatically. Client should wait; the same error type may fire again as retrying, then once as exhausted when the retry budget runs out.

          - `BetaManagedAgentsRetryStatusExhausted object`

            This turn is dead and the session returns to idle. Client may send a new prompt. User messages that the agent has not yet read stay queued for a later turn. If the session has `async_tools` enabled, it can stay `running` with no time limit. The client can send a new prompt before it goes idle, which can end open tool calls. It can also go idle with `requires_action` if a tool call still waits on the client.

          - `BetaManagedAgentsRetryStatusTerminal object`

            The session encountered a terminal error and will transition to `terminated` state.

    - `processed_at: string`

      Timestamp when the error occurred.

      format: date-time

  - `BetaManagedAgentsSessionStatusRescheduledEvent object`

    Indicates the session is recovering from an error state and is rescheduled for execution.

    - `type: "session.status_rescheduled"`

    - `id: string`

      Unique identifier for this event.

    - `processed_at: string`

      Timestamp of status change.

      format: date-time

  - `BetaManagedAgentsSessionStatusRunningEvent object`

    Indicates the session is actively running and the agent is working.

    - `type: "session.status_running"`

    - `id: string`

      Unique identifier for this event.

    - `processed_at: string`

      Timestamp of status change.

      format: date-time

  - `BetaManagedAgentsSessionStatusIdleEvent object`

    Indicates the agent has paused and is awaiting user input.

    - `type: "session.status_idle"`

    - `id: string`

      Unique identifier for this event.

    - `processed_at: string`

      Timestamp of status change.

      format: date-time

    - `stop_details: BetaManagedAgentsSessionRefusalStopDetails or null`

      Structured information about why the session stopped. `null` when there is nothing more to report.

      - `type: "refusal"`

      - `category: "cyber" or "bio" or "frontier_llm" or 3 more or null`

        The policy category that triggered the refusal, or `null` when there is no named category. New values can be added over time.

        - `"cyber"`

        - `"bio"`

        - `"frontier_llm"`

        - `"reasoning_extraction"`

        - `"general_harms"`

        - `"cryptanalysis"`

      - `explanation: string or null`

        Human-readable explanation of the refusal, or `null` when none is available. The wording can change, so do not parse it.

    - `stop_reason: BetaManagedAgentsSessionEndTurn or BetaManagedAgentsSessionRequiresAction or BetaManagedAgentsSessionRetriesExhausted or 2 more`

      - `BetaManagedAgentsSessionEndTurn object`

        The agent completed its turn naturally and is ready for the next user message.

        - `type: "end_turn"`

      - `BetaManagedAgentsSessionRequiresAction object`

        The agent is idle waiting on one or more blocking user-input events (tool confirmation, custom tool result, etc.). Resolving all of them transitions the session back to running. If the session has `async_tools` enabled, it can also go back to running after some of them are resolved, after an accepted `user.message`, or with no input from the client.

        - `type: "requires_action"`

        - `event_ids: array of string`

          The ids of events the agent is blocked on. Resolving fewer than all re-emits `session.status_idle` with the remainder. If the session has `async_tools` enabled, it can go to `running` first, and the next idle event can list other ids. Several idle events can list the same id, so execute each call only once.

      - `BetaManagedAgentsSessionRetriesExhausted object`

        The turn ended because repeated errors exhausted the retry budget or an error escalated to `retry_status: 'exhausted'`.

        - `type: "retries_exhausted"`

      - `BetaManagedAgentsSessionBudgetReached object`

        The agent stopped because the session's tracked list cost reached its budget, or because its usage includes a model with no list price (which the budget cannot measure). Raise the budget to continue — or, if raising is rejected because a model has no list price, remove the budget.

        - `type: "budget_reached"`

      - `BetaManagedAgentsSessionRefusal object`

        The turn ended because the model's response was refused, for example by a safety classifier.

        - `type: "refusal"`

  - `BetaManagedAgentsSessionStatusTerminatedEvent object`

    Indicates the session has terminated, either due to an error or completion.

    - `type: "session.status_terminated"`

    - `id: string`

      Unique identifier for this event.

    - `processed_at: string`

      Timestamp of status change.

      format: date-time

  - `BetaManagedAgentsSessionThreadCreatedEvent object`

    Emitted when a child thread is created. Written to the parent thread's output stream so clients observing the session see child creation.

    - `type: "session.thread_created"`

    - `id: string`

      Unique identifier for this event.

    - `agent_name: string`

      Name of the callable agent the thread runs.

    - `processed_at: string`

      Timestamp when the thread was created.

      format: date-time

    - `session_thread_id: string`

      Public `sthr_` ID of the newly created thread.

    - `workflow_run_id: string or null`

      Identifier of the workflow run that created the thread, or `null` for any other thread.

  - `BetaManagedAgentsSessionThreadStatusRunningEvent object`

    A session thread has begun executing. Emitted on the thread's own stream and cross-posted to the primary stream for child threads.

    - `type: "session.thread_status_running"`

    - `id: string`

      Unique identifier for this event.

    - `agent_name: string`

      Name of the agent the thread runs.

    - `processed_at: string`

      Timestamp of the status transition.

      format: date-time

    - `session_thread_id: string`

      Public sthr_ ID of the thread that started running.

  - `BetaManagedAgentsSessionThreadStatusIdleEvent object`

    A session thread has yielded and is awaiting input. Emitted on the thread's own stream and cross-posted to the primary stream for child threads.

    - `type: "session.thread_status_idle"`

    - `id: string`

      Unique identifier for this event.

    - `agent_name: string`

      Name of the agent the thread runs.

    - `processed_at: string`

      Timestamp of the status transition.

      format: date-time

    - `session_thread_id: string`

      Public sthr_ ID of the thread that went idle.

    - `stop_details: BetaManagedAgentsSessionRefusalStopDetails or null`

      Structured information about why the thread stopped. `null` when there is nothing more to report.

    - `stop_reason: BetaManagedAgentsSessionEndTurn or BetaManagedAgentsSessionRequiresAction or BetaManagedAgentsSessionRetriesExhausted or 2 more`

      - `BetaManagedAgentsSessionEndTurn object`

        The agent completed its turn naturally and is ready for the next user message.

      - `BetaManagedAgentsSessionRequiresAction object`

        The agent is idle waiting on one or more blocking user-input events (tool confirmation, custom tool result, etc.). Resolving all of them transitions the session back to running. If the session has `async_tools` enabled, it can also go back to running after some of them are resolved, after an accepted `user.message`, or with no input from the client.

      - `BetaManagedAgentsSessionRetriesExhausted object`

        The turn ended because repeated errors exhausted the retry budget or an error escalated to `retry_status: 'exhausted'`.

      - `BetaManagedAgentsSessionBudgetReached object`

        The agent stopped because the session's tracked list cost reached its budget, or because its usage includes a model with no list price (which the budget cannot measure). Raise the budget to continue — or, if raising is rejected because a model has no list price, remove the budget.

      - `BetaManagedAgentsSessionRefusal object`

        The turn ended because the model's response was refused, for example by a safety classifier.

  - `BetaManagedAgentsSessionThreadStatusTerminatedEvent object`

    A session thread has terminated and will accept no further input. Emitted on the thread's own stream and cross-posted to the primary stream for child threads.

    - `type: "session.thread_status_terminated"`

    - `id: string`

      Unique identifier for this event.

    - `agent_name: string`

      Name of the agent the thread runs.

    - `processed_at: string`

      Timestamp of the status transition.

      format: date-time

    - `session_thread_id: string`

      Public sthr_ ID of the thread that terminated.

  - `BetaManagedAgentsSessionThreadStatusRescheduledEvent object`

    A session thread hit a transient error and is retrying automatically. Emitted on the thread's own stream and cross-posted to the primary stream for child threads.

    - `type: "session.thread_status_rescheduled"`

    - `id: string`

      Unique identifier for this event.

    - `agent_name: string`

      Name of the agent the thread runs.

    - `processed_at: string`

      Timestamp of the status transition.

      format: date-time

    - `session_thread_id: string`

      Public sthr_ ID of the thread that is retrying.

  - `BetaManagedAgentsBedrockSessionUpdatedEvent object`

    Emitted when a session update changed at least one field. The new configuration applies from the next turn.

    - `type: "session.updated"`

    - `id: string`

      Unique identifier for this event.

      pattern: ^sevt_(local_)?01[1-9A-HJ-NP-Za-km-z]{22}$

    - `processed_at: string`

      Timestamp when the update was applied.

      format: date-time

    - `sent_by: BetaManagedAgentsCallerIdentity or null`

      The caller that made the update. Null when none was recorded.

    - `agent: optional BetaManagedAgentsBedrockSessionAgent`

      The session's effective agent configuration after the update. Present only when the update changed `agent` (tools or mcp_servers); when present it is the full materialised snapshot, not a diff.

      - `type: "agent"`

      - `id: string`

        Unique identifier of the agent.

      - `description: string or null`

        Description of what the agent does. Null if unset.

      - `mcp_servers: array of BetaManagedAgentsGatewayMCPServer`

        MCP servers the agent connects to.

        - `BetaManagedAgentsAWSAgentCoreGatewayMCPServer object`

          MCP server connection through an Amazon Bedrock AgentCore gateway as returned in API responses.

          - `type: "aws_agentcore_gateway"`

          - `gateway_arn: string`

            ARN of the gateway.

          - `name: string`

            Unique name of this server, referenced by mcp_toolset configurations.

      - `model: BetaManagedAgentsModelConfig`

        Model the agent uses.

        - `id: BetaManagedAgentsModel`

          The model that will power your agent.

          See [models](https://docs.anthropic.com/en/docs/models-overview) for additional details and options.

          - `"claude-opus-5-6"`

            Powerful intelligence for coding, knowledge work, and long-running agents

          - `"claude-sonnet-5-6"`

            Efficient model for coding and agents

          - `"claude-fable-5-2"`

            Built for the most ambitious work in coding, enterprise workflows, and the sciences

          - `"claude-haiku-5-5"`

            Fastest model for high-volume, real-time tasks

          - `"claude-sonnet-5-5"`

            Efficient model for coding and agents

          - `"claude-opus-5-5"`

            Powerful intelligence for coding, knowledge work, and long-running agents

          - `"claude-fable-5-1"`

            Frontier intelligence for ambitious tasks across coding, scientific discovery, and enterprise workflows

          - `"claude-sonnet-5"`

            Efficient model for coding and agents

          - `"claude-fable-5"`

            Next generation of intelligence for the hardest knowledge work and coding problems

          - `"claude-opus-5"`

            Powerful intelligence for long-running agents and coding

          - `"claude-opus-4-8"`

            Powerful intelligence for long-running agents and coding

          - `"claude-opus-4-7"`

            Powerful intelligence for long-running agents and coding

          - `"claude-opus-4-6"`

            Powerful intelligence for long-running agents and coding

          - `"claude-sonnet-4-6"`

            Best combination of speed and intelligence

          - `"claude-haiku-4-5"`

          - `"claude-haiku-4-5-20251001"`

          - `"claude-opus-4-5"`

            **Deprecated**: Will reach end-of-life on January 22, 2027. Please migrate to claude-opus-5-5. Visit https://docs.anthropic.com/en/docs/resources/model-deprecations for more information.

            Powerful intelligence for long-running agents and coding

          - `"claude-opus-4-5-20251101"`

            **Deprecated**: Will reach end-of-life on January 22, 2027. Please migrate to claude-opus-5-5. Visit https://docs.anthropic.com/en/docs/resources/model-deprecations for more information.

            Powerful intelligence for long-running agents and coding

          - `string`

        - `effort: optional BetaManagedAgentsEffortLow or BetaManagedAgentsEffortMedium or BetaManagedAgentsEffortHigh or 2 more`

          How hard Claude works on each inference call. One of `low`, `medium`, `high`, `xhigh`, `max`. Always present; resolved to the per-model default at save time when not supplied.

          - `BetaManagedAgentsEffortLow object`

            Low effort. Favors latency over reasoning depth.

            - `type: "low"`

          - `BetaManagedAgentsEffortMedium object`

            Medium effort. Balances latency and reasoning depth.

            - `type: "medium"`

          - `BetaManagedAgentsEffortHigh object`

            High effort. Favors reasoning depth.

            - `type: "high"`

          - `BetaManagedAgentsEffortXHigh object`

            Extra-high effort. Not all models accept this level.

            - `type: "xhigh"`

          - `BetaManagedAgentsEffortMax object`

            Maximum effort. Favors reasoning depth over latency.

            - `type: "max"`

        - `inference_geo: optional string`

          Geographic region for model inference. When unset, requests fall through to the workspace's default_inference_geo.

        - `speed: optional "standard" or "fast"`

          Inference speed mode. `fast` provides significantly faster output token generation at premium pricing. Defaults to `standard`. Not all models support `fast`; invalid combinations are rejected at create time.

          - `"standard"`

          - `"fast"`

      - `multiagent: BetaManagedAgentsBedrockSessionMultiagent or null`

        Resolved multiagent orchestration configuration. Null when the agent is single-threaded.

        - `BetaManagedAgentsBedrockSessionMultiagentCoordinator object`

          Resolved coordinator topology with full agent definitions for each roster member.

          - `type: "coordinator"`

          - `agents: array of BetaManagedAgentsBedrockSessionRosterEntry`

            Full `agent` definitions the coordinator may spawn as session threads.

            - `BetaManagedAgentsBedrockSessionThreadAgent object`

              Resolved `agent` definition for a single `session_thread` on Amazon Bedrock. Snapshot of the agent at thread creation time. The multiagent roster is not repeated here; read it from the session's `agent`.

              - `type: "agent"`

              - `id: string`

                Unique identifier of the agent.

              - `description: string or null`

                Description of what the agent does. Null if unset.

              - `mcp_servers: array of BetaManagedAgentsGatewayMCPServer`

                MCP servers the agent connects to.

                - `BetaManagedAgentsAWSAgentCoreGatewayMCPServer object`

                  MCP server connection through an Amazon Bedrock AgentCore gateway as returned in API responses.

              - `model: BetaManagedAgentsModelConfig`

                Model the agent uses.

              - `name: string`

                Human-readable name of the agent.

              - `skills: array of BetaManagedAgentsSandboxSkill`

                Folders of skills available to the agent, with `{session_id}` filled in.

                - `BetaManagedAgentsSandboxPathSkill object`

                  A folder in the session's sandbox that contains skills, as returned in API responses.

                  - `type: "sandbox_path"`

                  - `path: string`

                    Absolute path of the folder.

                - `BetaManagedAgentsS3MountSkill object`

                  An S3 folder that contains skills, as returned in API responses.

                  - `type: "s3_mount"`

                  - `mount_path: string`

                    Where the folder is mounted in the sandbox.

                  - `region: string`

                    AWS Region of the bucket.

                  - `s3_uri: string`

                    The S3 folder, with exactly one trailing `/`. `{session_id}` is returned as written.

              - `system: string or null`

                System prompt. Null if unset.

              - `tools: array of BetaManagedAgentsBedrockAgentTool`

                Tool configurations available to the agent.

                - `BetaManagedAgentsAgentToolset20260401 object`

                  - `type: "agent_toolset_20260401"`

                  - `configs: array of BetaManagedAgentsAgentToolConfig`

                    - `BetaManagedAgentsBashToolConfig object`

                      Configuration for the bash tool.

                      - `type: "bash"`

                      - `enabled: boolean`

                      - `name: "bash"`

                      - `permission_policy: BetaManagedAgentsAlwaysAllowPolicy or BetaManagedAgentsAlwaysAskPolicy or BetaManagedAgentsAutoPolicy`

                        Permission policy for tool execution.

                        - `BetaManagedAgentsAlwaysAllowPolicy object`

                          Tool calls are automatically approved without user confirmation.

                          - `type: "always_allow"`

                        - `BetaManagedAgentsAlwaysAskPolicy object`

                          Tool calls require user confirmation before execution.

                          - `type: "always_ask"`

                        - `BetaManagedAgentsAutoPolicy object`

                          The server decides each tool call individually: it judges, from the tool, its input, and the session content so far, whether the call is safe to execute or high-risk, and evaluates it to allow when judged safe and to deny when judged high-risk. A call the server cannot reach a judgement on evaluates to ask, or for some causes to deny, for example when the organization is out of credits or has reached a spend limit.

                          - `type: "auto"`

                    - `BetaManagedAgentsEditToolConfig object`

                      Configuration for the edit tool.

                      - `type: "edit"`

                      - `enabled: boolean`

                      - `name: "edit"`

                      - `permission_policy: BetaManagedAgentsAlwaysAllowPolicy or BetaManagedAgentsAlwaysAskPolicy or BetaManagedAgentsAutoPolicy`

                        Permission policy for tool execution.

                        - `BetaManagedAgentsAlwaysAllowPolicy object`

                          Tool calls are automatically approved without user confirmation.

                        - `BetaManagedAgentsAlwaysAskPolicy object`

                          Tool calls require user confirmation before execution.

                        - `BetaManagedAgentsAutoPolicy object`

                          The server decides each tool call individually: it judges, from the tool, its input, and the session content so far, whether the call is safe to execute or high-risk, and evaluates it to allow when judged safe and to deny when judged high-risk. A call the server cannot reach a judgement on evaluates to ask, or for some causes to deny, for example when the organization is out of credits or has reached a spend limit.

                    - `BetaManagedAgentsReadToolConfig object`

                      Configuration for the read tool.

                      - `type: "read"`

                      - `enabled: boolean`

                      - `name: "read"`

                      - `permission_policy: BetaManagedAgentsAlwaysAllowPolicy or BetaManagedAgentsAlwaysAskPolicy or BetaManagedAgentsAutoPolicy`

                        Permission policy for tool execution.

                        - `BetaManagedAgentsAlwaysAllowPolicy object`

                          Tool calls are automatically approved without user confirmation.

                        - `BetaManagedAgentsAlwaysAskPolicy object`

                          Tool calls require user confirmation before execution.

                        - `BetaManagedAgentsAutoPolicy object`

                          The server decides each tool call individually: it judges, from the tool, its input, and the session content so far, whether the call is safe to execute or high-risk, and evaluates it to allow when judged safe and to deny when judged high-risk. A call the server cannot reach a judgement on evaluates to ask, or for some causes to deny, for example when the organization is out of credits or has reached a spend limit.

                    - `BetaManagedAgentsWriteToolConfig object`

                      Configuration for the write tool.

                      - `type: "write"`

                      - `enabled: boolean`

                      - `name: "write"`

                      - `permission_policy: BetaManagedAgentsAlwaysAllowPolicy or BetaManagedAgentsAlwaysAskPolicy or BetaManagedAgentsAutoPolicy`

                        Permission policy for tool execution.

                        - `BetaManagedAgentsAlwaysAllowPolicy object`

                          Tool calls are automatically approved without user confirmation.

                        - `BetaManagedAgentsAlwaysAskPolicy object`

                          Tool calls require user confirmation before execution.

                        - `BetaManagedAgentsAutoPolicy object`

                          The server decides each tool call individually: it judges, from the tool, its input, and the session content so far, whether the call is safe to execute or high-risk, and evaluates it to allow when judged safe and to deny when judged high-risk. A call the server cannot reach a judgement on evaluates to ask, or for some causes to deny, for example when the organization is out of credits or has reached a spend limit.

                    - `BetaManagedAgentsGlobToolConfig object`

                      Configuration for the glob tool.

                      - `type: "glob"`

                      - `enabled: boolean`

                      - `name: "glob"`

                      - `permission_policy: BetaManagedAgentsAlwaysAllowPolicy or BetaManagedAgentsAlwaysAskPolicy or BetaManagedAgentsAutoPolicy`

                        Permission policy for tool execution.

                        - `BetaManagedAgentsAlwaysAllowPolicy object`

                          Tool calls are automatically approved without user confirmation.

                        - `BetaManagedAgentsAlwaysAskPolicy object`

                          Tool calls require user confirmation before execution.

                        - `BetaManagedAgentsAutoPolicy object`

                          The server decides each tool call individually: it judges, from the tool, its input, and the session content so far, whether the call is safe to execute or high-risk, and evaluates it to allow when judged safe and to deny when judged high-risk. A call the server cannot reach a judgement on evaluates to ask, or for some causes to deny, for example when the organization is out of credits or has reached a spend limit.

                    - `BetaManagedAgentsGrepToolConfig object`

                      Configuration for the grep tool.

                      - `type: "grep"`

                      - `enabled: boolean`

                      - `name: "grep"`

                      - `permission_policy: BetaManagedAgentsAlwaysAllowPolicy or BetaManagedAgentsAlwaysAskPolicy or BetaManagedAgentsAutoPolicy`

                        Permission policy for tool execution.

                        - `BetaManagedAgentsAlwaysAllowPolicy object`

                          Tool calls are automatically approved without user confirmation.

                        - `BetaManagedAgentsAlwaysAskPolicy object`

                          Tool calls require user confirmation before execution.

                        - `BetaManagedAgentsAutoPolicy object`

                          The server decides each tool call individually: it judges, from the tool, its input, and the session content so far, whether the call is safe to execute or high-risk, and evaluates it to allow when judged safe and to deny when judged high-risk. A call the server cannot reach a judgement on evaluates to ask, or for some causes to deny, for example when the organization is out of credits or has reached a spend limit.

                    - `BetaManagedAgentsWebFetchToolConfig object`

                      Configuration for the web_fetch tool.

                      - `type: "web_fetch"`

                      - `enabled: boolean`

                      - `name: "web_fetch"`

                      - `permission_policy: BetaManagedAgentsAlwaysAllowPolicy or BetaManagedAgentsAlwaysAskPolicy or BetaManagedAgentsAutoPolicy`

                        Permission policy for tool execution.

                        - `BetaManagedAgentsAlwaysAllowPolicy object`

                          Tool calls are automatically approved without user confirmation.

                        - `BetaManagedAgentsAlwaysAskPolicy object`

                          Tool calls require user confirmation before execution.

                        - `BetaManagedAgentsAutoPolicy object`

                          The server decides each tool call individually: it judges, from the tool, its input, and the session content so far, whether the call is safe to execute or high-risk, and evaluates it to allow when judged safe and to deny when judged high-risk. A call the server cannot reach a judgement on evaluates to ask, or for some causes to deny, for example when the organization is out of credits or has reached a spend limit.

                      - `url_sources: BetaManagedAgentsWebFetchURLSources or null`

                        Which sources contribute URLs the tool may fetch, always in the object form. Null when not set, which allows every source.

                        - `client_tool_results: BetaManagedAgentsWebFetchURLSourceToolFilter or null`

                          Which custom tools' results contribute URLs that may be fetched. Null when not set, which allows every custom tool's results.

                          - `BetaManagedAgentsWebFetchURLSourceAll object`

                            Every URL from this source may be fetched. This is the default.

                            - `type: "all"`

                          - `BetaManagedAgentsWebFetchURLSourceNone object`

                            This source contributes no URLs that may be fetched.

                            - `type: "none"`

                          - `BetaManagedAgentsWebFetchURLSourceOnly object`

                            Only the named tools' results contribute URLs that may be fetched.

                            - `type: "only"`

                            - `tools: array of BetaManagedAgentsWebFetchURLSourceToolReference`

                              The tools whose results contribute. Between 1 and 128 entries, each with a different name. An empty list is rejected; use "none" to allow no tool's results.

                              - `type: "tool_reference"`

                                Must be "tool_reference".

                              - `name: string`

                                Name of the tool. Compared exactly, so upper and lower case letters are different.

                                minLength: 1, maxLength: 128

                          - `BetaManagedAgentsWebFetchURLSourceExcept object`

                            Every tool's results contribute URLs that may be fetched, except the named tools' results.

                            - `type: "except"`

                            - `tools: array of BetaManagedAgentsWebFetchURLSourceToolReference`

                              The tools whose results do not contribute. Between 1 and 128 entries, each with a different name. An empty list is rejected; use "all" to leave out no tool's results.

                              - `type: "tool_reference"`

                                Must be "tool_reference".

                              - `name: string`

                                Name of the tool. Compared exactly, so upper and lower case letters are different.

                                minLength: 1, maxLength: 128

                        - `server_tool_results: BetaManagedAgentsWebFetchURLSourceToolFilter or null`

                          Which of the web_search and web_fetch tools' results contribute URLs that may be fetched. Null when not set, which allows both.

                        - `user_input: BetaManagedAgentsWebFetchURLSourceUserInput or null`

                          Whether URLs in the text of user messages may be fetched. Null when not set, which allows them.

                          - `BetaManagedAgentsWebFetchURLSourceAll object`

                            Every URL from this source may be fetched. This is the default.

                          - `BetaManagedAgentsWebFetchURLSourceNone object`

                            This source contributes no URLs that may be fetched.

                      - `allowed_domains: optional array of string`

                      - `blocked_domains: optional array of string`

                      - `max_content_tokens: optional number or null`

                        format: int32

                    - `BetaManagedAgentsWebSearchToolConfig object`

                      Configuration for the web_search tool.

                      - `type: "web_search"`

                      - `enabled: boolean`

                      - `name: "web_search"`

                      - `permission_policy: BetaManagedAgentsAlwaysAllowPolicy or BetaManagedAgentsAlwaysAskPolicy or BetaManagedAgentsAutoPolicy`

                        Permission policy for tool execution.

                        - `BetaManagedAgentsAlwaysAllowPolicy object`

                          Tool calls are automatically approved without user confirmation.

                        - `BetaManagedAgentsAlwaysAskPolicy object`

                          Tool calls require user confirmation before execution.

                        - `BetaManagedAgentsAutoPolicy object`

                          The server decides each tool call individually: it judges, from the tool, its input, and the session content so far, whether the call is safe to execute or high-risk, and evaluates it to allow when judged safe and to deny when judged high-risk. A call the server cannot reach a judgement on evaluates to ask, or for some causes to deny, for example when the organization is out of credits or has reached a spend limit.

                      - `allowed_domains: optional array of string`

                      - `blocked_domains: optional array of string`

                      - `user_location: optional BetaManagedAgentsUserLocation or null`

                        Approximate user location for search result localization.

                        - `type: "approximate"`

                          Location precision. Only "approximate" is supported.

                        - `city: optional string or null`

                          City name.

                          minLength: 1, maxLength: 255

                        - `country: optional string or null`

                          Two-letter ISO 3166-1 country code, uppercase.

                          pattern: ^[A-Z]{2}$

                        - `region: optional string or null`

                          Region or state name.

                          minLength: 1, maxLength: 255

                        - `timezone: optional string or null`

                          IANA timezone identifier, e.g. "America/Los_Angeles".

                          minLength: 1, maxLength: 255

                  - `default_config: BetaManagedAgentsAgentToolsetDefaultConfig`

                    Resolved default configuration for agent tools.

                    - `enabled: boolean`

                    - `permission_policy: BetaManagedAgentsAlwaysAllowPolicy or BetaManagedAgentsAlwaysAskPolicy or BetaManagedAgentsAutoPolicy`

                      Permission policy for tool execution.

                      - `BetaManagedAgentsAlwaysAllowPolicy object`

                        Tool calls are automatically approved without user confirmation.

                      - `BetaManagedAgentsAlwaysAskPolicy object`

                        Tool calls require user confirmation before execution.

                      - `BetaManagedAgentsAutoPolicy object`

                        The server decides each tool call individually: it judges, from the tool, its input, and the session content so far, whether the call is safe to execute or high-risk, and evaluates it to allow when judged safe and to deny when judged high-risk. A call the server cannot reach a judgement on evaluates to ask, or for some causes to deny, for example when the organization is out of credits or has reached a spend limit.

                - `BetaManagedAgentsMCPToolset object`

                  - `type: "mcp_toolset"`

                  - `configs: array of BetaManagedAgentsMCPToolConfig`

                    - `enabled: boolean`

                    - `name: string`

                    - `permission_policy: BetaManagedAgentsAlwaysAllowPolicy or BetaManagedAgentsAlwaysAskPolicy or BetaManagedAgentsAutoPolicy`

                      Permission policy for tool execution.

                      - `BetaManagedAgentsAlwaysAllowPolicy object`

                        Tool calls are automatically approved without user confirmation.

                      - `BetaManagedAgentsAlwaysAskPolicy object`

                        Tool calls require user confirmation before execution.

                      - `BetaManagedAgentsAutoPolicy object`

                        The server decides each tool call individually: it judges, from the tool, its input, and the session content so far, whether the call is safe to execute or high-risk, and evaluates it to allow when judged safe and to deny when judged high-risk. A call the server cannot reach a judgement on evaluates to ask, or for some causes to deny, for example when the organization is out of credits or has reached a spend limit.

                  - `default_config: BetaManagedAgentsMCPToolsetDefaultConfig`

                    Resolved default configuration for all tools from an MCP server.

                    - `enabled: boolean`

                    - `permission_policy: BetaManagedAgentsAlwaysAllowPolicy or BetaManagedAgentsAlwaysAskPolicy or BetaManagedAgentsAutoPolicy`

                      Permission policy for tool execution.

                      - `BetaManagedAgentsAlwaysAllowPolicy object`

                        Tool calls are automatically approved without user confirmation.

                      - `BetaManagedAgentsAlwaysAskPolicy object`

                        Tool calls require user confirmation before execution.

                      - `BetaManagedAgentsAutoPolicy object`

                        The server decides each tool call individually: it judges, from the tool, its input, and the session content so far, whether the call is safe to execute or high-risk, and evaluates it to allow when judged safe and to deny when judged high-risk. A call the server cannot reach a judgement on evaluates to ask, or for some causes to deny, for example when the organization is out of credits or has reached a spend limit.

                  - `mcp_server_name: string`

                - `BetaManagedAgentsCustomTool object`

                  A custom tool as returned in API responses.

                  - `type: "custom"`

                  - `description: string`

                  - `input_schema: BetaManagedAgentsCustomToolInputSchema`

                    JSON Schema for custom tool input parameters.

                    - `type: "object"`

                    - `properties: optional map[unknown] or null`

                    - `required: optional array of string or null`

                  - `name: string`

                  - `permission_policy: optional BetaManagedAgentsAlwaysAllowPolicy or BetaManagedAgentsAlwaysAskPolicy or BetaManagedAgentsAutoPolicy`

                    Permission policy for this tool. Can be absent when none was set, which means always_allow.

                    - `BetaManagedAgentsAlwaysAllowPolicy object`

                      Tool calls are automatically approved without user confirmation.

                    - `BetaManagedAgentsAlwaysAskPolicy object`

                      Tool calls require user confirmation before execution.

                    - `BetaManagedAgentsAutoPolicy object`

                      The server decides each tool call individually: it judges, from the tool, its input, and the session content so far, whether the call is safe to execute or high-risk, and evaluates it to allow when judged safe and to deny when judged high-risk. A call the server cannot reach a judgement on evaluates to ask, or for some causes to deny, for example when the organization is out of credits or has reached a spend limit.

                - `BetaManagedAgentsMemoryToolset20261030 object`

                  The memory toolset of an agent, with every default filled in.

                  - `type: "memory_toolset_20261030"`

                  - `configs: array of BetaManagedAgentsMemoryToolConfig`

                    The entries the request sent, in its order. Empty if it sent none.

                    - `type: BetaManagedAgentsMemoryToolName`

                      The same value as `name`.

                      - `"memory_list"`

                      - `"memory_read"`

                      - `"memory_search"`

                      - `"memory_write"`

                      - `"memory_str_replace"`

                      - `"memory_append"`

                      - `"memory_delete"`

                    - `enabled: boolean`

                    - `name: BetaManagedAgentsMemoryToolName`

                      Memory tool identifier. `memory_list`, `memory_read` and `memory_search` read. `memory_write`, `memory_str_replace`, `memory_append` and `memory_delete` write.

                    - `permission_policy: BetaManagedAgentsAlwaysAllowPolicy or BetaManagedAgentsAlwaysAskPolicy or BetaManagedAgentsAutoPolicy`

                      Permission policy for tool execution.

                      - `BetaManagedAgentsAlwaysAllowPolicy object`

                        Tool calls are automatically approved without user confirmation.

                      - `BetaManagedAgentsAlwaysAskPolicy object`

                        Tool calls require user confirmation before execution.

                      - `BetaManagedAgentsAutoPolicy object`

                        The server decides each tool call individually: it judges, from the tool, its input, and the session content so far, whether the call is safe to execute or high-risk, and evaluates it to allow when judged safe and to deny when judged high-risk. A call the server cannot reach a judgement on evaluates to ask, or for some causes to deny, for example when the organization is out of credits or has reached a spend limit.

                  - `default_config: BetaManagedAgentsAgentToolsetDefaultConfig`

                    Resolved default configuration for agent tools.

              - `version: number`

                Version of the agent the snapshot was taken from.

                format: int32

      - `name: string`

        Human-readable name of the agent.

      - `skills: array of BetaManagedAgentsSandboxSkill`

        Folders of skills available to the agent, with `{session_id}` filled in.

        - `BetaManagedAgentsSandboxPathSkill object`

          A folder in the session's sandbox that contains skills, as returned in API responses.

        - `BetaManagedAgentsS3MountSkill object`

          An S3 folder that contains skills, as returned in API responses.

      - `system: string or null`

        System prompt. Null if unset.

      - `tools: array of BetaManagedAgentsBedrockAgentTool`

        Tool configurations available to the agent.

        - `BetaManagedAgentsAgentToolset20260401 object`

        - `BetaManagedAgentsMCPToolset object`

        - `BetaManagedAgentsCustomTool object`

          A custom tool as returned in API responses.

        - `BetaManagedAgentsMemoryToolset20261030 object`

          The memory toolset of an agent, with every default filled in.

      - `version: number`

        Version of the agent the session was created from.

        format: int32

    - `budget: optional BetaManagedAgentsBudgetLimit or null`

      The session's budget after the update: the new budget when set or replaced, or null when the update removed it. Present only when the update changed the budget.

      - `type: "limit"`

      - `max_list_cost: BetaMonetaryAmount`

        Maximum list cost the session may accrue. List price is used regardless of any negotiated discount, so the cap fires at or before the actual charge.

        - `amount: string`

          Amount in minor units of the currency, as an integer decimal string with no leading zeros: "2500" is $25.00 and "50" is fifty cents. A string rather than a number so no float rounding is ever applied.

          maxLength: 19, pattern: ^(0|[1-9]\d*)$

        - `currency: BetaCurrency`

          Uppercase ISO-4217 currency code. `USD` is the only currency currently supported; the accepted set is closed and grows only when a new currency is priced.

    - `metadata: optional map[string]`

      The session's full metadata after the update, when this field has entries. If the field is absent or `{}`, the metadata did not change or was cleared. To get the metadata, read the session.

    - `title: optional string`

      The session's new title. Present only when the update changed it.

  - `BetaManagedAgentsSessionDeletedEvent object`

    Emitted when a session has been deleted. Terminates any active event stream — no further events will be emitted for this session.

    - `type: "session.deleted"`

    - `id: string`

      Unique identifier for this event.

    - `processed_at: string`

      Timestamp when the session was deleted.

      format: date-time

  - `BetaManagedAgentsSessionUsageEvent object`

    Periodic snapshot of the session's cumulative usage and tracked list cost.

    - `type: "session.usage"`

    - `id: string`

      Unique identifier for this event.

    - `processed_at: string`

      Timestamp when the snapshot was taken.

      format: date-time

    - `usage: BetaManagedAgentsSessionUsageSnapshot`

      The session's cumulative usage at the snapshot time.

      - `active_seconds: optional number`

        Cumulative time in seconds during which the session had at least one thread in running status. Overlapping activity from concurrent threads is counted once. This is the duration the session's runtime cost is priced on.

        format: double

      - `cache_creation: optional BetaManagedAgentsCacheCreationUsage`

        Tokens used to create prompt cache entries, broken down by cache TTL.

        - `ephemeral_1h_input_tokens: optional number`

          Tokens used to create 1-hour ephemeral cache entries.

          format: int64

        - `ephemeral_5m_input_tokens: optional number`

          Tokens used to create 5-minute ephemeral cache entries.

          format: int64

      - `cache_read_input_tokens: optional number`

        Total tokens read from prompt cache.

        format: int64

      - `input_tokens: optional number`

        Total input tokens consumed across all turns.

        format: int64

      - `list_cost: optional BetaMonetaryAmount`

        Cumulative list cost of the session across all turns, priced at public list rates.

      - `output_tokens: optional number`

        Total output tokens generated across all turns.

        format: int64

      - `server_tool_use: optional BetaManagedAgentsServerToolUsage`

        Cumulative server-executed tool usage across all turns.

        - `web_fetch_requests: optional number`

          Number of server-executed web fetch requests.

          format: int32

        - `web_search_requests: optional number`

          Number of server-executed web search requests.

          format: int32

    - `budget: optional BetaManagedAgentsBudgetLimit or null`

      The session's configured budget at the snapshot time, or null when the session has no budget.

  - `BetaManagedAgentsBedrockAgentMCPElicitationEvent object`

    An MCP server needs a person to act before it can finish a tool call, for example to sign in or give consent at a link. MCP calls this an elicitation. The person is the one who signed in through an identity provider and created the session: the `person_actor` in the session's `created_by`. The service sends this event only on a session that a person created and whose agent names a gateway that takes the person's token. On any other session, for example one whose `created_by` is a `role_actor`, a tool call whose MCP server asks ends with an error result.

    Show the request to the person, then send a `user.mcp_elicitation_response` event. Until then, or until a `user.interrupt` reaches the thread, the call waits. Such an interrupt ends the tool call with an error result, and the service applies no answer after it. The wait has no default answer and no time limit, but you can answer only while the session accepts events: a terminated or archived session accepts none. If the person needs a new link, send `accept`. A new link comes only if the MCP server asks again.

    Act on this event when it arrives. Do not wait for `session.status_idle`, which comes only when every thread is idle. The `session.thread_status_idle` event of the waiting thread has `stop_reason.type` `requires_action`, and its `stop_reason.event_ids` holds this event's id.

    - `type: "agent.mcp_elicitation"`

    - `id: string`

      Identifier for this event. A child thread's event has two copies, one in each stream, with the same id. A `user.mcp_elicitation_response` names it in `mcp_elicitation_id`.

      pattern: ^sevt_(local_)?01[1-9A-HJ-NP-Za-km-z]{22}$

    - `mcp_server_name: string`

      Name of the MCP server that asks. It is the same name as on the `agent.mcp_tool_use` event of the waiting call, and it names an entry of `mcp_servers` on the agent whose thread made the call.

    - `mcp_tool_use_id: string`

      The id of the `agent.mcp_tool_use` event of the waiting call. That event has the tool's name. If a child thread made the call, that event may be in the child thread's stream and not in the primary thread's stream. On the primary thread's copy of this event, `session_thread_id` names that thread.

      pattern: ^sevt_(local_)?01[1-9A-HJ-NP-Za-km-z]{22}$

    - `processed_at: string`

      Timestamp when this event was processed.

      format: date-time

    - `request: BetaManagedAgentsBedrockMCPElicitationRequest`

      What the MCP server asks the person to do.

      - `BetaManagedAgentsBedrockMCPElicitationURLRequest object`

        A link that the MCP server asks the person to open. The MCP server writes both the link and the message, and the service checks the form of the link and its host, not the page that it leads to. Every AWS account shares that host, so the host does not show who made the link or where it leads. Treat the link and the message as untrusted content from the MCP server. Show the person the whole link and which MCP server asks (`mcp_server_name` on the `agent.mcp_elicitation` event). Do not fetch or open the link until the person chooses to. Open it in a browser view that neither your application nor a model can read.

        - `type: "url"`

        - `message: string`

          Plain text from the MCP server, at most 10,000 characters. Empty when the MCP server gave none. The service takes the link out of this text: a word that holds the link's host reads `[link removed]`, and the whole text reads `[link removed]` when another word holds a part of the link that can be secret. Show it as plain text. Do not turn any address in it into a clickable link.

        - `url: string or null`

          The link, an `https` address of at most 8,192 bytes on the host `bedrock-agentcore.{region}.amazonaws.com`, where `{region}` is the AWS Region in the gateway's `gateway_arn`, with no port, user name or password. Only the person who created the session can read it. Every other caller gets null: to get the link, your application must read this event while signed in as that person.

    - `session_thread_id: string or null`

      The id of the child thread that made the call. It has a value only on the copy of this event in the primary thread's stream. Null on the child thread's own stream, and when the primary thread made the call. Both copies have the same `id`, so answer once.

      pattern: ^sthr_(local_)?01[1-9A-HJ-NP-Za-km-z]{22}$

  - `BetaManagedAgentsBedrockUserMCPElicitationResponseEvent object`

    An answer to an `agent.mcp_elicitation`, as the service returns it. The event list holds only the answer that the service applied. The response to your send-events request holds this event for every answer, even for an answer that the service did not apply.

    - `type: "user.mcp_elicitation_response"`

    - `id: string`

      Unique identifier for this event.

      pattern: ^sevt_(local_)?01[1-9A-HJ-NP-Za-km-z]{22}$

    - `mcp_elicitation_id: string`

      The id of the `agent.mcp_elicitation` event that this answers.

      pattern: ^sevt_(local_)?01[1-9A-HJ-NP-Za-km-z]{22}$

    - `processed_at: string or null`

      Timestamp when the service applied the answer. Null until then, so it is always null in the response to your send-events request.

      format: date-time

    - `response: BetaManagedAgentsBedrockMCPElicitationResponse`

      The answer. More types can be added: if you read a type that you do not recognize, treat the elicitation as answered.

      - `BetaManagedAgentsBedrockMCPElicitationAccept object`

        Send this in any of three cases: your application has completed the consent (see the parameters of `user.mcp_elicitation_response`), the person has already given the same consent at a different link, or the person needs a new link. The service then makes the tool call again with the same input, and writes no second `agent.mcp_tool_use` event. If the tool is by then removed or disabled, or the `mcp_servers` entry of that name has changed, the service does not make the call, and the tool call ends with an error result. If the first call already changed something, that change can happen twice. `accept` does not show that the consent succeeded: only the MCP server knows that, and it can ask again with a new `agent.mcp_elicitation`.

        - `type: "accept"`

      - `BetaManagedAgentsBedrockMCPElicitationDecline object`

        The person said no. The tool call ends with an error result.

        - `type: "decline"`

      - `BetaManagedAgentsBedrockMCPElicitationCancel object`

        The person left without choosing. The tool call ends with an error result.

        - `type: "cancel"`

    - `sent_by: BetaManagedAgentsCallerIdentity or null`

      The caller that sent this event. Null when no sender was recorded.

    - `session_thread_id: string or null`

      The id of the child thread that waited. Null if the primary thread made the call. It can also be null in the response to your send-events request, for an answer that the service did not apply. This event is in the primary thread's stream.

      pattern: ^sthr_(local_)?01[1-9A-HJ-NP-Za-km-z]{22}$

  - `BetaManagedAgentsSpanModelRequestStartEvent object`

    Emitted when a model request is initiated by the agent.

    - `type: "span.model_request_start"`

    - `id: string`

      Unique identifier for this event.

    - `processed_at: string`

      Timestamp when the model request started.

      format: date-time

  - `BetaManagedAgentsSpanModelRequestEndEvent object`

    Emitted when a model request completes.

    - `type: "span.model_request_end"`

    - `id: string`

      Unique identifier for this event.

    - `is_error: boolean or null`

      Whether the model request resulted in an error.

    - `model_request_start_id: string`

      The id of the corresponding `span.model_request_start` event.

    - `model_usage: BetaManagedAgentsSpanModelUsage`

      Token usage for this model request.

      - `cache_creation_input_tokens: number`

        Tokens used to create prompt cache in this request.

        format: int32

      - `cache_read_input_tokens: number`

        Tokens read from prompt cache in this request.

        format: int32

      - `input_tokens: number`

        Input tokens consumed by this request.

        format: int32

      - `output_tokens: number`

        Output tokens generated by this request.

        format: int32

      - `speed: optional "standard" or "fast" or null`

        Inference speed tier this request actually ran at. Mirrors `usage.speed` on /v1/messages. Only present when the fast-mode beta is active.

        - `"standard"`

        - `"fast"`

    - `processed_at: string`

      Timestamp when the model request completed.

      format: date-time

  - `BetaManagedAgentsSpanOutcomeEvaluationStartEvent object`

    Emitted when an outcome evaluation cycle begins.

    - `type: "span.outcome_evaluation_start"`

    - `id: string`

      Unique identifier for this event.

    - `iteration: number`

      0-indexed revision cycle. 0 is the first evaluation; 1 is the re-evaluation after the first revision; etc.

      format: int32

    - `outcome_id: string`

      The `outc_` ID of the outcome being evaluated.

    - `processed_at: string`

      Timestamp when outcome evaluation started.

      format: date-time

  - `BetaManagedAgentsSpanOutcomeEvaluationOngoingEvent object`

    Periodic heartbeat emitted while an outcome evaluation cycle is in progress. Distinguishes 'evaluation is actively running' from 'evaluation is stuck' between the corresponding `span.outcome_evaluation_start` and `span.outcome_evaluation_end` events.

    - `type: "span.outcome_evaluation_ongoing"`

    - `id: string`

      Unique identifier for this event.

    - `iteration: number`

      0-indexed revision cycle, matching the corresponding `span.outcome_evaluation_start`.

      format: int32

    - `outcome_id: string`

      The `outc_` ID of the outcome being evaluated.

    - `processed_at: string`

      Timestamp when this heartbeat was emitted.

      format: date-time

  - `BetaManagedAgentsSpanOutcomeEvaluationEndEvent object`

    Emitted when an outcome evaluation cycle completes. Carries the verdict and aggregate token usage. A verdict of `needs_revision` means another evaluation cycle follows; `satisfied`, `max_iterations_reached`, `failed`, or `interrupted` are terminal — no further evaluation cycles follow.

    - `type: "span.outcome_evaluation_end"`

    - `id: string`

      Unique identifier for this event.

    - `explanation: string`

      Human-readable explanation of the verdict. For `needs_revision`, describes which criteria failed and why.

    - `iteration: number`

      0-indexed revision cycle, matching the corresponding `span.outcome_evaluation_start`.

      format: int32

    - `outcome_evaluation_start_id: string`

      The id of the corresponding `span.outcome_evaluation_start` event.

    - `outcome_id: string`

      The `outc_` ID of the outcome being evaluated.

    - `processed_at: string`

      Timestamp when outcome evaluation ended.

      format: date-time

    - `result: string`

      Evaluation verdict. 'satisfied': criteria met, session goes idle. 'needs_revision': criteria not met, another revision cycle follows. 'max_iterations_reached': evaluation budget exhausted with criteria still unmet — one final acknowledgment turn follows before the session goes idle, but no further evaluation runs. 'failed': grader determined the rubric does not apply to the deliverables. 'interrupted': user sent an interrupt while evaluation was in progress.

    - `usage: BetaManagedAgentsSpanModelUsage`

      Aggregate token usage for this evaluation cycle. Sums across all grader model requests within the cycle.

  - `BetaManagedAgentsStartEvent object`

    Opens a preview of a buffered event. Carries the previewed event's type and id only. Followed by zero or more event_delta events with the same event id, normally concluded by the buffered event carrying that id. If the producing model request ends without that event (an error or interrupt mid-stream), its terminal span.model_request_end closes the preview. Only sent on stream connections that opt in via event_deltas; never appears in event history.

    - `type: "event_start"`

    - `event: BetaManagedAgentsStartEventPreview`

      The previewed event's type and id. The event type determines which delta types the preview's event_delta events carry: agent.message events stream content_delta fragments; agent.thinking previews are start-only — no deltas follow, and the buffered agent.thinking with the same id concludes them.

      - `BetaManagedAgentsAgentMessagePreview object`

        - `type: "agent.message"`

        - `id: string`

          The id the buffered agent.message will carry if it is emitted. Matches the event_id on this preview's event_delta events.

      - `BetaManagedAgentsAgentThinkingPreview object`

        - `type: "agent.thinking"`

        - `id: string`

          The id the buffered agent.thinking will carry if it is emitted. Start-only — no event_delta events follow.

  - `BetaManagedAgentsDeltaEvent object`

    An incremental update to an event that is still being streamed. Deltas are best-effort and may stop early; when the buffered event with id == event_id is produced it carries the complete content. A model request that ends early (an error or interrupt) produces no buffered event — its terminal span.model_request_end closes the preview. Only sent on stream connections that opt in via event_deltas; never appears in event history.

    - `type: "event_delta"`

    - `delta: BetaManagedAgentsDeltaContent`

      One fragment of the previewed event. The delta type is named for the previewed event's field it streams into: agent.message events stream content_delta fragments, each a partial element of the content array.

      - `type: "content_delta"`

      - `content: BetaManagedAgentsTextBlock`

        A partial element of the content array at index, typed like the element itself — the same shape the buffered agent.message carries in content.

      - `index: optional number`

        Which entry in the previewed event's content array this fragment lands in. Insert content as that entry when the index is new; append to the existing entry otherwise.

    - `event_id: string`

      The id of the event being previewed. Matches event.id on the corresponding event_start and the buffered event that reconciles the preview.

#### Example

```bash
curl https://bedrock.$AWS_REGION.amazonaws.com/anthropic/v1/sessions/$SESSION_ID/events/stream \
    -H 'anthropic-version: 2026-10-21' \
    -H 'anthropic-beta: managed-agents-2026-04-01' \
    --aws-sigv4 "aws:amz:$AWS_REGION:bedrock" \
    --user "$AWS_ACCESS_KEY_ID:$AWS_SECRET_ACCESS_KEY" \
    -H "x-amz-security-token: $AWS_SESSION_TOKEN"
```

##### Response (200)

```json
{
  "id": "sevt_011CZkZGPp1iBcp4kaQSihUm",
  "content": [
    {
      "text": "Summarize claim 2291.",
      "type": "text"
    }
  ],
  "sent_by": {
    "arn": "arn:aws:iam::111122223333:role/ExampleRole",
    "role_id": "AROAEXAMPLEID",
    "type": "role_actor"
  },
  "type": "user.message",
  "processed_at": "2026-03-15T10:00:00Z"
}
```

## Sessions › Threads

### List Session Threads

**GET** `/anthropic/v1/sessions/{session_id}/threads`

List Session Threads

#### Path parameters

- `session_id: string`

  Session ID to list threads for.

#### Query parameters

- `limit: optional number`

  Maximum results per page, from 1 to 1000. The default is not fixed, so send this field if you need a known page size.

  format: int32, maximum: 1000

- `page: optional string`

  Opaque pagination cursor from a previous response's `next_page`. Forward-only.

#### Headers

- `"anthropic-version": optional string`

  The version of the Claude API you want to use.

  Read more about versioning and our version history [here](https://platform.claude.com/docs/en/api/versioning?sdk=http).

- `"anthropic-beta": optional array of AnthropicBeta`

  This endpoint is in beta: requests must send `managed-agents-2026-04-01` in this header.

  - `string`

  - `"computer-use-2024-10-22"`

  - `"computer-use-2025-01-24"`

  - `"output-128k-2025-02-19"`

  - `"mcp-client-2025-04-04"`

  - `"mcp-client-2025-11-20"`

  - `"dev-full-thinking-2025-05-14"`

  - `"interleaved-thinking-2025-05-14"`

  - `"code-execution-2025-05-22"`

  - `"context-1m-2025-08-07"`

  - `"context-management-2025-06-27"`

  - `"model-context-window-exceeded-2025-08-26"`

  - `"fast-mode-2026-02-01"`

  - `"output-300k-2026-03-24"`

  - `"user-profiles-2026-03-24"`

  - `"user-profiles-2026-08-18"`

  - `"user-profiles-2026-09-04"`

  - `"advisor-tool-2026-03-01"`

  - `"managed-agents-2026-04-01"`

  - `"dreaming-2026-04-21"`

  - `"thinking-token-count-2026-05-13"`

  - `"server-side-fallback-2026-06-01"`

  - `"server-side-fallback-2026-07-01"`

  - `"fallback-credit-2026-06-01"`

  - `"fallback-credit-2026-07-01"`

  - `"agent-memory-2026-07-22"`

  - `"mid-conversation-tool-changes-2026-07-01"`

  - `"compact-2026-01-12"`

  - `"computer-use-2025-11-24"`

  - `"mcp-tunnels-2026-06-22"`

  - `"structured-outputs-2025-11-13"`

  - `"task-budgets-2026-03-13"`

  - `"thinking-display-updates-2026-08-18"`

  - `"mid-conversation-output-config-2026-07-01"`

  - `"thinking-binding-controls-2026-08-01"`

  - `"mid-conversation-system-clear-at-2026-08-21"`

  - `"compact-2026-09-04"`

  - `"inline-tools-2026-09-15"`

  - `"mcp-client-2026-09-15"`

  - `"ce-plugins-2026-09-01"`

  - `"spend-limit-reads-2026-09-26"`

  - `"telemetry-destinations-2026-08-11"`

  - `"webhooks-2026-10-07"`

  - `"admin-user-sign-out-2026-10-08"`

  - `"message-threads-2026-08-12"`

  - `"analytics-usage-cost-2026-08-24"`

  - `"experimental-claude-tag-2026-10-21"`

  - `"admin-ip-allowlist-2026-10-22"`

  - `"ce-claude-code-managed-settings-2026-10-06"`

  - `"ce-connectors-2026-09-16"`

  - `"ce-project-tags-2026-10-09"`

  - `"efs-2026-10-01"`

  - `"google-managed-data-controls-2026-09-01"`

  - `"mcp-client-2026-11-21"`

  - `"platform-efs-attestation-2026-11-05"`

  - `"resumption-2026-10-08"`

  - `"thinking-display-titles-2026-12-01"`

  - `"user-profiles-billing-2026-10-01"`

#### Returns

- `data: array of BetaManagedAgentsBedrockSessionThread`

  Threads in the session, primary first then children in spawn order.

  - `type: "session_thread"`

  - `id: string`

    Unique identifier for this thread.

    pattern: ^sthr_(local_)?01[1-9A-HJ-NP-Za-km-z]{22}$

  - `agent: BetaManagedAgentsBedrockSessionThreadAgentEntry`

    Resolved agent definition for this thread. Snapshot of the agent at thread creation time.

    - `BetaManagedAgentsBedrockSessionThreadAgent object`

      Resolved `agent` definition for a single `session_thread` on Amazon Bedrock. Snapshot of the agent at thread creation time. The multiagent roster is not repeated here; read it from the session's `agent`.

      - `type: "agent"`

      - `id: string`

        Unique identifier of the agent.

      - `description: string or null`

        Description of what the agent does. Null if unset.

      - `mcp_servers: array of BetaManagedAgentsGatewayMCPServer`

        MCP servers the agent connects to.

        - `BetaManagedAgentsAWSAgentCoreGatewayMCPServer object`

          MCP server connection through an Amazon Bedrock AgentCore gateway as returned in API responses.

          - `type: "aws_agentcore_gateway"`

          - `gateway_arn: string`

            ARN of the gateway.

          - `name: string`

            Unique name of this server, referenced by mcp_toolset configurations.

      - `model: BetaManagedAgentsModelConfig`

        Model the agent uses.

        - `id: BetaManagedAgentsModel`

          The model that will power your agent.

          See [models](https://docs.anthropic.com/en/docs/models-overview) for additional details and options.

          - `"claude-opus-5-6"`

            Powerful intelligence for coding, knowledge work, and long-running agents

          - `"claude-sonnet-5-6"`

            Efficient model for coding and agents

          - `"claude-fable-5-2"`

            Built for the most ambitious work in coding, enterprise workflows, and the sciences

          - `"claude-haiku-5-5"`

            Fastest model for high-volume, real-time tasks

          - `"claude-sonnet-5-5"`

            Efficient model for coding and agents

          - `"claude-opus-5-5"`

            Powerful intelligence for coding, knowledge work, and long-running agents

          - `"claude-fable-5-1"`

            Frontier intelligence for ambitious tasks across coding, scientific discovery, and enterprise workflows

          - `"claude-sonnet-5"`

            Efficient model for coding and agents

          - `"claude-fable-5"`

            Next generation of intelligence for the hardest knowledge work and coding problems

          - `"claude-opus-5"`

            Powerful intelligence for long-running agents and coding

          - `"claude-opus-4-8"`

            Powerful intelligence for long-running agents and coding

          - `"claude-opus-4-7"`

            Powerful intelligence for long-running agents and coding

          - `"claude-opus-4-6"`

            Powerful intelligence for long-running agents and coding

          - `"claude-sonnet-4-6"`

            Best combination of speed and intelligence

          - `"claude-haiku-4-5"`

          - `"claude-haiku-4-5-20251001"`

          - `"claude-opus-4-5"`

            **Deprecated**: Will reach end-of-life on January 22, 2027. Please migrate to claude-opus-5-5. Visit https://docs.anthropic.com/en/docs/resources/model-deprecations for more information.

            Powerful intelligence for long-running agents and coding

          - `"claude-opus-4-5-20251101"`

            **Deprecated**: Will reach end-of-life on January 22, 2027. Please migrate to claude-opus-5-5. Visit https://docs.anthropic.com/en/docs/resources/model-deprecations for more information.

            Powerful intelligence for long-running agents and coding

          - `string`

        - `effort: optional BetaManagedAgentsEffortLow or BetaManagedAgentsEffortMedium or BetaManagedAgentsEffortHigh or 2 more`

          How hard Claude works on each inference call. One of `low`, `medium`, `high`, `xhigh`, `max`. Always present; resolved to the per-model default at save time when not supplied.

          - `BetaManagedAgentsEffortLow object`

            Low effort. Favors latency over reasoning depth.

            - `type: "low"`

          - `BetaManagedAgentsEffortMedium object`

            Medium effort. Balances latency and reasoning depth.

            - `type: "medium"`

          - `BetaManagedAgentsEffortHigh object`

            High effort. Favors reasoning depth.

            - `type: "high"`

          - `BetaManagedAgentsEffortXHigh object`

            Extra-high effort. Not all models accept this level.

            - `type: "xhigh"`

          - `BetaManagedAgentsEffortMax object`

            Maximum effort. Favors reasoning depth over latency.

            - `type: "max"`

        - `inference_geo: optional string`

          Geographic region for model inference. When unset, requests fall through to the workspace's default_inference_geo.

        - `speed: optional "standard" or "fast"`

          Inference speed mode. `fast` provides significantly faster output token generation at premium pricing. Defaults to `standard`. Not all models support `fast`; invalid combinations are rejected at create time.

          - `"standard"`

          - `"fast"`

      - `name: string`

        Human-readable name of the agent.

      - `skills: array of BetaManagedAgentsSandboxSkill`

        Folders of skills available to the agent, with `{session_id}` filled in.

        - `BetaManagedAgentsSandboxPathSkill object`

          A folder in the session's sandbox that contains skills, as returned in API responses.

          - `type: "sandbox_path"`

          - `path: string`

            Absolute path of the folder.

        - `BetaManagedAgentsS3MountSkill object`

          An S3 folder that contains skills, as returned in API responses.

          - `type: "s3_mount"`

          - `mount_path: string`

            Where the folder is mounted in the sandbox.

          - `region: string`

            AWS Region of the bucket.

          - `s3_uri: string`

            The S3 folder, with exactly one trailing `/`. `{session_id}` is returned as written.

      - `system: string or null`

        System prompt. Null if unset.

      - `tools: array of BetaManagedAgentsBedrockAgentTool`

        Tool configurations available to the agent.

        - `BetaManagedAgentsAgentToolset20260401 object`

          - `type: "agent_toolset_20260401"`

          - `configs: array of BetaManagedAgentsAgentToolConfig`

            - `BetaManagedAgentsBashToolConfig object`

              Configuration for the bash tool.

              - `type: "bash"`

              - `enabled: boolean`

              - `name: "bash"`

              - `permission_policy: BetaManagedAgentsAlwaysAllowPolicy or BetaManagedAgentsAlwaysAskPolicy or BetaManagedAgentsAutoPolicy`

                Permission policy for tool execution.

                - `BetaManagedAgentsAlwaysAllowPolicy object`

                  Tool calls are automatically approved without user confirmation.

                  - `type: "always_allow"`

                - `BetaManagedAgentsAlwaysAskPolicy object`

                  Tool calls require user confirmation before execution.

                  - `type: "always_ask"`

                - `BetaManagedAgentsAutoPolicy object`

                  The server decides each tool call individually: it judges, from the tool, its input, and the session content so far, whether the call is safe to execute or high-risk, and evaluates it to allow when judged safe and to deny when judged high-risk. A call the server cannot reach a judgement on evaluates to ask, or for some causes to deny, for example when the organization is out of credits or has reached a spend limit.

                  - `type: "auto"`

            - `BetaManagedAgentsEditToolConfig object`

              Configuration for the edit tool.

              - `type: "edit"`

              - `enabled: boolean`

              - `name: "edit"`

              - `permission_policy: BetaManagedAgentsAlwaysAllowPolicy or BetaManagedAgentsAlwaysAskPolicy or BetaManagedAgentsAutoPolicy`

                Permission policy for tool execution.

                - `BetaManagedAgentsAlwaysAllowPolicy object`

                  Tool calls are automatically approved without user confirmation.

                - `BetaManagedAgentsAlwaysAskPolicy object`

                  Tool calls require user confirmation before execution.

                - `BetaManagedAgentsAutoPolicy object`

                  The server decides each tool call individually: it judges, from the tool, its input, and the session content so far, whether the call is safe to execute or high-risk, and evaluates it to allow when judged safe and to deny when judged high-risk. A call the server cannot reach a judgement on evaluates to ask, or for some causes to deny, for example when the organization is out of credits or has reached a spend limit.

            - `BetaManagedAgentsReadToolConfig object`

              Configuration for the read tool.

              - `type: "read"`

              - `enabled: boolean`

              - `name: "read"`

              - `permission_policy: BetaManagedAgentsAlwaysAllowPolicy or BetaManagedAgentsAlwaysAskPolicy or BetaManagedAgentsAutoPolicy`

                Permission policy for tool execution.

                - `BetaManagedAgentsAlwaysAllowPolicy object`

                  Tool calls are automatically approved without user confirmation.

                - `BetaManagedAgentsAlwaysAskPolicy object`

                  Tool calls require user confirmation before execution.

                - `BetaManagedAgentsAutoPolicy object`

                  The server decides each tool call individually: it judges, from the tool, its input, and the session content so far, whether the call is safe to execute or high-risk, and evaluates it to allow when judged safe and to deny when judged high-risk. A call the server cannot reach a judgement on evaluates to ask, or for some causes to deny, for example when the organization is out of credits or has reached a spend limit.

            - `BetaManagedAgentsWriteToolConfig object`

              Configuration for the write tool.

              - `type: "write"`

              - `enabled: boolean`

              - `name: "write"`

              - `permission_policy: BetaManagedAgentsAlwaysAllowPolicy or BetaManagedAgentsAlwaysAskPolicy or BetaManagedAgentsAutoPolicy`

                Permission policy for tool execution.

                - `BetaManagedAgentsAlwaysAllowPolicy object`

                  Tool calls are automatically approved without user confirmation.

                - `BetaManagedAgentsAlwaysAskPolicy object`

                  Tool calls require user confirmation before execution.

                - `BetaManagedAgentsAutoPolicy object`

                  The server decides each tool call individually: it judges, from the tool, its input, and the session content so far, whether the call is safe to execute or high-risk, and evaluates it to allow when judged safe and to deny when judged high-risk. A call the server cannot reach a judgement on evaluates to ask, or for some causes to deny, for example when the organization is out of credits or has reached a spend limit.

            - `BetaManagedAgentsGlobToolConfig object`

              Configuration for the glob tool.

              - `type: "glob"`

              - `enabled: boolean`

              - `name: "glob"`

              - `permission_policy: BetaManagedAgentsAlwaysAllowPolicy or BetaManagedAgentsAlwaysAskPolicy or BetaManagedAgentsAutoPolicy`

                Permission policy for tool execution.

                - `BetaManagedAgentsAlwaysAllowPolicy object`

                  Tool calls are automatically approved without user confirmation.

                - `BetaManagedAgentsAlwaysAskPolicy object`

                  Tool calls require user confirmation before execution.

                - `BetaManagedAgentsAutoPolicy object`

                  The server decides each tool call individually: it judges, from the tool, its input, and the session content so far, whether the call is safe to execute or high-risk, and evaluates it to allow when judged safe and to deny when judged high-risk. A call the server cannot reach a judgement on evaluates to ask, or for some causes to deny, for example when the organization is out of credits or has reached a spend limit.

            - `BetaManagedAgentsGrepToolConfig object`

              Configuration for the grep tool.

              - `type: "grep"`

              - `enabled: boolean`

              - `name: "grep"`

              - `permission_policy: BetaManagedAgentsAlwaysAllowPolicy or BetaManagedAgentsAlwaysAskPolicy or BetaManagedAgentsAutoPolicy`

                Permission policy for tool execution.

                - `BetaManagedAgentsAlwaysAllowPolicy object`

                  Tool calls are automatically approved without user confirmation.

                - `BetaManagedAgentsAlwaysAskPolicy object`

                  Tool calls require user confirmation before execution.

                - `BetaManagedAgentsAutoPolicy object`

                  The server decides each tool call individually: it judges, from the tool, its input, and the session content so far, whether the call is safe to execute or high-risk, and evaluates it to allow when judged safe and to deny when judged high-risk. A call the server cannot reach a judgement on evaluates to ask, or for some causes to deny, for example when the organization is out of credits or has reached a spend limit.

            - `BetaManagedAgentsWebFetchToolConfig object`

              Configuration for the web_fetch tool.

              - `type: "web_fetch"`

              - `enabled: boolean`

              - `name: "web_fetch"`

              - `permission_policy: BetaManagedAgentsAlwaysAllowPolicy or BetaManagedAgentsAlwaysAskPolicy or BetaManagedAgentsAutoPolicy`

                Permission policy for tool execution.

                - `BetaManagedAgentsAlwaysAllowPolicy object`

                  Tool calls are automatically approved without user confirmation.

                - `BetaManagedAgentsAlwaysAskPolicy object`

                  Tool calls require user confirmation before execution.

                - `BetaManagedAgentsAutoPolicy object`

                  The server decides each tool call individually: it judges, from the tool, its input, and the session content so far, whether the call is safe to execute or high-risk, and evaluates it to allow when judged safe and to deny when judged high-risk. A call the server cannot reach a judgement on evaluates to ask, or for some causes to deny, for example when the organization is out of credits or has reached a spend limit.

              - `url_sources: BetaManagedAgentsWebFetchURLSources or null`

                Which sources contribute URLs the tool may fetch, always in the object form. Null when not set, which allows every source.

                - `client_tool_results: BetaManagedAgentsWebFetchURLSourceToolFilter or null`

                  Which custom tools' results contribute URLs that may be fetched. Null when not set, which allows every custom tool's results.

                  - `BetaManagedAgentsWebFetchURLSourceAll object`

                    Every URL from this source may be fetched. This is the default.

                    - `type: "all"`

                  - `BetaManagedAgentsWebFetchURLSourceNone object`

                    This source contributes no URLs that may be fetched.

                    - `type: "none"`

                  - `BetaManagedAgentsWebFetchURLSourceOnly object`

                    Only the named tools' results contribute URLs that may be fetched.

                    - `type: "only"`

                    - `tools: array of BetaManagedAgentsWebFetchURLSourceToolReference`

                      The tools whose results contribute. Between 1 and 128 entries, each with a different name. An empty list is rejected; use "none" to allow no tool's results.

                      - `type: "tool_reference"`

                        Must be "tool_reference".

                      - `name: string`

                        Name of the tool. Compared exactly, so upper and lower case letters are different.

                        minLength: 1, maxLength: 128

                  - `BetaManagedAgentsWebFetchURLSourceExcept object`

                    Every tool's results contribute URLs that may be fetched, except the named tools' results.

                    - `type: "except"`

                    - `tools: array of BetaManagedAgentsWebFetchURLSourceToolReference`

                      The tools whose results do not contribute. Between 1 and 128 entries, each with a different name. An empty list is rejected; use "all" to leave out no tool's results.

                      - `type: "tool_reference"`

                        Must be "tool_reference".

                      - `name: string`

                        Name of the tool. Compared exactly, so upper and lower case letters are different.

                        minLength: 1, maxLength: 128

                - `server_tool_results: BetaManagedAgentsWebFetchURLSourceToolFilter or null`

                  Which of the web_search and web_fetch tools' results contribute URLs that may be fetched. Null when not set, which allows both.

                - `user_input: BetaManagedAgentsWebFetchURLSourceUserInput or null`

                  Whether URLs in the text of user messages may be fetched. Null when not set, which allows them.

                  - `BetaManagedAgentsWebFetchURLSourceAll object`

                    Every URL from this source may be fetched. This is the default.

                  - `BetaManagedAgentsWebFetchURLSourceNone object`

                    This source contributes no URLs that may be fetched.

              - `allowed_domains: optional array of string`

              - `blocked_domains: optional array of string`

              - `max_content_tokens: optional number or null`

                format: int32

            - `BetaManagedAgentsWebSearchToolConfig object`

              Configuration for the web_search tool.

              - `type: "web_search"`

              - `enabled: boolean`

              - `name: "web_search"`

              - `permission_policy: BetaManagedAgentsAlwaysAllowPolicy or BetaManagedAgentsAlwaysAskPolicy or BetaManagedAgentsAutoPolicy`

                Permission policy for tool execution.

                - `BetaManagedAgentsAlwaysAllowPolicy object`

                  Tool calls are automatically approved without user confirmation.

                - `BetaManagedAgentsAlwaysAskPolicy object`

                  Tool calls require user confirmation before execution.

                - `BetaManagedAgentsAutoPolicy object`

                  The server decides each tool call individually: it judges, from the tool, its input, and the session content so far, whether the call is safe to execute or high-risk, and evaluates it to allow when judged safe and to deny when judged high-risk. A call the server cannot reach a judgement on evaluates to ask, or for some causes to deny, for example when the organization is out of credits or has reached a spend limit.

              - `allowed_domains: optional array of string`

              - `blocked_domains: optional array of string`

              - `user_location: optional BetaManagedAgentsUserLocation or null`

                Approximate user location for search result localization.

                - `type: "approximate"`

                  Location precision. Only "approximate" is supported.

                - `city: optional string or null`

                  City name.

                  minLength: 1, maxLength: 255

                - `country: optional string or null`

                  Two-letter ISO 3166-1 country code, uppercase.

                  pattern: ^[A-Z]{2}$

                - `region: optional string or null`

                  Region or state name.

                  minLength: 1, maxLength: 255

                - `timezone: optional string or null`

                  IANA timezone identifier, e.g. "America/Los_Angeles".

                  minLength: 1, maxLength: 255

          - `default_config: BetaManagedAgentsAgentToolsetDefaultConfig`

            Resolved default configuration for agent tools.

            - `enabled: boolean`

            - `permission_policy: BetaManagedAgentsAlwaysAllowPolicy or BetaManagedAgentsAlwaysAskPolicy or BetaManagedAgentsAutoPolicy`

              Permission policy for tool execution.

              - `BetaManagedAgentsAlwaysAllowPolicy object`

                Tool calls are automatically approved without user confirmation.

              - `BetaManagedAgentsAlwaysAskPolicy object`

                Tool calls require user confirmation before execution.

              - `BetaManagedAgentsAutoPolicy object`

                The server decides each tool call individually: it judges, from the tool, its input, and the session content so far, whether the call is safe to execute or high-risk, and evaluates it to allow when judged safe and to deny when judged high-risk. A call the server cannot reach a judgement on evaluates to ask, or for some causes to deny, for example when the organization is out of credits or has reached a spend limit.

        - `BetaManagedAgentsMCPToolset object`

          - `type: "mcp_toolset"`

          - `configs: array of BetaManagedAgentsMCPToolConfig`

            - `enabled: boolean`

            - `name: string`

            - `permission_policy: BetaManagedAgentsAlwaysAllowPolicy or BetaManagedAgentsAlwaysAskPolicy or BetaManagedAgentsAutoPolicy`

              Permission policy for tool execution.

              - `BetaManagedAgentsAlwaysAllowPolicy object`

                Tool calls are automatically approved without user confirmation.

              - `BetaManagedAgentsAlwaysAskPolicy object`

                Tool calls require user confirmation before execution.

              - `BetaManagedAgentsAutoPolicy object`

                The server decides each tool call individually: it judges, from the tool, its input, and the session content so far, whether the call is safe to execute or high-risk, and evaluates it to allow when judged safe and to deny when judged high-risk. A call the server cannot reach a judgement on evaluates to ask, or for some causes to deny, for example when the organization is out of credits or has reached a spend limit.

          - `default_config: BetaManagedAgentsMCPToolsetDefaultConfig`

            Resolved default configuration for all tools from an MCP server.

            - `enabled: boolean`

            - `permission_policy: BetaManagedAgentsAlwaysAllowPolicy or BetaManagedAgentsAlwaysAskPolicy or BetaManagedAgentsAutoPolicy`

              Permission policy for tool execution.

              - `BetaManagedAgentsAlwaysAllowPolicy object`

                Tool calls are automatically approved without user confirmation.

              - `BetaManagedAgentsAlwaysAskPolicy object`

                Tool calls require user confirmation before execution.

              - `BetaManagedAgentsAutoPolicy object`

                The server decides each tool call individually: it judges, from the tool, its input, and the session content so far, whether the call is safe to execute or high-risk, and evaluates it to allow when judged safe and to deny when judged high-risk. A call the server cannot reach a judgement on evaluates to ask, or for some causes to deny, for example when the organization is out of credits or has reached a spend limit.

          - `mcp_server_name: string`

        - `BetaManagedAgentsCustomTool object`

          A custom tool as returned in API responses.

          - `type: "custom"`

          - `description: string`

          - `input_schema: BetaManagedAgentsCustomToolInputSchema`

            JSON Schema for custom tool input parameters.

            - `type: "object"`

            - `properties: optional map[unknown] or null`

            - `required: optional array of string or null`

          - `name: string`

          - `permission_policy: optional BetaManagedAgentsAlwaysAllowPolicy or BetaManagedAgentsAlwaysAskPolicy or BetaManagedAgentsAutoPolicy`

            Permission policy for this tool. Can be absent when none was set, which means always_allow.

            - `BetaManagedAgentsAlwaysAllowPolicy object`

              Tool calls are automatically approved without user confirmation.

            - `BetaManagedAgentsAlwaysAskPolicy object`

              Tool calls require user confirmation before execution.

            - `BetaManagedAgentsAutoPolicy object`

              The server decides each tool call individually: it judges, from the tool, its input, and the session content so far, whether the call is safe to execute or high-risk, and evaluates it to allow when judged safe and to deny when judged high-risk. A call the server cannot reach a judgement on evaluates to ask, or for some causes to deny, for example when the organization is out of credits or has reached a spend limit.

        - `BetaManagedAgentsMemoryToolset20261030 object`

          The memory toolset of an agent, with every default filled in.

          - `type: "memory_toolset_20261030"`

          - `configs: array of BetaManagedAgentsMemoryToolConfig`

            The entries the request sent, in its order. Empty if it sent none.

            - `type: BetaManagedAgentsMemoryToolName`

              The same value as `name`.

              - `"memory_list"`

              - `"memory_read"`

              - `"memory_search"`

              - `"memory_write"`

              - `"memory_str_replace"`

              - `"memory_append"`

              - `"memory_delete"`

            - `enabled: boolean`

            - `name: BetaManagedAgentsMemoryToolName`

              Memory tool identifier. `memory_list`, `memory_read` and `memory_search` read. `memory_write`, `memory_str_replace`, `memory_append` and `memory_delete` write.

            - `permission_policy: BetaManagedAgentsAlwaysAllowPolicy or BetaManagedAgentsAlwaysAskPolicy or BetaManagedAgentsAutoPolicy`

              Permission policy for tool execution.

              - `BetaManagedAgentsAlwaysAllowPolicy object`

                Tool calls are automatically approved without user confirmation.

              - `BetaManagedAgentsAlwaysAskPolicy object`

                Tool calls require user confirmation before execution.

              - `BetaManagedAgentsAutoPolicy object`

                The server decides each tool call individually: it judges, from the tool, its input, and the session content so far, whether the call is safe to execute or high-risk, and evaluates it to allow when judged safe and to deny when judged high-risk. A call the server cannot reach a judgement on evaluates to ask, or for some causes to deny, for example when the organization is out of credits or has reached a spend limit.

          - `default_config: BetaManagedAgentsAgentToolsetDefaultConfig`

            Resolved default configuration for agent tools.

      - `version: number`

        Version of the agent the snapshot was taken from.

        format: int32

  - `archived_at: string or null`

    When the thread was archived. Null if not archived.

    format: date-time

  - `created_at: string`

    When the thread was created.

    format: date-time

  - `parent_thread_id: string or null`

    Parent thread that spawned this thread. Null for the primary thread.

    pattern: ^sthr_(local_)?01[1-9A-HJ-NP-Za-km-z]{22}$

  - `session_id: string`

    The session this thread belongs to.

  - `stats: BetaManagedAgentsSessionThreadStats or null`

    Timing statistics for this thread. Null until the thread first runs.

    - `active_seconds: optional number`

      Cumulative time in seconds the thread spent actively running. Excludes idle time.

      format: double

    - `duration_seconds: optional number`

      Elapsed time since thread creation in seconds. For archived threads, frozen at the final update.

      format: double

    - `startup_seconds: optional number`

      Time in seconds for the thread to begin running. Zero for child threads, which start immediately.

      format: double

  - `status: BetaManagedAgentsSessionThreadStatus`

    Current execution status of the thread.

    - `"running"`

    - `"idle"`

    - `"rescheduling"`

    - `"terminated"`

  - `updated_at: string`

    When the thread was last updated.

    format: date-time

  - `usage: BetaManagedAgentsSessionThreadUsage or null`

    Cumulative token usage for this thread. Null until the thread first runs.

    - `active_seconds: optional number`

      Cumulative time in seconds this thread spent in running status. Equal to `stats.active_seconds`; surfaced here so a thread's usage carries every quantity its cost is priced on.

      format: double

    - `cache_creation: optional BetaManagedAgentsCacheCreationUsage`

      Tokens used to create prompt cache entries, broken down by cache TTL.

      - `ephemeral_1h_input_tokens: optional number`

        Tokens used to create 1-hour ephemeral cache entries.

        format: int64

      - `ephemeral_5m_input_tokens: optional number`

        Tokens used to create 5-minute ephemeral cache entries.

        format: int64

    - `cache_read_input_tokens: optional number`

      Total tokens read from prompt cache.

      format: int64

    - `input_tokens: optional number`

      Total input tokens consumed across all turns.

      format: int64

    - `list_cost: optional BetaMonetaryAmount or null`

      Cumulative list cost of this thread across all turns, priced at public list rates. Absent until cost tracking is available for the thread. Each figure is rounded to the nearest cent independently and the session's aggregate `usage.list_cost` additionally includes session runtime, so per-thread costs do not sum exactly to the session figure; the session figure is authoritative and is what a budget is enforced against.

      - `amount: string`

        Amount in minor units of the currency, as an integer decimal string with no leading zeros: "2500" is $25.00 and "50" is fifty cents. A string rather than a number so no float rounding is ever applied.

        maxLength: 19, pattern: ^(0|[1-9]\d*)$

      - `currency: BetaCurrency`

        Uppercase ISO-4217 currency code. `USD` is the only currency currently supported; the accepted set is closed and grows only when a new currency is priced.

    - `output_tokens: optional number`

      Total output tokens generated across all turns.

      format: int64

    - `server_tool_use: optional BetaManagedAgentsServerToolUsage or null`

      Cumulative server-executed tool usage across all turns of this thread. Absent until server-tool tracking is available for the thread.

      - `web_fetch_requests: optional number`

        Number of server-executed web fetch requests.

        format: int32

      - `web_search_requests: optional number`

        Number of server-executed web search requests.

        format: int32

- `next_page: optional string`

  Opaque cursor for the next page. Omitted when there are no more results.

  pattern: ^page_[A-Za-z0-9_-]+$

#### Example

```bash
curl https://bedrock.$AWS_REGION.amazonaws.com/anthropic/v1/sessions/$SESSION_ID/threads \
    -H 'anthropic-version: 2026-10-21' \
    -H 'anthropic-beta: managed-agents-2026-04-01' \
    --aws-sigv4 "aws:amz:$AWS_REGION:bedrock" \
    --user "$AWS_ACCESS_KEY_ID:$AWS_SECRET_ACCESS_KEY" \
    -H "x-amz-security-token: $AWS_SESSION_TOKEN"
```

##### Response (200)

```json
{
  "data": [
    {
      "id": "sthr_011CZkZVWa6oJjw1rgXZpnBt",
      "agent": {
        "id": "agent_011CZkYqphY8vELVzwCUpqiQ",
        "description": "A focused research subagent.",
        "mcp_servers": [],
        "model": {
          "id": "us.anthropic.claude-sonnet-5-5",
          "effort": {
            "type": "low"
          },
          "inference_geo": "inference_geo",
          "speed": "standard"
        },
        "name": "Researcher",
        "skills": [],
        "system": "You are a research subagent that gathers and summarises sources for the coordinating agent.",
        "tools": [
          {
            "configs": [],
            "default_config": {
              "enabled": true,
              "permission_policy": {
                "type": "always_ask"
              }
            },
            "type": "agent_toolset_20260401"
          }
        ],
        "type": "agent",
        "version": 1
      },
      "archived_at": null,
      "created_at": "2026-03-15T10:00:00Z",
      "parent_thread_id": null,
      "session_id": "sesn_011CZkZAtmR3yMPDzynEDxu7",
      "stats": {
        "active_seconds": 0,
        "duration_seconds": 0,
        "startup_seconds": 0
      },
      "status": "idle",
      "type": "session_thread",
      "updated_at": "2026-03-15T10:00:00Z",
      "usage": {
        "active_seconds": 0,
        "cache_creation": {
          "ephemeral_1h_input_tokens": 0,
          "ephemeral_5m_input_tokens": 0
        },
        "cache_read_input_tokens": 0,
        "input_tokens": 0,
        "list_cost": {
          "amount": "2500",
          "currency": "USD"
        },
        "output_tokens": 0,
        "server_tool_use": {
          "web_fetch_requests": 0,
          "web_search_requests": 3
        }
      }
    }
  ],
  "next_page": "page_N"
}
```

### Get Session Thread

**GET** `/anthropic/v1/sessions/{session_id}/threads/{thread_id}`

Get Session Thread

#### Path parameters

- `session_id: string`

  Unique identifier of the session the thread belongs to.

- `thread_id: string`

  Unique identifier of the thread to retrieve.

#### Headers

- `"anthropic-version": optional string`

  The version of the Claude API you want to use.

  Read more about versioning and our version history [here](https://platform.claude.com/docs/en/api/versioning?sdk=http).

- `"anthropic-beta": optional array of AnthropicBeta`

  This endpoint is in beta: requests must send `managed-agents-2026-04-01` in this header.

  - `string`

  - `"computer-use-2024-10-22"`

  - `"computer-use-2025-01-24"`

  - `"output-128k-2025-02-19"`

  - `"mcp-client-2025-04-04"`

  - `"mcp-client-2025-11-20"`

  - `"dev-full-thinking-2025-05-14"`

  - `"interleaved-thinking-2025-05-14"`

  - `"code-execution-2025-05-22"`

  - `"context-1m-2025-08-07"`

  - `"context-management-2025-06-27"`

  - `"model-context-window-exceeded-2025-08-26"`

  - `"fast-mode-2026-02-01"`

  - `"output-300k-2026-03-24"`

  - `"user-profiles-2026-03-24"`

  - `"user-profiles-2026-08-18"`

  - `"user-profiles-2026-09-04"`

  - `"advisor-tool-2026-03-01"`

  - `"managed-agents-2026-04-01"`

  - `"dreaming-2026-04-21"`

  - `"thinking-token-count-2026-05-13"`

  - `"server-side-fallback-2026-06-01"`

  - `"server-side-fallback-2026-07-01"`

  - `"fallback-credit-2026-06-01"`

  - `"fallback-credit-2026-07-01"`

  - `"agent-memory-2026-07-22"`

  - `"mid-conversation-tool-changes-2026-07-01"`

  - `"compact-2026-01-12"`

  - `"computer-use-2025-11-24"`

  - `"mcp-tunnels-2026-06-22"`

  - `"structured-outputs-2025-11-13"`

  - `"task-budgets-2026-03-13"`

  - `"thinking-display-updates-2026-08-18"`

  - `"mid-conversation-output-config-2026-07-01"`

  - `"thinking-binding-controls-2026-08-01"`

  - `"mid-conversation-system-clear-at-2026-08-21"`

  - `"compact-2026-09-04"`

  - `"inline-tools-2026-09-15"`

  - `"mcp-client-2026-09-15"`

  - `"ce-plugins-2026-09-01"`

  - `"spend-limit-reads-2026-09-26"`

  - `"telemetry-destinations-2026-08-11"`

  - `"webhooks-2026-10-07"`

  - `"admin-user-sign-out-2026-10-08"`

  - `"message-threads-2026-08-12"`

  - `"analytics-usage-cost-2026-08-24"`

  - `"experimental-claude-tag-2026-10-21"`

  - `"admin-ip-allowlist-2026-10-22"`

  - `"ce-claude-code-managed-settings-2026-10-06"`

  - `"ce-connectors-2026-09-16"`

  - `"ce-project-tags-2026-10-09"`

  - `"efs-2026-10-01"`

  - `"google-managed-data-controls-2026-09-01"`

  - `"mcp-client-2026-11-21"`

  - `"platform-efs-attestation-2026-11-05"`

  - `"resumption-2026-10-08"`

  - `"thinking-display-titles-2026-12-01"`

  - `"user-profiles-billing-2026-10-01"`

#### Returns

- `BetaManagedAgentsBedrockSessionThread object`

  An execution thread within a `session` on Amazon Bedrock. Each session has one primary thread plus zero or more child threads.

  - `type: "session_thread"`

  - `id: string`

    Unique identifier for this thread.

    pattern: ^sthr_(local_)?01[1-9A-HJ-NP-Za-km-z]{22}$

  - `agent: BetaManagedAgentsBedrockSessionThreadAgentEntry`

    Resolved agent definition for this thread. Snapshot of the agent at thread creation time.

    - `BetaManagedAgentsBedrockSessionThreadAgent object`

      Resolved `agent` definition for a single `session_thread` on Amazon Bedrock. Snapshot of the agent at thread creation time. The multiagent roster is not repeated here; read it from the session's `agent`.

      - `type: "agent"`

      - `id: string`

        Unique identifier of the agent.

      - `description: string or null`

        Description of what the agent does. Null if unset.

      - `mcp_servers: array of BetaManagedAgentsGatewayMCPServer`

        MCP servers the agent connects to.

        - `BetaManagedAgentsAWSAgentCoreGatewayMCPServer object`

          MCP server connection through an Amazon Bedrock AgentCore gateway as returned in API responses.

          - `type: "aws_agentcore_gateway"`

          - `gateway_arn: string`

            ARN of the gateway.

          - `name: string`

            Unique name of this server, referenced by mcp_toolset configurations.

      - `model: BetaManagedAgentsModelConfig`

        Model the agent uses.

        - `id: BetaManagedAgentsModel`

          The model that will power your agent.

          See [models](https://docs.anthropic.com/en/docs/models-overview) for additional details and options.

          - `"claude-opus-5-6"`

            Powerful intelligence for coding, knowledge work, and long-running agents

          - `"claude-sonnet-5-6"`

            Efficient model for coding and agents

          - `"claude-fable-5-2"`

            Built for the most ambitious work in coding, enterprise workflows, and the sciences

          - `"claude-haiku-5-5"`

            Fastest model for high-volume, real-time tasks

          - `"claude-sonnet-5-5"`

            Efficient model for coding and agents

          - `"claude-opus-5-5"`

            Powerful intelligence for coding, knowledge work, and long-running agents

          - `"claude-fable-5-1"`

            Frontier intelligence for ambitious tasks across coding, scientific discovery, and enterprise workflows

          - `"claude-sonnet-5"`

            Efficient model for coding and agents

          - `"claude-fable-5"`

            Next generation of intelligence for the hardest knowledge work and coding problems

          - `"claude-opus-5"`

            Powerful intelligence for long-running agents and coding

          - `"claude-opus-4-8"`

            Powerful intelligence for long-running agents and coding

          - `"claude-opus-4-7"`

            Powerful intelligence for long-running agents and coding

          - `"claude-opus-4-6"`

            Powerful intelligence for long-running agents and coding

          - `"claude-sonnet-4-6"`

            Best combination of speed and intelligence

          - `"claude-haiku-4-5"`

          - `"claude-haiku-4-5-20251001"`

          - `"claude-opus-4-5"`

            **Deprecated**: Will reach end-of-life on January 22, 2027. Please migrate to claude-opus-5-5. Visit https://docs.anthropic.com/en/docs/resources/model-deprecations for more information.

            Powerful intelligence for long-running agents and coding

          - `"claude-opus-4-5-20251101"`

            **Deprecated**: Will reach end-of-life on January 22, 2027. Please migrate to claude-opus-5-5. Visit https://docs.anthropic.com/en/docs/resources/model-deprecations for more information.

            Powerful intelligence for long-running agents and coding

          - `string`

        - `effort: optional BetaManagedAgentsEffortLow or BetaManagedAgentsEffortMedium or BetaManagedAgentsEffortHigh or 2 more`

          How hard Claude works on each inference call. One of `low`, `medium`, `high`, `xhigh`, `max`. Always present; resolved to the per-model default at save time when not supplied.

          - `BetaManagedAgentsEffortLow object`

            Low effort. Favors latency over reasoning depth.

            - `type: "low"`

          - `BetaManagedAgentsEffortMedium object`

            Medium effort. Balances latency and reasoning depth.

            - `type: "medium"`

          - `BetaManagedAgentsEffortHigh object`

            High effort. Favors reasoning depth.

            - `type: "high"`

          - `BetaManagedAgentsEffortXHigh object`

            Extra-high effort. Not all models accept this level.

            - `type: "xhigh"`

          - `BetaManagedAgentsEffortMax object`

            Maximum effort. Favors reasoning depth over latency.

            - `type: "max"`

        - `inference_geo: optional string`

          Geographic region for model inference. When unset, requests fall through to the workspace's default_inference_geo.

        - `speed: optional "standard" or "fast"`

          Inference speed mode. `fast` provides significantly faster output token generation at premium pricing. Defaults to `standard`. Not all models support `fast`; invalid combinations are rejected at create time.

          - `"standard"`

          - `"fast"`

      - `name: string`

        Human-readable name of the agent.

      - `skills: array of BetaManagedAgentsSandboxSkill`

        Folders of skills available to the agent, with `{session_id}` filled in.

        - `BetaManagedAgentsSandboxPathSkill object`

          A folder in the session's sandbox that contains skills, as returned in API responses.

          - `type: "sandbox_path"`

          - `path: string`

            Absolute path of the folder.

        - `BetaManagedAgentsS3MountSkill object`

          An S3 folder that contains skills, as returned in API responses.

          - `type: "s3_mount"`

          - `mount_path: string`

            Where the folder is mounted in the sandbox.

          - `region: string`

            AWS Region of the bucket.

          - `s3_uri: string`

            The S3 folder, with exactly one trailing `/`. `{session_id}` is returned as written.

      - `system: string or null`

        System prompt. Null if unset.

      - `tools: array of BetaManagedAgentsBedrockAgentTool`

        Tool configurations available to the agent.

        - `BetaManagedAgentsAgentToolset20260401 object`

          - `type: "agent_toolset_20260401"`

          - `configs: array of BetaManagedAgentsAgentToolConfig`

            - `BetaManagedAgentsBashToolConfig object`

              Configuration for the bash tool.

              - `type: "bash"`

              - `enabled: boolean`

              - `name: "bash"`

              - `permission_policy: BetaManagedAgentsAlwaysAllowPolicy or BetaManagedAgentsAlwaysAskPolicy or BetaManagedAgentsAutoPolicy`

                Permission policy for tool execution.

                - `BetaManagedAgentsAlwaysAllowPolicy object`

                  Tool calls are automatically approved without user confirmation.

                  - `type: "always_allow"`

                - `BetaManagedAgentsAlwaysAskPolicy object`

                  Tool calls require user confirmation before execution.

                  - `type: "always_ask"`

                - `BetaManagedAgentsAutoPolicy object`

                  The server decides each tool call individually: it judges, from the tool, its input, and the session content so far, whether the call is safe to execute or high-risk, and evaluates it to allow when judged safe and to deny when judged high-risk. A call the server cannot reach a judgement on evaluates to ask, or for some causes to deny, for example when the organization is out of credits or has reached a spend limit.

                  - `type: "auto"`

            - `BetaManagedAgentsEditToolConfig object`

              Configuration for the edit tool.

              - `type: "edit"`

              - `enabled: boolean`

              - `name: "edit"`

              - `permission_policy: BetaManagedAgentsAlwaysAllowPolicy or BetaManagedAgentsAlwaysAskPolicy or BetaManagedAgentsAutoPolicy`

                Permission policy for tool execution.

                - `BetaManagedAgentsAlwaysAllowPolicy object`

                  Tool calls are automatically approved without user confirmation.

                - `BetaManagedAgentsAlwaysAskPolicy object`

                  Tool calls require user confirmation before execution.

                - `BetaManagedAgentsAutoPolicy object`

                  The server decides each tool call individually: it judges, from the tool, its input, and the session content so far, whether the call is safe to execute or high-risk, and evaluates it to allow when judged safe and to deny when judged high-risk. A call the server cannot reach a judgement on evaluates to ask, or for some causes to deny, for example when the organization is out of credits or has reached a spend limit.

            - `BetaManagedAgentsReadToolConfig object`

              Configuration for the read tool.

              - `type: "read"`

              - `enabled: boolean`

              - `name: "read"`

              - `permission_policy: BetaManagedAgentsAlwaysAllowPolicy or BetaManagedAgentsAlwaysAskPolicy or BetaManagedAgentsAutoPolicy`

                Permission policy for tool execution.

                - `BetaManagedAgentsAlwaysAllowPolicy object`

                  Tool calls are automatically approved without user confirmation.

                - `BetaManagedAgentsAlwaysAskPolicy object`

                  Tool calls require user confirmation before execution.

                - `BetaManagedAgentsAutoPolicy object`

                  The server decides each tool call individually: it judges, from the tool, its input, and the session content so far, whether the call is safe to execute or high-risk, and evaluates it to allow when judged safe and to deny when judged high-risk. A call the server cannot reach a judgement on evaluates to ask, or for some causes to deny, for example when the organization is out of credits or has reached a spend limit.

            - `BetaManagedAgentsWriteToolConfig object`

              Configuration for the write tool.

              - `type: "write"`

              - `enabled: boolean`

              - `name: "write"`

              - `permission_policy: BetaManagedAgentsAlwaysAllowPolicy or BetaManagedAgentsAlwaysAskPolicy or BetaManagedAgentsAutoPolicy`

                Permission policy for tool execution.

                - `BetaManagedAgentsAlwaysAllowPolicy object`

                  Tool calls are automatically approved without user confirmation.

                - `BetaManagedAgentsAlwaysAskPolicy object`

                  Tool calls require user confirmation before execution.

                - `BetaManagedAgentsAutoPolicy object`

                  The server decides each tool call individually: it judges, from the tool, its input, and the session content so far, whether the call is safe to execute or high-risk, and evaluates it to allow when judged safe and to deny when judged high-risk. A call the server cannot reach a judgement on evaluates to ask, or for some causes to deny, for example when the organization is out of credits or has reached a spend limit.

            - `BetaManagedAgentsGlobToolConfig object`

              Configuration for the glob tool.

              - `type: "glob"`

              - `enabled: boolean`

              - `name: "glob"`

              - `permission_policy: BetaManagedAgentsAlwaysAllowPolicy or BetaManagedAgentsAlwaysAskPolicy or BetaManagedAgentsAutoPolicy`

                Permission policy for tool execution.

                - `BetaManagedAgentsAlwaysAllowPolicy object`

                  Tool calls are automatically approved without user confirmation.

                - `BetaManagedAgentsAlwaysAskPolicy object`

                  Tool calls require user confirmation before execution.

                - `BetaManagedAgentsAutoPolicy object`

                  The server decides each tool call individually: it judges, from the tool, its input, and the session content so far, whether the call is safe to execute or high-risk, and evaluates it to allow when judged safe and to deny when judged high-risk. A call the server cannot reach a judgement on evaluates to ask, or for some causes to deny, for example when the organization is out of credits or has reached a spend limit.

            - `BetaManagedAgentsGrepToolConfig object`

              Configuration for the grep tool.

              - `type: "grep"`

              - `enabled: boolean`

              - `name: "grep"`

              - `permission_policy: BetaManagedAgentsAlwaysAllowPolicy or BetaManagedAgentsAlwaysAskPolicy or BetaManagedAgentsAutoPolicy`

                Permission policy for tool execution.

                - `BetaManagedAgentsAlwaysAllowPolicy object`

                  Tool calls are automatically approved without user confirmation.

                - `BetaManagedAgentsAlwaysAskPolicy object`

                  Tool calls require user confirmation before execution.

                - `BetaManagedAgentsAutoPolicy object`

                  The server decides each tool call individually: it judges, from the tool, its input, and the session content so far, whether the call is safe to execute or high-risk, and evaluates it to allow when judged safe and to deny when judged high-risk. A call the server cannot reach a judgement on evaluates to ask, or for some causes to deny, for example when the organization is out of credits or has reached a spend limit.

            - `BetaManagedAgentsWebFetchToolConfig object`

              Configuration for the web_fetch tool.

              - `type: "web_fetch"`

              - `enabled: boolean`

              - `name: "web_fetch"`

              - `permission_policy: BetaManagedAgentsAlwaysAllowPolicy or BetaManagedAgentsAlwaysAskPolicy or BetaManagedAgentsAutoPolicy`

                Permission policy for tool execution.

                - `BetaManagedAgentsAlwaysAllowPolicy object`

                  Tool calls are automatically approved without user confirmation.

                - `BetaManagedAgentsAlwaysAskPolicy object`

                  Tool calls require user confirmation before execution.

                - `BetaManagedAgentsAutoPolicy object`

                  The server decides each tool call individually: it judges, from the tool, its input, and the session content so far, whether the call is safe to execute or high-risk, and evaluates it to allow when judged safe and to deny when judged high-risk. A call the server cannot reach a judgement on evaluates to ask, or for some causes to deny, for example when the organization is out of credits or has reached a spend limit.

              - `url_sources: BetaManagedAgentsWebFetchURLSources or null`

                Which sources contribute URLs the tool may fetch, always in the object form. Null when not set, which allows every source.

                - `client_tool_results: BetaManagedAgentsWebFetchURLSourceToolFilter or null`

                  Which custom tools' results contribute URLs that may be fetched. Null when not set, which allows every custom tool's results.

                  - `BetaManagedAgentsWebFetchURLSourceAll object`

                    Every URL from this source may be fetched. This is the default.

                    - `type: "all"`

                  - `BetaManagedAgentsWebFetchURLSourceNone object`

                    This source contributes no URLs that may be fetched.

                    - `type: "none"`

                  - `BetaManagedAgentsWebFetchURLSourceOnly object`

                    Only the named tools' results contribute URLs that may be fetched.

                    - `type: "only"`

                    - `tools: array of BetaManagedAgentsWebFetchURLSourceToolReference`

                      The tools whose results contribute. Between 1 and 128 entries, each with a different name. An empty list is rejected; use "none" to allow no tool's results.

                      - `type: "tool_reference"`

                        Must be "tool_reference".

                      - `name: string`

                        Name of the tool. Compared exactly, so upper and lower case letters are different.

                        minLength: 1, maxLength: 128

                  - `BetaManagedAgentsWebFetchURLSourceExcept object`

                    Every tool's results contribute URLs that may be fetched, except the named tools' results.

                    - `type: "except"`

                    - `tools: array of BetaManagedAgentsWebFetchURLSourceToolReference`

                      The tools whose results do not contribute. Between 1 and 128 entries, each with a different name. An empty list is rejected; use "all" to leave out no tool's results.

                      - `type: "tool_reference"`

                        Must be "tool_reference".

                      - `name: string`

                        Name of the tool. Compared exactly, so upper and lower case letters are different.

                        minLength: 1, maxLength: 128

                - `server_tool_results: BetaManagedAgentsWebFetchURLSourceToolFilter or null`

                  Which of the web_search and web_fetch tools' results contribute URLs that may be fetched. Null when not set, which allows both.

                - `user_input: BetaManagedAgentsWebFetchURLSourceUserInput or null`

                  Whether URLs in the text of user messages may be fetched. Null when not set, which allows them.

                  - `BetaManagedAgentsWebFetchURLSourceAll object`

                    Every URL from this source may be fetched. This is the default.

                  - `BetaManagedAgentsWebFetchURLSourceNone object`

                    This source contributes no URLs that may be fetched.

              - `allowed_domains: optional array of string`

              - `blocked_domains: optional array of string`

              - `max_content_tokens: optional number or null`

                format: int32

            - `BetaManagedAgentsWebSearchToolConfig object`

              Configuration for the web_search tool.

              - `type: "web_search"`

              - `enabled: boolean`

              - `name: "web_search"`

              - `permission_policy: BetaManagedAgentsAlwaysAllowPolicy or BetaManagedAgentsAlwaysAskPolicy or BetaManagedAgentsAutoPolicy`

                Permission policy for tool execution.

                - `BetaManagedAgentsAlwaysAllowPolicy object`

                  Tool calls are automatically approved without user confirmation.

                - `BetaManagedAgentsAlwaysAskPolicy object`

                  Tool calls require user confirmation before execution.

                - `BetaManagedAgentsAutoPolicy object`

                  The server decides each tool call individually: it judges, from the tool, its input, and the session content so far, whether the call is safe to execute or high-risk, and evaluates it to allow when judged safe and to deny when judged high-risk. A call the server cannot reach a judgement on evaluates to ask, or for some causes to deny, for example when the organization is out of credits or has reached a spend limit.

              - `allowed_domains: optional array of string`

              - `blocked_domains: optional array of string`

              - `user_location: optional BetaManagedAgentsUserLocation or null`

                Approximate user location for search result localization.

                - `type: "approximate"`

                  Location precision. Only "approximate" is supported.

                - `city: optional string or null`

                  City name.

                  minLength: 1, maxLength: 255

                - `country: optional string or null`

                  Two-letter ISO 3166-1 country code, uppercase.

                  pattern: ^[A-Z]{2}$

                - `region: optional string or null`

                  Region or state name.

                  minLength: 1, maxLength: 255

                - `timezone: optional string or null`

                  IANA timezone identifier, e.g. "America/Los_Angeles".

                  minLength: 1, maxLength: 255

          - `default_config: BetaManagedAgentsAgentToolsetDefaultConfig`

            Resolved default configuration for agent tools.

            - `enabled: boolean`

            - `permission_policy: BetaManagedAgentsAlwaysAllowPolicy or BetaManagedAgentsAlwaysAskPolicy or BetaManagedAgentsAutoPolicy`

              Permission policy for tool execution.

              - `BetaManagedAgentsAlwaysAllowPolicy object`

                Tool calls are automatically approved without user confirmation.

              - `BetaManagedAgentsAlwaysAskPolicy object`

                Tool calls require user confirmation before execution.

              - `BetaManagedAgentsAutoPolicy object`

                The server decides each tool call individually: it judges, from the tool, its input, and the session content so far, whether the call is safe to execute or high-risk, and evaluates it to allow when judged safe and to deny when judged high-risk. A call the server cannot reach a judgement on evaluates to ask, or for some causes to deny, for example when the organization is out of credits or has reached a spend limit.

        - `BetaManagedAgentsMCPToolset object`

          - `type: "mcp_toolset"`

          - `configs: array of BetaManagedAgentsMCPToolConfig`

            - `enabled: boolean`

            - `name: string`

            - `permission_policy: BetaManagedAgentsAlwaysAllowPolicy or BetaManagedAgentsAlwaysAskPolicy or BetaManagedAgentsAutoPolicy`

              Permission policy for tool execution.

              - `BetaManagedAgentsAlwaysAllowPolicy object`

                Tool calls are automatically approved without user confirmation.

              - `BetaManagedAgentsAlwaysAskPolicy object`

                Tool calls require user confirmation before execution.

              - `BetaManagedAgentsAutoPolicy object`

                The server decides each tool call individually: it judges, from the tool, its input, and the session content so far, whether the call is safe to execute or high-risk, and evaluates it to allow when judged safe and to deny when judged high-risk. A call the server cannot reach a judgement on evaluates to ask, or for some causes to deny, for example when the organization is out of credits or has reached a spend limit.

          - `default_config: BetaManagedAgentsMCPToolsetDefaultConfig`

            Resolved default configuration for all tools from an MCP server.

            - `enabled: boolean`

            - `permission_policy: BetaManagedAgentsAlwaysAllowPolicy or BetaManagedAgentsAlwaysAskPolicy or BetaManagedAgentsAutoPolicy`

              Permission policy for tool execution.

              - `BetaManagedAgentsAlwaysAllowPolicy object`

                Tool calls are automatically approved without user confirmation.

              - `BetaManagedAgentsAlwaysAskPolicy object`

                Tool calls require user confirmation before execution.

              - `BetaManagedAgentsAutoPolicy object`

                The server decides each tool call individually: it judges, from the tool, its input, and the session content so far, whether the call is safe to execute or high-risk, and evaluates it to allow when judged safe and to deny when judged high-risk. A call the server cannot reach a judgement on evaluates to ask, or for some causes to deny, for example when the organization is out of credits or has reached a spend limit.

          - `mcp_server_name: string`

        - `BetaManagedAgentsCustomTool object`

          A custom tool as returned in API responses.

          - `type: "custom"`

          - `description: string`

          - `input_schema: BetaManagedAgentsCustomToolInputSchema`

            JSON Schema for custom tool input parameters.

            - `type: "object"`

            - `properties: optional map[unknown] or null`

            - `required: optional array of string or null`

          - `name: string`

          - `permission_policy: optional BetaManagedAgentsAlwaysAllowPolicy or BetaManagedAgentsAlwaysAskPolicy or BetaManagedAgentsAutoPolicy`

            Permission policy for this tool. Can be absent when none was set, which means always_allow.

            - `BetaManagedAgentsAlwaysAllowPolicy object`

              Tool calls are automatically approved without user confirmation.

            - `BetaManagedAgentsAlwaysAskPolicy object`

              Tool calls require user confirmation before execution.

            - `BetaManagedAgentsAutoPolicy object`

              The server decides each tool call individually: it judges, from the tool, its input, and the session content so far, whether the call is safe to execute or high-risk, and evaluates it to allow when judged safe and to deny when judged high-risk. A call the server cannot reach a judgement on evaluates to ask, or for some causes to deny, for example when the organization is out of credits or has reached a spend limit.

        - `BetaManagedAgentsMemoryToolset20261030 object`

          The memory toolset of an agent, with every default filled in.

          - `type: "memory_toolset_20261030"`

          - `configs: array of BetaManagedAgentsMemoryToolConfig`

            The entries the request sent, in its order. Empty if it sent none.

            - `type: BetaManagedAgentsMemoryToolName`

              The same value as `name`.

              - `"memory_list"`

              - `"memory_read"`

              - `"memory_search"`

              - `"memory_write"`

              - `"memory_str_replace"`

              - `"memory_append"`

              - `"memory_delete"`

            - `enabled: boolean`

            - `name: BetaManagedAgentsMemoryToolName`

              Memory tool identifier. `memory_list`, `memory_read` and `memory_search` read. `memory_write`, `memory_str_replace`, `memory_append` and `memory_delete` write.

            - `permission_policy: BetaManagedAgentsAlwaysAllowPolicy or BetaManagedAgentsAlwaysAskPolicy or BetaManagedAgentsAutoPolicy`

              Permission policy for tool execution.

              - `BetaManagedAgentsAlwaysAllowPolicy object`

                Tool calls are automatically approved without user confirmation.

              - `BetaManagedAgentsAlwaysAskPolicy object`

                Tool calls require user confirmation before execution.

              - `BetaManagedAgentsAutoPolicy object`

                The server decides each tool call individually: it judges, from the tool, its input, and the session content so far, whether the call is safe to execute or high-risk, and evaluates it to allow when judged safe and to deny when judged high-risk. A call the server cannot reach a judgement on evaluates to ask, or for some causes to deny, for example when the organization is out of credits or has reached a spend limit.

          - `default_config: BetaManagedAgentsAgentToolsetDefaultConfig`

            Resolved default configuration for agent tools.

      - `version: number`

        Version of the agent the snapshot was taken from.

        format: int32

  - `archived_at: string or null`

    When the thread was archived. Null if not archived.

    format: date-time

  - `created_at: string`

    When the thread was created.

    format: date-time

  - `parent_thread_id: string or null`

    Parent thread that spawned this thread. Null for the primary thread.

    pattern: ^sthr_(local_)?01[1-9A-HJ-NP-Za-km-z]{22}$

  - `session_id: string`

    The session this thread belongs to.

  - `stats: BetaManagedAgentsSessionThreadStats or null`

    Timing statistics for this thread. Null until the thread first runs.

    - `active_seconds: optional number`

      Cumulative time in seconds the thread spent actively running. Excludes idle time.

      format: double

    - `duration_seconds: optional number`

      Elapsed time since thread creation in seconds. For archived threads, frozen at the final update.

      format: double

    - `startup_seconds: optional number`

      Time in seconds for the thread to begin running. Zero for child threads, which start immediately.

      format: double

  - `status: BetaManagedAgentsSessionThreadStatus`

    Current execution status of the thread.

    - `"running"`

    - `"idle"`

    - `"rescheduling"`

    - `"terminated"`

  - `updated_at: string`

    When the thread was last updated.

    format: date-time

  - `usage: BetaManagedAgentsSessionThreadUsage or null`

    Cumulative token usage for this thread. Null until the thread first runs.

    - `active_seconds: optional number`

      Cumulative time in seconds this thread spent in running status. Equal to `stats.active_seconds`; surfaced here so a thread's usage carries every quantity its cost is priced on.

      format: double

    - `cache_creation: optional BetaManagedAgentsCacheCreationUsage`

      Tokens used to create prompt cache entries, broken down by cache TTL.

      - `ephemeral_1h_input_tokens: optional number`

        Tokens used to create 1-hour ephemeral cache entries.

        format: int64

      - `ephemeral_5m_input_tokens: optional number`

        Tokens used to create 5-minute ephemeral cache entries.

        format: int64

    - `cache_read_input_tokens: optional number`

      Total tokens read from prompt cache.

      format: int64

    - `input_tokens: optional number`

      Total input tokens consumed across all turns.

      format: int64

    - `list_cost: optional BetaMonetaryAmount or null`

      Cumulative list cost of this thread across all turns, priced at public list rates. Absent until cost tracking is available for the thread. Each figure is rounded to the nearest cent independently and the session's aggregate `usage.list_cost` additionally includes session runtime, so per-thread costs do not sum exactly to the session figure; the session figure is authoritative and is what a budget is enforced against.

      - `amount: string`

        Amount in minor units of the currency, as an integer decimal string with no leading zeros: "2500" is $25.00 and "50" is fifty cents. A string rather than a number so no float rounding is ever applied.

        maxLength: 19, pattern: ^(0|[1-9]\d*)$

      - `currency: BetaCurrency`

        Uppercase ISO-4217 currency code. `USD` is the only currency currently supported; the accepted set is closed and grows only when a new currency is priced.

    - `output_tokens: optional number`

      Total output tokens generated across all turns.

      format: int64

    - `server_tool_use: optional BetaManagedAgentsServerToolUsage or null`

      Cumulative server-executed tool usage across all turns of this thread. Absent until server-tool tracking is available for the thread.

      - `web_fetch_requests: optional number`

        Number of server-executed web fetch requests.

        format: int32

      - `web_search_requests: optional number`

        Number of server-executed web search requests.

        format: int32

#### Example

```bash
curl https://bedrock.$AWS_REGION.amazonaws.com/anthropic/v1/sessions/$SESSION_ID/threads/$THREAD_ID \
    -H 'anthropic-version: 2026-10-21' \
    -H 'anthropic-beta: managed-agents-2026-04-01' \
    --aws-sigv4 "aws:amz:$AWS_REGION:bedrock" \
    --user "$AWS_ACCESS_KEY_ID:$AWS_SECRET_ACCESS_KEY" \
    -H "x-amz-security-token: $AWS_SESSION_TOKEN"
```

##### Response (200)

```json
{
  "id": "sthr_011CZkZVWa6oJjw1rgXZpnBt",
  "agent": {
    "id": "agent_011CZkYqphY8vELVzwCUpqiQ",
    "description": "A focused research subagent.",
    "mcp_servers": [],
    "model": {
      "id": "us.anthropic.claude-sonnet-5-5",
      "effort": {
        "type": "low"
      },
      "inference_geo": "inference_geo",
      "speed": "standard"
    },
    "name": "Researcher",
    "skills": [],
    "system": "You are a research subagent that gathers and summarises sources for the coordinating agent.",
    "tools": [
      {
        "configs": [],
        "default_config": {
          "enabled": true,
          "permission_policy": {
            "type": "always_ask"
          }
        },
        "type": "agent_toolset_20260401"
      }
    ],
    "type": "agent",
    "version": 1
  },
  "archived_at": null,
  "created_at": "2026-03-15T10:00:00Z",
  "parent_thread_id": null,
  "session_id": "sesn_011CZkZAtmR3yMPDzynEDxu7",
  "stats": {
    "active_seconds": 0,
    "duration_seconds": 0,
    "startup_seconds": 0
  },
  "status": "idle",
  "type": "session_thread",
  "updated_at": "2026-03-15T10:00:00Z",
  "usage": {
    "active_seconds": 0,
    "cache_creation": {
      "ephemeral_1h_input_tokens": 0,
      "ephemeral_5m_input_tokens": 0
    },
    "cache_read_input_tokens": 0,
    "input_tokens": 0,
    "list_cost": {
      "amount": "2500",
      "currency": "USD"
    },
    "output_tokens": 0,
    "server_tool_use": {
      "web_fetch_requests": 0,
      "web_search_requests": 3
    }
  }
}
```

### Archive Session Thread

**POST** `/anthropic/v1/sessions/{session_id}/threads/{thread_id}/archive`

Archive Session Thread

#### Path parameters

- `session_id: string`

  Unique identifier of the session the thread belongs to.

- `thread_id: string`

  Unique identifier of the thread to archive.

#### Headers

- `"anthropic-version": optional string`

  The version of the Claude API you want to use.

  Read more about versioning and our version history [here](https://platform.claude.com/docs/en/api/versioning?sdk=http).

- `"anthropic-beta": optional array of AnthropicBeta`

  This endpoint is in beta: requests must send `managed-agents-2026-04-01` in this header.

  - `string`

  - `"computer-use-2024-10-22"`

  - `"computer-use-2025-01-24"`

  - `"output-128k-2025-02-19"`

  - `"mcp-client-2025-04-04"`

  - `"mcp-client-2025-11-20"`

  - `"dev-full-thinking-2025-05-14"`

  - `"interleaved-thinking-2025-05-14"`

  - `"code-execution-2025-05-22"`

  - `"context-1m-2025-08-07"`

  - `"context-management-2025-06-27"`

  - `"model-context-window-exceeded-2025-08-26"`

  - `"fast-mode-2026-02-01"`

  - `"output-300k-2026-03-24"`

  - `"user-profiles-2026-03-24"`

  - `"user-profiles-2026-08-18"`

  - `"user-profiles-2026-09-04"`

  - `"advisor-tool-2026-03-01"`

  - `"managed-agents-2026-04-01"`

  - `"dreaming-2026-04-21"`

  - `"thinking-token-count-2026-05-13"`

  - `"server-side-fallback-2026-06-01"`

  - `"server-side-fallback-2026-07-01"`

  - `"fallback-credit-2026-06-01"`

  - `"fallback-credit-2026-07-01"`

  - `"agent-memory-2026-07-22"`

  - `"mid-conversation-tool-changes-2026-07-01"`

  - `"compact-2026-01-12"`

  - `"computer-use-2025-11-24"`

  - `"mcp-tunnels-2026-06-22"`

  - `"structured-outputs-2025-11-13"`

  - `"task-budgets-2026-03-13"`

  - `"thinking-display-updates-2026-08-18"`

  - `"mid-conversation-output-config-2026-07-01"`

  - `"thinking-binding-controls-2026-08-01"`

  - `"mid-conversation-system-clear-at-2026-08-21"`

  - `"compact-2026-09-04"`

  - `"inline-tools-2026-09-15"`

  - `"mcp-client-2026-09-15"`

  - `"ce-plugins-2026-09-01"`

  - `"spend-limit-reads-2026-09-26"`

  - `"telemetry-destinations-2026-08-11"`

  - `"webhooks-2026-10-07"`

  - `"admin-user-sign-out-2026-10-08"`

  - `"message-threads-2026-08-12"`

  - `"analytics-usage-cost-2026-08-24"`

  - `"experimental-claude-tag-2026-10-21"`

  - `"admin-ip-allowlist-2026-10-22"`

  - `"ce-claude-code-managed-settings-2026-10-06"`

  - `"ce-connectors-2026-09-16"`

  - `"ce-project-tags-2026-10-09"`

  - `"efs-2026-10-01"`

  - `"google-managed-data-controls-2026-09-01"`

  - `"mcp-client-2026-11-21"`

  - `"platform-efs-attestation-2026-11-05"`

  - `"resumption-2026-10-08"`

  - `"thinking-display-titles-2026-12-01"`

  - `"user-profiles-billing-2026-10-01"`

#### Returns

- `BetaManagedAgentsBedrockSessionThread object`

  An execution thread within a `session` on Amazon Bedrock. Each session has one primary thread plus zero or more child threads.

  - `type: "session_thread"`

  - `id: string`

    Unique identifier for this thread.

    pattern: ^sthr_(local_)?01[1-9A-HJ-NP-Za-km-z]{22}$

  - `agent: BetaManagedAgentsBedrockSessionThreadAgentEntry`

    Resolved agent definition for this thread. Snapshot of the agent at thread creation time.

    - `BetaManagedAgentsBedrockSessionThreadAgent object`

      Resolved `agent` definition for a single `session_thread` on Amazon Bedrock. Snapshot of the agent at thread creation time. The multiagent roster is not repeated here; read it from the session's `agent`.

      - `type: "agent"`

      - `id: string`

        Unique identifier of the agent.

      - `description: string or null`

        Description of what the agent does. Null if unset.

      - `mcp_servers: array of BetaManagedAgentsGatewayMCPServer`

        MCP servers the agent connects to.

        - `BetaManagedAgentsAWSAgentCoreGatewayMCPServer object`

          MCP server connection through an Amazon Bedrock AgentCore gateway as returned in API responses.

          - `type: "aws_agentcore_gateway"`

          - `gateway_arn: string`

            ARN of the gateway.

          - `name: string`

            Unique name of this server, referenced by mcp_toolset configurations.

      - `model: BetaManagedAgentsModelConfig`

        Model the agent uses.

        - `id: BetaManagedAgentsModel`

          The model that will power your agent.

          See [models](https://docs.anthropic.com/en/docs/models-overview) for additional details and options.

          - `"claude-opus-5-6"`

            Powerful intelligence for coding, knowledge work, and long-running agents

          - `"claude-sonnet-5-6"`

            Efficient model for coding and agents

          - `"claude-fable-5-2"`

            Built for the most ambitious work in coding, enterprise workflows, and the sciences

          - `"claude-haiku-5-5"`

            Fastest model for high-volume, real-time tasks

          - `"claude-sonnet-5-5"`

            Efficient model for coding and agents

          - `"claude-opus-5-5"`

            Powerful intelligence for coding, knowledge work, and long-running agents

          - `"claude-fable-5-1"`

            Frontier intelligence for ambitious tasks across coding, scientific discovery, and enterprise workflows

          - `"claude-sonnet-5"`

            Efficient model for coding and agents

          - `"claude-fable-5"`

            Next generation of intelligence for the hardest knowledge work and coding problems

          - `"claude-opus-5"`

            Powerful intelligence for long-running agents and coding

          - `"claude-opus-4-8"`

            Powerful intelligence for long-running agents and coding

          - `"claude-opus-4-7"`

            Powerful intelligence for long-running agents and coding

          - `"claude-opus-4-6"`

            Powerful intelligence for long-running agents and coding

          - `"claude-sonnet-4-6"`

            Best combination of speed and intelligence

          - `"claude-haiku-4-5"`

          - `"claude-haiku-4-5-20251001"`

          - `"claude-opus-4-5"`

            **Deprecated**: Will reach end-of-life on January 22, 2027. Please migrate to claude-opus-5-5. Visit https://docs.anthropic.com/en/docs/resources/model-deprecations for more information.

            Powerful intelligence for long-running agents and coding

          - `"claude-opus-4-5-20251101"`

            **Deprecated**: Will reach end-of-life on January 22, 2027. Please migrate to claude-opus-5-5. Visit https://docs.anthropic.com/en/docs/resources/model-deprecations for more information.

            Powerful intelligence for long-running agents and coding

          - `string`

        - `effort: optional BetaManagedAgentsEffortLow or BetaManagedAgentsEffortMedium or BetaManagedAgentsEffortHigh or 2 more`

          How hard Claude works on each inference call. One of `low`, `medium`, `high`, `xhigh`, `max`. Always present; resolved to the per-model default at save time when not supplied.

          - `BetaManagedAgentsEffortLow object`

            Low effort. Favors latency over reasoning depth.

            - `type: "low"`

          - `BetaManagedAgentsEffortMedium object`

            Medium effort. Balances latency and reasoning depth.

            - `type: "medium"`

          - `BetaManagedAgentsEffortHigh object`

            High effort. Favors reasoning depth.

            - `type: "high"`

          - `BetaManagedAgentsEffortXHigh object`

            Extra-high effort. Not all models accept this level.

            - `type: "xhigh"`

          - `BetaManagedAgentsEffortMax object`

            Maximum effort. Favors reasoning depth over latency.

            - `type: "max"`

        - `inference_geo: optional string`

          Geographic region for model inference. When unset, requests fall through to the workspace's default_inference_geo.

        - `speed: optional "standard" or "fast"`

          Inference speed mode. `fast` provides significantly faster output token generation at premium pricing. Defaults to `standard`. Not all models support `fast`; invalid combinations are rejected at create time.

          - `"standard"`

          - `"fast"`

      - `name: string`

        Human-readable name of the agent.

      - `skills: array of BetaManagedAgentsSandboxSkill`

        Folders of skills available to the agent, with `{session_id}` filled in.

        - `BetaManagedAgentsSandboxPathSkill object`

          A folder in the session's sandbox that contains skills, as returned in API responses.

          - `type: "sandbox_path"`

          - `path: string`

            Absolute path of the folder.

        - `BetaManagedAgentsS3MountSkill object`

          An S3 folder that contains skills, as returned in API responses.

          - `type: "s3_mount"`

          - `mount_path: string`

            Where the folder is mounted in the sandbox.

          - `region: string`

            AWS Region of the bucket.

          - `s3_uri: string`

            The S3 folder, with exactly one trailing `/`. `{session_id}` is returned as written.

      - `system: string or null`

        System prompt. Null if unset.

      - `tools: array of BetaManagedAgentsBedrockAgentTool`

        Tool configurations available to the agent.

        - `BetaManagedAgentsAgentToolset20260401 object`

          - `type: "agent_toolset_20260401"`

          - `configs: array of BetaManagedAgentsAgentToolConfig`

            - `BetaManagedAgentsBashToolConfig object`

              Configuration for the bash tool.

              - `type: "bash"`

              - `enabled: boolean`

              - `name: "bash"`

              - `permission_policy: BetaManagedAgentsAlwaysAllowPolicy or BetaManagedAgentsAlwaysAskPolicy or BetaManagedAgentsAutoPolicy`

                Permission policy for tool execution.

                - `BetaManagedAgentsAlwaysAllowPolicy object`

                  Tool calls are automatically approved without user confirmation.

                  - `type: "always_allow"`

                - `BetaManagedAgentsAlwaysAskPolicy object`

                  Tool calls require user confirmation before execution.

                  - `type: "always_ask"`

                - `BetaManagedAgentsAutoPolicy object`

                  The server decides each tool call individually: it judges, from the tool, its input, and the session content so far, whether the call is safe to execute or high-risk, and evaluates it to allow when judged safe and to deny when judged high-risk. A call the server cannot reach a judgement on evaluates to ask, or for some causes to deny, for example when the organization is out of credits or has reached a spend limit.

                  - `type: "auto"`

            - `BetaManagedAgentsEditToolConfig object`

              Configuration for the edit tool.

              - `type: "edit"`

              - `enabled: boolean`

              - `name: "edit"`

              - `permission_policy: BetaManagedAgentsAlwaysAllowPolicy or BetaManagedAgentsAlwaysAskPolicy or BetaManagedAgentsAutoPolicy`

                Permission policy for tool execution.

                - `BetaManagedAgentsAlwaysAllowPolicy object`

                  Tool calls are automatically approved without user confirmation.

                - `BetaManagedAgentsAlwaysAskPolicy object`

                  Tool calls require user confirmation before execution.

                - `BetaManagedAgentsAutoPolicy object`

                  The server decides each tool call individually: it judges, from the tool, its input, and the session content so far, whether the call is safe to execute or high-risk, and evaluates it to allow when judged safe and to deny when judged high-risk. A call the server cannot reach a judgement on evaluates to ask, or for some causes to deny, for example when the organization is out of credits or has reached a spend limit.

            - `BetaManagedAgentsReadToolConfig object`

              Configuration for the read tool.

              - `type: "read"`

              - `enabled: boolean`

              - `name: "read"`

              - `permission_policy: BetaManagedAgentsAlwaysAllowPolicy or BetaManagedAgentsAlwaysAskPolicy or BetaManagedAgentsAutoPolicy`

                Permission policy for tool execution.

                - `BetaManagedAgentsAlwaysAllowPolicy object`

                  Tool calls are automatically approved without user confirmation.

                - `BetaManagedAgentsAlwaysAskPolicy object`

                  Tool calls require user confirmation before execution.

                - `BetaManagedAgentsAutoPolicy object`

                  The server decides each tool call individually: it judges, from the tool, its input, and the session content so far, whether the call is safe to execute or high-risk, and evaluates it to allow when judged safe and to deny when judged high-risk. A call the server cannot reach a judgement on evaluates to ask, or for some causes to deny, for example when the organization is out of credits or has reached a spend limit.

            - `BetaManagedAgentsWriteToolConfig object`

              Configuration for the write tool.

              - `type: "write"`

              - `enabled: boolean`

              - `name: "write"`

              - `permission_policy: BetaManagedAgentsAlwaysAllowPolicy or BetaManagedAgentsAlwaysAskPolicy or BetaManagedAgentsAutoPolicy`

                Permission policy for tool execution.

                - `BetaManagedAgentsAlwaysAllowPolicy object`

                  Tool calls are automatically approved without user confirmation.

                - `BetaManagedAgentsAlwaysAskPolicy object`

                  Tool calls require user confirmation before execution.

                - `BetaManagedAgentsAutoPolicy object`

                  The server decides each tool call individually: it judges, from the tool, its input, and the session content so far, whether the call is safe to execute or high-risk, and evaluates it to allow when judged safe and to deny when judged high-risk. A call the server cannot reach a judgement on evaluates to ask, or for some causes to deny, for example when the organization is out of credits or has reached a spend limit.

            - `BetaManagedAgentsGlobToolConfig object`

              Configuration for the glob tool.

              - `type: "glob"`

              - `enabled: boolean`

              - `name: "glob"`

              - `permission_policy: BetaManagedAgentsAlwaysAllowPolicy or BetaManagedAgentsAlwaysAskPolicy or BetaManagedAgentsAutoPolicy`

                Permission policy for tool execution.

                - `BetaManagedAgentsAlwaysAllowPolicy object`

                  Tool calls are automatically approved without user confirmation.

                - `BetaManagedAgentsAlwaysAskPolicy object`

                  Tool calls require user confirmation before execution.

                - `BetaManagedAgentsAutoPolicy object`

                  The server decides each tool call individually: it judges, from the tool, its input, and the session content so far, whether the call is safe to execute or high-risk, and evaluates it to allow when judged safe and to deny when judged high-risk. A call the server cannot reach a judgement on evaluates to ask, or for some causes to deny, for example when the organization is out of credits or has reached a spend limit.

            - `BetaManagedAgentsGrepToolConfig object`

              Configuration for the grep tool.

              - `type: "grep"`

              - `enabled: boolean`

              - `name: "grep"`

              - `permission_policy: BetaManagedAgentsAlwaysAllowPolicy or BetaManagedAgentsAlwaysAskPolicy or BetaManagedAgentsAutoPolicy`

                Permission policy for tool execution.

                - `BetaManagedAgentsAlwaysAllowPolicy object`

                  Tool calls are automatically approved without user confirmation.

                - `BetaManagedAgentsAlwaysAskPolicy object`

                  Tool calls require user confirmation before execution.

                - `BetaManagedAgentsAutoPolicy object`

                  The server decides each tool call individually: it judges, from the tool, its input, and the session content so far, whether the call is safe to execute or high-risk, and evaluates it to allow when judged safe and to deny when judged high-risk. A call the server cannot reach a judgement on evaluates to ask, or for some causes to deny, for example when the organization is out of credits or has reached a spend limit.

            - `BetaManagedAgentsWebFetchToolConfig object`

              Configuration for the web_fetch tool.

              - `type: "web_fetch"`

              - `enabled: boolean`

              - `name: "web_fetch"`

              - `permission_policy: BetaManagedAgentsAlwaysAllowPolicy or BetaManagedAgentsAlwaysAskPolicy or BetaManagedAgentsAutoPolicy`

                Permission policy for tool execution.

                - `BetaManagedAgentsAlwaysAllowPolicy object`

                  Tool calls are automatically approved without user confirmation.

                - `BetaManagedAgentsAlwaysAskPolicy object`

                  Tool calls require user confirmation before execution.

                - `BetaManagedAgentsAutoPolicy object`

                  The server decides each tool call individually: it judges, from the tool, its input, and the session content so far, whether the call is safe to execute or high-risk, and evaluates it to allow when judged safe and to deny when judged high-risk. A call the server cannot reach a judgement on evaluates to ask, or for some causes to deny, for example when the organization is out of credits or has reached a spend limit.

              - `url_sources: BetaManagedAgentsWebFetchURLSources or null`

                Which sources contribute URLs the tool may fetch, always in the object form. Null when not set, which allows every source.

                - `client_tool_results: BetaManagedAgentsWebFetchURLSourceToolFilter or null`

                  Which custom tools' results contribute URLs that may be fetched. Null when not set, which allows every custom tool's results.

                  - `BetaManagedAgentsWebFetchURLSourceAll object`

                    Every URL from this source may be fetched. This is the default.

                    - `type: "all"`

                  - `BetaManagedAgentsWebFetchURLSourceNone object`

                    This source contributes no URLs that may be fetched.

                    - `type: "none"`

                  - `BetaManagedAgentsWebFetchURLSourceOnly object`

                    Only the named tools' results contribute URLs that may be fetched.

                    - `type: "only"`

                    - `tools: array of BetaManagedAgentsWebFetchURLSourceToolReference`

                      The tools whose results contribute. Between 1 and 128 entries, each with a different name. An empty list is rejected; use "none" to allow no tool's results.

                      - `type: "tool_reference"`

                        Must be "tool_reference".

                      - `name: string`

                        Name of the tool. Compared exactly, so upper and lower case letters are different.

                        minLength: 1, maxLength: 128

                  - `BetaManagedAgentsWebFetchURLSourceExcept object`

                    Every tool's results contribute URLs that may be fetched, except the named tools' results.

                    - `type: "except"`

                    - `tools: array of BetaManagedAgentsWebFetchURLSourceToolReference`

                      The tools whose results do not contribute. Between 1 and 128 entries, each with a different name. An empty list is rejected; use "all" to leave out no tool's results.

                      - `type: "tool_reference"`

                        Must be "tool_reference".

                      - `name: string`

                        Name of the tool. Compared exactly, so upper and lower case letters are different.

                        minLength: 1, maxLength: 128

                - `server_tool_results: BetaManagedAgentsWebFetchURLSourceToolFilter or null`

                  Which of the web_search and web_fetch tools' results contribute URLs that may be fetched. Null when not set, which allows both.

                - `user_input: BetaManagedAgentsWebFetchURLSourceUserInput or null`

                  Whether URLs in the text of user messages may be fetched. Null when not set, which allows them.

                  - `BetaManagedAgentsWebFetchURLSourceAll object`

                    Every URL from this source may be fetched. This is the default.

                  - `BetaManagedAgentsWebFetchURLSourceNone object`

                    This source contributes no URLs that may be fetched.

              - `allowed_domains: optional array of string`

              - `blocked_domains: optional array of string`

              - `max_content_tokens: optional number or null`

                format: int32

            - `BetaManagedAgentsWebSearchToolConfig object`

              Configuration for the web_search tool.

              - `type: "web_search"`

              - `enabled: boolean`

              - `name: "web_search"`

              - `permission_policy: BetaManagedAgentsAlwaysAllowPolicy or BetaManagedAgentsAlwaysAskPolicy or BetaManagedAgentsAutoPolicy`

                Permission policy for tool execution.

                - `BetaManagedAgentsAlwaysAllowPolicy object`

                  Tool calls are automatically approved without user confirmation.

                - `BetaManagedAgentsAlwaysAskPolicy object`

                  Tool calls require user confirmation before execution.

                - `BetaManagedAgentsAutoPolicy object`

                  The server decides each tool call individually: it judges, from the tool, its input, and the session content so far, whether the call is safe to execute or high-risk, and evaluates it to allow when judged safe and to deny when judged high-risk. A call the server cannot reach a judgement on evaluates to ask, or for some causes to deny, for example when the organization is out of credits or has reached a spend limit.

              - `allowed_domains: optional array of string`

              - `blocked_domains: optional array of string`

              - `user_location: optional BetaManagedAgentsUserLocation or null`

                Approximate user location for search result localization.

                - `type: "approximate"`

                  Location precision. Only "approximate" is supported.

                - `city: optional string or null`

                  City name.

                  minLength: 1, maxLength: 255

                - `country: optional string or null`

                  Two-letter ISO 3166-1 country code, uppercase.

                  pattern: ^[A-Z]{2}$

                - `region: optional string or null`

                  Region or state name.

                  minLength: 1, maxLength: 255

                - `timezone: optional string or null`

                  IANA timezone identifier, e.g. "America/Los_Angeles".

                  minLength: 1, maxLength: 255

          - `default_config: BetaManagedAgentsAgentToolsetDefaultConfig`

            Resolved default configuration for agent tools.

            - `enabled: boolean`

            - `permission_policy: BetaManagedAgentsAlwaysAllowPolicy or BetaManagedAgentsAlwaysAskPolicy or BetaManagedAgentsAutoPolicy`

              Permission policy for tool execution.

              - `BetaManagedAgentsAlwaysAllowPolicy object`

                Tool calls are automatically approved without user confirmation.

              - `BetaManagedAgentsAlwaysAskPolicy object`

                Tool calls require user confirmation before execution.

              - `BetaManagedAgentsAutoPolicy object`

                The server decides each tool call individually: it judges, from the tool, its input, and the session content so far, whether the call is safe to execute or high-risk, and evaluates it to allow when judged safe and to deny when judged high-risk. A call the server cannot reach a judgement on evaluates to ask, or for some causes to deny, for example when the organization is out of credits or has reached a spend limit.

        - `BetaManagedAgentsMCPToolset object`

          - `type: "mcp_toolset"`

          - `configs: array of BetaManagedAgentsMCPToolConfig`

            - `enabled: boolean`

            - `name: string`

            - `permission_policy: BetaManagedAgentsAlwaysAllowPolicy or BetaManagedAgentsAlwaysAskPolicy or BetaManagedAgentsAutoPolicy`

              Permission policy for tool execution.

              - `BetaManagedAgentsAlwaysAllowPolicy object`

                Tool calls are automatically approved without user confirmation.

              - `BetaManagedAgentsAlwaysAskPolicy object`

                Tool calls require user confirmation before execution.

              - `BetaManagedAgentsAutoPolicy object`

                The server decides each tool call individually: it judges, from the tool, its input, and the session content so far, whether the call is safe to execute or high-risk, and evaluates it to allow when judged safe and to deny when judged high-risk. A call the server cannot reach a judgement on evaluates to ask, or for some causes to deny, for example when the organization is out of credits or has reached a spend limit.

          - `default_config: BetaManagedAgentsMCPToolsetDefaultConfig`

            Resolved default configuration for all tools from an MCP server.

            - `enabled: boolean`

            - `permission_policy: BetaManagedAgentsAlwaysAllowPolicy or BetaManagedAgentsAlwaysAskPolicy or BetaManagedAgentsAutoPolicy`

              Permission policy for tool execution.

              - `BetaManagedAgentsAlwaysAllowPolicy object`

                Tool calls are automatically approved without user confirmation.

              - `BetaManagedAgentsAlwaysAskPolicy object`

                Tool calls require user confirmation before execution.

              - `BetaManagedAgentsAutoPolicy object`

                The server decides each tool call individually: it judges, from the tool, its input, and the session content so far, whether the call is safe to execute or high-risk, and evaluates it to allow when judged safe and to deny when judged high-risk. A call the server cannot reach a judgement on evaluates to ask, or for some causes to deny, for example when the organization is out of credits or has reached a spend limit.

          - `mcp_server_name: string`

        - `BetaManagedAgentsCustomTool object`

          A custom tool as returned in API responses.

          - `type: "custom"`

          - `description: string`

          - `input_schema: BetaManagedAgentsCustomToolInputSchema`

            JSON Schema for custom tool input parameters.

            - `type: "object"`

            - `properties: optional map[unknown] or null`

            - `required: optional array of string or null`

          - `name: string`

          - `permission_policy: optional BetaManagedAgentsAlwaysAllowPolicy or BetaManagedAgentsAlwaysAskPolicy or BetaManagedAgentsAutoPolicy`

            Permission policy for this tool. Can be absent when none was set, which means always_allow.

            - `BetaManagedAgentsAlwaysAllowPolicy object`

              Tool calls are automatically approved without user confirmation.

            - `BetaManagedAgentsAlwaysAskPolicy object`

              Tool calls require user confirmation before execution.

            - `BetaManagedAgentsAutoPolicy object`

              The server decides each tool call individually: it judges, from the tool, its input, and the session content so far, whether the call is safe to execute or high-risk, and evaluates it to allow when judged safe and to deny when judged high-risk. A call the server cannot reach a judgement on evaluates to ask, or for some causes to deny, for example when the organization is out of credits or has reached a spend limit.

        - `BetaManagedAgentsMemoryToolset20261030 object`

          The memory toolset of an agent, with every default filled in.

          - `type: "memory_toolset_20261030"`

          - `configs: array of BetaManagedAgentsMemoryToolConfig`

            The entries the request sent, in its order. Empty if it sent none.

            - `type: BetaManagedAgentsMemoryToolName`

              The same value as `name`.

              - `"memory_list"`

              - `"memory_read"`

              - `"memory_search"`

              - `"memory_write"`

              - `"memory_str_replace"`

              - `"memory_append"`

              - `"memory_delete"`

            - `enabled: boolean`

            - `name: BetaManagedAgentsMemoryToolName`

              Memory tool identifier. `memory_list`, `memory_read` and `memory_search` read. `memory_write`, `memory_str_replace`, `memory_append` and `memory_delete` write.

            - `permission_policy: BetaManagedAgentsAlwaysAllowPolicy or BetaManagedAgentsAlwaysAskPolicy or BetaManagedAgentsAutoPolicy`

              Permission policy for tool execution.

              - `BetaManagedAgentsAlwaysAllowPolicy object`

                Tool calls are automatically approved without user confirmation.

              - `BetaManagedAgentsAlwaysAskPolicy object`

                Tool calls require user confirmation before execution.

              - `BetaManagedAgentsAutoPolicy object`

                The server decides each tool call individually: it judges, from the tool, its input, and the session content so far, whether the call is safe to execute or high-risk, and evaluates it to allow when judged safe and to deny when judged high-risk. A call the server cannot reach a judgement on evaluates to ask, or for some causes to deny, for example when the organization is out of credits or has reached a spend limit.

          - `default_config: BetaManagedAgentsAgentToolsetDefaultConfig`

            Resolved default configuration for agent tools.

      - `version: number`

        Version of the agent the snapshot was taken from.

        format: int32

  - `archived_at: string or null`

    When the thread was archived. Null if not archived.

    format: date-time

  - `created_at: string`

    When the thread was created.

    format: date-time

  - `parent_thread_id: string or null`

    Parent thread that spawned this thread. Null for the primary thread.

    pattern: ^sthr_(local_)?01[1-9A-HJ-NP-Za-km-z]{22}$

  - `session_id: string`

    The session this thread belongs to.

  - `stats: BetaManagedAgentsSessionThreadStats or null`

    Timing statistics for this thread. Null until the thread first runs.

    - `active_seconds: optional number`

      Cumulative time in seconds the thread spent actively running. Excludes idle time.

      format: double

    - `duration_seconds: optional number`

      Elapsed time since thread creation in seconds. For archived threads, frozen at the final update.

      format: double

    - `startup_seconds: optional number`

      Time in seconds for the thread to begin running. Zero for child threads, which start immediately.

      format: double

  - `status: BetaManagedAgentsSessionThreadStatus`

    Current execution status of the thread.

    - `"running"`

    - `"idle"`

    - `"rescheduling"`

    - `"terminated"`

  - `updated_at: string`

    When the thread was last updated.

    format: date-time

  - `usage: BetaManagedAgentsSessionThreadUsage or null`

    Cumulative token usage for this thread. Null until the thread first runs.

    - `active_seconds: optional number`

      Cumulative time in seconds this thread spent in running status. Equal to `stats.active_seconds`; surfaced here so a thread's usage carries every quantity its cost is priced on.

      format: double

    - `cache_creation: optional BetaManagedAgentsCacheCreationUsage`

      Tokens used to create prompt cache entries, broken down by cache TTL.

      - `ephemeral_1h_input_tokens: optional number`

        Tokens used to create 1-hour ephemeral cache entries.

        format: int64

      - `ephemeral_5m_input_tokens: optional number`

        Tokens used to create 5-minute ephemeral cache entries.

        format: int64

    - `cache_read_input_tokens: optional number`

      Total tokens read from prompt cache.

      format: int64

    - `input_tokens: optional number`

      Total input tokens consumed across all turns.

      format: int64

    - `list_cost: optional BetaMonetaryAmount or null`

      Cumulative list cost of this thread across all turns, priced at public list rates. Absent until cost tracking is available for the thread. Each figure is rounded to the nearest cent independently and the session's aggregate `usage.list_cost` additionally includes session runtime, so per-thread costs do not sum exactly to the session figure; the session figure is authoritative and is what a budget is enforced against.

      - `amount: string`

        Amount in minor units of the currency, as an integer decimal string with no leading zeros: "2500" is $25.00 and "50" is fifty cents. A string rather than a number so no float rounding is ever applied.

        maxLength: 19, pattern: ^(0|[1-9]\d*)$

      - `currency: BetaCurrency`

        Uppercase ISO-4217 currency code. `USD` is the only currency currently supported; the accepted set is closed and grows only when a new currency is priced.

    - `output_tokens: optional number`

      Total output tokens generated across all turns.

      format: int64

    - `server_tool_use: optional BetaManagedAgentsServerToolUsage or null`

      Cumulative server-executed tool usage across all turns of this thread. Absent until server-tool tracking is available for the thread.

      - `web_fetch_requests: optional number`

        Number of server-executed web fetch requests.

        format: int32

      - `web_search_requests: optional number`

        Number of server-executed web search requests.

        format: int32

#### Example

```bash
curl https://bedrock.$AWS_REGION.amazonaws.com/anthropic/v1/sessions/$SESSION_ID/threads/$THREAD_ID/archive \
    -X POST \
    -H 'anthropic-version: 2026-10-21' \
    -H 'anthropic-beta: managed-agents-2026-04-01' \
    --aws-sigv4 "aws:amz:$AWS_REGION:bedrock" \
    --user "$AWS_ACCESS_KEY_ID:$AWS_SECRET_ACCESS_KEY" \
    -H "x-amz-security-token: $AWS_SESSION_TOKEN"
```

##### Response (200)

```json
{
  "id": "sthr_011CZkZVWa6oJjw1rgXZpnBt",
  "agent": {
    "id": "agent_011CZkYqphY8vELVzwCUpqiQ",
    "description": "A focused research subagent.",
    "mcp_servers": [],
    "model": {
      "id": "us.anthropic.claude-sonnet-5-5",
      "effort": {
        "type": "low"
      },
      "inference_geo": "inference_geo",
      "speed": "standard"
    },
    "name": "Researcher",
    "skills": [],
    "system": "You are a research subagent that gathers and summarises sources for the coordinating agent.",
    "tools": [
      {
        "configs": [],
        "default_config": {
          "enabled": true,
          "permission_policy": {
            "type": "always_ask"
          }
        },
        "type": "agent_toolset_20260401"
      }
    ],
    "type": "agent",
    "version": 1
  },
  "archived_at": null,
  "created_at": "2026-03-15T10:00:00Z",
  "parent_thread_id": null,
  "session_id": "sesn_011CZkZAtmR3yMPDzynEDxu7",
  "stats": {
    "active_seconds": 0,
    "duration_seconds": 0,
    "startup_seconds": 0
  },
  "status": "idle",
  "type": "session_thread",
  "updated_at": "2026-03-15T10:00:00Z",
  "usage": {
    "active_seconds": 0,
    "cache_creation": {
      "ephemeral_1h_input_tokens": 0,
      "ephemeral_5m_input_tokens": 0
    },
    "cache_read_input_tokens": 0,
    "input_tokens": 0,
    "list_cost": {
      "amount": "2500",
      "currency": "USD"
    },
    "output_tokens": 0,
    "server_tool_use": {
      "web_fetch_requests": 0,
      "web_search_requests": 3
    }
  }
}
```

## Sessions › Threads › Events

### List Session Thread Events

**GET** `/anthropic/v1/sessions/{session_id}/threads/{thread_id}/events`

Lists the thread's events. The result of a built-in tool call can be a `user.tool_result` event or an `agent.tool_result` event, so handle both.

#### Path parameters

- `session_id: string`

  Unique identifier of the session the thread belongs to.

- `thread_id: string`

  Thread ID to list events for.

#### Query parameters

- `limit: optional number`

  Maximum results per page. Default 1000, maximum 1000.

  format: int32, maximum: 1000

- `page: optional string`

  Opaque pagination cursor from a previous response's `next_page`. Forward-only.

#### Headers

- `"anthropic-version": optional string`

  The version of the Claude API you want to use.

  Read more about versioning and our version history [here](https://platform.claude.com/docs/en/api/versioning?sdk=http).

- `"anthropic-beta": optional array of AnthropicBeta`

  This endpoint is in beta: requests must send `managed-agents-2026-04-01` in this header.

  - `string`

  - `"computer-use-2024-10-22"`

  - `"computer-use-2025-01-24"`

  - `"output-128k-2025-02-19"`

  - `"mcp-client-2025-04-04"`

  - `"mcp-client-2025-11-20"`

  - `"dev-full-thinking-2025-05-14"`

  - `"interleaved-thinking-2025-05-14"`

  - `"code-execution-2025-05-22"`

  - `"context-1m-2025-08-07"`

  - `"context-management-2025-06-27"`

  - `"model-context-window-exceeded-2025-08-26"`

  - `"fast-mode-2026-02-01"`

  - `"output-300k-2026-03-24"`

  - `"user-profiles-2026-03-24"`

  - `"user-profiles-2026-08-18"`

  - `"user-profiles-2026-09-04"`

  - `"advisor-tool-2026-03-01"`

  - `"managed-agents-2026-04-01"`

  - `"dreaming-2026-04-21"`

  - `"thinking-token-count-2026-05-13"`

  - `"server-side-fallback-2026-06-01"`

  - `"server-side-fallback-2026-07-01"`

  - `"fallback-credit-2026-06-01"`

  - `"fallback-credit-2026-07-01"`

  - `"agent-memory-2026-07-22"`

  - `"mid-conversation-tool-changes-2026-07-01"`

  - `"compact-2026-01-12"`

  - `"computer-use-2025-11-24"`

  - `"mcp-tunnels-2026-06-22"`

  - `"structured-outputs-2025-11-13"`

  - `"task-budgets-2026-03-13"`

  - `"thinking-display-updates-2026-08-18"`

  - `"mid-conversation-output-config-2026-07-01"`

  - `"thinking-binding-controls-2026-08-01"`

  - `"mid-conversation-system-clear-at-2026-08-21"`

  - `"compact-2026-09-04"`

  - `"inline-tools-2026-09-15"`

  - `"mcp-client-2026-09-15"`

  - `"ce-plugins-2026-09-01"`

  - `"spend-limit-reads-2026-09-26"`

  - `"telemetry-destinations-2026-08-11"`

  - `"webhooks-2026-10-07"`

  - `"admin-user-sign-out-2026-10-08"`

  - `"message-threads-2026-08-12"`

  - `"analytics-usage-cost-2026-08-24"`

  - `"experimental-claude-tag-2026-10-21"`

  - `"admin-ip-allowlist-2026-10-22"`

  - `"ce-claude-code-managed-settings-2026-10-06"`

  - `"ce-connectors-2026-09-16"`

  - `"ce-project-tags-2026-10-09"`

  - `"efs-2026-10-01"`

  - `"google-managed-data-controls-2026-09-01"`

  - `"mcp-client-2026-11-21"`

  - `"platform-efs-attestation-2026-11-05"`

  - `"resumption-2026-10-08"`

  - `"thinking-display-titles-2026-12-01"`

  - `"user-profiles-billing-2026-10-01"`

#### Returns

- `data: array of BetaManagedAgentsBedrockSessionEvent`

  Events for the thread, ordered by `processed_at`.

  - `BetaManagedAgentsBedrockUserMessageEvent object`

    A user message event in the session conversation.

    - `type: "user.message"`

    - `id: string`

      Unique identifier for this event.

      pattern: ^sevt_(local_)?01[1-9A-HJ-NP-Za-km-z]{22}$

    - `content: array of BetaManagedAgentsTextBlock or BetaManagedAgentsImageBlock or BetaManagedAgentsDocumentBlock or BetaManagedAgentsRedactedBlock`

      Array of content blocks comprising the user message.

      - `BetaManagedAgentsTextBlock object`

        Regular text content.

        - `type: "text"`

        - `text: string`

          The text content.

          minLength: 1

      - `BetaManagedAgentsImageBlock object`

        Image content specified directly as base64 data or as a reference via a URL.

        - `type: "image"`

        - `source: BetaManagedAgentsBase64ImageSource or BetaManagedAgentsURLImageSource or BetaManagedAgentsFileImageSource`

          The source of the image data.

          - `BetaManagedAgentsBase64ImageSource object`

            Base64-encoded image data.

            - `type: "base64"`

            - `data: string`

              Base64-encoded image data.

              minLength: 1

            - `media_type: string`

              MIME type of the image (e.g., "image/png", "image/jpeg", "image/gif", "image/webp").

              minLength: 1

          - `BetaManagedAgentsURLImageSource object`

            Image referenced by URL.

            - `type: "url"`

            - `url: string`

              URL of the image to fetch.

              minLength: 1

          - `BetaManagedAgentsFileImageSource object`

            Image referenced by file ID.

            - `type: "file"`

            - `file_id: string`

              ID of a previously uploaded file.

              minLength: 1

      - `BetaManagedAgentsDocumentBlock object`

        Document content, either specified directly as base64 data, as text, or as a reference via a URL.

        - `type: "document"`

        - `source: BetaManagedAgentsBase64DocumentSource or BetaManagedAgentsPlainTextDocumentSource or BetaManagedAgentsURLDocumentSource or BetaManagedAgentsFileDocumentSource`

          The source of the document data.

          - `BetaManagedAgentsBase64DocumentSource object`

            Base64-encoded document data.

            - `type: "base64"`

            - `data: string`

              Base64-encoded document data.

              minLength: 1

            - `media_type: string`

              MIME type of the document (e.g., "application/pdf").

              minLength: 1

          - `BetaManagedAgentsPlainTextDocumentSource object`

            Plain text document content.

            - `type: "text"`

            - `data: string`

              The plain text content.

              minLength: 1

            - `media_type: "text/plain"`

              MIME type of the text content. Must be "text/plain".

          - `BetaManagedAgentsURLDocumentSource object`

            Document referenced by URL.

            - `type: "url"`

            - `url: string`

              URL of the document to fetch.

              minLength: 1

          - `BetaManagedAgentsFileDocumentSource object`

            Document referenced by file ID.

            - `type: "file"`

            - `file_id: string`

              ID of a previously uploaded file.

              minLength: 1

        - `context: optional string or null`

          Additional context about the document for the model.

        - `title: optional string or null`

          The title of the document.

      - `BetaManagedAgentsRedactedBlock object`

        Placeholder for content withheld by Anthropic model policy.

        - `type: "redacted"`

    - `sent_by: BetaManagedAgentsCallerIdentity or null`

      The caller that sent this event. Null when no sender was recorded.

      - `BetaManagedAgentsPersonActor object`

        A person who signed in through an identity provider.

        - `type: "person_actor"`

        - `issuer: string`

          The person's identity provider.

          maxLength: 512

        - `subject: string`

          The person's subject at that identity provider.

          maxLength: 1024

      - `BetaManagedAgentsRoleActor object`

        An IAM role.

        - `type: "role_actor"`

        - `arn: string`

          The IAM role's ARN.

          maxLength: 768

        - `role_id: string`

          The IAM role's unique ID.

          maxLength: 128

      - `BetaManagedAgentsIAMUserActor object`

        An IAM user.

        - `type: "iam_user_actor"`

        - `arn: string`

          The IAM user's ARN at the time of the request. Renaming the user changes its ARN and not its ID.

          maxLength: 768

        - `iam_user_id: string`

          The IAM user's unique ID.

          maxLength: 128

      - `BetaManagedAgentsRootUserActor object`

        The root user of an AWS account.

        - `type: "root_user_actor"`

        - `arn: string`

          The root user's ARN.

          maxLength: 768

    - `processed_at: optional string`

      Timestamp when the agent finished processing this message. Omitted while the event is queued.

      format: date-time

  - `BetaManagedAgentsBedrockUserInterruptEvent object`

    An interrupt event that pauses agent execution and returns control to the user.

    - `type: "user.interrupt"`

    - `id: string`

      Unique identifier for this event.

      pattern: ^sevt_(local_)?01[1-9A-HJ-NP-Za-km-z]{22}$

    - `sent_by: BetaManagedAgentsCallerIdentity or null`

      The caller that sent this event. Null when no sender was recorded.

    - `processed_at: optional string`

      Timestamp when the interrupt was processed. Omitted while the event is queued.

      format: date-time

    - `session_thread_id: optional string`

      If absent, interrupts every non-archived thread in a multiagent session (or the primary alone in a single-agent session). If present, interrupts only the named thread.

      pattern: ^sthr_(local_)?01[1-9A-HJ-NP-Za-km-z]{22}$

  - `BetaManagedAgentsBedrockUserToolConfirmationEvent object`

    A tool confirmation event that approves or denies a pending tool execution.

    - `type: "user.tool_confirmation"`

    - `id: string`

      Unique identifier for this event.

      pattern: ^sevt_(local_)?01[1-9A-HJ-NP-Za-km-z]{22}$

    - `result: "allow" or "deny"`

      The confirmation result: 'allow' or 'deny'.

      - `"allow"`

      - `"deny"`

    - `sent_by: BetaManagedAgentsCallerIdentity or null`

      The caller that sent this event. Null when no sender was recorded.

    - `tool_use_id: string`

      The id of the `agent.tool_use`, `agent.mcp_tool_use` or `agent.custom_tool_use` event this confirmation answers. That event has `evaluated_permission` `ask`. A `session.status_idle` event's `stop_reason.event_ids` field can also list the id, but that event can come much later, or never.

      pattern: ^(sevt_|toolu_)[A-Za-z0-9_-]+$

    - `deny_message: optional string`

      Message providing context for a 'deny' decision.

    - `processed_at: optional string`

      Timestamp when the confirmation was processed. Omitted while the event is queued.

      format: date-time

    - `session_thread_id: optional string`

      Set by the server to the subagent thread this confirmation was routed to. Omitted when it was routed to the primary thread.

      pattern: ^sthr_(local_)?01[1-9A-HJ-NP-Za-km-z]{22}$

  - `BetaManagedAgentsBedrockUserCustomToolResultEvent object`

    Event sent by the client providing the result of a custom tool execution.

    - `type: "user.custom_tool_result"`

    - `id: string`

      Unique identifier for this event.

      pattern: ^sevt_(local_)?01[1-9A-HJ-NP-Za-km-z]{22}$

    - `custom_tool_use_id: string`

      The id of the `agent.custom_tool_use` event this result corresponds to. A `session.status_idle` event's `stop_reason.event_ids` field can also list the id, but that event can come much later, or never.

    - `sent_by: BetaManagedAgentsCallerIdentity or null`

      The caller that sent this event. Null when no sender was recorded.

    - `content: optional array of BetaManagedAgentsTextBlock or BetaManagedAgentsImageBlock or BetaManagedAgentsDocumentBlock or BetaManagedAgentsSearchResultBlock`

      The result content returned by the tool.

      - `BetaManagedAgentsTextBlock object`

        Regular text content.

      - `BetaManagedAgentsImageBlock object`

        Image content specified directly as base64 data or as a reference via a URL.

      - `BetaManagedAgentsDocumentBlock object`

        Document content, either specified directly as base64 data, as text, or as a reference via a URL.

      - `BetaManagedAgentsSearchResultBlock object`

        A block containing a web search result.

        - `type: "search_result"`

        - `citations: BetaManagedAgentsSearchResultCitations`

          Citation settings for this search result.

          - `enabled: boolean`

            Whether citations are enabled for this search result.

        - `content: array of BetaManagedAgentsSearchResultContent`

          Array of text content blocks from the search result.

          - `type: "text"`

          - `text: string`

            The text content.

            minLength: 1

        - `source: string`

          The URL source of the search result.

          minLength: 1

        - `title: string`

          The title of the search result.

          minLength: 1

    - `is_error: optional boolean`

      Whether the tool execution resulted in an error.

    - `processed_at: optional string`

      Timestamp when this result was processed. Omitted while the event is queued.

      format: date-time

    - `session_thread_id: optional string`

      Set by the server to the subagent thread this result was routed to. Omitted when it was routed to the primary thread.

      pattern: ^sthr_(local_)?01[1-9A-HJ-NP-Za-km-z]{22}$

  - `BetaManagedAgentsBedrockUserDefineOutcomeEvent object`

    A stored `user.define_outcome` event. It holds the server-generated `outcome_id` that the `span.outcome_evaluation_*` events reference. Amazon Bedrock does not support outcomes: a request that sends this event fails with a 400 error. When the error has details, `error.details.error_code` is `feature_unsupported_on_platform`.

    - `type: "user.define_outcome"`

    - `id: string`

      Unique identifier for this event.

      pattern: ^sevt_(local_)?01[1-9A-HJ-NP-Za-km-z]{22}$

    - `description: string`

      What the agent should produce. Copied from the input event.

    - `max_iterations: number or null`

      Evaluate-then-revise cycles before giving up. Null when the input event set none.

      format: int32

    - `outcome_id: string`

      Server-generated `outc_` ID for this outcome. Referenced by `span.outcome_evaluation_*` events and the session's `outcome_evaluations` list.

      pattern: ^outc_(local_)?01[1-9A-HJ-NP-Za-km-z]{22}$

    - `processed_at: string`

      The arrival time while the outcome waits, then the time the server processed the event.

      format: date-time

    - `rubric: BetaManagedAgentsFileRubric or BetaManagedAgentsTextRubric`

      How to grade the outcome.

      - `BetaManagedAgentsFileRubric object`

        Rubric referenced by a file uploaded via the Files API.

        - `type: "file"`

        - `file_id: string`

          ID of the rubric file.

      - `BetaManagedAgentsTextRubric object`

        Rubric content provided inline as text.

        - `type: "text"`

        - `content: string`

          Rubric content. Plain text or markdown — the grader treats it as freeform text.

    - `sent_by: BetaManagedAgentsCallerIdentity or null`

      The caller that sent this event. Null when no sender was recorded.

  - `BetaManagedAgentsUserToolResultEvent object`

    Event sent by the client providing the result of an agent-toolset tool execution. Only valid on `self_hosted` environments, where sandbox-routed tools are executed by the client rather than the server.

    - `type: "user.tool_result"`

    - `id: string`

      Unique identifier for this event.

    - `tool_use_id: string`

      The id of the `agent.tool_use` event this result corresponds to, which can be found in the last `session.status_idle` [event's](https://platform.claude.com/docs/en/api/beta/sessions/events/list?sdk=http#beta_managed_agents_session_requires_action.event_ids) `stop_reason.event_ids` field. If the session has `async_tools` enabled, the session may never enter the idle state, so watch for `agent.tool_use` events and not session status. Run a call only if its `evaluated_permission` is `allow`, or after a `user.tool_confirmation` allows it.

    - `content: optional array of BetaManagedAgentsTextBlock or BetaManagedAgentsImageBlock or BetaManagedAgentsDocumentBlock or BetaManagedAgentsSearchResultBlock`

      The result content returned by the tool.

      - `BetaManagedAgentsTextBlock object`

        Regular text content.

      - `BetaManagedAgentsImageBlock object`

        Image content specified directly as base64 data or as a reference via a URL.

      - `BetaManagedAgentsDocumentBlock object`

        Document content, either specified directly as base64 data, as text, or as a reference via a URL.

      - `BetaManagedAgentsSearchResultBlock object`

        A block containing a web search result.

    - `is_error: optional boolean or null`

      Whether the tool execution resulted in an error.

    - `processed_at: optional string or null`

      Timestamp when this result was processed.

      format: date-time

    - `session_thread_id: optional string or null`

      Set by the server to the subagent thread this result was routed to. Omitted when it was routed to the primary thread.

  - `BetaManagedAgentsBedrockSystemMessageEvent object`

    A mid-conversation system message event. Carries system-role content that is appended to the session as a `role: "system"` turn.

    - `type: "system.message"`

    - `id: string`

      Unique identifier for this event.

      pattern: ^sevt_(local_)?01[1-9A-HJ-NP-Za-km-z]{22}$

    - `content: array of BetaManagedAgentsSystemContentBlock`

      System content blocks. Text-only.

      - `type: "text"`

      - `text: string`

        The text content.

        minLength: 1

    - `sent_by: BetaManagedAgentsCallerIdentity or null`

      The caller that sent this event. Null when no sender was recorded.

    - `processed_at: optional string`

      Timestamp when this system message was processed. Omitted while the event is queued.

      format: date-time

  - `BetaManagedAgentsAgentCustomToolUseEvent object`

    Event emitted when the agent calls a custom tool. When `evaluated_permission` is present, act on it as soon as this event arrives, without waiting for `session.status_idle`: on `allow`, run the tool and send `user.custom_tool_result`; on `ask`, send `user.tool_confirmation`; on `deny`, do not run the tool. The session stays `running` while it has other work to do, so an idle event for this call can come much later, or never. When `evaluated_permission` is absent, no decision is shown and the server may have refused the call: run it only once a `session.status_idle` lists its id in `stop_reason.event_ids`, even if that takes a long time or never happens. In either case, the server can close a call before the client answers it, for example at an interrupt: a result for this event's id that the client did not send then appears on the thread that made the call. The call is then over: do not start the tool, stop it if it is running, and send nothing more for this id.

    - `type: "agent.custom_tool_use"`

    - `id: string`

      Unique identifier for this event.

    - `input: map[unknown]`

      Input parameters for the tool call.

    - `name: string`

      Name of the custom tool being called.

    - `processed_at: string`

      Timestamp when this tool use was processed.

      format: date-time

    - `evaluated_permission: optional BetaManagedAgentsAgentEvaluatedPermission`

      The server's permission decision for this call. allow: the call waits for the client to run the tool and send `user.custom_tool_result`. ask: the call waits for a `user.tool_confirmation` naming this event's id; if the client allows the call, it then runs the tool and sends `user.custom_tool_result` for the same id, and no new `agent.custom_tool_use` event comes for it. deny: the call is not for the client to run; the server closes it with an error result itself, and any result the client sends for this id has no effect. Can be absent, for example on events recorded before custom tools carried a permission policy. An absent value is not a decision, and the server may have refused the call: run such a call only once a `session.status_idle` lists its id in `stop_reason.event_ids`. If `evaluated_permission` is present, do not wait for an idle event.

      - `"allow"`

      - `"ask"`

      - `"deny"`

    - `evaluation: optional BetaManagedAgentsAgentToolEvaluation`

      Which resolved permission_policy produced evaluated_permission: always_allow, always_ask, or auto (with the server's per-invocation judgement). Absent when evaluated_permission is absent, and when the server refused the call before any policy applied (for example, the tool was removed from the session); such a refusal has evaluated_permission deny.

      - `BetaManagedAgentsAgentToolEvaluationAlwaysAllow object`

        The resolved permission_policy was always_allow; accompanies evaluated_permission "allow".

        - `type: "always_allow"`

      - `BetaManagedAgentsAgentToolEvaluationAlwaysAsk object`

        The resolved permission_policy was always_ask; accompanies evaluated_permission "ask".

        - `type: "always_ask"`

      - `BetaManagedAgentsAgentToolEvaluationAuto object`

        The resolved permission_policy was auto: the server judged this invocation individually.

        - `type: "auto"`

        - `evaluated_permission: BetaManagedAgentsAgentAutoEvaluatedPermission`

          The server's judgement for this invocation.

          - `BetaManagedAgentsAgentAutoEvaluatedPermissionAllow object`

            The server judged the invocation safe to execute without client approval.

            - `type: "allow"`

          - `BetaManagedAgentsAgentAutoEvaluatedPermissionAsk object`

            The server reached no judgement; the invocation is held for client approval.

            - `type: "ask"`

            - `reason_code: string`

              The judgement's grounds in registry-bound terms, for client branching and audit rather than end-user display. Open registry; currently "indeterminate" (no judgement was reached). Clients must tolerate values outside this set.

              maxLength: 64

          - `BetaManagedAgentsAgentAutoEvaluatedPermissionDeny object`

            The server judged the invocation high-risk, or reached no judgement and did not hold it for client approval (for example, because the organization is out of credits or has reached a spend limit): it is not executed, and an error tool result is appended in its place.

            - `type: "deny"`

            - `reason_code: string`

              The judgement's grounds in registry-bound terms. Open registry; currently "high_risk" (judged high-risk; the call does not run) and "indeterminate" (no judgement was reached; the call does not run). Clients must tolerate values outside this set.

              maxLength: 64

    - `session_thread_id: optional string or null`

      When set, this event was cross-posted from a subagent's thread to surface its custom tool use on the primary thread's stream. Empty on the thread's own events. Informational only: the server routes the matching `user.custom_tool_result` by `custom_tool_use_id`, so clients do not send it back.

  - `BetaManagedAgentsAgentMessageEvent object`

    An agent response event in the session conversation.

    - `type: "agent.message"`

    - `id: string`

      Unique identifier for this event.

    - `content: array of BetaManagedAgentsTextBlock or BetaManagedAgentsRedactedBlock`

      Array of text blocks comprising the agent response.

      - `BetaManagedAgentsTextBlock object`

        Regular text content.

      - `BetaManagedAgentsRedactedBlock object`

        Placeholder for content withheld by Anthropic model policy.

    - `processed_at: string`

      Timestamp when this response was generated.

      format: date-time

  - `BetaManagedAgentsAgentThinkingEvent object`

    Indicates the agent is making forward progress via extended thinking. A progress signal, not a content carrier.

    - `type: "agent.thinking"`

    - `id: string`

      Unique identifier for this event.

    - `processed_at: string`

      Timestamp when this thinking was produced.

      format: date-time

  - `BetaManagedAgentsAgentMCPToolUseEvent object`

    Event emitted when the agent invokes a tool provided by an MCP server.

    - `type: "agent.mcp_tool_use"`

    - `id: string`

      Unique identifier for this event.

    - `input: map[unknown]`

      Input parameters for the tool call.

    - `mcp_server_name: string`

      Name of the MCP server providing the tool.

    - `name: string`

      Name of the MCP tool being used.

    - `processed_at: string`

      Timestamp when this event was processed.

      format: date-time

    - `evaluated_permission: optional BetaManagedAgentsAgentEvaluatedPermission`

      The evaluated permission policy for this tool invocation.

    - `evaluation: optional BetaManagedAgentsAgentToolEvaluation`

      Which resolved permission_policy produced evaluated_permission: always_allow, always_ask, or auto (with the server's per-invocation judgement). Absent only when the server refused the call before any policy applied (for example, the named tool is not enabled in the session); such a refusal has evaluated_permission deny. An event recorded before this field existed reads as the arm its evaluated_permission implies (always_allow for allow, always_ask for ask).

    - `session_thread_id: optional string or null`

      When set, this event was cross-posted from a subagent's thread to surface its permission request on the primary thread's stream. Empty on the thread's own events. Informational only: the server routes the matching `user.tool_confirmation` by `tool_use_id`, so clients do not send it back.

  - `BetaManagedAgentsBedrockAgentMCPToolResultEvent object`

    Event representing the result of an MCP tool execution.

    - `type: "agent.mcp_tool_result"`

    - `id: string`

      Unique identifier for this event.

      pattern: ^sevt_(local_)?01[1-9A-HJ-NP-Za-km-z]{22}$

    - `content: array of BetaManagedAgentsTextBlock or BetaManagedAgentsImageBlock or BetaManagedAgentsDocumentBlock or BetaManagedAgentsSearchResultBlock`

      The result content returned by the tool.

      - `BetaManagedAgentsTextBlock object`

        Regular text content.

      - `BetaManagedAgentsImageBlock object`

        Image content specified directly as base64 data or as a reference via a URL.

      - `BetaManagedAgentsDocumentBlock object`

        Document content, either specified directly as base64 data, as text, or as a reference via a URL.

      - `BetaManagedAgentsSearchResultBlock object`

        A block containing a web search result.

    - `is_error: boolean`

      Whether the tool execution resulted in an error.

    - `mcp_tool_use_id: string`

      The id of the `agent.mcp_tool_use` event this result corresponds to.

      pattern: ^sevt_(local_)?01[1-9A-HJ-NP-Za-km-z]{22}$

    - `processed_at: string or null`

      Timestamp when this event was processed. Null while the result is queued.

      format: date-time

  - `BetaManagedAgentsAgentToolUseEvent object`

    Event emitted when the agent invokes a built-in agent tool.

    - `type: "agent.tool_use"`

    - `id: string`

      Unique identifier for this event.

    - `input: map[unknown]`

      Input parameters for the tool call.

    - `name: string`

      Name of the agent tool being used.

    - `processed_at: string`

      Timestamp when this event was processed.

      format: date-time

    - `evaluated_permission: optional BetaManagedAgentsAgentEvaluatedPermission`

      The evaluated permission policy for this tool invocation.

    - `evaluation: optional BetaManagedAgentsAgentToolEvaluation`

      Which resolved permission_policy produced evaluated_permission: always_allow, always_ask, or auto (with the server's per-invocation judgement). Absent only when the server refused the call before any policy applied (for example, the named tool is not enabled in the session); such a refusal has evaluated_permission deny. An event recorded before this field existed reads as the arm its evaluated_permission implies (always_allow for allow, always_ask for ask).

    - `session_thread_id: optional string or null`

      When set, this event was cross-posted from a subagent's thread to surface its permission request on the primary thread's stream. Empty on the thread's own events. Informational only: the server routes the matching `user.tool_confirmation` or `user.tool_result` by `tool_use_id`, so clients do not send it back.

  - `BetaManagedAgentsBedrockAgentToolResultEvent object`

    The result of a tool call that the service ran or ended itself, such as a memory tool call, or a built-in tool call that was interrupted or denied. A call that goes to the sandbox normally gets a `user.tool_result` event instead, even when the sandbox does not start or stops answering. Clients cannot send either event.

    - `type: "agent.tool_result"`

    - `id: string`

      Unique identifier for this event.

      pattern: ^sevt_(local_)?01[1-9A-HJ-NP-Za-km-z]{22}$

    - `content: array of BetaManagedAgentsTextBlock or BetaManagedAgentsImageBlock or BetaManagedAgentsDocumentBlock or BetaManagedAgentsSearchResultBlock`

      The result content returned by the tool.

      - `BetaManagedAgentsTextBlock object`

        Regular text content.

      - `BetaManagedAgentsImageBlock object`

        Image content specified directly as base64 data or as a reference via a URL.

      - `BetaManagedAgentsDocumentBlock object`

        Document content, either specified directly as base64 data, as text, or as a reference via a URL.

      - `BetaManagedAgentsSearchResultBlock object`

        A block containing a web search result.

    - `is_error: boolean`

      Whether the tool execution resulted in an error.

    - `processed_at: string or null`

      Timestamp when this event was processed. Null while the result is queued.

      format: date-time

    - `tool_use_id: string`

      The id of the `agent.tool_use` event this result corresponds to.

      pattern: ^sevt_(local_)?01[1-9A-HJ-NP-Za-km-z]{22}$

  - `BetaManagedAgentsAgentThreadMessageReceivedEvent object`

    Delivery event written to the target thread's input stream when an agent-to-agent message arrives.

    - `type: "agent.thread_message_received"`

    - `id: string`

      Unique identifier for this event.

    - `content: array of BetaManagedAgentsTextBlock or BetaManagedAgentsImageBlock or BetaManagedAgentsDocumentBlock or BetaManagedAgentsRedactedBlock`

      Message content blocks.

      - `BetaManagedAgentsTextBlock object`

        Regular text content.

      - `BetaManagedAgentsImageBlock object`

        Image content specified directly as base64 data or as a reference via a URL.

      - `BetaManagedAgentsDocumentBlock object`

        Document content, either specified directly as base64 data, as text, or as a reference via a URL.

      - `BetaManagedAgentsRedactedBlock object`

        Placeholder for content withheld by Anthropic model policy.

    - `from_session_thread_id: string`

      Public `sthr_` ID of the thread that sent the message.

    - `processed_at: string`

      Timestamp when the message was received.

      format: date-time

    - `from_agent_name: optional string or null`

      Name of the callable agent this message came from. Absent when received from the primary agent.

  - `BetaManagedAgentsAgentThreadMessageSentEvent object`

    Observability event emitted to the sender's output stream when an agent-to-agent message is sent.

    - `type: "agent.thread_message_sent"`

    - `id: string`

      Unique identifier for this event.

    - `content: array of BetaManagedAgentsTextBlock or BetaManagedAgentsImageBlock or BetaManagedAgentsDocumentBlock or BetaManagedAgentsRedactedBlock`

      Message content blocks.

      - `BetaManagedAgentsTextBlock object`

        Regular text content.

      - `BetaManagedAgentsImageBlock object`

        Image content specified directly as base64 data or as a reference via a URL.

      - `BetaManagedAgentsDocumentBlock object`

        Document content, either specified directly as base64 data, as text, or as a reference via a URL.

      - `BetaManagedAgentsRedactedBlock object`

        Placeholder for content withheld by Anthropic model policy.

    - `processed_at: string`

      Timestamp when the message was sent.

      format: date-time

    - `to_session_thread_id: string`

      Public `sthr_` ID of the thread the message was sent to.

    - `to_agent_name: optional string or null`

      Name of the callable agent this message was sent to. Absent when sent to the primary agent.

  - `BetaManagedAgentsAgentThreadContextCompactedEvent object`

    Indicates that context compaction (summarization) occurred during the session.

    - `type: "agent.thread_context_compacted"`

    - `id: string`

      Unique identifier for this event.

    - `processed_at: string`

      Timestamp when compaction was processed.

      format: date-time

  - `BetaManagedAgentsBedrockSessionErrorEvent object`

    An error event indicating a problem occurred during session execution.

    - `type: "session.error"`

    - `id: string`

      Unique identifier for this event.

      pattern: ^sevt_(local_)?01[1-9A-HJ-NP-Za-km-z]{22}$

    - `error: BetaManagedAgentsUnknownErrorObject or BetaManagedAgentsModelOverloadedErrorObject or BetaManagedAgentsModelRateLimitedErrorObject or 11 more`

      - `BetaManagedAgentsUnknownErrorObject object`

        An unknown or unexpected error occurred during session execution. A fallback variant; clients that don't recognize a new error code can match on `retry_status` and `message` alone.

        - `type: "unknown_error"`

        - `message: string`

          Human-readable error description.

        - `retry_status: BetaManagedAgentsRetryStatusRetrying or BetaManagedAgentsRetryStatusExhausted or BetaManagedAgentsRetryStatusTerminal`

          What the client should do next.

          - `BetaManagedAgentsRetryStatusRetrying object`

            The server is retrying automatically. Client should wait; the same error type may fire again as retrying, then once as exhausted when the retry budget runs out.

            - `type: "retrying"`

          - `BetaManagedAgentsRetryStatusExhausted object`

            This turn is dead and the session returns to idle. Client may send a new prompt. User messages that the agent has not yet read stay queued for a later turn. If the session has `async_tools` enabled, it can stay `running` with no time limit. The client can send a new prompt before it goes idle, which can end open tool calls. It can also go idle with `requires_action` if a tool call still waits on the client.

            - `type: "exhausted"`

          - `BetaManagedAgentsRetryStatusTerminal object`

            The session encountered a terminal error and will transition to `terminated` state.

            - `type: "terminal"`

      - `BetaManagedAgentsModelOverloadedErrorObject object`

        The model is currently overloaded. Emitted after automatic retries are exhausted.

        - `type: "model_overloaded_error"`

        - `message: string`

          Human-readable error description.

        - `retry_status: BetaManagedAgentsRetryStatusRetrying or BetaManagedAgentsRetryStatusExhausted or BetaManagedAgentsRetryStatusTerminal`

          What the client should do next.

          - `BetaManagedAgentsRetryStatusRetrying object`

            The server is retrying automatically. Client should wait; the same error type may fire again as retrying, then once as exhausted when the retry budget runs out.

          - `BetaManagedAgentsRetryStatusExhausted object`

            This turn is dead and the session returns to idle. Client may send a new prompt. User messages that the agent has not yet read stay queued for a later turn. If the session has `async_tools` enabled, it can stay `running` with no time limit. The client can send a new prompt before it goes idle, which can end open tool calls. It can also go idle with `requires_action` if a tool call still waits on the client.

          - `BetaManagedAgentsRetryStatusTerminal object`

            The session encountered a terminal error and will transition to `terminated` state.

      - `BetaManagedAgentsModelRateLimitedErrorObject object`

        The model request was rate-limited.

        - `type: "model_rate_limited_error"`

        - `message: string`

          Human-readable error description.

        - `retry_status: BetaManagedAgentsRetryStatusRetrying or BetaManagedAgentsRetryStatusExhausted or BetaManagedAgentsRetryStatusTerminal`

          What the client should do next.

          - `BetaManagedAgentsRetryStatusRetrying object`

            The server is retrying automatically. Client should wait; the same error type may fire again as retrying, then once as exhausted when the retry budget runs out.

          - `BetaManagedAgentsRetryStatusExhausted object`

            This turn is dead and the session returns to idle. Client may send a new prompt. User messages that the agent has not yet read stay queued for a later turn. If the session has `async_tools` enabled, it can stay `running` with no time limit. The client can send a new prompt before it goes idle, which can end open tool calls. It can also go idle with `requires_action` if a tool call still waits on the client.

          - `BetaManagedAgentsRetryStatusTerminal object`

            The session encountered a terminal error and will transition to `terminated` state.

      - `BetaManagedAgentsModelRequestFailedErrorObject object`

        A model request failed for a reason other than overload or rate-limiting.

        - `type: "model_request_failed_error"`

        - `message: string`

          Human-readable error description.

        - `retry_status: BetaManagedAgentsRetryStatusRetrying or BetaManagedAgentsRetryStatusExhausted or BetaManagedAgentsRetryStatusTerminal`

          What the client should do next.

          - `BetaManagedAgentsRetryStatusRetrying object`

            The server is retrying automatically. Client should wait; the same error type may fire again as retrying, then once as exhausted when the retry budget runs out.

          - `BetaManagedAgentsRetryStatusExhausted object`

            This turn is dead and the session returns to idle. Client may send a new prompt. User messages that the agent has not yet read stay queued for a later turn. If the session has `async_tools` enabled, it can stay `running` with no time limit. The client can send a new prompt before it goes idle, which can end open tool calls. It can also go idle with `requires_action` if a tool call still waits on the client.

          - `BetaManagedAgentsRetryStatusTerminal object`

            The session encountered a terminal error and will transition to `terminated` state.

      - `BetaManagedAgentsMCPConnectionFailedErrorObject object`

        Failed to connect to an MCP server.

        - `type: "mcp_connection_failed_error"`

        - `mcp_server_name: string`

          Name of the MCP server that failed to connect.

        - `message: string`

          Human-readable error description.

        - `retry_status: BetaManagedAgentsRetryStatusRetrying or BetaManagedAgentsRetryStatusExhausted or BetaManagedAgentsRetryStatusTerminal`

          What the client should do next.

          - `BetaManagedAgentsRetryStatusRetrying object`

            The server is retrying automatically. Client should wait; the same error type may fire again as retrying, then once as exhausted when the retry budget runs out.

          - `BetaManagedAgentsRetryStatusExhausted object`

            This turn is dead and the session returns to idle. Client may send a new prompt. User messages that the agent has not yet read stay queued for a later turn. If the session has `async_tools` enabled, it can stay `running` with no time limit. The client can send a new prompt before it goes idle, which can end open tool calls. It can also go idle with `requires_action` if a tool call still waits on the client.

          - `BetaManagedAgentsRetryStatusTerminal object`

            The session encountered a terminal error and will transition to `terminated` state.

      - `BetaManagedAgentsMCPAuthenticationFailedErrorObject object`

        Authentication to an MCP server failed.

        - `type: "mcp_authentication_failed_error"`

        - `mcp_server_name: string`

          Name of the MCP server that failed authentication.

        - `message: string`

          Human-readable error description.

        - `retry_status: BetaManagedAgentsRetryStatusRetrying or BetaManagedAgentsRetryStatusExhausted or BetaManagedAgentsRetryStatusTerminal`

          What the client should do next.

          - `BetaManagedAgentsRetryStatusRetrying object`

            The server is retrying automatically. Client should wait; the same error type may fire again as retrying, then once as exhausted when the retry budget runs out.

          - `BetaManagedAgentsRetryStatusExhausted object`

            This turn is dead and the session returns to idle. Client may send a new prompt. User messages that the agent has not yet read stay queued for a later turn. If the session has `async_tools` enabled, it can stay `running` with no time limit. The client can send a new prompt before it goes idle, which can end open tool calls. It can also go idle with `requires_action` if a tool call still waits on the client.

          - `BetaManagedAgentsRetryStatusTerminal object`

            The session encountered a terminal error and will transition to `terminated` state.

      - `BetaManagedAgentsToolUseLimitReachedErrorObject object`

        The turn stopped at one of two limits on tool use, not because a request failed. One limit is on tool-use rounds (one model response that calls tools, plus running those tools, is one round). The other is on model responses in a row that each request a single tool call and are cut off by the model's output or context limit before the call is complete. None of those calls runs. `message` states the limit that applied. The thread goes idle with `stop_reason: retries_exhausted` (a child thread then terminates); the next `user.message` starts a new turn. If the session has `async_tools` enabled, the thread can stay `running` first. It can also go idle with `requires_action`, without terminating, if a tool call still waits on the client.

        - `type: "tool_use_limit_reached_error"`

        - `message: string`

          Human-readable error description.

        - `retry_status: BetaManagedAgentsRetryStatusRetrying or BetaManagedAgentsRetryStatusExhausted or BetaManagedAgentsRetryStatusTerminal`

          What the client should do next.

          - `BetaManagedAgentsRetryStatusRetrying object`

            The server is retrying automatically. Client should wait; the same error type may fire again as retrying, then once as exhausted when the retry budget runs out.

          - `BetaManagedAgentsRetryStatusExhausted object`

            This turn is dead and the session returns to idle. Client may send a new prompt. User messages that the agent has not yet read stay queued for a later turn. If the session has `async_tools` enabled, it can stay `running` with no time limit. The client can send a new prompt before it goes idle, which can end open tool calls. It can also go idle with `requires_action` if a tool call still waits on the client.

          - `BetaManagedAgentsRetryStatusTerminal object`

            The session encountered a terminal error and will transition to `terminated` state.

      - `BetaManagedAgentsCompactionLimitReachedErrorObject object`

        The turn stopped because the context was compacted the maximum number of times in a row without the model producing a message or a tool call, not because a request failed. The thread goes idle with `stop_reason: retries_exhausted` (a child thread then terminates); the next `user.message` starts a new turn. If the session has `async_tools` enabled, the thread can stay `running` first. It can also go idle with `requires_action`, without terminating, if a tool call still waits on the client.

        - `type: "compaction_limit_reached_error"`

        - `message: string`

          Human-readable error description.

        - `retry_status: BetaManagedAgentsRetryStatusRetrying or BetaManagedAgentsRetryStatusExhausted or BetaManagedAgentsRetryStatusTerminal`

          What the client should do next.

          - `BetaManagedAgentsRetryStatusRetrying object`

            The server is retrying automatically. Client should wait; the same error type may fire again as retrying, then once as exhausted when the retry budget runs out.

          - `BetaManagedAgentsRetryStatusExhausted object`

            This turn is dead and the session returns to idle. Client may send a new prompt. User messages that the agent has not yet read stay queued for a later turn. If the session has `async_tools` enabled, it can stay `running` with no time limit. The client can send a new prompt before it goes idle, which can end open tool calls. It can also go idle with `requires_action` if a tool call still waits on the client.

          - `BetaManagedAgentsRetryStatusTerminal object`

            The session encountered a terminal error and will transition to `terminated` state.

      - `BetaManagedAgentsS3AccessDeniedErrorObject object`

        S3 refused the sandbox's execution role, or the bucket does not belong to the account that created the session. No tool runs in the sandbox until it starts successfully.

        - `type: "s3_access_denied_error"`

        - `message: string`

          Human-readable error description.

        - `path: string or null`

          The `mount_path` of the entry that failed. Null when it could not be identified.

        - `retry_status: BetaManagedAgentsRetryStatusRetrying or BetaManagedAgentsRetryStatusExhausted or BetaManagedAgentsRetryStatusTerminal`

          What the client should do next. Always `exhausted`. Fix the cause before trying again. This error can end a running turn with the stop reason `retries_exhausted`. To retry, send a new message, which tries the mounts and copies again. Messages the session already accepted are kept, so do not send them again. If the session is already idle, it keeps its stop reason, and no `session.status_idle` event follows.

          - `BetaManagedAgentsRetryStatusRetrying object`

            The server is retrying automatically. Client should wait; the same error type may fire again as retrying, then once as exhausted when the retry budget runs out.

          - `BetaManagedAgentsRetryStatusExhausted object`

            This turn is dead and the session returns to idle. Client may send a new prompt. User messages that the agent has not yet read stay queued for a later turn. If the session has `async_tools` enabled, it can stay `running` with no time limit. The client can send a new prompt before it goes idle, which can end open tool calls. It can also go idle with `requires_action` if a tool call still waits on the client.

          - `BetaManagedAgentsRetryStatusTerminal object`

            The session encountered a terminal error and will transition to `terminated` state.

      - `BetaManagedAgentsS3NotFoundErrorObject object`

        The bucket of a mount, or the object of a copy, does not exist. No tool runs in the sandbox until it starts successfully.

        - `type: "s3_not_found_error"`

        - `message: string`

          Human-readable error description.

        - `path: string or null`

          The `mount_path` of the entry that failed. Null when it could not be identified.

        - `retry_status: BetaManagedAgentsRetryStatusRetrying or BetaManagedAgentsRetryStatusExhausted or BetaManagedAgentsRetryStatusTerminal`

          What the client should do next. Always `exhausted`. Fix the cause before trying again. This error can end a running turn with the stop reason `retries_exhausted`. To retry, send a new message, which tries the mounts and copies again. Messages the session already accepted are kept, so do not send them again. If the session is already idle, it keeps its stop reason, and no `session.status_idle` event follows.

          - `BetaManagedAgentsRetryStatusRetrying object`

            The server is retrying automatically. Client should wait; the same error type may fire again as retrying, then once as exhausted when the retry budget runs out.

          - `BetaManagedAgentsRetryStatusExhausted object`

            This turn is dead and the session returns to idle. Client may send a new prompt. User messages that the agent has not yet read stay queued for a later turn. If the session has `async_tools` enabled, it can stay `running` with no time limit. The client can send a new prompt before it goes idle, which can end open tool calls. It can also go idle with `requires_action` if a tool call still waits on the client.

          - `BetaManagedAgentsRetryStatusTerminal object`

            The session encountered a terminal error and will transition to `terminated` state.

      - `BetaManagedAgentsS3MountErrorObject object`

        A mount failed, and no more specific error type describes the cause. It can also be sent, with a null `path`, when the sandbox is not ready in time. No tool runs in the sandbox until it starts successfully.

        - `type: "s3_mount_error"`

        - `message: string`

          Human-readable error description.

        - `path: string or null`

          The `mount_path` of the entry that failed. Null when it could not be identified.

        - `retry_status: BetaManagedAgentsRetryStatusRetrying or BetaManagedAgentsRetryStatusExhausted or BetaManagedAgentsRetryStatusTerminal`

          What the client should do next. Always `exhausted`. Fix the cause, if there is one, before trying again. This error can end a running turn with the stop reason `retries_exhausted`. To retry, send a new message, which tries the mounts and copies again. Messages the session already accepted are kept, so do not send them again. If the session is already idle, it keeps its stop reason, and no `session.status_idle` event follows. If the sandbox stopped while a tool call was running and the retry fails too, create a new session.

          - `BetaManagedAgentsRetryStatusRetrying object`

            The server is retrying automatically. Client should wait; the same error type may fire again as retrying, then once as exhausted when the retry budget runs out.

          - `BetaManagedAgentsRetryStatusExhausted object`

            This turn is dead and the session returns to idle. Client may send a new prompt. User messages that the agent has not yet read stay queued for a later turn. If the session has `async_tools` enabled, it can stay `running` with no time limit. The client can send a new prompt before it goes idle, which can end open tool calls. It can also go idle with `requires_action` if a tool call still waits on the client.

          - `BetaManagedAgentsRetryStatusTerminal object`

            The session encountered a terminal error and will transition to `terminated` state.

      - `BetaManagedAgentsS3CopyErrorObject object`

        A copy failed, and no more specific error type describes the cause. An object over the `s3_object` size limits is one such cause. No tool runs in the sandbox until it starts successfully.

        - `type: "s3_copy_error"`

        - `message: string`

          Human-readable error description.

        - `path: string or null`

          The `mount_path` of the entry that failed. Null when it could not be identified.

        - `retry_status: BetaManagedAgentsRetryStatusRetrying or BetaManagedAgentsRetryStatusExhausted or BetaManagedAgentsRetryStatusTerminal`

          What the client should do next. Always `exhausted`. Fix the cause before trying again. This error can end a running turn with the stop reason `retries_exhausted`. To retry, send a new message, which tries the mounts and copies again. Messages the session already accepted are kept, so do not send them again. If the session is already idle, it keeps its stop reason, and no `session.status_idle` event follows.

          - `BetaManagedAgentsRetryStatusRetrying object`

            The server is retrying automatically. Client should wait; the same error type may fire again as retrying, then once as exhausted when the retry budget runs out.

          - `BetaManagedAgentsRetryStatusExhausted object`

            This turn is dead and the session returns to idle. Client may send a new prompt. User messages that the agent has not yet read stay queued for a later turn. If the session has `async_tools` enabled, it can stay `running` with no time limit. The client can send a new prompt before it goes idle, which can end open tool calls. It can also go idle with `requires_action` if a tool call still waits on the client.

          - `BetaManagedAgentsRetryStatusTerminal object`

            The session encountered a terminal error and will transition to `terminated` state.

      - `BetaManagedAgentsMountPathConflictErrorObject object`

        The `mount_path` of an `s3_mount` or `s3_object` is at, above, or under a mount the sandbox already holds. An `s3_object` under storage kept for this session alone, such as AgentCore session storage, is not a conflict. A retry cannot clear the conflict: create a new session with another path, or change the sandbox.

        - `type: "mount_path_conflict_error"`

        - `message: string`

          Human-readable error description.

        - `path: string or null`

          The `mount_path` of the entry that failed. Null when it could not be identified.

        - `retry_status: BetaManagedAgentsRetryStatusRetrying or BetaManagedAgentsRetryStatusExhausted or BetaManagedAgentsRetryStatusTerminal`

          What the client should do next. Always `exhausted`. Create a new session with another path, or change the sandbox. This error can end a running turn with the stop reason `retries_exhausted`. If the session is already idle, it keeps its stop reason, and no `session.status_idle` event follows.

          - `BetaManagedAgentsRetryStatusRetrying object`

            The server is retrying automatically. Client should wait; the same error type may fire again as retrying, then once as exhausted when the retry budget runs out.

          - `BetaManagedAgentsRetryStatusExhausted object`

            This turn is dead and the session returns to idle. Client may send a new prompt. User messages that the agent has not yet read stay queued for a later turn. If the session has `async_tools` enabled, it can stay `running` with no time limit. The client can send a new prompt before it goes idle, which can end open tool calls. It can also go idle with `requires_action` if a tool call still waits on the client.

          - `BetaManagedAgentsRetryStatusTerminal object`

            The session encountered a terminal error and will transition to `terminated` state.

      - `BetaManagedAgentsWorkingDirectoryErrorObject object`

        `working_directory` does not exist, and the user the session's tools run as may not create it. A retry cannot clear it: create a new session with another path, or change the sandbox.

        - `type: "working_directory_error"`

        - `message: string`

          Human-readable error description.

        - `path: string or null`

          The session's `working_directory`. Null when it could not be identified.

        - `retry_status: BetaManagedAgentsRetryStatusRetrying or BetaManagedAgentsRetryStatusExhausted or BetaManagedAgentsRetryStatusTerminal`

          What the client should do next. Always `exhausted`. Create a new session with another path, or change the sandbox. This error can end a running turn with the stop reason `retries_exhausted`. If the session is already idle, it keeps its stop reason, and no `session.status_idle` event follows.

          - `BetaManagedAgentsRetryStatusRetrying object`

            The server is retrying automatically. Client should wait; the same error type may fire again as retrying, then once as exhausted when the retry budget runs out.

          - `BetaManagedAgentsRetryStatusExhausted object`

            This turn is dead and the session returns to idle. Client may send a new prompt. User messages that the agent has not yet read stay queued for a later turn. If the session has `async_tools` enabled, it can stay `running` with no time limit. The client can send a new prompt before it goes idle, which can end open tool calls. It can also go idle with `requires_action` if a tool call still waits on the client.

          - `BetaManagedAgentsRetryStatusTerminal object`

            The session encountered a terminal error and will transition to `terminated` state.

    - `processed_at: string`

      Timestamp when the error occurred.

      format: date-time

  - `BetaManagedAgentsSessionStatusRescheduledEvent object`

    Indicates the session is recovering from an error state and is rescheduled for execution.

    - `type: "session.status_rescheduled"`

    - `id: string`

      Unique identifier for this event.

    - `processed_at: string`

      Timestamp of status change.

      format: date-time

  - `BetaManagedAgentsSessionStatusRunningEvent object`

    Indicates the session is actively running and the agent is working.

    - `type: "session.status_running"`

    - `id: string`

      Unique identifier for this event.

    - `processed_at: string`

      Timestamp of status change.

      format: date-time

  - `BetaManagedAgentsSessionStatusIdleEvent object`

    Indicates the agent has paused and is awaiting user input.

    - `type: "session.status_idle"`

    - `id: string`

      Unique identifier for this event.

    - `processed_at: string`

      Timestamp of status change.

      format: date-time

    - `stop_details: BetaManagedAgentsSessionRefusalStopDetails or null`

      Structured information about why the session stopped. `null` when there is nothing more to report.

      - `type: "refusal"`

      - `category: "cyber" or "bio" or "frontier_llm" or 3 more or null`

        The policy category that triggered the refusal, or `null` when there is no named category. New values can be added over time.

        - `"cyber"`

        - `"bio"`

        - `"frontier_llm"`

        - `"reasoning_extraction"`

        - `"general_harms"`

        - `"cryptanalysis"`

      - `explanation: string or null`

        Human-readable explanation of the refusal, or `null` when none is available. The wording can change, so do not parse it.

    - `stop_reason: BetaManagedAgentsSessionEndTurn or BetaManagedAgentsSessionRequiresAction or BetaManagedAgentsSessionRetriesExhausted or 2 more`

      - `BetaManagedAgentsSessionEndTurn object`

        The agent completed its turn naturally and is ready for the next user message.

        - `type: "end_turn"`

      - `BetaManagedAgentsSessionRequiresAction object`

        The agent is idle waiting on one or more blocking user-input events (tool confirmation, custom tool result, etc.). Resolving all of them transitions the session back to running. If the session has `async_tools` enabled, it can also go back to running after some of them are resolved, after an accepted `user.message`, or with no input from the client.

        - `type: "requires_action"`

        - `event_ids: array of string`

          The ids of events the agent is blocked on. Resolving fewer than all re-emits `session.status_idle` with the remainder. If the session has `async_tools` enabled, it can go to `running` first, and the next idle event can list other ids. Several idle events can list the same id, so execute each call only once.

      - `BetaManagedAgentsSessionRetriesExhausted object`

        The turn ended because repeated errors exhausted the retry budget or an error escalated to `retry_status: 'exhausted'`.

        - `type: "retries_exhausted"`

      - `BetaManagedAgentsSessionBudgetReached object`

        The agent stopped because the session's tracked list cost reached its budget, or because its usage includes a model with no list price (which the budget cannot measure). Raise the budget to continue — or, if raising is rejected because a model has no list price, remove the budget.

        - `type: "budget_reached"`

      - `BetaManagedAgentsSessionRefusal object`

        The turn ended because the model's response was refused, for example by a safety classifier.

        - `type: "refusal"`

  - `BetaManagedAgentsSessionStatusTerminatedEvent object`

    Indicates the session has terminated, either due to an error or completion.

    - `type: "session.status_terminated"`

    - `id: string`

      Unique identifier for this event.

    - `processed_at: string`

      Timestamp of status change.

      format: date-time

  - `BetaManagedAgentsSessionThreadCreatedEvent object`

    Emitted when a child thread is created. Written to the parent thread's output stream so clients observing the session see child creation.

    - `type: "session.thread_created"`

    - `id: string`

      Unique identifier for this event.

    - `agent_name: string`

      Name of the callable agent the thread runs.

    - `processed_at: string`

      Timestamp when the thread was created.

      format: date-time

    - `session_thread_id: string`

      Public `sthr_` ID of the newly created thread.

    - `workflow_run_id: string or null`

      Identifier of the workflow run that created the thread, or `null` for any other thread.

  - `BetaManagedAgentsSessionThreadStatusRunningEvent object`

    A session thread has begun executing. Emitted on the thread's own stream and cross-posted to the primary stream for child threads.

    - `type: "session.thread_status_running"`

    - `id: string`

      Unique identifier for this event.

    - `agent_name: string`

      Name of the agent the thread runs.

    - `processed_at: string`

      Timestamp of the status transition.

      format: date-time

    - `session_thread_id: string`

      Public sthr_ ID of the thread that started running.

  - `BetaManagedAgentsSessionThreadStatusIdleEvent object`

    A session thread has yielded and is awaiting input. Emitted on the thread's own stream and cross-posted to the primary stream for child threads.

    - `type: "session.thread_status_idle"`

    - `id: string`

      Unique identifier for this event.

    - `agent_name: string`

      Name of the agent the thread runs.

    - `processed_at: string`

      Timestamp of the status transition.

      format: date-time

    - `session_thread_id: string`

      Public sthr_ ID of the thread that went idle.

    - `stop_details: BetaManagedAgentsSessionRefusalStopDetails or null`

      Structured information about why the thread stopped. `null` when there is nothing more to report.

    - `stop_reason: BetaManagedAgentsSessionEndTurn or BetaManagedAgentsSessionRequiresAction or BetaManagedAgentsSessionRetriesExhausted or 2 more`

      - `BetaManagedAgentsSessionEndTurn object`

        The agent completed its turn naturally and is ready for the next user message.

      - `BetaManagedAgentsSessionRequiresAction object`

        The agent is idle waiting on one or more blocking user-input events (tool confirmation, custom tool result, etc.). Resolving all of them transitions the session back to running. If the session has `async_tools` enabled, it can also go back to running after some of them are resolved, after an accepted `user.message`, or with no input from the client.

      - `BetaManagedAgentsSessionRetriesExhausted object`

        The turn ended because repeated errors exhausted the retry budget or an error escalated to `retry_status: 'exhausted'`.

      - `BetaManagedAgentsSessionBudgetReached object`

        The agent stopped because the session's tracked list cost reached its budget, or because its usage includes a model with no list price (which the budget cannot measure). Raise the budget to continue — or, if raising is rejected because a model has no list price, remove the budget.

      - `BetaManagedAgentsSessionRefusal object`

        The turn ended because the model's response was refused, for example by a safety classifier.

  - `BetaManagedAgentsSessionThreadStatusTerminatedEvent object`

    A session thread has terminated and will accept no further input. Emitted on the thread's own stream and cross-posted to the primary stream for child threads.

    - `type: "session.thread_status_terminated"`

    - `id: string`

      Unique identifier for this event.

    - `agent_name: string`

      Name of the agent the thread runs.

    - `processed_at: string`

      Timestamp of the status transition.

      format: date-time

    - `session_thread_id: string`

      Public sthr_ ID of the thread that terminated.

  - `BetaManagedAgentsSessionThreadStatusRescheduledEvent object`

    A session thread hit a transient error and is retrying automatically. Emitted on the thread's own stream and cross-posted to the primary stream for child threads.

    - `type: "session.thread_status_rescheduled"`

    - `id: string`

      Unique identifier for this event.

    - `agent_name: string`

      Name of the agent the thread runs.

    - `processed_at: string`

      Timestamp of the status transition.

      format: date-time

    - `session_thread_id: string`

      Public sthr_ ID of the thread that is retrying.

  - `BetaManagedAgentsBedrockSessionUpdatedEvent object`

    Emitted when a session update changed at least one field. The new configuration applies from the next turn.

    - `type: "session.updated"`

    - `id: string`

      Unique identifier for this event.

      pattern: ^sevt_(local_)?01[1-9A-HJ-NP-Za-km-z]{22}$

    - `processed_at: string`

      Timestamp when the update was applied.

      format: date-time

    - `sent_by: BetaManagedAgentsCallerIdentity or null`

      The caller that made the update. Null when none was recorded.

    - `agent: optional BetaManagedAgentsBedrockSessionAgent`

      The session's effective agent configuration after the update. Present only when the update changed `agent` (tools or mcp_servers); when present it is the full materialised snapshot, not a diff.

      - `type: "agent"`

      - `id: string`

        Unique identifier of the agent.

      - `description: string or null`

        Description of what the agent does. Null if unset.

      - `mcp_servers: array of BetaManagedAgentsGatewayMCPServer`

        MCP servers the agent connects to.

        - `BetaManagedAgentsAWSAgentCoreGatewayMCPServer object`

          MCP server connection through an Amazon Bedrock AgentCore gateway as returned in API responses.

          - `type: "aws_agentcore_gateway"`

          - `gateway_arn: string`

            ARN of the gateway.

          - `name: string`

            Unique name of this server, referenced by mcp_toolset configurations.

      - `model: BetaManagedAgentsModelConfig`

        Model the agent uses.

        - `id: BetaManagedAgentsModel`

          The model that will power your agent.

          See [models](https://docs.anthropic.com/en/docs/models-overview) for additional details and options.

          - `"claude-opus-5-6"`

            Powerful intelligence for coding, knowledge work, and long-running agents

          - `"claude-sonnet-5-6"`

            Efficient model for coding and agents

          - `"claude-fable-5-2"`

            Built for the most ambitious work in coding, enterprise workflows, and the sciences

          - `"claude-haiku-5-5"`

            Fastest model for high-volume, real-time tasks

          - `"claude-sonnet-5-5"`

            Efficient model for coding and agents

          - `"claude-opus-5-5"`

            Powerful intelligence for coding, knowledge work, and long-running agents

          - `"claude-fable-5-1"`

            Frontier intelligence for ambitious tasks across coding, scientific discovery, and enterprise workflows

          - `"claude-sonnet-5"`

            Efficient model for coding and agents

          - `"claude-fable-5"`

            Next generation of intelligence for the hardest knowledge work and coding problems

          - `"claude-opus-5"`

            Powerful intelligence for long-running agents and coding

          - `"claude-opus-4-8"`

            Powerful intelligence for long-running agents and coding

          - `"claude-opus-4-7"`

            Powerful intelligence for long-running agents and coding

          - `"claude-opus-4-6"`

            Powerful intelligence for long-running agents and coding

          - `"claude-sonnet-4-6"`

            Best combination of speed and intelligence

          - `"claude-haiku-4-5"`

          - `"claude-haiku-4-5-20251001"`

          - `"claude-opus-4-5"`

            **Deprecated**: Will reach end-of-life on January 22, 2027. Please migrate to claude-opus-5-5. Visit https://docs.anthropic.com/en/docs/resources/model-deprecations for more information.

            Powerful intelligence for long-running agents and coding

          - `"claude-opus-4-5-20251101"`

            **Deprecated**: Will reach end-of-life on January 22, 2027. Please migrate to claude-opus-5-5. Visit https://docs.anthropic.com/en/docs/resources/model-deprecations for more information.

            Powerful intelligence for long-running agents and coding

          - `string`

        - `effort: optional BetaManagedAgentsEffortLow or BetaManagedAgentsEffortMedium or BetaManagedAgentsEffortHigh or 2 more`

          How hard Claude works on each inference call. One of `low`, `medium`, `high`, `xhigh`, `max`. Always present; resolved to the per-model default at save time when not supplied.

          - `BetaManagedAgentsEffortLow object`

            Low effort. Favors latency over reasoning depth.

            - `type: "low"`

          - `BetaManagedAgentsEffortMedium object`

            Medium effort. Balances latency and reasoning depth.

            - `type: "medium"`

          - `BetaManagedAgentsEffortHigh object`

            High effort. Favors reasoning depth.

            - `type: "high"`

          - `BetaManagedAgentsEffortXHigh object`

            Extra-high effort. Not all models accept this level.

            - `type: "xhigh"`

          - `BetaManagedAgentsEffortMax object`

            Maximum effort. Favors reasoning depth over latency.

            - `type: "max"`

        - `inference_geo: optional string`

          Geographic region for model inference. When unset, requests fall through to the workspace's default_inference_geo.

        - `speed: optional "standard" or "fast"`

          Inference speed mode. `fast` provides significantly faster output token generation at premium pricing. Defaults to `standard`. Not all models support `fast`; invalid combinations are rejected at create time.

          - `"standard"`

          - `"fast"`

      - `multiagent: BetaManagedAgentsBedrockSessionMultiagent or null`

        Resolved multiagent orchestration configuration. Null when the agent is single-threaded.

        - `BetaManagedAgentsBedrockSessionMultiagentCoordinator object`

          Resolved coordinator topology with full agent definitions for each roster member.

          - `type: "coordinator"`

          - `agents: array of BetaManagedAgentsBedrockSessionRosterEntry`

            Full `agent` definitions the coordinator may spawn as session threads.

            - `BetaManagedAgentsBedrockSessionThreadAgent object`

              Resolved `agent` definition for a single `session_thread` on Amazon Bedrock. Snapshot of the agent at thread creation time. The multiagent roster is not repeated here; read it from the session's `agent`.

              - `type: "agent"`

              - `id: string`

                Unique identifier of the agent.

              - `description: string or null`

                Description of what the agent does. Null if unset.

              - `mcp_servers: array of BetaManagedAgentsGatewayMCPServer`

                MCP servers the agent connects to.

                - `BetaManagedAgentsAWSAgentCoreGatewayMCPServer object`

                  MCP server connection through an Amazon Bedrock AgentCore gateway as returned in API responses.

              - `model: BetaManagedAgentsModelConfig`

                Model the agent uses.

              - `name: string`

                Human-readable name of the agent.

              - `skills: array of BetaManagedAgentsSandboxSkill`

                Folders of skills available to the agent, with `{session_id}` filled in.

                - `BetaManagedAgentsSandboxPathSkill object`

                  A folder in the session's sandbox that contains skills, as returned in API responses.

                  - `type: "sandbox_path"`

                  - `path: string`

                    Absolute path of the folder.

                - `BetaManagedAgentsS3MountSkill object`

                  An S3 folder that contains skills, as returned in API responses.

                  - `type: "s3_mount"`

                  - `mount_path: string`

                    Where the folder is mounted in the sandbox.

                  - `region: string`

                    AWS Region of the bucket.

                  - `s3_uri: string`

                    The S3 folder, with exactly one trailing `/`. `{session_id}` is returned as written.

              - `system: string or null`

                System prompt. Null if unset.

              - `tools: array of BetaManagedAgentsBedrockAgentTool`

                Tool configurations available to the agent.

                - `BetaManagedAgentsAgentToolset20260401 object`

                  - `type: "agent_toolset_20260401"`

                  - `configs: array of BetaManagedAgentsAgentToolConfig`

                    - `BetaManagedAgentsBashToolConfig object`

                      Configuration for the bash tool.

                      - `type: "bash"`

                      - `enabled: boolean`

                      - `name: "bash"`

                      - `permission_policy: BetaManagedAgentsAlwaysAllowPolicy or BetaManagedAgentsAlwaysAskPolicy or BetaManagedAgentsAutoPolicy`

                        Permission policy for tool execution.

                        - `BetaManagedAgentsAlwaysAllowPolicy object`

                          Tool calls are automatically approved without user confirmation.

                          - `type: "always_allow"`

                        - `BetaManagedAgentsAlwaysAskPolicy object`

                          Tool calls require user confirmation before execution.

                          - `type: "always_ask"`

                        - `BetaManagedAgentsAutoPolicy object`

                          The server decides each tool call individually: it judges, from the tool, its input, and the session content so far, whether the call is safe to execute or high-risk, and evaluates it to allow when judged safe and to deny when judged high-risk. A call the server cannot reach a judgement on evaluates to ask, or for some causes to deny, for example when the organization is out of credits or has reached a spend limit.

                          - `type: "auto"`

                    - `BetaManagedAgentsEditToolConfig object`

                      Configuration for the edit tool.

                      - `type: "edit"`

                      - `enabled: boolean`

                      - `name: "edit"`

                      - `permission_policy: BetaManagedAgentsAlwaysAllowPolicy or BetaManagedAgentsAlwaysAskPolicy or BetaManagedAgentsAutoPolicy`

                        Permission policy for tool execution.

                        - `BetaManagedAgentsAlwaysAllowPolicy object`

                          Tool calls are automatically approved without user confirmation.

                        - `BetaManagedAgentsAlwaysAskPolicy object`

                          Tool calls require user confirmation before execution.

                        - `BetaManagedAgentsAutoPolicy object`

                          The server decides each tool call individually: it judges, from the tool, its input, and the session content so far, whether the call is safe to execute or high-risk, and evaluates it to allow when judged safe and to deny when judged high-risk. A call the server cannot reach a judgement on evaluates to ask, or for some causes to deny, for example when the organization is out of credits or has reached a spend limit.

                    - `BetaManagedAgentsReadToolConfig object`

                      Configuration for the read tool.

                      - `type: "read"`

                      - `enabled: boolean`

                      - `name: "read"`

                      - `permission_policy: BetaManagedAgentsAlwaysAllowPolicy or BetaManagedAgentsAlwaysAskPolicy or BetaManagedAgentsAutoPolicy`

                        Permission policy for tool execution.

                        - `BetaManagedAgentsAlwaysAllowPolicy object`

                          Tool calls are automatically approved without user confirmation.

                        - `BetaManagedAgentsAlwaysAskPolicy object`

                          Tool calls require user confirmation before execution.

                        - `BetaManagedAgentsAutoPolicy object`

                          The server decides each tool call individually: it judges, from the tool, its input, and the session content so far, whether the call is safe to execute or high-risk, and evaluates it to allow when judged safe and to deny when judged high-risk. A call the server cannot reach a judgement on evaluates to ask, or for some causes to deny, for example when the organization is out of credits or has reached a spend limit.

                    - `BetaManagedAgentsWriteToolConfig object`

                      Configuration for the write tool.

                      - `type: "write"`

                      - `enabled: boolean`

                      - `name: "write"`

                      - `permission_policy: BetaManagedAgentsAlwaysAllowPolicy or BetaManagedAgentsAlwaysAskPolicy or BetaManagedAgentsAutoPolicy`

                        Permission policy for tool execution.

                        - `BetaManagedAgentsAlwaysAllowPolicy object`

                          Tool calls are automatically approved without user confirmation.

                        - `BetaManagedAgentsAlwaysAskPolicy object`

                          Tool calls require user confirmation before execution.

                        - `BetaManagedAgentsAutoPolicy object`

                          The server decides each tool call individually: it judges, from the tool, its input, and the session content so far, whether the call is safe to execute or high-risk, and evaluates it to allow when judged safe and to deny when judged high-risk. A call the server cannot reach a judgement on evaluates to ask, or for some causes to deny, for example when the organization is out of credits or has reached a spend limit.

                    - `BetaManagedAgentsGlobToolConfig object`

                      Configuration for the glob tool.

                      - `type: "glob"`

                      - `enabled: boolean`

                      - `name: "glob"`

                      - `permission_policy: BetaManagedAgentsAlwaysAllowPolicy or BetaManagedAgentsAlwaysAskPolicy or BetaManagedAgentsAutoPolicy`

                        Permission policy for tool execution.

                        - `BetaManagedAgentsAlwaysAllowPolicy object`

                          Tool calls are automatically approved without user confirmation.

                        - `BetaManagedAgentsAlwaysAskPolicy object`

                          Tool calls require user confirmation before execution.

                        - `BetaManagedAgentsAutoPolicy object`

                          The server decides each tool call individually: it judges, from the tool, its input, and the session content so far, whether the call is safe to execute or high-risk, and evaluates it to allow when judged safe and to deny when judged high-risk. A call the server cannot reach a judgement on evaluates to ask, or for some causes to deny, for example when the organization is out of credits or has reached a spend limit.

                    - `BetaManagedAgentsGrepToolConfig object`

                      Configuration for the grep tool.

                      - `type: "grep"`

                      - `enabled: boolean`

                      - `name: "grep"`

                      - `permission_policy: BetaManagedAgentsAlwaysAllowPolicy or BetaManagedAgentsAlwaysAskPolicy or BetaManagedAgentsAutoPolicy`

                        Permission policy for tool execution.

                        - `BetaManagedAgentsAlwaysAllowPolicy object`

                          Tool calls are automatically approved without user confirmation.

                        - `BetaManagedAgentsAlwaysAskPolicy object`

                          Tool calls require user confirmation before execution.

                        - `BetaManagedAgentsAutoPolicy object`

                          The server decides each tool call individually: it judges, from the tool, its input, and the session content so far, whether the call is safe to execute or high-risk, and evaluates it to allow when judged safe and to deny when judged high-risk. A call the server cannot reach a judgement on evaluates to ask, or for some causes to deny, for example when the organization is out of credits or has reached a spend limit.

                    - `BetaManagedAgentsWebFetchToolConfig object`

                      Configuration for the web_fetch tool.

                      - `type: "web_fetch"`

                      - `enabled: boolean`

                      - `name: "web_fetch"`

                      - `permission_policy: BetaManagedAgentsAlwaysAllowPolicy or BetaManagedAgentsAlwaysAskPolicy or BetaManagedAgentsAutoPolicy`

                        Permission policy for tool execution.

                        - `BetaManagedAgentsAlwaysAllowPolicy object`

                          Tool calls are automatically approved without user confirmation.

                        - `BetaManagedAgentsAlwaysAskPolicy object`

                          Tool calls require user confirmation before execution.

                        - `BetaManagedAgentsAutoPolicy object`

                          The server decides each tool call individually: it judges, from the tool, its input, and the session content so far, whether the call is safe to execute or high-risk, and evaluates it to allow when judged safe and to deny when judged high-risk. A call the server cannot reach a judgement on evaluates to ask, or for some causes to deny, for example when the organization is out of credits or has reached a spend limit.

                      - `url_sources: BetaManagedAgentsWebFetchURLSources or null`

                        Which sources contribute URLs the tool may fetch, always in the object form. Null when not set, which allows every source.

                        - `client_tool_results: BetaManagedAgentsWebFetchURLSourceToolFilter or null`

                          Which custom tools' results contribute URLs that may be fetched. Null when not set, which allows every custom tool's results.

                          - `BetaManagedAgentsWebFetchURLSourceAll object`

                            Every URL from this source may be fetched. This is the default.

                            - `type: "all"`

                          - `BetaManagedAgentsWebFetchURLSourceNone object`

                            This source contributes no URLs that may be fetched.

                            - `type: "none"`

                          - `BetaManagedAgentsWebFetchURLSourceOnly object`

                            Only the named tools' results contribute URLs that may be fetched.

                            - `type: "only"`

                            - `tools: array of BetaManagedAgentsWebFetchURLSourceToolReference`

                              The tools whose results contribute. Between 1 and 128 entries, each with a different name. An empty list is rejected; use "none" to allow no tool's results.

                              - `type: "tool_reference"`

                                Must be "tool_reference".

                              - `name: string`

                                Name of the tool. Compared exactly, so upper and lower case letters are different.

                                minLength: 1, maxLength: 128

                          - `BetaManagedAgentsWebFetchURLSourceExcept object`

                            Every tool's results contribute URLs that may be fetched, except the named tools' results.

                            - `type: "except"`

                            - `tools: array of BetaManagedAgentsWebFetchURLSourceToolReference`

                              The tools whose results do not contribute. Between 1 and 128 entries, each with a different name. An empty list is rejected; use "all" to leave out no tool's results.

                              - `type: "tool_reference"`

                                Must be "tool_reference".

                              - `name: string`

                                Name of the tool. Compared exactly, so upper and lower case letters are different.

                                minLength: 1, maxLength: 128

                        - `server_tool_results: BetaManagedAgentsWebFetchURLSourceToolFilter or null`

                          Which of the web_search and web_fetch tools' results contribute URLs that may be fetched. Null when not set, which allows both.

                        - `user_input: BetaManagedAgentsWebFetchURLSourceUserInput or null`

                          Whether URLs in the text of user messages may be fetched. Null when not set, which allows them.

                          - `BetaManagedAgentsWebFetchURLSourceAll object`

                            Every URL from this source may be fetched. This is the default.

                          - `BetaManagedAgentsWebFetchURLSourceNone object`

                            This source contributes no URLs that may be fetched.

                      - `allowed_domains: optional array of string`

                      - `blocked_domains: optional array of string`

                      - `max_content_tokens: optional number or null`

                        format: int32

                    - `BetaManagedAgentsWebSearchToolConfig object`

                      Configuration for the web_search tool.

                      - `type: "web_search"`

                      - `enabled: boolean`

                      - `name: "web_search"`

                      - `permission_policy: BetaManagedAgentsAlwaysAllowPolicy or BetaManagedAgentsAlwaysAskPolicy or BetaManagedAgentsAutoPolicy`

                        Permission policy for tool execution.

                        - `BetaManagedAgentsAlwaysAllowPolicy object`

                          Tool calls are automatically approved without user confirmation.

                        - `BetaManagedAgentsAlwaysAskPolicy object`

                          Tool calls require user confirmation before execution.

                        - `BetaManagedAgentsAutoPolicy object`

                          The server decides each tool call individually: it judges, from the tool, its input, and the session content so far, whether the call is safe to execute or high-risk, and evaluates it to allow when judged safe and to deny when judged high-risk. A call the server cannot reach a judgement on evaluates to ask, or for some causes to deny, for example when the organization is out of credits or has reached a spend limit.

                      - `allowed_domains: optional array of string`

                      - `blocked_domains: optional array of string`

                      - `user_location: optional BetaManagedAgentsUserLocation or null`

                        Approximate user location for search result localization.

                        - `type: "approximate"`

                          Location precision. Only "approximate" is supported.

                        - `city: optional string or null`

                          City name.

                          minLength: 1, maxLength: 255

                        - `country: optional string or null`

                          Two-letter ISO 3166-1 country code, uppercase.

                          pattern: ^[A-Z]{2}$

                        - `region: optional string or null`

                          Region or state name.

                          minLength: 1, maxLength: 255

                        - `timezone: optional string or null`

                          IANA timezone identifier, e.g. "America/Los_Angeles".

                          minLength: 1, maxLength: 255

                  - `default_config: BetaManagedAgentsAgentToolsetDefaultConfig`

                    Resolved default configuration for agent tools.

                    - `enabled: boolean`

                    - `permission_policy: BetaManagedAgentsAlwaysAllowPolicy or BetaManagedAgentsAlwaysAskPolicy or BetaManagedAgentsAutoPolicy`

                      Permission policy for tool execution.

                      - `BetaManagedAgentsAlwaysAllowPolicy object`

                        Tool calls are automatically approved without user confirmation.

                      - `BetaManagedAgentsAlwaysAskPolicy object`

                        Tool calls require user confirmation before execution.

                      - `BetaManagedAgentsAutoPolicy object`

                        The server decides each tool call individually: it judges, from the tool, its input, and the session content so far, whether the call is safe to execute or high-risk, and evaluates it to allow when judged safe and to deny when judged high-risk. A call the server cannot reach a judgement on evaluates to ask, or for some causes to deny, for example when the organization is out of credits or has reached a spend limit.

                - `BetaManagedAgentsMCPToolset object`

                  - `type: "mcp_toolset"`

                  - `configs: array of BetaManagedAgentsMCPToolConfig`

                    - `enabled: boolean`

                    - `name: string`

                    - `permission_policy: BetaManagedAgentsAlwaysAllowPolicy or BetaManagedAgentsAlwaysAskPolicy or BetaManagedAgentsAutoPolicy`

                      Permission policy for tool execution.

                      - `BetaManagedAgentsAlwaysAllowPolicy object`

                        Tool calls are automatically approved without user confirmation.

                      - `BetaManagedAgentsAlwaysAskPolicy object`

                        Tool calls require user confirmation before execution.

                      - `BetaManagedAgentsAutoPolicy object`

                        The server decides each tool call individually: it judges, from the tool, its input, and the session content so far, whether the call is safe to execute or high-risk, and evaluates it to allow when judged safe and to deny when judged high-risk. A call the server cannot reach a judgement on evaluates to ask, or for some causes to deny, for example when the organization is out of credits or has reached a spend limit.

                  - `default_config: BetaManagedAgentsMCPToolsetDefaultConfig`

                    Resolved default configuration for all tools from an MCP server.

                    - `enabled: boolean`

                    - `permission_policy: BetaManagedAgentsAlwaysAllowPolicy or BetaManagedAgentsAlwaysAskPolicy or BetaManagedAgentsAutoPolicy`

                      Permission policy for tool execution.

                      - `BetaManagedAgentsAlwaysAllowPolicy object`

                        Tool calls are automatically approved without user confirmation.

                      - `BetaManagedAgentsAlwaysAskPolicy object`

                        Tool calls require user confirmation before execution.

                      - `BetaManagedAgentsAutoPolicy object`

                        The server decides each tool call individually: it judges, from the tool, its input, and the session content so far, whether the call is safe to execute or high-risk, and evaluates it to allow when judged safe and to deny when judged high-risk. A call the server cannot reach a judgement on evaluates to ask, or for some causes to deny, for example when the organization is out of credits or has reached a spend limit.

                  - `mcp_server_name: string`

                - `BetaManagedAgentsCustomTool object`

                  A custom tool as returned in API responses.

                  - `type: "custom"`

                  - `description: string`

                  - `input_schema: BetaManagedAgentsCustomToolInputSchema`

                    JSON Schema for custom tool input parameters.

                    - `type: "object"`

                    - `properties: optional map[unknown] or null`

                    - `required: optional array of string or null`

                  - `name: string`

                  - `permission_policy: optional BetaManagedAgentsAlwaysAllowPolicy or BetaManagedAgentsAlwaysAskPolicy or BetaManagedAgentsAutoPolicy`

                    Permission policy for this tool. Can be absent when none was set, which means always_allow.

                    - `BetaManagedAgentsAlwaysAllowPolicy object`

                      Tool calls are automatically approved without user confirmation.

                    - `BetaManagedAgentsAlwaysAskPolicy object`

                      Tool calls require user confirmation before execution.

                    - `BetaManagedAgentsAutoPolicy object`

                      The server decides each tool call individually: it judges, from the tool, its input, and the session content so far, whether the call is safe to execute or high-risk, and evaluates it to allow when judged safe and to deny when judged high-risk. A call the server cannot reach a judgement on evaluates to ask, or for some causes to deny, for example when the organization is out of credits or has reached a spend limit.

                - `BetaManagedAgentsMemoryToolset20261030 object`

                  The memory toolset of an agent, with every default filled in.

                  - `type: "memory_toolset_20261030"`

                  - `configs: array of BetaManagedAgentsMemoryToolConfig`

                    The entries the request sent, in its order. Empty if it sent none.

                    - `type: BetaManagedAgentsMemoryToolName`

                      The same value as `name`.

                      - `"memory_list"`

                      - `"memory_read"`

                      - `"memory_search"`

                      - `"memory_write"`

                      - `"memory_str_replace"`

                      - `"memory_append"`

                      - `"memory_delete"`

                    - `enabled: boolean`

                    - `name: BetaManagedAgentsMemoryToolName`

                      Memory tool identifier. `memory_list`, `memory_read` and `memory_search` read. `memory_write`, `memory_str_replace`, `memory_append` and `memory_delete` write.

                    - `permission_policy: BetaManagedAgentsAlwaysAllowPolicy or BetaManagedAgentsAlwaysAskPolicy or BetaManagedAgentsAutoPolicy`

                      Permission policy for tool execution.

                      - `BetaManagedAgentsAlwaysAllowPolicy object`

                        Tool calls are automatically approved without user confirmation.

                      - `BetaManagedAgentsAlwaysAskPolicy object`

                        Tool calls require user confirmation before execution.

                      - `BetaManagedAgentsAutoPolicy object`

                        The server decides each tool call individually: it judges, from the tool, its input, and the session content so far, whether the call is safe to execute or high-risk, and evaluates it to allow when judged safe and to deny when judged high-risk. A call the server cannot reach a judgement on evaluates to ask, or for some causes to deny, for example when the organization is out of credits or has reached a spend limit.

                  - `default_config: BetaManagedAgentsAgentToolsetDefaultConfig`

                    Resolved default configuration for agent tools.

              - `version: number`

                Version of the agent the snapshot was taken from.

                format: int32

      - `name: string`

        Human-readable name of the agent.

      - `skills: array of BetaManagedAgentsSandboxSkill`

        Folders of skills available to the agent, with `{session_id}` filled in.

        - `BetaManagedAgentsSandboxPathSkill object`

          A folder in the session's sandbox that contains skills, as returned in API responses.

        - `BetaManagedAgentsS3MountSkill object`

          An S3 folder that contains skills, as returned in API responses.

      - `system: string or null`

        System prompt. Null if unset.

      - `tools: array of BetaManagedAgentsBedrockAgentTool`

        Tool configurations available to the agent.

        - `BetaManagedAgentsAgentToolset20260401 object`

        - `BetaManagedAgentsMCPToolset object`

        - `BetaManagedAgentsCustomTool object`

          A custom tool as returned in API responses.

        - `BetaManagedAgentsMemoryToolset20261030 object`

          The memory toolset of an agent, with every default filled in.

      - `version: number`

        Version of the agent the session was created from.

        format: int32

    - `budget: optional BetaManagedAgentsBudgetLimit or null`

      The session's budget after the update: the new budget when set or replaced, or null when the update removed it. Present only when the update changed the budget.

      - `type: "limit"`

      - `max_list_cost: BetaMonetaryAmount`

        Maximum list cost the session may accrue. List price is used regardless of any negotiated discount, so the cap fires at or before the actual charge.

        - `amount: string`

          Amount in minor units of the currency, as an integer decimal string with no leading zeros: "2500" is $25.00 and "50" is fifty cents. A string rather than a number so no float rounding is ever applied.

          maxLength: 19, pattern: ^(0|[1-9]\d*)$

        - `currency: BetaCurrency`

          Uppercase ISO-4217 currency code. `USD` is the only currency currently supported; the accepted set is closed and grows only when a new currency is priced.

    - `metadata: optional map[string]`

      The session's full metadata after the update, when this field has entries. If the field is absent or `{}`, the metadata did not change or was cleared. To get the metadata, read the session.

    - `title: optional string`

      The session's new title. Present only when the update changed it.

  - `BetaManagedAgentsSessionDeletedEvent object`

    Emitted when a session has been deleted. Terminates any active event stream — no further events will be emitted for this session.

    - `type: "session.deleted"`

    - `id: string`

      Unique identifier for this event.

    - `processed_at: string`

      Timestamp when the session was deleted.

      format: date-time

  - `BetaManagedAgentsSessionUsageEvent object`

    Periodic snapshot of the session's cumulative usage and tracked list cost.

    - `type: "session.usage"`

    - `id: string`

      Unique identifier for this event.

    - `processed_at: string`

      Timestamp when the snapshot was taken.

      format: date-time

    - `usage: BetaManagedAgentsSessionUsageSnapshot`

      The session's cumulative usage at the snapshot time.

      - `active_seconds: optional number`

        Cumulative time in seconds during which the session had at least one thread in running status. Overlapping activity from concurrent threads is counted once. This is the duration the session's runtime cost is priced on.

        format: double

      - `cache_creation: optional BetaManagedAgentsCacheCreationUsage`

        Tokens used to create prompt cache entries, broken down by cache TTL.

        - `ephemeral_1h_input_tokens: optional number`

          Tokens used to create 1-hour ephemeral cache entries.

          format: int64

        - `ephemeral_5m_input_tokens: optional number`

          Tokens used to create 5-minute ephemeral cache entries.

          format: int64

      - `cache_read_input_tokens: optional number`

        Total tokens read from prompt cache.

        format: int64

      - `input_tokens: optional number`

        Total input tokens consumed across all turns.

        format: int64

      - `list_cost: optional BetaMonetaryAmount`

        Cumulative list cost of the session across all turns, priced at public list rates.

      - `output_tokens: optional number`

        Total output tokens generated across all turns.

        format: int64

      - `server_tool_use: optional BetaManagedAgentsServerToolUsage`

        Cumulative server-executed tool usage across all turns.

        - `web_fetch_requests: optional number`

          Number of server-executed web fetch requests.

          format: int32

        - `web_search_requests: optional number`

          Number of server-executed web search requests.

          format: int32

    - `budget: optional BetaManagedAgentsBudgetLimit or null`

      The session's configured budget at the snapshot time, or null when the session has no budget.

  - `BetaManagedAgentsBedrockAgentMCPElicitationEvent object`

    An MCP server needs a person to act before it can finish a tool call, for example to sign in or give consent at a link. MCP calls this an elicitation. The person is the one who signed in through an identity provider and created the session: the `person_actor` in the session's `created_by`. The service sends this event only on a session that a person created and whose agent names a gateway that takes the person's token. On any other session, for example one whose `created_by` is a `role_actor`, a tool call whose MCP server asks ends with an error result.

    Show the request to the person, then send a `user.mcp_elicitation_response` event. Until then, or until a `user.interrupt` reaches the thread, the call waits. Such an interrupt ends the tool call with an error result, and the service applies no answer after it. The wait has no default answer and no time limit, but you can answer only while the session accepts events: a terminated or archived session accepts none. If the person needs a new link, send `accept`. A new link comes only if the MCP server asks again.

    Act on this event when it arrives. Do not wait for `session.status_idle`, which comes only when every thread is idle. The `session.thread_status_idle` event of the waiting thread has `stop_reason.type` `requires_action`, and its `stop_reason.event_ids` holds this event's id.

    - `type: "agent.mcp_elicitation"`

    - `id: string`

      Identifier for this event. A child thread's event has two copies, one in each stream, with the same id. A `user.mcp_elicitation_response` names it in `mcp_elicitation_id`.

      pattern: ^sevt_(local_)?01[1-9A-HJ-NP-Za-km-z]{22}$

    - `mcp_server_name: string`

      Name of the MCP server that asks. It is the same name as on the `agent.mcp_tool_use` event of the waiting call, and it names an entry of `mcp_servers` on the agent whose thread made the call.

    - `mcp_tool_use_id: string`

      The id of the `agent.mcp_tool_use` event of the waiting call. That event has the tool's name. If a child thread made the call, that event may be in the child thread's stream and not in the primary thread's stream. On the primary thread's copy of this event, `session_thread_id` names that thread.

      pattern: ^sevt_(local_)?01[1-9A-HJ-NP-Za-km-z]{22}$

    - `processed_at: string`

      Timestamp when this event was processed.

      format: date-time

    - `request: BetaManagedAgentsBedrockMCPElicitationRequest`

      What the MCP server asks the person to do.

      - `BetaManagedAgentsBedrockMCPElicitationURLRequest object`

        A link that the MCP server asks the person to open. The MCP server writes both the link and the message, and the service checks the form of the link and its host, not the page that it leads to. Every AWS account shares that host, so the host does not show who made the link or where it leads. Treat the link and the message as untrusted content from the MCP server. Show the person the whole link and which MCP server asks (`mcp_server_name` on the `agent.mcp_elicitation` event). Do not fetch or open the link until the person chooses to. Open it in a browser view that neither your application nor a model can read.

        - `type: "url"`

        - `message: string`

          Plain text from the MCP server, at most 10,000 characters. Empty when the MCP server gave none. The service takes the link out of this text: a word that holds the link's host reads `[link removed]`, and the whole text reads `[link removed]` when another word holds a part of the link that can be secret. Show it as plain text. Do not turn any address in it into a clickable link.

        - `url: string or null`

          The link, an `https` address of at most 8,192 bytes on the host `bedrock-agentcore.{region}.amazonaws.com`, where `{region}` is the AWS Region in the gateway's `gateway_arn`, with no port, user name or password. Only the person who created the session can read it. Every other caller gets null: to get the link, your application must read this event while signed in as that person.

    - `session_thread_id: string or null`

      The id of the child thread that made the call. It has a value only on the copy of this event in the primary thread's stream. Null on the child thread's own stream, and when the primary thread made the call. Both copies have the same `id`, so answer once.

      pattern: ^sthr_(local_)?01[1-9A-HJ-NP-Za-km-z]{22}$

  - `BetaManagedAgentsBedrockUserMCPElicitationResponseEvent object`

    An answer to an `agent.mcp_elicitation`, as the service returns it. The event list holds only the answer that the service applied. The response to your send-events request holds this event for every answer, even for an answer that the service did not apply.

    - `type: "user.mcp_elicitation_response"`

    - `id: string`

      Unique identifier for this event.

      pattern: ^sevt_(local_)?01[1-9A-HJ-NP-Za-km-z]{22}$

    - `mcp_elicitation_id: string`

      The id of the `agent.mcp_elicitation` event that this answers.

      pattern: ^sevt_(local_)?01[1-9A-HJ-NP-Za-km-z]{22}$

    - `processed_at: string or null`

      Timestamp when the service applied the answer. Null until then, so it is always null in the response to your send-events request.

      format: date-time

    - `response: BetaManagedAgentsBedrockMCPElicitationResponse`

      The answer. More types can be added: if you read a type that you do not recognize, treat the elicitation as answered.

      - `BetaManagedAgentsBedrockMCPElicitationAccept object`

        Send this in any of three cases: your application has completed the consent (see the parameters of `user.mcp_elicitation_response`), the person has already given the same consent at a different link, or the person needs a new link. The service then makes the tool call again with the same input, and writes no second `agent.mcp_tool_use` event. If the tool is by then removed or disabled, or the `mcp_servers` entry of that name has changed, the service does not make the call, and the tool call ends with an error result. If the first call already changed something, that change can happen twice. `accept` does not show that the consent succeeded: only the MCP server knows that, and it can ask again with a new `agent.mcp_elicitation`.

        - `type: "accept"`

      - `BetaManagedAgentsBedrockMCPElicitationDecline object`

        The person said no. The tool call ends with an error result.

        - `type: "decline"`

      - `BetaManagedAgentsBedrockMCPElicitationCancel object`

        The person left without choosing. The tool call ends with an error result.

        - `type: "cancel"`

    - `sent_by: BetaManagedAgentsCallerIdentity or null`

      The caller that sent this event. Null when no sender was recorded.

    - `session_thread_id: string or null`

      The id of the child thread that waited. Null if the primary thread made the call. It can also be null in the response to your send-events request, for an answer that the service did not apply. This event is in the primary thread's stream.

      pattern: ^sthr_(local_)?01[1-9A-HJ-NP-Za-km-z]{22}$

  - `BetaManagedAgentsSpanModelRequestStartEvent object`

    Emitted when a model request is initiated by the agent.

    - `type: "span.model_request_start"`

    - `id: string`

      Unique identifier for this event.

    - `processed_at: string`

      Timestamp when the model request started.

      format: date-time

  - `BetaManagedAgentsSpanModelRequestEndEvent object`

    Emitted when a model request completes.

    - `type: "span.model_request_end"`

    - `id: string`

      Unique identifier for this event.

    - `is_error: boolean or null`

      Whether the model request resulted in an error.

    - `model_request_start_id: string`

      The id of the corresponding `span.model_request_start` event.

    - `model_usage: BetaManagedAgentsSpanModelUsage`

      Token usage for this model request.

      - `cache_creation_input_tokens: number`

        Tokens used to create prompt cache in this request.

        format: int32

      - `cache_read_input_tokens: number`

        Tokens read from prompt cache in this request.

        format: int32

      - `input_tokens: number`

        Input tokens consumed by this request.

        format: int32

      - `output_tokens: number`

        Output tokens generated by this request.

        format: int32

      - `speed: optional "standard" or "fast" or null`

        Inference speed tier this request actually ran at. Mirrors `usage.speed` on /v1/messages. Only present when the fast-mode beta is active.

        - `"standard"`

        - `"fast"`

    - `processed_at: string`

      Timestamp when the model request completed.

      format: date-time

  - `BetaManagedAgentsSpanOutcomeEvaluationStartEvent object`

    Emitted when an outcome evaluation cycle begins.

    - `type: "span.outcome_evaluation_start"`

    - `id: string`

      Unique identifier for this event.

    - `iteration: number`

      0-indexed revision cycle. 0 is the first evaluation; 1 is the re-evaluation after the first revision; etc.

      format: int32

    - `outcome_id: string`

      The `outc_` ID of the outcome being evaluated.

    - `processed_at: string`

      Timestamp when outcome evaluation started.

      format: date-time

  - `BetaManagedAgentsSpanOutcomeEvaluationOngoingEvent object`

    Periodic heartbeat emitted while an outcome evaluation cycle is in progress. Distinguishes 'evaluation is actively running' from 'evaluation is stuck' between the corresponding `span.outcome_evaluation_start` and `span.outcome_evaluation_end` events.

    - `type: "span.outcome_evaluation_ongoing"`

    - `id: string`

      Unique identifier for this event.

    - `iteration: number`

      0-indexed revision cycle, matching the corresponding `span.outcome_evaluation_start`.

      format: int32

    - `outcome_id: string`

      The `outc_` ID of the outcome being evaluated.

    - `processed_at: string`

      Timestamp when this heartbeat was emitted.

      format: date-time

  - `BetaManagedAgentsSpanOutcomeEvaluationEndEvent object`

    Emitted when an outcome evaluation cycle completes. Carries the verdict and aggregate token usage. A verdict of `needs_revision` means another evaluation cycle follows; `satisfied`, `max_iterations_reached`, `failed`, or `interrupted` are terminal — no further evaluation cycles follow.

    - `type: "span.outcome_evaluation_end"`

    - `id: string`

      Unique identifier for this event.

    - `explanation: string`

      Human-readable explanation of the verdict. For `needs_revision`, describes which criteria failed and why.

    - `iteration: number`

      0-indexed revision cycle, matching the corresponding `span.outcome_evaluation_start`.

      format: int32

    - `outcome_evaluation_start_id: string`

      The id of the corresponding `span.outcome_evaluation_start` event.

    - `outcome_id: string`

      The `outc_` ID of the outcome being evaluated.

    - `processed_at: string`

      Timestamp when outcome evaluation ended.

      format: date-time

    - `result: string`

      Evaluation verdict. 'satisfied': criteria met, session goes idle. 'needs_revision': criteria not met, another revision cycle follows. 'max_iterations_reached': evaluation budget exhausted with criteria still unmet — one final acknowledgment turn follows before the session goes idle, but no further evaluation runs. 'failed': grader determined the rubric does not apply to the deliverables. 'interrupted': user sent an interrupt while evaluation was in progress.

    - `usage: BetaManagedAgentsSpanModelUsage`

      Aggregate token usage for this evaluation cycle. Sums across all grader model requests within the cycle.

- `next_page: optional string`

  Opaque cursor for the next page. Omitted when there are no more results.

  pattern: ^page_[A-Za-z0-9_-]+$

#### Example

```bash
curl https://bedrock.$AWS_REGION.amazonaws.com/anthropic/v1/sessions/$SESSION_ID/threads/$THREAD_ID/events \
    -H 'anthropic-version: 2026-10-21' \
    -H 'anthropic-beta: managed-agents-2026-04-01' \
    --aws-sigv4 "aws:amz:$AWS_REGION:bedrock" \
    --user "$AWS_ACCESS_KEY_ID:$AWS_SECRET_ACCESS_KEY" \
    -H "x-amz-security-token: $AWS_SESSION_TOKEN"
```

##### Response (200)

```json
{
  "data": [
    {
      "id": "sevt_011CZkZGPp1iBcp4kaQSihUm",
      "content": [
        {
          "text": "Summarize claim 2291.",
          "type": "text"
        }
      ],
      "sent_by": {
        "arn": "arn:aws:iam::111122223333:role/ExampleRole",
        "role_id": "AROAEXAMPLEID",
        "type": "role_actor"
      },
      "type": "user.message",
      "processed_at": "2026-03-15T10:00:00Z"
    }
  ],
  "next_page": "page_N"
}
```

### Stream Session Thread Events

**GET** `/anthropic/v1/sessions/{session_id}/threads/{thread_id}/stream`

Streams the thread's events. The result of a built-in tool call can be a `user.tool_result` event or an `agent.tool_result` event, so handle both.

#### Path parameters

- `session_id: string`

  Unique identifier of the session the thread belongs to.

- `thread_id: string`

  Thread ID to stream events from.

#### Query parameters

- `"event_deltas[]": optional array of BetaManagedAgentsBedrockDeltaType`

  When set, this connection also receives streaming deltas (`event_start`, `event_delta`) while an event is being produced, before the event itself arrives. Deltas are best-effort; when the final event is produced it carries the complete content. A model request that ends early (an error or interrupt) produces no final event — its terminal `span.model_request_end` closes the preview. Accepts one or more event types to preview and may be repeated: `agent.message` streams `content_delta` fragments; `agent.thinking` is start-only — a signal that the agent has begun extended thinking, concluded by the `agent.thinking` event itself. Only previews of the requested event types are sent.

  - `"agent.message"`

  - `"agent.thinking"`

#### Headers

- `"anthropic-version": optional string`

  The version of the Claude API you want to use.

  Read more about versioning and our version history [here](https://platform.claude.com/docs/en/api/versioning?sdk=http).

- `"anthropic-beta": optional array of AnthropicBeta`

  This endpoint is in beta: requests must send `managed-agents-2026-04-01` in this header.

  - `string`

  - `"computer-use-2024-10-22"`

  - `"computer-use-2025-01-24"`

  - `"output-128k-2025-02-19"`

  - `"mcp-client-2025-04-04"`

  - `"mcp-client-2025-11-20"`

  - `"dev-full-thinking-2025-05-14"`

  - `"interleaved-thinking-2025-05-14"`

  - `"code-execution-2025-05-22"`

  - `"context-1m-2025-08-07"`

  - `"context-management-2025-06-27"`

  - `"model-context-window-exceeded-2025-08-26"`

  - `"fast-mode-2026-02-01"`

  - `"output-300k-2026-03-24"`

  - `"user-profiles-2026-03-24"`

  - `"user-profiles-2026-08-18"`

  - `"user-profiles-2026-09-04"`

  - `"advisor-tool-2026-03-01"`

  - `"managed-agents-2026-04-01"`

  - `"dreaming-2026-04-21"`

  - `"thinking-token-count-2026-05-13"`

  - `"server-side-fallback-2026-06-01"`

  - `"server-side-fallback-2026-07-01"`

  - `"fallback-credit-2026-06-01"`

  - `"fallback-credit-2026-07-01"`

  - `"agent-memory-2026-07-22"`

  - `"mid-conversation-tool-changes-2026-07-01"`

  - `"compact-2026-01-12"`

  - `"computer-use-2025-11-24"`

  - `"mcp-tunnels-2026-06-22"`

  - `"structured-outputs-2025-11-13"`

  - `"task-budgets-2026-03-13"`

  - `"thinking-display-updates-2026-08-18"`

  - `"mid-conversation-output-config-2026-07-01"`

  - `"thinking-binding-controls-2026-08-01"`

  - `"mid-conversation-system-clear-at-2026-08-21"`

  - `"compact-2026-09-04"`

  - `"inline-tools-2026-09-15"`

  - `"mcp-client-2026-09-15"`

  - `"ce-plugins-2026-09-01"`

  - `"spend-limit-reads-2026-09-26"`

  - `"telemetry-destinations-2026-08-11"`

  - `"webhooks-2026-10-07"`

  - `"admin-user-sign-out-2026-10-08"`

  - `"message-threads-2026-08-12"`

  - `"analytics-usage-cost-2026-08-24"`

  - `"experimental-claude-tag-2026-10-21"`

  - `"admin-ip-allowlist-2026-10-22"`

  - `"ce-claude-code-managed-settings-2026-10-06"`

  - `"ce-connectors-2026-09-16"`

  - `"ce-project-tags-2026-10-09"`

  - `"efs-2026-10-01"`

  - `"google-managed-data-controls-2026-09-01"`

  - `"mcp-client-2026-11-21"`

  - `"platform-efs-attestation-2026-11-05"`

  - `"resumption-2026-10-08"`

  - `"thinking-display-titles-2026-12-01"`

  - `"user-profiles-billing-2026-10-01"`

#### Returns

- `BetaManagedAgentsStreamBedrockSessionThreadEvents = BetaManagedAgentsBedrockUserMessageEvent or BetaManagedAgentsBedrockUserInterruptEvent or BetaManagedAgentsBedrockUserToolConfirmationEvent or 36 more`

  Server-sent event in a single thread's stream.

  - `BetaManagedAgentsBedrockUserMessageEvent object`

    A user message event in the session conversation.

    - `type: "user.message"`

    - `id: string`

      Unique identifier for this event.

      pattern: ^sevt_(local_)?01[1-9A-HJ-NP-Za-km-z]{22}$

    - `content: array of BetaManagedAgentsTextBlock or BetaManagedAgentsImageBlock or BetaManagedAgentsDocumentBlock or BetaManagedAgentsRedactedBlock`

      Array of content blocks comprising the user message.

      - `BetaManagedAgentsTextBlock object`

        Regular text content.

        - `type: "text"`

        - `text: string`

          The text content.

          minLength: 1

      - `BetaManagedAgentsImageBlock object`

        Image content specified directly as base64 data or as a reference via a URL.

        - `type: "image"`

        - `source: BetaManagedAgentsBase64ImageSource or BetaManagedAgentsURLImageSource or BetaManagedAgentsFileImageSource`

          The source of the image data.

          - `BetaManagedAgentsBase64ImageSource object`

            Base64-encoded image data.

            - `type: "base64"`

            - `data: string`

              Base64-encoded image data.

              minLength: 1

            - `media_type: string`

              MIME type of the image (e.g., "image/png", "image/jpeg", "image/gif", "image/webp").

              minLength: 1

          - `BetaManagedAgentsURLImageSource object`

            Image referenced by URL.

            - `type: "url"`

            - `url: string`

              URL of the image to fetch.

              minLength: 1

          - `BetaManagedAgentsFileImageSource object`

            Image referenced by file ID.

            - `type: "file"`

            - `file_id: string`

              ID of a previously uploaded file.

              minLength: 1

      - `BetaManagedAgentsDocumentBlock object`

        Document content, either specified directly as base64 data, as text, or as a reference via a URL.

        - `type: "document"`

        - `source: BetaManagedAgentsBase64DocumentSource or BetaManagedAgentsPlainTextDocumentSource or BetaManagedAgentsURLDocumentSource or BetaManagedAgentsFileDocumentSource`

          The source of the document data.

          - `BetaManagedAgentsBase64DocumentSource object`

            Base64-encoded document data.

            - `type: "base64"`

            - `data: string`

              Base64-encoded document data.

              minLength: 1

            - `media_type: string`

              MIME type of the document (e.g., "application/pdf").

              minLength: 1

          - `BetaManagedAgentsPlainTextDocumentSource object`

            Plain text document content.

            - `type: "text"`

            - `data: string`

              The plain text content.

              minLength: 1

            - `media_type: "text/plain"`

              MIME type of the text content. Must be "text/plain".

          - `BetaManagedAgentsURLDocumentSource object`

            Document referenced by URL.

            - `type: "url"`

            - `url: string`

              URL of the document to fetch.

              minLength: 1

          - `BetaManagedAgentsFileDocumentSource object`

            Document referenced by file ID.

            - `type: "file"`

            - `file_id: string`

              ID of a previously uploaded file.

              minLength: 1

        - `context: optional string or null`

          Additional context about the document for the model.

        - `title: optional string or null`

          The title of the document.

      - `BetaManagedAgentsRedactedBlock object`

        Placeholder for content withheld by Anthropic model policy.

        - `type: "redacted"`

    - `sent_by: BetaManagedAgentsCallerIdentity or null`

      The caller that sent this event. Null when no sender was recorded.

      - `BetaManagedAgentsPersonActor object`

        A person who signed in through an identity provider.

        - `type: "person_actor"`

        - `issuer: string`

          The person's identity provider.

          maxLength: 512

        - `subject: string`

          The person's subject at that identity provider.

          maxLength: 1024

      - `BetaManagedAgentsRoleActor object`

        An IAM role.

        - `type: "role_actor"`

        - `arn: string`

          The IAM role's ARN.

          maxLength: 768

        - `role_id: string`

          The IAM role's unique ID.

          maxLength: 128

      - `BetaManagedAgentsIAMUserActor object`

        An IAM user.

        - `type: "iam_user_actor"`

        - `arn: string`

          The IAM user's ARN at the time of the request. Renaming the user changes its ARN and not its ID.

          maxLength: 768

        - `iam_user_id: string`

          The IAM user's unique ID.

          maxLength: 128

      - `BetaManagedAgentsRootUserActor object`

        The root user of an AWS account.

        - `type: "root_user_actor"`

        - `arn: string`

          The root user's ARN.

          maxLength: 768

    - `processed_at: optional string`

      Timestamp when the agent finished processing this message. Omitted while the event is queued.

      format: date-time

  - `BetaManagedAgentsBedrockUserInterruptEvent object`

    An interrupt event that pauses agent execution and returns control to the user.

    - `type: "user.interrupt"`

    - `id: string`

      Unique identifier for this event.

      pattern: ^sevt_(local_)?01[1-9A-HJ-NP-Za-km-z]{22}$

    - `sent_by: BetaManagedAgentsCallerIdentity or null`

      The caller that sent this event. Null when no sender was recorded.

    - `processed_at: optional string`

      Timestamp when the interrupt was processed. Omitted while the event is queued.

      format: date-time

    - `session_thread_id: optional string`

      If absent, interrupts every non-archived thread in a multiagent session (or the primary alone in a single-agent session). If present, interrupts only the named thread.

      pattern: ^sthr_(local_)?01[1-9A-HJ-NP-Za-km-z]{22}$

  - `BetaManagedAgentsBedrockUserToolConfirmationEvent object`

    A tool confirmation event that approves or denies a pending tool execution.

    - `type: "user.tool_confirmation"`

    - `id: string`

      Unique identifier for this event.

      pattern: ^sevt_(local_)?01[1-9A-HJ-NP-Za-km-z]{22}$

    - `result: "allow" or "deny"`

      The confirmation result: 'allow' or 'deny'.

      - `"allow"`

      - `"deny"`

    - `sent_by: BetaManagedAgentsCallerIdentity or null`

      The caller that sent this event. Null when no sender was recorded.

    - `tool_use_id: string`

      The id of the `agent.tool_use`, `agent.mcp_tool_use` or `agent.custom_tool_use` event this confirmation answers. That event has `evaluated_permission` `ask`. A `session.status_idle` event's `stop_reason.event_ids` field can also list the id, but that event can come much later, or never.

      pattern: ^(sevt_|toolu_)[A-Za-z0-9_-]+$

    - `deny_message: optional string`

      Message providing context for a 'deny' decision.

    - `processed_at: optional string`

      Timestamp when the confirmation was processed. Omitted while the event is queued.

      format: date-time

    - `session_thread_id: optional string`

      Set by the server to the subagent thread this confirmation was routed to. Omitted when it was routed to the primary thread.

      pattern: ^sthr_(local_)?01[1-9A-HJ-NP-Za-km-z]{22}$

  - `BetaManagedAgentsBedrockUserCustomToolResultEvent object`

    Event sent by the client providing the result of a custom tool execution.

    - `type: "user.custom_tool_result"`

    - `id: string`

      Unique identifier for this event.

      pattern: ^sevt_(local_)?01[1-9A-HJ-NP-Za-km-z]{22}$

    - `custom_tool_use_id: string`

      The id of the `agent.custom_tool_use` event this result corresponds to. A `session.status_idle` event's `stop_reason.event_ids` field can also list the id, but that event can come much later, or never.

    - `sent_by: BetaManagedAgentsCallerIdentity or null`

      The caller that sent this event. Null when no sender was recorded.

    - `content: optional array of BetaManagedAgentsTextBlock or BetaManagedAgentsImageBlock or BetaManagedAgentsDocumentBlock or BetaManagedAgentsSearchResultBlock`

      The result content returned by the tool.

      - `BetaManagedAgentsTextBlock object`

        Regular text content.

      - `BetaManagedAgentsImageBlock object`

        Image content specified directly as base64 data or as a reference via a URL.

      - `BetaManagedAgentsDocumentBlock object`

        Document content, either specified directly as base64 data, as text, or as a reference via a URL.

      - `BetaManagedAgentsSearchResultBlock object`

        A block containing a web search result.

        - `type: "search_result"`

        - `citations: BetaManagedAgentsSearchResultCitations`

          Citation settings for this search result.

          - `enabled: boolean`

            Whether citations are enabled for this search result.

        - `content: array of BetaManagedAgentsSearchResultContent`

          Array of text content blocks from the search result.

          - `type: "text"`

          - `text: string`

            The text content.

            minLength: 1

        - `source: string`

          The URL source of the search result.

          minLength: 1

        - `title: string`

          The title of the search result.

          minLength: 1

    - `is_error: optional boolean`

      Whether the tool execution resulted in an error.

    - `processed_at: optional string`

      Timestamp when this result was processed. Omitted while the event is queued.

      format: date-time

    - `session_thread_id: optional string`

      Set by the server to the subagent thread this result was routed to. Omitted when it was routed to the primary thread.

      pattern: ^sthr_(local_)?01[1-9A-HJ-NP-Za-km-z]{22}$

  - `BetaManagedAgentsBedrockUserDefineOutcomeEvent object`

    A stored `user.define_outcome` event. It holds the server-generated `outcome_id` that the `span.outcome_evaluation_*` events reference. Amazon Bedrock does not support outcomes: a request that sends this event fails with a 400 error. When the error has details, `error.details.error_code` is `feature_unsupported_on_platform`.

    - `type: "user.define_outcome"`

    - `id: string`

      Unique identifier for this event.

      pattern: ^sevt_(local_)?01[1-9A-HJ-NP-Za-km-z]{22}$

    - `description: string`

      What the agent should produce. Copied from the input event.

    - `max_iterations: number or null`

      Evaluate-then-revise cycles before giving up. Null when the input event set none.

      format: int32

    - `outcome_id: string`

      Server-generated `outc_` ID for this outcome. Referenced by `span.outcome_evaluation_*` events and the session's `outcome_evaluations` list.

      pattern: ^outc_(local_)?01[1-9A-HJ-NP-Za-km-z]{22}$

    - `processed_at: string`

      The arrival time while the outcome waits, then the time the server processed the event.

      format: date-time

    - `rubric: BetaManagedAgentsFileRubric or BetaManagedAgentsTextRubric`

      How to grade the outcome.

      - `BetaManagedAgentsFileRubric object`

        Rubric referenced by a file uploaded via the Files API.

        - `type: "file"`

        - `file_id: string`

          ID of the rubric file.

      - `BetaManagedAgentsTextRubric object`

        Rubric content provided inline as text.

        - `type: "text"`

        - `content: string`

          Rubric content. Plain text or markdown — the grader treats it as freeform text.

    - `sent_by: BetaManagedAgentsCallerIdentity or null`

      The caller that sent this event. Null when no sender was recorded.

  - `BetaManagedAgentsUserToolResultEvent object`

    Event sent by the client providing the result of an agent-toolset tool execution. Only valid on `self_hosted` environments, where sandbox-routed tools are executed by the client rather than the server.

    - `type: "user.tool_result"`

    - `id: string`

      Unique identifier for this event.

    - `tool_use_id: string`

      The id of the `agent.tool_use` event this result corresponds to, which can be found in the last `session.status_idle` [event's](https://platform.claude.com/docs/en/api/beta/sessions/events/list?sdk=http#beta_managed_agents_session_requires_action.event_ids) `stop_reason.event_ids` field. If the session has `async_tools` enabled, the session may never enter the idle state, so watch for `agent.tool_use` events and not session status. Run a call only if its `evaluated_permission` is `allow`, or after a `user.tool_confirmation` allows it.

    - `content: optional array of BetaManagedAgentsTextBlock or BetaManagedAgentsImageBlock or BetaManagedAgentsDocumentBlock or BetaManagedAgentsSearchResultBlock`

      The result content returned by the tool.

      - `BetaManagedAgentsTextBlock object`

        Regular text content.

      - `BetaManagedAgentsImageBlock object`

        Image content specified directly as base64 data or as a reference via a URL.

      - `BetaManagedAgentsDocumentBlock object`

        Document content, either specified directly as base64 data, as text, or as a reference via a URL.

      - `BetaManagedAgentsSearchResultBlock object`

        A block containing a web search result.

    - `is_error: optional boolean or null`

      Whether the tool execution resulted in an error.

    - `processed_at: optional string or null`

      Timestamp when this result was processed.

      format: date-time

    - `session_thread_id: optional string or null`

      Set by the server to the subagent thread this result was routed to. Omitted when it was routed to the primary thread.

  - `BetaManagedAgentsBedrockSystemMessageEvent object`

    A mid-conversation system message event. Carries system-role content that is appended to the session as a `role: "system"` turn.

    - `type: "system.message"`

    - `id: string`

      Unique identifier for this event.

      pattern: ^sevt_(local_)?01[1-9A-HJ-NP-Za-km-z]{22}$

    - `content: array of BetaManagedAgentsSystemContentBlock`

      System content blocks. Text-only.

      - `type: "text"`

      - `text: string`

        The text content.

        minLength: 1

    - `sent_by: BetaManagedAgentsCallerIdentity or null`

      The caller that sent this event. Null when no sender was recorded.

    - `processed_at: optional string`

      Timestamp when this system message was processed. Omitted while the event is queued.

      format: date-time

  - `BetaManagedAgentsAgentCustomToolUseEvent object`

    Event emitted when the agent calls a custom tool. When `evaluated_permission` is present, act on it as soon as this event arrives, without waiting for `session.status_idle`: on `allow`, run the tool and send `user.custom_tool_result`; on `ask`, send `user.tool_confirmation`; on `deny`, do not run the tool. The session stays `running` while it has other work to do, so an idle event for this call can come much later, or never. When `evaluated_permission` is absent, no decision is shown and the server may have refused the call: run it only once a `session.status_idle` lists its id in `stop_reason.event_ids`, even if that takes a long time or never happens. In either case, the server can close a call before the client answers it, for example at an interrupt: a result for this event's id that the client did not send then appears on the thread that made the call. The call is then over: do not start the tool, stop it if it is running, and send nothing more for this id.

    - `type: "agent.custom_tool_use"`

    - `id: string`

      Unique identifier for this event.

    - `input: map[unknown]`

      Input parameters for the tool call.

    - `name: string`

      Name of the custom tool being called.

    - `processed_at: string`

      Timestamp when this tool use was processed.

      format: date-time

    - `evaluated_permission: optional BetaManagedAgentsAgentEvaluatedPermission`

      The server's permission decision for this call. allow: the call waits for the client to run the tool and send `user.custom_tool_result`. ask: the call waits for a `user.tool_confirmation` naming this event's id; if the client allows the call, it then runs the tool and sends `user.custom_tool_result` for the same id, and no new `agent.custom_tool_use` event comes for it. deny: the call is not for the client to run; the server closes it with an error result itself, and any result the client sends for this id has no effect. Can be absent, for example on events recorded before custom tools carried a permission policy. An absent value is not a decision, and the server may have refused the call: run such a call only once a `session.status_idle` lists its id in `stop_reason.event_ids`. If `evaluated_permission` is present, do not wait for an idle event.

      - `"allow"`

      - `"ask"`

      - `"deny"`

    - `evaluation: optional BetaManagedAgentsAgentToolEvaluation`

      Which resolved permission_policy produced evaluated_permission: always_allow, always_ask, or auto (with the server's per-invocation judgement). Absent when evaluated_permission is absent, and when the server refused the call before any policy applied (for example, the tool was removed from the session); such a refusal has evaluated_permission deny.

      - `BetaManagedAgentsAgentToolEvaluationAlwaysAllow object`

        The resolved permission_policy was always_allow; accompanies evaluated_permission "allow".

        - `type: "always_allow"`

      - `BetaManagedAgentsAgentToolEvaluationAlwaysAsk object`

        The resolved permission_policy was always_ask; accompanies evaluated_permission "ask".

        - `type: "always_ask"`

      - `BetaManagedAgentsAgentToolEvaluationAuto object`

        The resolved permission_policy was auto: the server judged this invocation individually.

        - `type: "auto"`

        - `evaluated_permission: BetaManagedAgentsAgentAutoEvaluatedPermission`

          The server's judgement for this invocation.

          - `BetaManagedAgentsAgentAutoEvaluatedPermissionAllow object`

            The server judged the invocation safe to execute without client approval.

            - `type: "allow"`

          - `BetaManagedAgentsAgentAutoEvaluatedPermissionAsk object`

            The server reached no judgement; the invocation is held for client approval.

            - `type: "ask"`

            - `reason_code: string`

              The judgement's grounds in registry-bound terms, for client branching and audit rather than end-user display. Open registry; currently "indeterminate" (no judgement was reached). Clients must tolerate values outside this set.

              maxLength: 64

          - `BetaManagedAgentsAgentAutoEvaluatedPermissionDeny object`

            The server judged the invocation high-risk, or reached no judgement and did not hold it for client approval (for example, because the organization is out of credits or has reached a spend limit): it is not executed, and an error tool result is appended in its place.

            - `type: "deny"`

            - `reason_code: string`

              The judgement's grounds in registry-bound terms. Open registry; currently "high_risk" (judged high-risk; the call does not run) and "indeterminate" (no judgement was reached; the call does not run). Clients must tolerate values outside this set.

              maxLength: 64

    - `session_thread_id: optional string or null`

      When set, this event was cross-posted from a subagent's thread to surface its custom tool use on the primary thread's stream. Empty on the thread's own events. Informational only: the server routes the matching `user.custom_tool_result` by `custom_tool_use_id`, so clients do not send it back.

  - `BetaManagedAgentsAgentMessageEvent object`

    An agent response event in the session conversation.

    - `type: "agent.message"`

    - `id: string`

      Unique identifier for this event.

    - `content: array of BetaManagedAgentsTextBlock or BetaManagedAgentsRedactedBlock`

      Array of text blocks comprising the agent response.

      - `BetaManagedAgentsTextBlock object`

        Regular text content.

      - `BetaManagedAgentsRedactedBlock object`

        Placeholder for content withheld by Anthropic model policy.

    - `processed_at: string`

      Timestamp when this response was generated.

      format: date-time

  - `BetaManagedAgentsAgentThinkingEvent object`

    Indicates the agent is making forward progress via extended thinking. A progress signal, not a content carrier.

    - `type: "agent.thinking"`

    - `id: string`

      Unique identifier for this event.

    - `processed_at: string`

      Timestamp when this thinking was produced.

      format: date-time

  - `BetaManagedAgentsAgentMCPToolUseEvent object`

    Event emitted when the agent invokes a tool provided by an MCP server.

    - `type: "agent.mcp_tool_use"`

    - `id: string`

      Unique identifier for this event.

    - `input: map[unknown]`

      Input parameters for the tool call.

    - `mcp_server_name: string`

      Name of the MCP server providing the tool.

    - `name: string`

      Name of the MCP tool being used.

    - `processed_at: string`

      Timestamp when this event was processed.

      format: date-time

    - `evaluated_permission: optional BetaManagedAgentsAgentEvaluatedPermission`

      The evaluated permission policy for this tool invocation.

    - `evaluation: optional BetaManagedAgentsAgentToolEvaluation`

      Which resolved permission_policy produced evaluated_permission: always_allow, always_ask, or auto (with the server's per-invocation judgement). Absent only when the server refused the call before any policy applied (for example, the named tool is not enabled in the session); such a refusal has evaluated_permission deny. An event recorded before this field existed reads as the arm its evaluated_permission implies (always_allow for allow, always_ask for ask).

    - `session_thread_id: optional string or null`

      When set, this event was cross-posted from a subagent's thread to surface its permission request on the primary thread's stream. Empty on the thread's own events. Informational only: the server routes the matching `user.tool_confirmation` by `tool_use_id`, so clients do not send it back.

  - `BetaManagedAgentsBedrockAgentMCPToolResultEvent object`

    Event representing the result of an MCP tool execution.

    - `type: "agent.mcp_tool_result"`

    - `id: string`

      Unique identifier for this event.

      pattern: ^sevt_(local_)?01[1-9A-HJ-NP-Za-km-z]{22}$

    - `content: array of BetaManagedAgentsTextBlock or BetaManagedAgentsImageBlock or BetaManagedAgentsDocumentBlock or BetaManagedAgentsSearchResultBlock`

      The result content returned by the tool.

      - `BetaManagedAgentsTextBlock object`

        Regular text content.

      - `BetaManagedAgentsImageBlock object`

        Image content specified directly as base64 data or as a reference via a URL.

      - `BetaManagedAgentsDocumentBlock object`

        Document content, either specified directly as base64 data, as text, or as a reference via a URL.

      - `BetaManagedAgentsSearchResultBlock object`

        A block containing a web search result.

    - `is_error: boolean`

      Whether the tool execution resulted in an error.

    - `mcp_tool_use_id: string`

      The id of the `agent.mcp_tool_use` event this result corresponds to.

      pattern: ^sevt_(local_)?01[1-9A-HJ-NP-Za-km-z]{22}$

    - `processed_at: string or null`

      Timestamp when this event was processed. Null while the result is queued.

      format: date-time

  - `BetaManagedAgentsAgentToolUseEvent object`

    Event emitted when the agent invokes a built-in agent tool.

    - `type: "agent.tool_use"`

    - `id: string`

      Unique identifier for this event.

    - `input: map[unknown]`

      Input parameters for the tool call.

    - `name: string`

      Name of the agent tool being used.

    - `processed_at: string`

      Timestamp when this event was processed.

      format: date-time

    - `evaluated_permission: optional BetaManagedAgentsAgentEvaluatedPermission`

      The evaluated permission policy for this tool invocation.

    - `evaluation: optional BetaManagedAgentsAgentToolEvaluation`

      Which resolved permission_policy produced evaluated_permission: always_allow, always_ask, or auto (with the server's per-invocation judgement). Absent only when the server refused the call before any policy applied (for example, the named tool is not enabled in the session); such a refusal has evaluated_permission deny. An event recorded before this field existed reads as the arm its evaluated_permission implies (always_allow for allow, always_ask for ask).

    - `session_thread_id: optional string or null`

      When set, this event was cross-posted from a subagent's thread to surface its permission request on the primary thread's stream. Empty on the thread's own events. Informational only: the server routes the matching `user.tool_confirmation` or `user.tool_result` by `tool_use_id`, so clients do not send it back.

  - `BetaManagedAgentsBedrockAgentToolResultEvent object`

    The result of a tool call that the service ran or ended itself, such as a memory tool call, or a built-in tool call that was interrupted or denied. A call that goes to the sandbox normally gets a `user.tool_result` event instead, even when the sandbox does not start or stops answering. Clients cannot send either event.

    - `type: "agent.tool_result"`

    - `id: string`

      Unique identifier for this event.

      pattern: ^sevt_(local_)?01[1-9A-HJ-NP-Za-km-z]{22}$

    - `content: array of BetaManagedAgentsTextBlock or BetaManagedAgentsImageBlock or BetaManagedAgentsDocumentBlock or BetaManagedAgentsSearchResultBlock`

      The result content returned by the tool.

      - `BetaManagedAgentsTextBlock object`

        Regular text content.

      - `BetaManagedAgentsImageBlock object`

        Image content specified directly as base64 data or as a reference via a URL.

      - `BetaManagedAgentsDocumentBlock object`

        Document content, either specified directly as base64 data, as text, or as a reference via a URL.

      - `BetaManagedAgentsSearchResultBlock object`

        A block containing a web search result.

    - `is_error: boolean`

      Whether the tool execution resulted in an error.

    - `processed_at: string or null`

      Timestamp when this event was processed. Null while the result is queued.

      format: date-time

    - `tool_use_id: string`

      The id of the `agent.tool_use` event this result corresponds to.

      pattern: ^sevt_(local_)?01[1-9A-HJ-NP-Za-km-z]{22}$

  - `BetaManagedAgentsAgentThreadMessageReceivedEvent object`

    Delivery event written to the target thread's input stream when an agent-to-agent message arrives.

    - `type: "agent.thread_message_received"`

    - `id: string`

      Unique identifier for this event.

    - `content: array of BetaManagedAgentsTextBlock or BetaManagedAgentsImageBlock or BetaManagedAgentsDocumentBlock or BetaManagedAgentsRedactedBlock`

      Message content blocks.

      - `BetaManagedAgentsTextBlock object`

        Regular text content.

      - `BetaManagedAgentsImageBlock object`

        Image content specified directly as base64 data or as a reference via a URL.

      - `BetaManagedAgentsDocumentBlock object`

        Document content, either specified directly as base64 data, as text, or as a reference via a URL.

      - `BetaManagedAgentsRedactedBlock object`

        Placeholder for content withheld by Anthropic model policy.

    - `from_session_thread_id: string`

      Public `sthr_` ID of the thread that sent the message.

    - `processed_at: string`

      Timestamp when the message was received.

      format: date-time

    - `from_agent_name: optional string or null`

      Name of the callable agent this message came from. Absent when received from the primary agent.

  - `BetaManagedAgentsAgentThreadMessageSentEvent object`

    Observability event emitted to the sender's output stream when an agent-to-agent message is sent.

    - `type: "agent.thread_message_sent"`

    - `id: string`

      Unique identifier for this event.

    - `content: array of BetaManagedAgentsTextBlock or BetaManagedAgentsImageBlock or BetaManagedAgentsDocumentBlock or BetaManagedAgentsRedactedBlock`

      Message content blocks.

      - `BetaManagedAgentsTextBlock object`

        Regular text content.

      - `BetaManagedAgentsImageBlock object`

        Image content specified directly as base64 data or as a reference via a URL.

      - `BetaManagedAgentsDocumentBlock object`

        Document content, either specified directly as base64 data, as text, or as a reference via a URL.

      - `BetaManagedAgentsRedactedBlock object`

        Placeholder for content withheld by Anthropic model policy.

    - `processed_at: string`

      Timestamp when the message was sent.

      format: date-time

    - `to_session_thread_id: string`

      Public `sthr_` ID of the thread the message was sent to.

    - `to_agent_name: optional string or null`

      Name of the callable agent this message was sent to. Absent when sent to the primary agent.

  - `BetaManagedAgentsAgentThreadContextCompactedEvent object`

    Indicates that context compaction (summarization) occurred during the session.

    - `type: "agent.thread_context_compacted"`

    - `id: string`

      Unique identifier for this event.

    - `processed_at: string`

      Timestamp when compaction was processed.

      format: date-time

  - `BetaManagedAgentsBedrockSessionErrorEvent object`

    An error event indicating a problem occurred during session execution.

    - `type: "session.error"`

    - `id: string`

      Unique identifier for this event.

      pattern: ^sevt_(local_)?01[1-9A-HJ-NP-Za-km-z]{22}$

    - `error: BetaManagedAgentsUnknownErrorObject or BetaManagedAgentsModelOverloadedErrorObject or BetaManagedAgentsModelRateLimitedErrorObject or 11 more`

      - `BetaManagedAgentsUnknownErrorObject object`

        An unknown or unexpected error occurred during session execution. A fallback variant; clients that don't recognize a new error code can match on `retry_status` and `message` alone.

        - `type: "unknown_error"`

        - `message: string`

          Human-readable error description.

        - `retry_status: BetaManagedAgentsRetryStatusRetrying or BetaManagedAgentsRetryStatusExhausted or BetaManagedAgentsRetryStatusTerminal`

          What the client should do next.

          - `BetaManagedAgentsRetryStatusRetrying object`

            The server is retrying automatically. Client should wait; the same error type may fire again as retrying, then once as exhausted when the retry budget runs out.

            - `type: "retrying"`

          - `BetaManagedAgentsRetryStatusExhausted object`

            This turn is dead and the session returns to idle. Client may send a new prompt. User messages that the agent has not yet read stay queued for a later turn. If the session has `async_tools` enabled, it can stay `running` with no time limit. The client can send a new prompt before it goes idle, which can end open tool calls. It can also go idle with `requires_action` if a tool call still waits on the client.

            - `type: "exhausted"`

          - `BetaManagedAgentsRetryStatusTerminal object`

            The session encountered a terminal error and will transition to `terminated` state.

            - `type: "terminal"`

      - `BetaManagedAgentsModelOverloadedErrorObject object`

        The model is currently overloaded. Emitted after automatic retries are exhausted.

        - `type: "model_overloaded_error"`

        - `message: string`

          Human-readable error description.

        - `retry_status: BetaManagedAgentsRetryStatusRetrying or BetaManagedAgentsRetryStatusExhausted or BetaManagedAgentsRetryStatusTerminal`

          What the client should do next.

          - `BetaManagedAgentsRetryStatusRetrying object`

            The server is retrying automatically. Client should wait; the same error type may fire again as retrying, then once as exhausted when the retry budget runs out.

          - `BetaManagedAgentsRetryStatusExhausted object`

            This turn is dead and the session returns to idle. Client may send a new prompt. User messages that the agent has not yet read stay queued for a later turn. If the session has `async_tools` enabled, it can stay `running` with no time limit. The client can send a new prompt before it goes idle, which can end open tool calls. It can also go idle with `requires_action` if a tool call still waits on the client.

          - `BetaManagedAgentsRetryStatusTerminal object`

            The session encountered a terminal error and will transition to `terminated` state.

      - `BetaManagedAgentsModelRateLimitedErrorObject object`

        The model request was rate-limited.

        - `type: "model_rate_limited_error"`

        - `message: string`

          Human-readable error description.

        - `retry_status: BetaManagedAgentsRetryStatusRetrying or BetaManagedAgentsRetryStatusExhausted or BetaManagedAgentsRetryStatusTerminal`

          What the client should do next.

          - `BetaManagedAgentsRetryStatusRetrying object`

            The server is retrying automatically. Client should wait; the same error type may fire again as retrying, then once as exhausted when the retry budget runs out.

          - `BetaManagedAgentsRetryStatusExhausted object`

            This turn is dead and the session returns to idle. Client may send a new prompt. User messages that the agent has not yet read stay queued for a later turn. If the session has `async_tools` enabled, it can stay `running` with no time limit. The client can send a new prompt before it goes idle, which can end open tool calls. It can also go idle with `requires_action` if a tool call still waits on the client.

          - `BetaManagedAgentsRetryStatusTerminal object`

            The session encountered a terminal error and will transition to `terminated` state.

      - `BetaManagedAgentsModelRequestFailedErrorObject object`

        A model request failed for a reason other than overload or rate-limiting.

        - `type: "model_request_failed_error"`

        - `message: string`

          Human-readable error description.

        - `retry_status: BetaManagedAgentsRetryStatusRetrying or BetaManagedAgentsRetryStatusExhausted or BetaManagedAgentsRetryStatusTerminal`

          What the client should do next.

          - `BetaManagedAgentsRetryStatusRetrying object`

            The server is retrying automatically. Client should wait; the same error type may fire again as retrying, then once as exhausted when the retry budget runs out.

          - `BetaManagedAgentsRetryStatusExhausted object`

            This turn is dead and the session returns to idle. Client may send a new prompt. User messages that the agent has not yet read stay queued for a later turn. If the session has `async_tools` enabled, it can stay `running` with no time limit. The client can send a new prompt before it goes idle, which can end open tool calls. It can also go idle with `requires_action` if a tool call still waits on the client.

          - `BetaManagedAgentsRetryStatusTerminal object`

            The session encountered a terminal error and will transition to `terminated` state.

      - `BetaManagedAgentsMCPConnectionFailedErrorObject object`

        Failed to connect to an MCP server.

        - `type: "mcp_connection_failed_error"`

        - `mcp_server_name: string`

          Name of the MCP server that failed to connect.

        - `message: string`

          Human-readable error description.

        - `retry_status: BetaManagedAgentsRetryStatusRetrying or BetaManagedAgentsRetryStatusExhausted or BetaManagedAgentsRetryStatusTerminal`

          What the client should do next.

          - `BetaManagedAgentsRetryStatusRetrying object`

            The server is retrying automatically. Client should wait; the same error type may fire again as retrying, then once as exhausted when the retry budget runs out.

          - `BetaManagedAgentsRetryStatusExhausted object`

            This turn is dead and the session returns to idle. Client may send a new prompt. User messages that the agent has not yet read stay queued for a later turn. If the session has `async_tools` enabled, it can stay `running` with no time limit. The client can send a new prompt before it goes idle, which can end open tool calls. It can also go idle with `requires_action` if a tool call still waits on the client.

          - `BetaManagedAgentsRetryStatusTerminal object`

            The session encountered a terminal error and will transition to `terminated` state.

      - `BetaManagedAgentsMCPAuthenticationFailedErrorObject object`

        Authentication to an MCP server failed.

        - `type: "mcp_authentication_failed_error"`

        - `mcp_server_name: string`

          Name of the MCP server that failed authentication.

        - `message: string`

          Human-readable error description.

        - `retry_status: BetaManagedAgentsRetryStatusRetrying or BetaManagedAgentsRetryStatusExhausted or BetaManagedAgentsRetryStatusTerminal`

          What the client should do next.

          - `BetaManagedAgentsRetryStatusRetrying object`

            The server is retrying automatically. Client should wait; the same error type may fire again as retrying, then once as exhausted when the retry budget runs out.

          - `BetaManagedAgentsRetryStatusExhausted object`

            This turn is dead and the session returns to idle. Client may send a new prompt. User messages that the agent has not yet read stay queued for a later turn. If the session has `async_tools` enabled, it can stay `running` with no time limit. The client can send a new prompt before it goes idle, which can end open tool calls. It can also go idle with `requires_action` if a tool call still waits on the client.

          - `BetaManagedAgentsRetryStatusTerminal object`

            The session encountered a terminal error and will transition to `terminated` state.

      - `BetaManagedAgentsToolUseLimitReachedErrorObject object`

        The turn stopped at one of two limits on tool use, not because a request failed. One limit is on tool-use rounds (one model response that calls tools, plus running those tools, is one round). The other is on model responses in a row that each request a single tool call and are cut off by the model's output or context limit before the call is complete. None of those calls runs. `message` states the limit that applied. The thread goes idle with `stop_reason: retries_exhausted` (a child thread then terminates); the next `user.message` starts a new turn. If the session has `async_tools` enabled, the thread can stay `running` first. It can also go idle with `requires_action`, without terminating, if a tool call still waits on the client.

        - `type: "tool_use_limit_reached_error"`

        - `message: string`

          Human-readable error description.

        - `retry_status: BetaManagedAgentsRetryStatusRetrying or BetaManagedAgentsRetryStatusExhausted or BetaManagedAgentsRetryStatusTerminal`

          What the client should do next.

          - `BetaManagedAgentsRetryStatusRetrying object`

            The server is retrying automatically. Client should wait; the same error type may fire again as retrying, then once as exhausted when the retry budget runs out.

          - `BetaManagedAgentsRetryStatusExhausted object`

            This turn is dead and the session returns to idle. Client may send a new prompt. User messages that the agent has not yet read stay queued for a later turn. If the session has `async_tools` enabled, it can stay `running` with no time limit. The client can send a new prompt before it goes idle, which can end open tool calls. It can also go idle with `requires_action` if a tool call still waits on the client.

          - `BetaManagedAgentsRetryStatusTerminal object`

            The session encountered a terminal error and will transition to `terminated` state.

      - `BetaManagedAgentsCompactionLimitReachedErrorObject object`

        The turn stopped because the context was compacted the maximum number of times in a row without the model producing a message or a tool call, not because a request failed. The thread goes idle with `stop_reason: retries_exhausted` (a child thread then terminates); the next `user.message` starts a new turn. If the session has `async_tools` enabled, the thread can stay `running` first. It can also go idle with `requires_action`, without terminating, if a tool call still waits on the client.

        - `type: "compaction_limit_reached_error"`

        - `message: string`

          Human-readable error description.

        - `retry_status: BetaManagedAgentsRetryStatusRetrying or BetaManagedAgentsRetryStatusExhausted or BetaManagedAgentsRetryStatusTerminal`

          What the client should do next.

          - `BetaManagedAgentsRetryStatusRetrying object`

            The server is retrying automatically. Client should wait; the same error type may fire again as retrying, then once as exhausted when the retry budget runs out.

          - `BetaManagedAgentsRetryStatusExhausted object`

            This turn is dead and the session returns to idle. Client may send a new prompt. User messages that the agent has not yet read stay queued for a later turn. If the session has `async_tools` enabled, it can stay `running` with no time limit. The client can send a new prompt before it goes idle, which can end open tool calls. It can also go idle with `requires_action` if a tool call still waits on the client.

          - `BetaManagedAgentsRetryStatusTerminal object`

            The session encountered a terminal error and will transition to `terminated` state.

      - `BetaManagedAgentsS3AccessDeniedErrorObject object`

        S3 refused the sandbox's execution role, or the bucket does not belong to the account that created the session. No tool runs in the sandbox until it starts successfully.

        - `type: "s3_access_denied_error"`

        - `message: string`

          Human-readable error description.

        - `path: string or null`

          The `mount_path` of the entry that failed. Null when it could not be identified.

        - `retry_status: BetaManagedAgentsRetryStatusRetrying or BetaManagedAgentsRetryStatusExhausted or BetaManagedAgentsRetryStatusTerminal`

          What the client should do next. Always `exhausted`. Fix the cause before trying again. This error can end a running turn with the stop reason `retries_exhausted`. To retry, send a new message, which tries the mounts and copies again. Messages the session already accepted are kept, so do not send them again. If the session is already idle, it keeps its stop reason, and no `session.status_idle` event follows.

          - `BetaManagedAgentsRetryStatusRetrying object`

            The server is retrying automatically. Client should wait; the same error type may fire again as retrying, then once as exhausted when the retry budget runs out.

          - `BetaManagedAgentsRetryStatusExhausted object`

            This turn is dead and the session returns to idle. Client may send a new prompt. User messages that the agent has not yet read stay queued for a later turn. If the session has `async_tools` enabled, it can stay `running` with no time limit. The client can send a new prompt before it goes idle, which can end open tool calls. It can also go idle with `requires_action` if a tool call still waits on the client.

          - `BetaManagedAgentsRetryStatusTerminal object`

            The session encountered a terminal error and will transition to `terminated` state.

      - `BetaManagedAgentsS3NotFoundErrorObject object`

        The bucket of a mount, or the object of a copy, does not exist. No tool runs in the sandbox until it starts successfully.

        - `type: "s3_not_found_error"`

        - `message: string`

          Human-readable error description.

        - `path: string or null`

          The `mount_path` of the entry that failed. Null when it could not be identified.

        - `retry_status: BetaManagedAgentsRetryStatusRetrying or BetaManagedAgentsRetryStatusExhausted or BetaManagedAgentsRetryStatusTerminal`

          What the client should do next. Always `exhausted`. Fix the cause before trying again. This error can end a running turn with the stop reason `retries_exhausted`. To retry, send a new message, which tries the mounts and copies again. Messages the session already accepted are kept, so do not send them again. If the session is already idle, it keeps its stop reason, and no `session.status_idle` event follows.

          - `BetaManagedAgentsRetryStatusRetrying object`

            The server is retrying automatically. Client should wait; the same error type may fire again as retrying, then once as exhausted when the retry budget runs out.

          - `BetaManagedAgentsRetryStatusExhausted object`

            This turn is dead and the session returns to idle. Client may send a new prompt. User messages that the agent has not yet read stay queued for a later turn. If the session has `async_tools` enabled, it can stay `running` with no time limit. The client can send a new prompt before it goes idle, which can end open tool calls. It can also go idle with `requires_action` if a tool call still waits on the client.

          - `BetaManagedAgentsRetryStatusTerminal object`

            The session encountered a terminal error and will transition to `terminated` state.

      - `BetaManagedAgentsS3MountErrorObject object`

        A mount failed, and no more specific error type describes the cause. It can also be sent, with a null `path`, when the sandbox is not ready in time. No tool runs in the sandbox until it starts successfully.

        - `type: "s3_mount_error"`

        - `message: string`

          Human-readable error description.

        - `path: string or null`

          The `mount_path` of the entry that failed. Null when it could not be identified.

        - `retry_status: BetaManagedAgentsRetryStatusRetrying or BetaManagedAgentsRetryStatusExhausted or BetaManagedAgentsRetryStatusTerminal`

          What the client should do next. Always `exhausted`. Fix the cause, if there is one, before trying again. This error can end a running turn with the stop reason `retries_exhausted`. To retry, send a new message, which tries the mounts and copies again. Messages the session already accepted are kept, so do not send them again. If the session is already idle, it keeps its stop reason, and no `session.status_idle` event follows. If the sandbox stopped while a tool call was running and the retry fails too, create a new session.

          - `BetaManagedAgentsRetryStatusRetrying object`

            The server is retrying automatically. Client should wait; the same error type may fire again as retrying, then once as exhausted when the retry budget runs out.

          - `BetaManagedAgentsRetryStatusExhausted object`

            This turn is dead and the session returns to idle. Client may send a new prompt. User messages that the agent has not yet read stay queued for a later turn. If the session has `async_tools` enabled, it can stay `running` with no time limit. The client can send a new prompt before it goes idle, which can end open tool calls. It can also go idle with `requires_action` if a tool call still waits on the client.

          - `BetaManagedAgentsRetryStatusTerminal object`

            The session encountered a terminal error and will transition to `terminated` state.

      - `BetaManagedAgentsS3CopyErrorObject object`

        A copy failed, and no more specific error type describes the cause. An object over the `s3_object` size limits is one such cause. No tool runs in the sandbox until it starts successfully.

        - `type: "s3_copy_error"`

        - `message: string`

          Human-readable error description.

        - `path: string or null`

          The `mount_path` of the entry that failed. Null when it could not be identified.

        - `retry_status: BetaManagedAgentsRetryStatusRetrying or BetaManagedAgentsRetryStatusExhausted or BetaManagedAgentsRetryStatusTerminal`

          What the client should do next. Always `exhausted`. Fix the cause before trying again. This error can end a running turn with the stop reason `retries_exhausted`. To retry, send a new message, which tries the mounts and copies again. Messages the session already accepted are kept, so do not send them again. If the session is already idle, it keeps its stop reason, and no `session.status_idle` event follows.

          - `BetaManagedAgentsRetryStatusRetrying object`

            The server is retrying automatically. Client should wait; the same error type may fire again as retrying, then once as exhausted when the retry budget runs out.

          - `BetaManagedAgentsRetryStatusExhausted object`

            This turn is dead and the session returns to idle. Client may send a new prompt. User messages that the agent has not yet read stay queued for a later turn. If the session has `async_tools` enabled, it can stay `running` with no time limit. The client can send a new prompt before it goes idle, which can end open tool calls. It can also go idle with `requires_action` if a tool call still waits on the client.

          - `BetaManagedAgentsRetryStatusTerminal object`

            The session encountered a terminal error and will transition to `terminated` state.

      - `BetaManagedAgentsMountPathConflictErrorObject object`

        The `mount_path` of an `s3_mount` or `s3_object` is at, above, or under a mount the sandbox already holds. An `s3_object` under storage kept for this session alone, such as AgentCore session storage, is not a conflict. A retry cannot clear the conflict: create a new session with another path, or change the sandbox.

        - `type: "mount_path_conflict_error"`

        - `message: string`

          Human-readable error description.

        - `path: string or null`

          The `mount_path` of the entry that failed. Null when it could not be identified.

        - `retry_status: BetaManagedAgentsRetryStatusRetrying or BetaManagedAgentsRetryStatusExhausted or BetaManagedAgentsRetryStatusTerminal`

          What the client should do next. Always `exhausted`. Create a new session with another path, or change the sandbox. This error can end a running turn with the stop reason `retries_exhausted`. If the session is already idle, it keeps its stop reason, and no `session.status_idle` event follows.

          - `BetaManagedAgentsRetryStatusRetrying object`

            The server is retrying automatically. Client should wait; the same error type may fire again as retrying, then once as exhausted when the retry budget runs out.

          - `BetaManagedAgentsRetryStatusExhausted object`

            This turn is dead and the session returns to idle. Client may send a new prompt. User messages that the agent has not yet read stay queued for a later turn. If the session has `async_tools` enabled, it can stay `running` with no time limit. The client can send a new prompt before it goes idle, which can end open tool calls. It can also go idle with `requires_action` if a tool call still waits on the client.

          - `BetaManagedAgentsRetryStatusTerminal object`

            The session encountered a terminal error and will transition to `terminated` state.

      - `BetaManagedAgentsWorkingDirectoryErrorObject object`

        `working_directory` does not exist, and the user the session's tools run as may not create it. A retry cannot clear it: create a new session with another path, or change the sandbox.

        - `type: "working_directory_error"`

        - `message: string`

          Human-readable error description.

        - `path: string or null`

          The session's `working_directory`. Null when it could not be identified.

        - `retry_status: BetaManagedAgentsRetryStatusRetrying or BetaManagedAgentsRetryStatusExhausted or BetaManagedAgentsRetryStatusTerminal`

          What the client should do next. Always `exhausted`. Create a new session with another path, or change the sandbox. This error can end a running turn with the stop reason `retries_exhausted`. If the session is already idle, it keeps its stop reason, and no `session.status_idle` event follows.

          - `BetaManagedAgentsRetryStatusRetrying object`

            The server is retrying automatically. Client should wait; the same error type may fire again as retrying, then once as exhausted when the retry budget runs out.

          - `BetaManagedAgentsRetryStatusExhausted object`

            This turn is dead and the session returns to idle. Client may send a new prompt. User messages that the agent has not yet read stay queued for a later turn. If the session has `async_tools` enabled, it can stay `running` with no time limit. The client can send a new prompt before it goes idle, which can end open tool calls. It can also go idle with `requires_action` if a tool call still waits on the client.

          - `BetaManagedAgentsRetryStatusTerminal object`

            The session encountered a terminal error and will transition to `terminated` state.

    - `processed_at: string`

      Timestamp when the error occurred.

      format: date-time

  - `BetaManagedAgentsSessionStatusRescheduledEvent object`

    Indicates the session is recovering from an error state and is rescheduled for execution.

    - `type: "session.status_rescheduled"`

    - `id: string`

      Unique identifier for this event.

    - `processed_at: string`

      Timestamp of status change.

      format: date-time

  - `BetaManagedAgentsSessionStatusRunningEvent object`

    Indicates the session is actively running and the agent is working.

    - `type: "session.status_running"`

    - `id: string`

      Unique identifier for this event.

    - `processed_at: string`

      Timestamp of status change.

      format: date-time

  - `BetaManagedAgentsSessionStatusIdleEvent object`

    Indicates the agent has paused and is awaiting user input.

    - `type: "session.status_idle"`

    - `id: string`

      Unique identifier for this event.

    - `processed_at: string`

      Timestamp of status change.

      format: date-time

    - `stop_details: BetaManagedAgentsSessionRefusalStopDetails or null`

      Structured information about why the session stopped. `null` when there is nothing more to report.

      - `type: "refusal"`

      - `category: "cyber" or "bio" or "frontier_llm" or 3 more or null`

        The policy category that triggered the refusal, or `null` when there is no named category. New values can be added over time.

        - `"cyber"`

        - `"bio"`

        - `"frontier_llm"`

        - `"reasoning_extraction"`

        - `"general_harms"`

        - `"cryptanalysis"`

      - `explanation: string or null`

        Human-readable explanation of the refusal, or `null` when none is available. The wording can change, so do not parse it.

    - `stop_reason: BetaManagedAgentsSessionEndTurn or BetaManagedAgentsSessionRequiresAction or BetaManagedAgentsSessionRetriesExhausted or 2 more`

      - `BetaManagedAgentsSessionEndTurn object`

        The agent completed its turn naturally and is ready for the next user message.

        - `type: "end_turn"`

      - `BetaManagedAgentsSessionRequiresAction object`

        The agent is idle waiting on one or more blocking user-input events (tool confirmation, custom tool result, etc.). Resolving all of them transitions the session back to running. If the session has `async_tools` enabled, it can also go back to running after some of them are resolved, after an accepted `user.message`, or with no input from the client.

        - `type: "requires_action"`

        - `event_ids: array of string`

          The ids of events the agent is blocked on. Resolving fewer than all re-emits `session.status_idle` with the remainder. If the session has `async_tools` enabled, it can go to `running` first, and the next idle event can list other ids. Several idle events can list the same id, so execute each call only once.

      - `BetaManagedAgentsSessionRetriesExhausted object`

        The turn ended because repeated errors exhausted the retry budget or an error escalated to `retry_status: 'exhausted'`.

        - `type: "retries_exhausted"`

      - `BetaManagedAgentsSessionBudgetReached object`

        The agent stopped because the session's tracked list cost reached its budget, or because its usage includes a model with no list price (which the budget cannot measure). Raise the budget to continue — or, if raising is rejected because a model has no list price, remove the budget.

        - `type: "budget_reached"`

      - `BetaManagedAgentsSessionRefusal object`

        The turn ended because the model's response was refused, for example by a safety classifier.

        - `type: "refusal"`

  - `BetaManagedAgentsSessionStatusTerminatedEvent object`

    Indicates the session has terminated, either due to an error or completion.

    - `type: "session.status_terminated"`

    - `id: string`

      Unique identifier for this event.

    - `processed_at: string`

      Timestamp of status change.

      format: date-time

  - `BetaManagedAgentsSessionThreadCreatedEvent object`

    Emitted when a child thread is created. Written to the parent thread's output stream so clients observing the session see child creation.

    - `type: "session.thread_created"`

    - `id: string`

      Unique identifier for this event.

    - `agent_name: string`

      Name of the callable agent the thread runs.

    - `processed_at: string`

      Timestamp when the thread was created.

      format: date-time

    - `session_thread_id: string`

      Public `sthr_` ID of the newly created thread.

    - `workflow_run_id: string or null`

      Identifier of the workflow run that created the thread, or `null` for any other thread.

  - `BetaManagedAgentsSessionThreadStatusRunningEvent object`

    A session thread has begun executing. Emitted on the thread's own stream and cross-posted to the primary stream for child threads.

    - `type: "session.thread_status_running"`

    - `id: string`

      Unique identifier for this event.

    - `agent_name: string`

      Name of the agent the thread runs.

    - `processed_at: string`

      Timestamp of the status transition.

      format: date-time

    - `session_thread_id: string`

      Public sthr_ ID of the thread that started running.

  - `BetaManagedAgentsSessionThreadStatusIdleEvent object`

    A session thread has yielded and is awaiting input. Emitted on the thread's own stream and cross-posted to the primary stream for child threads.

    - `type: "session.thread_status_idle"`

    - `id: string`

      Unique identifier for this event.

    - `agent_name: string`

      Name of the agent the thread runs.

    - `processed_at: string`

      Timestamp of the status transition.

      format: date-time

    - `session_thread_id: string`

      Public sthr_ ID of the thread that went idle.

    - `stop_details: BetaManagedAgentsSessionRefusalStopDetails or null`

      Structured information about why the thread stopped. `null` when there is nothing more to report.

    - `stop_reason: BetaManagedAgentsSessionEndTurn or BetaManagedAgentsSessionRequiresAction or BetaManagedAgentsSessionRetriesExhausted or 2 more`

      - `BetaManagedAgentsSessionEndTurn object`

        The agent completed its turn naturally and is ready for the next user message.

      - `BetaManagedAgentsSessionRequiresAction object`

        The agent is idle waiting on one or more blocking user-input events (tool confirmation, custom tool result, etc.). Resolving all of them transitions the session back to running. If the session has `async_tools` enabled, it can also go back to running after some of them are resolved, after an accepted `user.message`, or with no input from the client.

      - `BetaManagedAgentsSessionRetriesExhausted object`

        The turn ended because repeated errors exhausted the retry budget or an error escalated to `retry_status: 'exhausted'`.

      - `BetaManagedAgentsSessionBudgetReached object`

        The agent stopped because the session's tracked list cost reached its budget, or because its usage includes a model with no list price (which the budget cannot measure). Raise the budget to continue — or, if raising is rejected because a model has no list price, remove the budget.

      - `BetaManagedAgentsSessionRefusal object`

        The turn ended because the model's response was refused, for example by a safety classifier.

  - `BetaManagedAgentsSessionThreadStatusTerminatedEvent object`

    A session thread has terminated and will accept no further input. Emitted on the thread's own stream and cross-posted to the primary stream for child threads.

    - `type: "session.thread_status_terminated"`

    - `id: string`

      Unique identifier for this event.

    - `agent_name: string`

      Name of the agent the thread runs.

    - `processed_at: string`

      Timestamp of the status transition.

      format: date-time

    - `session_thread_id: string`

      Public sthr_ ID of the thread that terminated.

  - `BetaManagedAgentsSessionThreadStatusRescheduledEvent object`

    A session thread hit a transient error and is retrying automatically. Emitted on the thread's own stream and cross-posted to the primary stream for child threads.

    - `type: "session.thread_status_rescheduled"`

    - `id: string`

      Unique identifier for this event.

    - `agent_name: string`

      Name of the agent the thread runs.

    - `processed_at: string`

      Timestamp of the status transition.

      format: date-time

    - `session_thread_id: string`

      Public sthr_ ID of the thread that is retrying.

  - `BetaManagedAgentsBedrockSessionUpdatedEvent object`

    Emitted when a session update changed at least one field. The new configuration applies from the next turn.

    - `type: "session.updated"`

    - `id: string`

      Unique identifier for this event.

      pattern: ^sevt_(local_)?01[1-9A-HJ-NP-Za-km-z]{22}$

    - `processed_at: string`

      Timestamp when the update was applied.

      format: date-time

    - `sent_by: BetaManagedAgentsCallerIdentity or null`

      The caller that made the update. Null when none was recorded.

    - `agent: optional BetaManagedAgentsBedrockSessionAgent`

      The session's effective agent configuration after the update. Present only when the update changed `agent` (tools or mcp_servers); when present it is the full materialised snapshot, not a diff.

      - `type: "agent"`

      - `id: string`

        Unique identifier of the agent.

      - `description: string or null`

        Description of what the agent does. Null if unset.

      - `mcp_servers: array of BetaManagedAgentsGatewayMCPServer`

        MCP servers the agent connects to.

        - `BetaManagedAgentsAWSAgentCoreGatewayMCPServer object`

          MCP server connection through an Amazon Bedrock AgentCore gateway as returned in API responses.

          - `type: "aws_agentcore_gateway"`

          - `gateway_arn: string`

            ARN of the gateway.

          - `name: string`

            Unique name of this server, referenced by mcp_toolset configurations.

      - `model: BetaManagedAgentsModelConfig`

        Model the agent uses.

        - `id: BetaManagedAgentsModel`

          The model that will power your agent.

          See [models](https://docs.anthropic.com/en/docs/models-overview) for additional details and options.

          - `"claude-opus-5-6"`

            Powerful intelligence for coding, knowledge work, and long-running agents

          - `"claude-sonnet-5-6"`

            Efficient model for coding and agents

          - `"claude-fable-5-2"`

            Built for the most ambitious work in coding, enterprise workflows, and the sciences

          - `"claude-haiku-5-5"`

            Fastest model for high-volume, real-time tasks

          - `"claude-sonnet-5-5"`

            Efficient model for coding and agents

          - `"claude-opus-5-5"`

            Powerful intelligence for coding, knowledge work, and long-running agents

          - `"claude-fable-5-1"`

            Frontier intelligence for ambitious tasks across coding, scientific discovery, and enterprise workflows

          - `"claude-sonnet-5"`

            Efficient model for coding and agents

          - `"claude-fable-5"`

            Next generation of intelligence for the hardest knowledge work and coding problems

          - `"claude-opus-5"`

            Powerful intelligence for long-running agents and coding

          - `"claude-opus-4-8"`

            Powerful intelligence for long-running agents and coding

          - `"claude-opus-4-7"`

            Powerful intelligence for long-running agents and coding

          - `"claude-opus-4-6"`

            Powerful intelligence for long-running agents and coding

          - `"claude-sonnet-4-6"`

            Best combination of speed and intelligence

          - `"claude-haiku-4-5"`

          - `"claude-haiku-4-5-20251001"`

          - `"claude-opus-4-5"`

            **Deprecated**: Will reach end-of-life on January 22, 2027. Please migrate to claude-opus-5-5. Visit https://docs.anthropic.com/en/docs/resources/model-deprecations for more information.

            Powerful intelligence for long-running agents and coding

          - `"claude-opus-4-5-20251101"`

            **Deprecated**: Will reach end-of-life on January 22, 2027. Please migrate to claude-opus-5-5. Visit https://docs.anthropic.com/en/docs/resources/model-deprecations for more information.

            Powerful intelligence for long-running agents and coding

          - `string`

        - `effort: optional BetaManagedAgentsEffortLow or BetaManagedAgentsEffortMedium or BetaManagedAgentsEffortHigh or 2 more`

          How hard Claude works on each inference call. One of `low`, `medium`, `high`, `xhigh`, `max`. Always present; resolved to the per-model default at save time when not supplied.

          - `BetaManagedAgentsEffortLow object`

            Low effort. Favors latency over reasoning depth.

            - `type: "low"`

          - `BetaManagedAgentsEffortMedium object`

            Medium effort. Balances latency and reasoning depth.

            - `type: "medium"`

          - `BetaManagedAgentsEffortHigh object`

            High effort. Favors reasoning depth.

            - `type: "high"`

          - `BetaManagedAgentsEffortXHigh object`

            Extra-high effort. Not all models accept this level.

            - `type: "xhigh"`

          - `BetaManagedAgentsEffortMax object`

            Maximum effort. Favors reasoning depth over latency.

            - `type: "max"`

        - `inference_geo: optional string`

          Geographic region for model inference. When unset, requests fall through to the workspace's default_inference_geo.

        - `speed: optional "standard" or "fast"`

          Inference speed mode. `fast` provides significantly faster output token generation at premium pricing. Defaults to `standard`. Not all models support `fast`; invalid combinations are rejected at create time.

          - `"standard"`

          - `"fast"`

      - `multiagent: BetaManagedAgentsBedrockSessionMultiagent or null`

        Resolved multiagent orchestration configuration. Null when the agent is single-threaded.

        - `BetaManagedAgentsBedrockSessionMultiagentCoordinator object`

          Resolved coordinator topology with full agent definitions for each roster member.

          - `type: "coordinator"`

          - `agents: array of BetaManagedAgentsBedrockSessionRosterEntry`

            Full `agent` definitions the coordinator may spawn as session threads.

            - `BetaManagedAgentsBedrockSessionThreadAgent object`

              Resolved `agent` definition for a single `session_thread` on Amazon Bedrock. Snapshot of the agent at thread creation time. The multiagent roster is not repeated here; read it from the session's `agent`.

              - `type: "agent"`

              - `id: string`

                Unique identifier of the agent.

              - `description: string or null`

                Description of what the agent does. Null if unset.

              - `mcp_servers: array of BetaManagedAgentsGatewayMCPServer`

                MCP servers the agent connects to.

                - `BetaManagedAgentsAWSAgentCoreGatewayMCPServer object`

                  MCP server connection through an Amazon Bedrock AgentCore gateway as returned in API responses.

              - `model: BetaManagedAgentsModelConfig`

                Model the agent uses.

              - `name: string`

                Human-readable name of the agent.

              - `skills: array of BetaManagedAgentsSandboxSkill`

                Folders of skills available to the agent, with `{session_id}` filled in.

                - `BetaManagedAgentsSandboxPathSkill object`

                  A folder in the session's sandbox that contains skills, as returned in API responses.

                  - `type: "sandbox_path"`

                  - `path: string`

                    Absolute path of the folder.

                - `BetaManagedAgentsS3MountSkill object`

                  An S3 folder that contains skills, as returned in API responses.

                  - `type: "s3_mount"`

                  - `mount_path: string`

                    Where the folder is mounted in the sandbox.

                  - `region: string`

                    AWS Region of the bucket.

                  - `s3_uri: string`

                    The S3 folder, with exactly one trailing `/`. `{session_id}` is returned as written.

              - `system: string or null`

                System prompt. Null if unset.

              - `tools: array of BetaManagedAgentsBedrockAgentTool`

                Tool configurations available to the agent.

                - `BetaManagedAgentsAgentToolset20260401 object`

                  - `type: "agent_toolset_20260401"`

                  - `configs: array of BetaManagedAgentsAgentToolConfig`

                    - `BetaManagedAgentsBashToolConfig object`

                      Configuration for the bash tool.

                      - `type: "bash"`

                      - `enabled: boolean`

                      - `name: "bash"`

                      - `permission_policy: BetaManagedAgentsAlwaysAllowPolicy or BetaManagedAgentsAlwaysAskPolicy or BetaManagedAgentsAutoPolicy`

                        Permission policy for tool execution.

                        - `BetaManagedAgentsAlwaysAllowPolicy object`

                          Tool calls are automatically approved without user confirmation.

                          - `type: "always_allow"`

                        - `BetaManagedAgentsAlwaysAskPolicy object`

                          Tool calls require user confirmation before execution.

                          - `type: "always_ask"`

                        - `BetaManagedAgentsAutoPolicy object`

                          The server decides each tool call individually: it judges, from the tool, its input, and the session content so far, whether the call is safe to execute or high-risk, and evaluates it to allow when judged safe and to deny when judged high-risk. A call the server cannot reach a judgement on evaluates to ask, or for some causes to deny, for example when the organization is out of credits or has reached a spend limit.

                          - `type: "auto"`

                    - `BetaManagedAgentsEditToolConfig object`

                      Configuration for the edit tool.

                      - `type: "edit"`

                      - `enabled: boolean`

                      - `name: "edit"`

                      - `permission_policy: BetaManagedAgentsAlwaysAllowPolicy or BetaManagedAgentsAlwaysAskPolicy or BetaManagedAgentsAutoPolicy`

                        Permission policy for tool execution.

                        - `BetaManagedAgentsAlwaysAllowPolicy object`

                          Tool calls are automatically approved without user confirmation.

                        - `BetaManagedAgentsAlwaysAskPolicy object`

                          Tool calls require user confirmation before execution.

                        - `BetaManagedAgentsAutoPolicy object`

                          The server decides each tool call individually: it judges, from the tool, its input, and the session content so far, whether the call is safe to execute or high-risk, and evaluates it to allow when judged safe and to deny when judged high-risk. A call the server cannot reach a judgement on evaluates to ask, or for some causes to deny, for example when the organization is out of credits or has reached a spend limit.

                    - `BetaManagedAgentsReadToolConfig object`

                      Configuration for the read tool.

                      - `type: "read"`

                      - `enabled: boolean`

                      - `name: "read"`

                      - `permission_policy: BetaManagedAgentsAlwaysAllowPolicy or BetaManagedAgentsAlwaysAskPolicy or BetaManagedAgentsAutoPolicy`

                        Permission policy for tool execution.

                        - `BetaManagedAgentsAlwaysAllowPolicy object`

                          Tool calls are automatically approved without user confirmation.

                        - `BetaManagedAgentsAlwaysAskPolicy object`

                          Tool calls require user confirmation before execution.

                        - `BetaManagedAgentsAutoPolicy object`

                          The server decides each tool call individually: it judges, from the tool, its input, and the session content so far, whether the call is safe to execute or high-risk, and evaluates it to allow when judged safe and to deny when judged high-risk. A call the server cannot reach a judgement on evaluates to ask, or for some causes to deny, for example when the organization is out of credits or has reached a spend limit.

                    - `BetaManagedAgentsWriteToolConfig object`

                      Configuration for the write tool.

                      - `type: "write"`

                      - `enabled: boolean`

                      - `name: "write"`

                      - `permission_policy: BetaManagedAgentsAlwaysAllowPolicy or BetaManagedAgentsAlwaysAskPolicy or BetaManagedAgentsAutoPolicy`

                        Permission policy for tool execution.

                        - `BetaManagedAgentsAlwaysAllowPolicy object`

                          Tool calls are automatically approved without user confirmation.

                        - `BetaManagedAgentsAlwaysAskPolicy object`

                          Tool calls require user confirmation before execution.

                        - `BetaManagedAgentsAutoPolicy object`

                          The server decides each tool call individually: it judges, from the tool, its input, and the session content so far, whether the call is safe to execute or high-risk, and evaluates it to allow when judged safe and to deny when judged high-risk. A call the server cannot reach a judgement on evaluates to ask, or for some causes to deny, for example when the organization is out of credits or has reached a spend limit.

                    - `BetaManagedAgentsGlobToolConfig object`

                      Configuration for the glob tool.

                      - `type: "glob"`

                      - `enabled: boolean`

                      - `name: "glob"`

                      - `permission_policy: BetaManagedAgentsAlwaysAllowPolicy or BetaManagedAgentsAlwaysAskPolicy or BetaManagedAgentsAutoPolicy`

                        Permission policy for tool execution.

                        - `BetaManagedAgentsAlwaysAllowPolicy object`

                          Tool calls are automatically approved without user confirmation.

                        - `BetaManagedAgentsAlwaysAskPolicy object`

                          Tool calls require user confirmation before execution.

                        - `BetaManagedAgentsAutoPolicy object`

                          The server decides each tool call individually: it judges, from the tool, its input, and the session content so far, whether the call is safe to execute or high-risk, and evaluates it to allow when judged safe and to deny when judged high-risk. A call the server cannot reach a judgement on evaluates to ask, or for some causes to deny, for example when the organization is out of credits or has reached a spend limit.

                    - `BetaManagedAgentsGrepToolConfig object`

                      Configuration for the grep tool.

                      - `type: "grep"`

                      - `enabled: boolean`

                      - `name: "grep"`

                      - `permission_policy: BetaManagedAgentsAlwaysAllowPolicy or BetaManagedAgentsAlwaysAskPolicy or BetaManagedAgentsAutoPolicy`

                        Permission policy for tool execution.

                        - `BetaManagedAgentsAlwaysAllowPolicy object`

                          Tool calls are automatically approved without user confirmation.

                        - `BetaManagedAgentsAlwaysAskPolicy object`

                          Tool calls require user confirmation before execution.

                        - `BetaManagedAgentsAutoPolicy object`

                          The server decides each tool call individually: it judges, from the tool, its input, and the session content so far, whether the call is safe to execute or high-risk, and evaluates it to allow when judged safe and to deny when judged high-risk. A call the server cannot reach a judgement on evaluates to ask, or for some causes to deny, for example when the organization is out of credits or has reached a spend limit.

                    - `BetaManagedAgentsWebFetchToolConfig object`

                      Configuration for the web_fetch tool.

                      - `type: "web_fetch"`

                      - `enabled: boolean`

                      - `name: "web_fetch"`

                      - `permission_policy: BetaManagedAgentsAlwaysAllowPolicy or BetaManagedAgentsAlwaysAskPolicy or BetaManagedAgentsAutoPolicy`

                        Permission policy for tool execution.

                        - `BetaManagedAgentsAlwaysAllowPolicy object`

                          Tool calls are automatically approved without user confirmation.

                        - `BetaManagedAgentsAlwaysAskPolicy object`

                          Tool calls require user confirmation before execution.

                        - `BetaManagedAgentsAutoPolicy object`

                          The server decides each tool call individually: it judges, from the tool, its input, and the session content so far, whether the call is safe to execute or high-risk, and evaluates it to allow when judged safe and to deny when judged high-risk. A call the server cannot reach a judgement on evaluates to ask, or for some causes to deny, for example when the organization is out of credits or has reached a spend limit.

                      - `url_sources: BetaManagedAgentsWebFetchURLSources or null`

                        Which sources contribute URLs the tool may fetch, always in the object form. Null when not set, which allows every source.

                        - `client_tool_results: BetaManagedAgentsWebFetchURLSourceToolFilter or null`

                          Which custom tools' results contribute URLs that may be fetched. Null when not set, which allows every custom tool's results.

                          - `BetaManagedAgentsWebFetchURLSourceAll object`

                            Every URL from this source may be fetched. This is the default.

                            - `type: "all"`

                          - `BetaManagedAgentsWebFetchURLSourceNone object`

                            This source contributes no URLs that may be fetched.

                            - `type: "none"`

                          - `BetaManagedAgentsWebFetchURLSourceOnly object`

                            Only the named tools' results contribute URLs that may be fetched.

                            - `type: "only"`

                            - `tools: array of BetaManagedAgentsWebFetchURLSourceToolReference`

                              The tools whose results contribute. Between 1 and 128 entries, each with a different name. An empty list is rejected; use "none" to allow no tool's results.

                              - `type: "tool_reference"`

                                Must be "tool_reference".

                              - `name: string`

                                Name of the tool. Compared exactly, so upper and lower case letters are different.

                                minLength: 1, maxLength: 128

                          - `BetaManagedAgentsWebFetchURLSourceExcept object`

                            Every tool's results contribute URLs that may be fetched, except the named tools' results.

                            - `type: "except"`

                            - `tools: array of BetaManagedAgentsWebFetchURLSourceToolReference`

                              The tools whose results do not contribute. Between 1 and 128 entries, each with a different name. An empty list is rejected; use "all" to leave out no tool's results.

                              - `type: "tool_reference"`

                                Must be "tool_reference".

                              - `name: string`

                                Name of the tool. Compared exactly, so upper and lower case letters are different.

                                minLength: 1, maxLength: 128

                        - `server_tool_results: BetaManagedAgentsWebFetchURLSourceToolFilter or null`

                          Which of the web_search and web_fetch tools' results contribute URLs that may be fetched. Null when not set, which allows both.

                        - `user_input: BetaManagedAgentsWebFetchURLSourceUserInput or null`

                          Whether URLs in the text of user messages may be fetched. Null when not set, which allows them.

                          - `BetaManagedAgentsWebFetchURLSourceAll object`

                            Every URL from this source may be fetched. This is the default.

                          - `BetaManagedAgentsWebFetchURLSourceNone object`

                            This source contributes no URLs that may be fetched.

                      - `allowed_domains: optional array of string`

                      - `blocked_domains: optional array of string`

                      - `max_content_tokens: optional number or null`

                        format: int32

                    - `BetaManagedAgentsWebSearchToolConfig object`

                      Configuration for the web_search tool.

                      - `type: "web_search"`

                      - `enabled: boolean`

                      - `name: "web_search"`

                      - `permission_policy: BetaManagedAgentsAlwaysAllowPolicy or BetaManagedAgentsAlwaysAskPolicy or BetaManagedAgentsAutoPolicy`

                        Permission policy for tool execution.

                        - `BetaManagedAgentsAlwaysAllowPolicy object`

                          Tool calls are automatically approved without user confirmation.

                        - `BetaManagedAgentsAlwaysAskPolicy object`

                          Tool calls require user confirmation before execution.

                        - `BetaManagedAgentsAutoPolicy object`

                          The server decides each tool call individually: it judges, from the tool, its input, and the session content so far, whether the call is safe to execute or high-risk, and evaluates it to allow when judged safe and to deny when judged high-risk. A call the server cannot reach a judgement on evaluates to ask, or for some causes to deny, for example when the organization is out of credits or has reached a spend limit.

                      - `allowed_domains: optional array of string`

                      - `blocked_domains: optional array of string`

                      - `user_location: optional BetaManagedAgentsUserLocation or null`

                        Approximate user location for search result localization.

                        - `type: "approximate"`

                          Location precision. Only "approximate" is supported.

                        - `city: optional string or null`

                          City name.

                          minLength: 1, maxLength: 255

                        - `country: optional string or null`

                          Two-letter ISO 3166-1 country code, uppercase.

                          pattern: ^[A-Z]{2}$

                        - `region: optional string or null`

                          Region or state name.

                          minLength: 1, maxLength: 255

                        - `timezone: optional string or null`

                          IANA timezone identifier, e.g. "America/Los_Angeles".

                          minLength: 1, maxLength: 255

                  - `default_config: BetaManagedAgentsAgentToolsetDefaultConfig`

                    Resolved default configuration for agent tools.

                    - `enabled: boolean`

                    - `permission_policy: BetaManagedAgentsAlwaysAllowPolicy or BetaManagedAgentsAlwaysAskPolicy or BetaManagedAgentsAutoPolicy`

                      Permission policy for tool execution.

                      - `BetaManagedAgentsAlwaysAllowPolicy object`

                        Tool calls are automatically approved without user confirmation.

                      - `BetaManagedAgentsAlwaysAskPolicy object`

                        Tool calls require user confirmation before execution.

                      - `BetaManagedAgentsAutoPolicy object`

                        The server decides each tool call individually: it judges, from the tool, its input, and the session content so far, whether the call is safe to execute or high-risk, and evaluates it to allow when judged safe and to deny when judged high-risk. A call the server cannot reach a judgement on evaluates to ask, or for some causes to deny, for example when the organization is out of credits or has reached a spend limit.

                - `BetaManagedAgentsMCPToolset object`

                  - `type: "mcp_toolset"`

                  - `configs: array of BetaManagedAgentsMCPToolConfig`

                    - `enabled: boolean`

                    - `name: string`

                    - `permission_policy: BetaManagedAgentsAlwaysAllowPolicy or BetaManagedAgentsAlwaysAskPolicy or BetaManagedAgentsAutoPolicy`

                      Permission policy for tool execution.

                      - `BetaManagedAgentsAlwaysAllowPolicy object`

                        Tool calls are automatically approved without user confirmation.

                      - `BetaManagedAgentsAlwaysAskPolicy object`

                        Tool calls require user confirmation before execution.

                      - `BetaManagedAgentsAutoPolicy object`

                        The server decides each tool call individually: it judges, from the tool, its input, and the session content so far, whether the call is safe to execute or high-risk, and evaluates it to allow when judged safe and to deny when judged high-risk. A call the server cannot reach a judgement on evaluates to ask, or for some causes to deny, for example when the organization is out of credits or has reached a spend limit.

                  - `default_config: BetaManagedAgentsMCPToolsetDefaultConfig`

                    Resolved default configuration for all tools from an MCP server.

                    - `enabled: boolean`

                    - `permission_policy: BetaManagedAgentsAlwaysAllowPolicy or BetaManagedAgentsAlwaysAskPolicy or BetaManagedAgentsAutoPolicy`

                      Permission policy for tool execution.

                      - `BetaManagedAgentsAlwaysAllowPolicy object`

                        Tool calls are automatically approved without user confirmation.

                      - `BetaManagedAgentsAlwaysAskPolicy object`

                        Tool calls require user confirmation before execution.

                      - `BetaManagedAgentsAutoPolicy object`

                        The server decides each tool call individually: it judges, from the tool, its input, and the session content so far, whether the call is safe to execute or high-risk, and evaluates it to allow when judged safe and to deny when judged high-risk. A call the server cannot reach a judgement on evaluates to ask, or for some causes to deny, for example when the organization is out of credits or has reached a spend limit.

                  - `mcp_server_name: string`

                - `BetaManagedAgentsCustomTool object`

                  A custom tool as returned in API responses.

                  - `type: "custom"`

                  - `description: string`

                  - `input_schema: BetaManagedAgentsCustomToolInputSchema`

                    JSON Schema for custom tool input parameters.

                    - `type: "object"`

                    - `properties: optional map[unknown] or null`

                    - `required: optional array of string or null`

                  - `name: string`

                  - `permission_policy: optional BetaManagedAgentsAlwaysAllowPolicy or BetaManagedAgentsAlwaysAskPolicy or BetaManagedAgentsAutoPolicy`

                    Permission policy for this tool. Can be absent when none was set, which means always_allow.

                    - `BetaManagedAgentsAlwaysAllowPolicy object`

                      Tool calls are automatically approved without user confirmation.

                    - `BetaManagedAgentsAlwaysAskPolicy object`

                      Tool calls require user confirmation before execution.

                    - `BetaManagedAgentsAutoPolicy object`

                      The server decides each tool call individually: it judges, from the tool, its input, and the session content so far, whether the call is safe to execute or high-risk, and evaluates it to allow when judged safe and to deny when judged high-risk. A call the server cannot reach a judgement on evaluates to ask, or for some causes to deny, for example when the organization is out of credits or has reached a spend limit.

                - `BetaManagedAgentsMemoryToolset20261030 object`

                  The memory toolset of an agent, with every default filled in.

                  - `type: "memory_toolset_20261030"`

                  - `configs: array of BetaManagedAgentsMemoryToolConfig`

                    The entries the request sent, in its order. Empty if it sent none.

                    - `type: BetaManagedAgentsMemoryToolName`

                      The same value as `name`.

                      - `"memory_list"`

                      - `"memory_read"`

                      - `"memory_search"`

                      - `"memory_write"`

                      - `"memory_str_replace"`

                      - `"memory_append"`

                      - `"memory_delete"`

                    - `enabled: boolean`

                    - `name: BetaManagedAgentsMemoryToolName`

                      Memory tool identifier. `memory_list`, `memory_read` and `memory_search` read. `memory_write`, `memory_str_replace`, `memory_append` and `memory_delete` write.

                    - `permission_policy: BetaManagedAgentsAlwaysAllowPolicy or BetaManagedAgentsAlwaysAskPolicy or BetaManagedAgentsAutoPolicy`

                      Permission policy for tool execution.

                      - `BetaManagedAgentsAlwaysAllowPolicy object`

                        Tool calls are automatically approved without user confirmation.

                      - `BetaManagedAgentsAlwaysAskPolicy object`

                        Tool calls require user confirmation before execution.

                      - `BetaManagedAgentsAutoPolicy object`

                        The server decides each tool call individually: it judges, from the tool, its input, and the session content so far, whether the call is safe to execute or high-risk, and evaluates it to allow when judged safe and to deny when judged high-risk. A call the server cannot reach a judgement on evaluates to ask, or for some causes to deny, for example when the organization is out of credits or has reached a spend limit.

                  - `default_config: BetaManagedAgentsAgentToolsetDefaultConfig`

                    Resolved default configuration for agent tools.

              - `version: number`

                Version of the agent the snapshot was taken from.

                format: int32

      - `name: string`

        Human-readable name of the agent.

      - `skills: array of BetaManagedAgentsSandboxSkill`

        Folders of skills available to the agent, with `{session_id}` filled in.

        - `BetaManagedAgentsSandboxPathSkill object`

          A folder in the session's sandbox that contains skills, as returned in API responses.

        - `BetaManagedAgentsS3MountSkill object`

          An S3 folder that contains skills, as returned in API responses.

      - `system: string or null`

        System prompt. Null if unset.

      - `tools: array of BetaManagedAgentsBedrockAgentTool`

        Tool configurations available to the agent.

        - `BetaManagedAgentsAgentToolset20260401 object`

        - `BetaManagedAgentsMCPToolset object`

        - `BetaManagedAgentsCustomTool object`

          A custom tool as returned in API responses.

        - `BetaManagedAgentsMemoryToolset20261030 object`

          The memory toolset of an agent, with every default filled in.

      - `version: number`

        Version of the agent the session was created from.

        format: int32

    - `budget: optional BetaManagedAgentsBudgetLimit or null`

      The session's budget after the update: the new budget when set or replaced, or null when the update removed it. Present only when the update changed the budget.

      - `type: "limit"`

      - `max_list_cost: BetaMonetaryAmount`

        Maximum list cost the session may accrue. List price is used regardless of any negotiated discount, so the cap fires at or before the actual charge.

        - `amount: string`

          Amount in minor units of the currency, as an integer decimal string with no leading zeros: "2500" is $25.00 and "50" is fifty cents. A string rather than a number so no float rounding is ever applied.

          maxLength: 19, pattern: ^(0|[1-9]\d*)$

        - `currency: BetaCurrency`

          Uppercase ISO-4217 currency code. `USD` is the only currency currently supported; the accepted set is closed and grows only when a new currency is priced.

    - `metadata: optional map[string]`

      The session's full metadata after the update, when this field has entries. If the field is absent or `{}`, the metadata did not change or was cleared. To get the metadata, read the session.

    - `title: optional string`

      The session's new title. Present only when the update changed it.

  - `BetaManagedAgentsSessionDeletedEvent object`

    Emitted when a session has been deleted. Terminates any active event stream — no further events will be emitted for this session.

    - `type: "session.deleted"`

    - `id: string`

      Unique identifier for this event.

    - `processed_at: string`

      Timestamp when the session was deleted.

      format: date-time

  - `BetaManagedAgentsSessionUsageEvent object`

    Periodic snapshot of the session's cumulative usage and tracked list cost.

    - `type: "session.usage"`

    - `id: string`

      Unique identifier for this event.

    - `processed_at: string`

      Timestamp when the snapshot was taken.

      format: date-time

    - `usage: BetaManagedAgentsSessionUsageSnapshot`

      The session's cumulative usage at the snapshot time.

      - `active_seconds: optional number`

        Cumulative time in seconds during which the session had at least one thread in running status. Overlapping activity from concurrent threads is counted once. This is the duration the session's runtime cost is priced on.

        format: double

      - `cache_creation: optional BetaManagedAgentsCacheCreationUsage`

        Tokens used to create prompt cache entries, broken down by cache TTL.

        - `ephemeral_1h_input_tokens: optional number`

          Tokens used to create 1-hour ephemeral cache entries.

          format: int64

        - `ephemeral_5m_input_tokens: optional number`

          Tokens used to create 5-minute ephemeral cache entries.

          format: int64

      - `cache_read_input_tokens: optional number`

        Total tokens read from prompt cache.

        format: int64

      - `input_tokens: optional number`

        Total input tokens consumed across all turns.

        format: int64

      - `list_cost: optional BetaMonetaryAmount`

        Cumulative list cost of the session across all turns, priced at public list rates.

      - `output_tokens: optional number`

        Total output tokens generated across all turns.

        format: int64

      - `server_tool_use: optional BetaManagedAgentsServerToolUsage`

        Cumulative server-executed tool usage across all turns.

        - `web_fetch_requests: optional number`

          Number of server-executed web fetch requests.

          format: int32

        - `web_search_requests: optional number`

          Number of server-executed web search requests.

          format: int32

    - `budget: optional BetaManagedAgentsBudgetLimit or null`

      The session's configured budget at the snapshot time, or null when the session has no budget.

  - `BetaManagedAgentsBedrockAgentMCPElicitationEvent object`

    An MCP server needs a person to act before it can finish a tool call, for example to sign in or give consent at a link. MCP calls this an elicitation. The person is the one who signed in through an identity provider and created the session: the `person_actor` in the session's `created_by`. The service sends this event only on a session that a person created and whose agent names a gateway that takes the person's token. On any other session, for example one whose `created_by` is a `role_actor`, a tool call whose MCP server asks ends with an error result.

    Show the request to the person, then send a `user.mcp_elicitation_response` event. Until then, or until a `user.interrupt` reaches the thread, the call waits. Such an interrupt ends the tool call with an error result, and the service applies no answer after it. The wait has no default answer and no time limit, but you can answer only while the session accepts events: a terminated or archived session accepts none. If the person needs a new link, send `accept`. A new link comes only if the MCP server asks again.

    Act on this event when it arrives. Do not wait for `session.status_idle`, which comes only when every thread is idle. The `session.thread_status_idle` event of the waiting thread has `stop_reason.type` `requires_action`, and its `stop_reason.event_ids` holds this event's id.

    - `type: "agent.mcp_elicitation"`

    - `id: string`

      Identifier for this event. A child thread's event has two copies, one in each stream, with the same id. A `user.mcp_elicitation_response` names it in `mcp_elicitation_id`.

      pattern: ^sevt_(local_)?01[1-9A-HJ-NP-Za-km-z]{22}$

    - `mcp_server_name: string`

      Name of the MCP server that asks. It is the same name as on the `agent.mcp_tool_use` event of the waiting call, and it names an entry of `mcp_servers` on the agent whose thread made the call.

    - `mcp_tool_use_id: string`

      The id of the `agent.mcp_tool_use` event of the waiting call. That event has the tool's name. If a child thread made the call, that event may be in the child thread's stream and not in the primary thread's stream. On the primary thread's copy of this event, `session_thread_id` names that thread.

      pattern: ^sevt_(local_)?01[1-9A-HJ-NP-Za-km-z]{22}$

    - `processed_at: string`

      Timestamp when this event was processed.

      format: date-time

    - `request: BetaManagedAgentsBedrockMCPElicitationRequest`

      What the MCP server asks the person to do.

      - `BetaManagedAgentsBedrockMCPElicitationURLRequest object`

        A link that the MCP server asks the person to open. The MCP server writes both the link and the message, and the service checks the form of the link and its host, not the page that it leads to. Every AWS account shares that host, so the host does not show who made the link or where it leads. Treat the link and the message as untrusted content from the MCP server. Show the person the whole link and which MCP server asks (`mcp_server_name` on the `agent.mcp_elicitation` event). Do not fetch or open the link until the person chooses to. Open it in a browser view that neither your application nor a model can read.

        - `type: "url"`

        - `message: string`

          Plain text from the MCP server, at most 10,000 characters. Empty when the MCP server gave none. The service takes the link out of this text: a word that holds the link's host reads `[link removed]`, and the whole text reads `[link removed]` when another word holds a part of the link that can be secret. Show it as plain text. Do not turn any address in it into a clickable link.

        - `url: string or null`

          The link, an `https` address of at most 8,192 bytes on the host `bedrock-agentcore.{region}.amazonaws.com`, where `{region}` is the AWS Region in the gateway's `gateway_arn`, with no port, user name or password. Only the person who created the session can read it. Every other caller gets null: to get the link, your application must read this event while signed in as that person.

    - `session_thread_id: string or null`

      The id of the child thread that made the call. It has a value only on the copy of this event in the primary thread's stream. Null on the child thread's own stream, and when the primary thread made the call. Both copies have the same `id`, so answer once.

      pattern: ^sthr_(local_)?01[1-9A-HJ-NP-Za-km-z]{22}$

  - `BetaManagedAgentsBedrockUserMCPElicitationResponseEvent object`

    An answer to an `agent.mcp_elicitation`, as the service returns it. The event list holds only the answer that the service applied. The response to your send-events request holds this event for every answer, even for an answer that the service did not apply.

    - `type: "user.mcp_elicitation_response"`

    - `id: string`

      Unique identifier for this event.

      pattern: ^sevt_(local_)?01[1-9A-HJ-NP-Za-km-z]{22}$

    - `mcp_elicitation_id: string`

      The id of the `agent.mcp_elicitation` event that this answers.

      pattern: ^sevt_(local_)?01[1-9A-HJ-NP-Za-km-z]{22}$

    - `processed_at: string or null`

      Timestamp when the service applied the answer. Null until then, so it is always null in the response to your send-events request.

      format: date-time

    - `response: BetaManagedAgentsBedrockMCPElicitationResponse`

      The answer. More types can be added: if you read a type that you do not recognize, treat the elicitation as answered.

      - `BetaManagedAgentsBedrockMCPElicitationAccept object`

        Send this in any of three cases: your application has completed the consent (see the parameters of `user.mcp_elicitation_response`), the person has already given the same consent at a different link, or the person needs a new link. The service then makes the tool call again with the same input, and writes no second `agent.mcp_tool_use` event. If the tool is by then removed or disabled, or the `mcp_servers` entry of that name has changed, the service does not make the call, and the tool call ends with an error result. If the first call already changed something, that change can happen twice. `accept` does not show that the consent succeeded: only the MCP server knows that, and it can ask again with a new `agent.mcp_elicitation`.

        - `type: "accept"`

      - `BetaManagedAgentsBedrockMCPElicitationDecline object`

        The person said no. The tool call ends with an error result.

        - `type: "decline"`

      - `BetaManagedAgentsBedrockMCPElicitationCancel object`

        The person left without choosing. The tool call ends with an error result.

        - `type: "cancel"`

    - `sent_by: BetaManagedAgentsCallerIdentity or null`

      The caller that sent this event. Null when no sender was recorded.

    - `session_thread_id: string or null`

      The id of the child thread that waited. Null if the primary thread made the call. It can also be null in the response to your send-events request, for an answer that the service did not apply. This event is in the primary thread's stream.

      pattern: ^sthr_(local_)?01[1-9A-HJ-NP-Za-km-z]{22}$

  - `BetaManagedAgentsSpanModelRequestStartEvent object`

    Emitted when a model request is initiated by the agent.

    - `type: "span.model_request_start"`

    - `id: string`

      Unique identifier for this event.

    - `processed_at: string`

      Timestamp when the model request started.

      format: date-time

  - `BetaManagedAgentsSpanModelRequestEndEvent object`

    Emitted when a model request completes.

    - `type: "span.model_request_end"`

    - `id: string`

      Unique identifier for this event.

    - `is_error: boolean or null`

      Whether the model request resulted in an error.

    - `model_request_start_id: string`

      The id of the corresponding `span.model_request_start` event.

    - `model_usage: BetaManagedAgentsSpanModelUsage`

      Token usage for this model request.

      - `cache_creation_input_tokens: number`

        Tokens used to create prompt cache in this request.

        format: int32

      - `cache_read_input_tokens: number`

        Tokens read from prompt cache in this request.

        format: int32

      - `input_tokens: number`

        Input tokens consumed by this request.

        format: int32

      - `output_tokens: number`

        Output tokens generated by this request.

        format: int32

      - `speed: optional "standard" or "fast" or null`

        Inference speed tier this request actually ran at. Mirrors `usage.speed` on /v1/messages. Only present when the fast-mode beta is active.

        - `"standard"`

        - `"fast"`

    - `processed_at: string`

      Timestamp when the model request completed.

      format: date-time

  - `BetaManagedAgentsSpanOutcomeEvaluationStartEvent object`

    Emitted when an outcome evaluation cycle begins.

    - `type: "span.outcome_evaluation_start"`

    - `id: string`

      Unique identifier for this event.

    - `iteration: number`

      0-indexed revision cycle. 0 is the first evaluation; 1 is the re-evaluation after the first revision; etc.

      format: int32

    - `outcome_id: string`

      The `outc_` ID of the outcome being evaluated.

    - `processed_at: string`

      Timestamp when outcome evaluation started.

      format: date-time

  - `BetaManagedAgentsSpanOutcomeEvaluationOngoingEvent object`

    Periodic heartbeat emitted while an outcome evaluation cycle is in progress. Distinguishes 'evaluation is actively running' from 'evaluation is stuck' between the corresponding `span.outcome_evaluation_start` and `span.outcome_evaluation_end` events.

    - `type: "span.outcome_evaluation_ongoing"`

    - `id: string`

      Unique identifier for this event.

    - `iteration: number`

      0-indexed revision cycle, matching the corresponding `span.outcome_evaluation_start`.

      format: int32

    - `outcome_id: string`

      The `outc_` ID of the outcome being evaluated.

    - `processed_at: string`

      Timestamp when this heartbeat was emitted.

      format: date-time

  - `BetaManagedAgentsSpanOutcomeEvaluationEndEvent object`

    Emitted when an outcome evaluation cycle completes. Carries the verdict and aggregate token usage. A verdict of `needs_revision` means another evaluation cycle follows; `satisfied`, `max_iterations_reached`, `failed`, or `interrupted` are terminal — no further evaluation cycles follow.

    - `type: "span.outcome_evaluation_end"`

    - `id: string`

      Unique identifier for this event.

    - `explanation: string`

      Human-readable explanation of the verdict. For `needs_revision`, describes which criteria failed and why.

    - `iteration: number`

      0-indexed revision cycle, matching the corresponding `span.outcome_evaluation_start`.

      format: int32

    - `outcome_evaluation_start_id: string`

      The id of the corresponding `span.outcome_evaluation_start` event.

    - `outcome_id: string`

      The `outc_` ID of the outcome being evaluated.

    - `processed_at: string`

      Timestamp when outcome evaluation ended.

      format: date-time

    - `result: string`

      Evaluation verdict. 'satisfied': criteria met, session goes idle. 'needs_revision': criteria not met, another revision cycle follows. 'max_iterations_reached': evaluation budget exhausted with criteria still unmet — one final acknowledgment turn follows before the session goes idle, but no further evaluation runs. 'failed': grader determined the rubric does not apply to the deliverables. 'interrupted': user sent an interrupt while evaluation was in progress.

    - `usage: BetaManagedAgentsSpanModelUsage`

      Aggregate token usage for this evaluation cycle. Sums across all grader model requests within the cycle.

  - `BetaManagedAgentsStartEvent object`

    Opens a preview of a buffered event. Carries the previewed event's type and id only. Followed by zero or more event_delta events with the same event id, normally concluded by the buffered event carrying that id. If the producing model request ends without that event (an error or interrupt mid-stream), its terminal span.model_request_end closes the preview. Only sent on stream connections that opt in via event_deltas; never appears in event history.

    - `type: "event_start"`

    - `event: BetaManagedAgentsStartEventPreview`

      The previewed event's type and id. The event type determines which delta types the preview's event_delta events carry: agent.message events stream content_delta fragments; agent.thinking previews are start-only — no deltas follow, and the buffered agent.thinking with the same id concludes them.

      - `BetaManagedAgentsAgentMessagePreview object`

        - `type: "agent.message"`

        - `id: string`

          The id the buffered agent.message will carry if it is emitted. Matches the event_id on this preview's event_delta events.

      - `BetaManagedAgentsAgentThinkingPreview object`

        - `type: "agent.thinking"`

        - `id: string`

          The id the buffered agent.thinking will carry if it is emitted. Start-only — no event_delta events follow.

  - `BetaManagedAgentsDeltaEvent object`

    An incremental update to an event that is still being streamed. Deltas are best-effort and may stop early; when the buffered event with id == event_id is produced it carries the complete content. A model request that ends early (an error or interrupt) produces no buffered event — its terminal span.model_request_end closes the preview. Only sent on stream connections that opt in via event_deltas; never appears in event history.

    - `type: "event_delta"`

    - `delta: BetaManagedAgentsDeltaContent`

      One fragment of the previewed event. The delta type is named for the previewed event's field it streams into: agent.message events stream content_delta fragments, each a partial element of the content array.

      - `type: "content_delta"`

      - `content: BetaManagedAgentsTextBlock`

        A partial element of the content array at index, typed like the element itself — the same shape the buffered agent.message carries in content.

      - `index: optional number`

        Which entry in the previewed event's content array this fragment lands in. Insert content as that entry when the index is new; append to the existing entry otherwise.

    - `event_id: string`

      The id of the event being previewed. Matches event.id on the corresponding event_start and the buffered event that reconciles the preview.

#### Example

```bash
curl https://bedrock.$AWS_REGION.amazonaws.com/anthropic/v1/sessions/$SESSION_ID/threads/$THREAD_ID/stream \
    -H 'anthropic-version: 2026-10-21' \
    -H 'anthropic-beta: managed-agents-2026-04-01' \
    --aws-sigv4 "aws:amz:$AWS_REGION:bedrock" \
    --user "$AWS_ACCESS_KEY_ID:$AWS_SECRET_ACCESS_KEY" \
    -H "x-amz-security-token: $AWS_SESSION_TOKEN"
```

##### Response (200)

```json
{
  "id": "sevt_011CZkZGPp1iBcp4kaQSihUm",
  "content": [
    {
      "text": "Summarize claim 2291.",
      "type": "text"
    }
  ],
  "sent_by": {
    "arn": "arn:aws:iam::111122223333:role/ExampleRole",
    "role_id": "AROAEXAMPLEID",
    "type": "role_actor"
  },
  "type": "user.message",
  "processed_at": "2026-03-15T10:00:00Z"
}
```