---
title: Sessions
url: https://platform.claude.com/docs/en/api/beta/sessions
---

# Sessions

See the [Amazon Bedrock version](/docs/en/api/http/beta/bedrock/sessions.md) of this page.

## Create Session

**POST** `/v1/sessions`

Create Session

### Headers

- `"anthropic-version": optional string`

  The version of the Claude API you want to use.

  Read more about versioning and our version history [here](https://platform.claude.com/docs/en/api/versioning?sdk=http).

- `"anthropic-beta": optional array of AnthropicBeta`

  This endpoint is in beta: requests must send `managed-agents-2026-04-01` in this header.

  - `string`

  - `"computer-use-2024-10-22"`

  - `"computer-use-2025-01-24"`

  - `"output-128k-2025-02-19"`

  - `"mcp-client-2025-04-04"`

  - `"mcp-client-2025-11-20"`

  - `"dev-full-thinking-2025-05-14"`

  - `"interleaved-thinking-2025-05-14"`

  - `"code-execution-2025-05-22"`

  - `"context-1m-2025-08-07"`

  - `"context-management-2025-06-27"`

  - `"model-context-window-exceeded-2025-08-26"`

  - `"fast-mode-2026-02-01"`

  - `"output-300k-2026-03-24"`

  - `"user-profiles-2026-03-24"`

  - `"user-profiles-2026-08-18"`

  - `"user-profiles-2026-09-04"`

  - `"advisor-tool-2026-03-01"`

  - `"managed-agents-2026-04-01"`

  - `"dreaming-2026-04-21"`

  - `"thinking-token-count-2026-05-13"`

  - `"server-side-fallback-2026-06-01"`

  - `"server-side-fallback-2026-07-01"`

  - `"fallback-credit-2026-06-01"`

  - `"fallback-credit-2026-07-01"`

  - `"agent-memory-2026-07-22"`

  - `"mid-conversation-tool-changes-2026-07-01"`

  - `"compact-2026-01-12"`

  - `"computer-use-2025-11-24"`

  - `"mcp-tunnels-2026-06-22"`

  - `"structured-outputs-2025-11-13"`

  - `"task-budgets-2026-03-13"`

  - `"thinking-display-updates-2026-08-18"`

  - `"mid-conversation-output-config-2026-07-01"`

  - `"thinking-binding-controls-2026-08-01"`

  - `"mid-conversation-system-clear-at-2026-08-21"`

  - `"compact-2026-09-04"`

  - `"inline-tools-2026-09-15"`

  - `"mcp-client-2026-09-15"`

  - `"ce-plugins-2026-09-01"`

  - `"spend-limit-reads-2026-09-26"`

  - `"telemetry-destinations-2026-08-11"`

  - `"webhooks-2026-10-07"`

  - `"admin-user-sign-out-2026-10-08"`

  - `"message-threads-2026-08-12"`

  - `"analytics-usage-cost-2026-08-24"`

  - `"experimental-claude-tag-2026-10-21"`

  - `"admin-ip-allowlist-2026-10-22"`

  - `"ce-claude-code-managed-settings-2026-10-06"`

  - `"ce-connectors-2026-09-16"`

  - `"ce-project-tags-2026-10-09"`

  - `"efs-2026-10-01"`

  - `"google-managed-data-controls-2026-09-01"`

  - `"mcp-client-2026-11-21"`

  - `"platform-efs-attestation-2026-11-05"`

  - `"resumption-2026-10-08"`

  - `"thinking-display-titles-2026-12-01"`

  - `"user-profiles-billing-2026-10-01"`

- `"anthropic-workspace-id": optional string`

  Optional header to select the Workspace for this request. The value is a Workspace ID (for example, `wrkspc_011CZkZaBF1tNoB5wlCeusgy`).

  Only needed for credentials that can act on more than one Workspace. A credential that belongs to a specific Workspace may omit it; if sent, it must match that Workspace.

### Body parameters

- `agent: string or BetaManagedAgentsAgentParams or BetaManagedAgentsAgentWithOverridesParams`

  Agent identifier. Accepts the `agent` ID string, which pins the latest version for the session, or an `agent` object with both id and version specified.

  - `string`

  - `BetaManagedAgentsAgentParams object`

    Specification for an Agent. Provide a specific `version` or use the short-form `agent="agent_id"` for the most recent version

    - `type: "agent"`

    - `id: string`

      The `agent` ID.

      minLength: 1, maxLength: 128

    - `version: optional number`

      The specific `agent` version to use. Omit to use the latest version. Must be at least 1 if specified.

      format: int32

  - `BetaManagedAgentsAgentWithOverridesParams object`

    Reference to an `agent` plus optional configuration overrides. Each provided field replaces the agent's value for the caller's use; the agent resource is unchanged.

    - `type: "agent_with_overrides"`

    - `id: string`

      The `agent` ID.

      minLength: 1, maxLength: 128

    - `mcp_servers: optional array of BetaManagedAgentsURLMCPServerParams`

      Replacement MCP server list. Full replacement: the provided array becomes the MCP servers. Send an empty array to clear; omit to preserve the agent's servers.

      - `type: "url"`

      - `name: string`

        Unique name for this server, referenced by mcp_toolset configurations. 1-255 characters.

        minLength: 1, maxLength: 255

      - `url: string`

        Endpoint URL for the MCP server.

        maxLength: 2048

    - `model: optional BetaManagedAgentsModel or BetaManagedAgentsModelConfigParams`

      Replacement model. Accepts the model string, e.g. `claude-opus-5-5`, or a `model_config` object. Omit to use the agent's model.

      - `BetaManagedAgentsModel = "claude-opus-5-6" or "claude-sonnet-5-6" or "claude-fable-5-2" or 15 more or string`

        The model that will power your agent.

        See [models](https://docs.anthropic.com/en/docs/models-overview) for additional details and options.

        - `"claude-opus-5-6"`

          Powerful intelligence for coding, knowledge work, and long-running agents

        - `"claude-sonnet-5-6"`

          Efficient model for coding and agents

        - `"claude-fable-5-2"`

          Built for the most ambitious work in coding, enterprise workflows, and the sciences

        - `"claude-haiku-5-5"`

          Fastest model for high-volume, real-time tasks

        - `"claude-sonnet-5-5"`

          Efficient model for coding and agents

        - `"claude-opus-5-5"`

          Powerful intelligence for coding, knowledge work, and long-running agents

        - `"claude-fable-5-1"`

          Frontier intelligence for ambitious tasks across coding, scientific discovery, and enterprise workflows

        - `"claude-sonnet-5"`

          Efficient model for coding and agents

        - `"claude-fable-5"`

          Next generation of intelligence for the hardest knowledge work and coding problems

        - `"claude-opus-5"`

          Powerful intelligence for long-running agents and coding

        - `"claude-opus-4-8"`

          Powerful intelligence for long-running agents and coding

        - `"claude-opus-4-7"`

          Powerful intelligence for long-running agents and coding

        - `"claude-opus-4-6"`

          Powerful intelligence for long-running agents and coding

        - `"claude-sonnet-4-6"`

          Best combination of speed and intelligence

        - `"claude-haiku-4-5"`

        - `"claude-haiku-4-5-20251001"`

        - `"claude-opus-4-5"`

          **Deprecated**: Will reach end-of-life on January 22, 2027. Please migrate to claude-opus-5-5. Visit https://docs.anthropic.com/en/docs/resources/model-deprecations for more information.

          Powerful intelligence for long-running agents and coding

        - `"claude-opus-4-5-20251101"`

          **Deprecated**: Will reach end-of-life on January 22, 2027. Please migrate to claude-opus-5-5. Visit https://docs.anthropic.com/en/docs/resources/model-deprecations for more information.

          Powerful intelligence for long-running agents and coding

        - `string`

      - `BetaManagedAgentsModelConfigParams object`

        An object that defines additional configuration control over model use

        - `id: BetaManagedAgentsModel`

          The model that will power your agent.

          See [models](https://docs.anthropic.com/en/docs/models-overview) for additional details and options.

        - `effort: optional "low" or "medium" or "high" or 2 more or BetaManagedAgentsEffortLow or BetaManagedAgentsEffortMedium or 3 more or null`

          How hard Claude works on each inference call. Accepts a bare level string (`"high"`) or `{"type": "high"}`. On create, omitting it resolves the per-model default; on update, omitting it leaves the stored value unchanged.

          - `"low"`

            Low effort. Favors latency over reasoning depth.

          - `"medium"`

            Medium effort. Balances latency and reasoning depth.

          - `"high"`

            High effort. Favors reasoning depth.

          - `"xhigh"`

            Extra-high effort. Not all models accept this level.

          - `"max"`

            Maximum effort. Favors reasoning depth over latency.

          - `BetaManagedAgentsEffortLow object`

            Low effort. Favors latency over reasoning depth.

            - `type: "low"`

          - `BetaManagedAgentsEffortMedium object`

            Medium effort. Balances latency and reasoning depth.

            - `type: "medium"`

          - `BetaManagedAgentsEffortHigh object`

            High effort. Favors reasoning depth.

            - `type: "high"`

          - `BetaManagedAgentsEffortXHigh object`

            Extra-high effort. Not all models accept this level.

            - `type: "xhigh"`

          - `BetaManagedAgentsEffortMax object`

            Maximum effort. Favors reasoning depth over latency.

            - `type: "max"`

        - `inference_geo: optional string or null`

          Geographic region for model inference. When unset, requests fall through to the workspace's default_inference_geo. On update, `model` is whole-object replacement — omitting inference_geo clears it.

        - `speed: optional "standard" or "fast" or null`

          Inference speed mode. `fast` provides significantly faster output token generation at premium pricing. Defaults to `standard`. Not all models support `fast`; invalid combinations are rejected at create time.

          - `"standard"`

          - `"fast"`

    - `skills: optional array of BetaManagedAgentsSkillParams`

      Replacement skill list. Full replacement: the provided array becomes the skills. Send an empty array to clear; omit to preserve the agent's skills.

      - `BetaManagedAgentsAnthropicSkillParams object`

        An Anthropic-managed skill.

        - `type: "anthropic"`

        - `skill_id: string`

          Identifier of the Anthropic skill (e.g., "xlsx").

          minLength: 1, maxLength: 64

        - `version: optional string or null`

          Version to pin. Defaults to latest if omitted.

          minLength: 1, maxLength: 64

      - `BetaManagedAgentsCustomSkillParams object`

        A user-created custom skill.

        - `type: "custom"`

        - `skill_id: string`

          Tagged ID of the custom skill (e.g., "skill_01XJ5...").

          minLength: 1, maxLength: 64

        - `version: optional string or null`

          Version to pin. Defaults to latest if omitted.

          minLength: 1, maxLength: 64

    - `system: optional string or null`

      Replacement system prompt. Up to 400,000 bytes of UTF-8 text. Set to null to clear the agent's system prompt; omit to preserve it.

    - `tools: optional array of BetaManagedAgentsAgentToolset20260401Params or BetaManagedAgentsMCPToolsetParams or BetaManagedAgentsCustomToolParams`

      Replacement tool list. Full replacement: the provided array becomes the tool configuration. Send an empty array to clear; omit to preserve the agent's tools.

      - `BetaManagedAgentsAgentToolset20260401Params object`

        Configuration for built-in agent tools. Use this to enable or disable groups of tools available to the agent.

        - `type: "agent_toolset_20260401"`

        - `configs: optional array of BetaManagedAgentsAgentToolConfigParams`

          Per-tool configuration overrides.

          - `BetaManagedAgentsBashToolConfigParams object`

            Configuration override for the bash tool.

            - `type: optional "bash"`

            - `name: "bash"`

              Must be "bash".

            - `enabled: optional boolean or null`

              Whether this tool is enabled and available to Claude. Overrides the default_config setting.

            - `permission_policy: optional BetaManagedAgentsAlwaysAllowPolicy or BetaManagedAgentsAlwaysAskPolicy or BetaManagedAgentsAutoPolicy or null`

              Permission policy for this tool. Controls whether tool calls are auto-approved or require confirmation.

              - `BetaManagedAgentsAlwaysAllowPolicy object`

                Tool calls are automatically approved without user confirmation.

                - `type: "always_allow"`

              - `BetaManagedAgentsAlwaysAskPolicy object`

                Tool calls require user confirmation before execution.

                - `type: "always_ask"`

              - `BetaManagedAgentsAutoPolicy object`

                The server decides each tool call individually: it judges, from the tool, its input, and the session content so far, whether the call is safe to execute or high-risk, and evaluates it to allow when judged safe and to deny when judged high-risk. A call the server cannot reach a judgement on evaluates to ask, or for some causes to deny, for example when the organization is out of credits or has reached a spend limit.

                - `type: "auto"`

          - `BetaManagedAgentsEditToolConfigParams object`

            Configuration override for the edit tool.

            - `type: optional "edit"`

            - `name: "edit"`

              Must be "edit".

            - `enabled: optional boolean or null`

              Whether this tool is enabled and available to Claude. Overrides the default_config setting.

            - `permission_policy: optional BetaManagedAgentsAlwaysAllowPolicy or BetaManagedAgentsAlwaysAskPolicy or BetaManagedAgentsAutoPolicy or null`

              Permission policy for this tool. Controls whether tool calls are auto-approved or require confirmation.

              - `BetaManagedAgentsAlwaysAllowPolicy object`

                Tool calls are automatically approved without user confirmation.

              - `BetaManagedAgentsAlwaysAskPolicy object`

                Tool calls require user confirmation before execution.

              - `BetaManagedAgentsAutoPolicy object`

                The server decides each tool call individually: it judges, from the tool, its input, and the session content so far, whether the call is safe to execute or high-risk, and evaluates it to allow when judged safe and to deny when judged high-risk. A call the server cannot reach a judgement on evaluates to ask, or for some causes to deny, for example when the organization is out of credits or has reached a spend limit.

          - `BetaManagedAgentsReadToolConfigParams object`

            Configuration override for the read tool.

            - `type: optional "read"`

            - `name: "read"`

              Must be "read".

            - `enabled: optional boolean or null`

              Whether this tool is enabled and available to Claude. Overrides the default_config setting.

            - `permission_policy: optional BetaManagedAgentsAlwaysAllowPolicy or BetaManagedAgentsAlwaysAskPolicy or BetaManagedAgentsAutoPolicy or null`

              Permission policy for this tool. Controls whether tool calls are auto-approved or require confirmation.

              - `BetaManagedAgentsAlwaysAllowPolicy object`

                Tool calls are automatically approved without user confirmation.

              - `BetaManagedAgentsAlwaysAskPolicy object`

                Tool calls require user confirmation before execution.

              - `BetaManagedAgentsAutoPolicy object`

                The server decides each tool call individually: it judges, from the tool, its input, and the session content so far, whether the call is safe to execute or high-risk, and evaluates it to allow when judged safe and to deny when judged high-risk. A call the server cannot reach a judgement on evaluates to ask, or for some causes to deny, for example when the organization is out of credits or has reached a spend limit.

          - `BetaManagedAgentsWriteToolConfigParams object`

            Configuration override for the write tool.

            - `type: optional "write"`

            - `name: "write"`

              Must be "write".

            - `enabled: optional boolean or null`

              Whether this tool is enabled and available to Claude. Overrides the default_config setting.

            - `permission_policy: optional BetaManagedAgentsAlwaysAllowPolicy or BetaManagedAgentsAlwaysAskPolicy or BetaManagedAgentsAutoPolicy or null`

              Permission policy for this tool. Controls whether tool calls are auto-approved or require confirmation.

              - `BetaManagedAgentsAlwaysAllowPolicy object`

                Tool calls are automatically approved without user confirmation.

              - `BetaManagedAgentsAlwaysAskPolicy object`

                Tool calls require user confirmation before execution.

              - `BetaManagedAgentsAutoPolicy object`

                The server decides each tool call individually: it judges, from the tool, its input, and the session content so far, whether the call is safe to execute or high-risk, and evaluates it to allow when judged safe and to deny when judged high-risk. A call the server cannot reach a judgement on evaluates to ask, or for some causes to deny, for example when the organization is out of credits or has reached a spend limit.

          - `BetaManagedAgentsGlobToolConfigParams object`

            Configuration override for the glob tool.

            - `type: optional "glob"`

            - `name: "glob"`

              Must be "glob".

            - `enabled: optional boolean or null`

              Whether this tool is enabled and available to Claude. Overrides the default_config setting.

            - `permission_policy: optional BetaManagedAgentsAlwaysAllowPolicy or BetaManagedAgentsAlwaysAskPolicy or BetaManagedAgentsAutoPolicy or null`

              Permission policy for this tool. Controls whether tool calls are auto-approved or require confirmation.

              - `BetaManagedAgentsAlwaysAllowPolicy object`

                Tool calls are automatically approved without user confirmation.

              - `BetaManagedAgentsAlwaysAskPolicy object`

                Tool calls require user confirmation before execution.

              - `BetaManagedAgentsAutoPolicy object`

                The server decides each tool call individually: it judges, from the tool, its input, and the session content so far, whether the call is safe to execute or high-risk, and evaluates it to allow when judged safe and to deny when judged high-risk. A call the server cannot reach a judgement on evaluates to ask, or for some causes to deny, for example when the organization is out of credits or has reached a spend limit.

          - `BetaManagedAgentsGrepToolConfigParams object`

            Configuration override for the grep tool.

            - `type: optional "grep"`

            - `name: "grep"`

              Must be "grep".

            - `enabled: optional boolean or null`

              Whether this tool is enabled and available to Claude. Overrides the default_config setting.

            - `permission_policy: optional BetaManagedAgentsAlwaysAllowPolicy or BetaManagedAgentsAlwaysAskPolicy or BetaManagedAgentsAutoPolicy or null`

              Permission policy for this tool. Controls whether tool calls are auto-approved or require confirmation.

              - `BetaManagedAgentsAlwaysAllowPolicy object`

                Tool calls are automatically approved without user confirmation.

              - `BetaManagedAgentsAlwaysAskPolicy object`

                Tool calls require user confirmation before execution.

              - `BetaManagedAgentsAutoPolicy object`

                The server decides each tool call individually: it judges, from the tool, its input, and the session content so far, whether the call is safe to execute or high-risk, and evaluates it to allow when judged safe and to deny when judged high-risk. A call the server cannot reach a judgement on evaluates to ask, or for some causes to deny, for example when the organization is out of credits or has reached a spend limit.

          - `BetaManagedAgentsWebFetchToolConfigParams object`

            Configuration override for the web_fetch tool.

            - `type: optional "web_fetch"`

            - `name: "web_fetch"`

              Must be "web_fetch".

            - `allowed_domains: optional array of string`

              Only fetch URLs whose host is one of these domains or a subdomain of one. Each entry is a plain hostname like "docs.example.com" (no scheme, port, or path). At most 64 entries; an empty list is rejected (omit the field instead). Cannot be combined with blocked_domains.

            - `blocked_domains: optional array of string`

              Never fetch URLs whose host is one of these domains or a subdomain of one. Each entry is a plain hostname like "ads.example.com" (no scheme, port, or path). At most 64 entries; an empty list is rejected (omit the field instead). Cannot be combined with allowed_domains.

            - `enabled: optional boolean or null`

              Whether this tool is enabled and available to Claude. Overrides the default_config setting.

            - `max_content_tokens: optional number or null`

              Maximum number of tokens of fetched text content to include in context per call. Does not apply to binary content such as PDFs.

              format: int32

            - `permission_policy: optional BetaManagedAgentsAlwaysAllowPolicy or BetaManagedAgentsAlwaysAskPolicy or BetaManagedAgentsAutoPolicy or null`

              Permission policy for this tool. Controls whether tool calls are auto-approved or require confirmation.

              - `BetaManagedAgentsAlwaysAllowPolicy object`

                Tool calls are automatically approved without user confirmation.

              - `BetaManagedAgentsAlwaysAskPolicy object`

                Tool calls require user confirmation before execution.

              - `BetaManagedAgentsAutoPolicy object`

                The server decides each tool call individually: it judges, from the tool, its input, and the session content so far, whether the call is safe to execute or high-risk, and evaluates it to allow when judged safe and to deny when judged high-risk. A call the server cannot reach a judgement on evaluates to ask, or for some causes to deny, for example when the organization is out of credits or has reached a spend limit.

            - `url_sources: optional BetaManagedAgentsWebFetchURLSourcesParams or null`

              Which sources contribute URLs the tool may fetch. Omit to allow every source.

              - `client_tool_results: optional BetaManagedAgentsWebFetchURLSourceToolFilterParams or null`

                Which custom tools' results contribute URLs that may be fetched: "all" (the default), "none", or an only or except list. Each name in a list must be a custom tool in the same tools array.

                - `BetaManagedAgentsWebFetchURLSourceShorthand = "all" or "none"`

                  String form of a url_sources value that has no field other than its type: "all" means {"type": "all"} and "none" means {"type": "none"}.

                  - `"all"`

                  - `"none"`

                - `BetaManagedAgentsWebFetchURLSourceToolFilter = BetaManagedAgentsWebFetchURLSourceAll or BetaManagedAgentsWebFetchURLSourceNone or BetaManagedAgentsWebFetchURLSourceOnly or BetaManagedAgentsWebFetchURLSourceExcept`

                  Which tools' results contribute URLs that may be fetched.

                  - `BetaManagedAgentsWebFetchURLSourceAll object`

                    Every URL from this source may be fetched. This is the default.

                    - `type: "all"`

                  - `BetaManagedAgentsWebFetchURLSourceNone object`

                    This source contributes no URLs that may be fetched.

                    - `type: "none"`

                  - `BetaManagedAgentsWebFetchURLSourceOnly object`

                    Only the named tools' results contribute URLs that may be fetched.

                    - `type: "only"`

                    - `tools: array of BetaManagedAgentsWebFetchURLSourceToolReference`

                      The tools whose results contribute. Between 1 and 128 entries, each with a different name. An empty list is rejected; use "none" to allow no tool's results.

                      - `type: "tool_reference"`

                        Must be "tool_reference".

                      - `name: string`

                        Name of the tool. Compared exactly, so upper and lower case letters are different.

                        minLength: 1, maxLength: 128

                  - `BetaManagedAgentsWebFetchURLSourceExcept object`

                    Every tool's results contribute URLs that may be fetched, except the named tools' results.

                    - `type: "except"`

                    - `tools: array of BetaManagedAgentsWebFetchURLSourceToolReference`

                      The tools whose results do not contribute. Between 1 and 128 entries, each with a different name. An empty list is rejected; use "all" to leave out no tool's results.

                      - `type: "tool_reference"`

                        Must be "tool_reference".

                      - `name: string`

                        Name of the tool. Compared exactly, so upper and lower case letters are different.

                        minLength: 1, maxLength: 128

              - `server_tool_results: optional BetaManagedAgentsWebFetchURLSourceToolFilterParams or null`

                Which of the web_search and web_fetch tools' results contribute URLs that may be fetched: "all" (the default), "none", or an only or except list. Each name in a list must be "web_search" or "web_fetch".

              - `user_input: optional BetaManagedAgentsWebFetchURLSourceUserInputParams or null`

                Whether URLs in the text of user messages may be fetched: "all" (the default) or "none".

                - `BetaManagedAgentsWebFetchURLSourceShorthand = "all" or "none"`

                  String form of a url_sources value that has no field other than its type: "all" means {"type": "all"} and "none" means {"type": "none"}.

                - `BetaManagedAgentsWebFetchURLSourceUserInput = BetaManagedAgentsWebFetchURLSourceAll or BetaManagedAgentsWebFetchURLSourceNone`

                  Whether URLs in the text of user messages may be fetched.

                  - `BetaManagedAgentsWebFetchURLSourceAll object`

                    Every URL from this source may be fetched. This is the default.

                  - `BetaManagedAgentsWebFetchURLSourceNone object`

                    This source contributes no URLs that may be fetched.

          - `BetaManagedAgentsWebSearchToolConfigParams object`

            Configuration override for the web_search tool.

            - `type: optional "web_search"`

            - `name: "web_search"`

              Must be "web_search".

            - `allowed_domains: optional array of string`

              Only return search results whose host is one of these domains or a subdomain of one. Each entry is a plain hostname like "docs.example.com" (no scheme or port; an optional path suffix is accepted). At most 64 entries; an empty list is rejected (omit the field instead). Cannot be combined with blocked_domains.

            - `blocked_domains: optional array of string`

              Never return search results whose host is one of these domains or a subdomain of one. Each entry is a plain hostname like "ads.example.com" (no scheme or port; an optional path suffix is accepted). At most 64 entries; an empty list is rejected (omit the field instead). Cannot be combined with allowed_domains.

            - `enabled: optional boolean or null`

              Whether this tool is enabled and available to Claude. Overrides the default_config setting.

            - `permission_policy: optional BetaManagedAgentsAlwaysAllowPolicy or BetaManagedAgentsAlwaysAskPolicy or BetaManagedAgentsAutoPolicy or null`

              Permission policy for this tool. Controls whether tool calls are auto-approved or require confirmation.

              - `BetaManagedAgentsAlwaysAllowPolicy object`

                Tool calls are automatically approved without user confirmation.

              - `BetaManagedAgentsAlwaysAskPolicy object`

                Tool calls require user confirmation before execution.

              - `BetaManagedAgentsAutoPolicy object`

                The server decides each tool call individually: it judges, from the tool, its input, and the session content so far, whether the call is safe to execute or high-risk, and evaluates it to allow when judged safe and to deny when judged high-risk. A call the server cannot reach a judgement on evaluates to ask, or for some causes to deny, for example when the organization is out of credits or has reached a spend limit.

            - `user_location: optional BetaManagedAgentsUserLocation or null`

              Approximate user location for search result localization.

              - `type: "approximate"`

                Location precision. Only "approximate" is supported.

              - `city: optional string or null`

                City name.

                minLength: 1, maxLength: 255

              - `country: optional string or null`

                Two-letter ISO 3166-1 country code, uppercase.

                pattern: ^[A-Z]{2}$

              - `region: optional string or null`

                Region or state name.

                minLength: 1, maxLength: 255

              - `timezone: optional string or null`

                IANA timezone identifier, e.g. "America/Los_Angeles".

                minLength: 1, maxLength: 255

        - `default_config: optional BetaManagedAgentsAgentToolsetDefaultConfigParams or null`

          Default configuration applied to all tools in this set.

          - `enabled: optional boolean or null`

            Whether tools are enabled and available to Claude by default. Defaults to true if not specified.

          - `permission_policy: optional BetaManagedAgentsAlwaysAllowPolicy or BetaManagedAgentsAlwaysAskPolicy or BetaManagedAgentsAutoPolicy or null`

            Default permission policy for tools. Controls whether tool calls are auto-approved or require confirmation.

            - `BetaManagedAgentsAlwaysAllowPolicy object`

              Tool calls are automatically approved without user confirmation.

            - `BetaManagedAgentsAlwaysAskPolicy object`

              Tool calls require user confirmation before execution.

            - `BetaManagedAgentsAutoPolicy object`

              The server decides each tool call individually: it judges, from the tool, its input, and the session content so far, whether the call is safe to execute or high-risk, and evaluates it to allow when judged safe and to deny when judged high-risk. A call the server cannot reach a judgement on evaluates to ask, or for some causes to deny, for example when the organization is out of credits or has reached a spend limit.

      - `BetaManagedAgentsMCPToolsetParams object`

        Configuration for tools from an MCP server defined in `mcp_servers`.

        - `type: "mcp_toolset"`

        - `mcp_server_name: string`

          Name of the MCP server. Must match a server name from the mcp_servers array. 1-255 characters.

          minLength: 1, maxLength: 255

        - `configs: optional array of BetaManagedAgentsMCPToolConfigParams`

          Per-tool configuration overrides.

          - `name: string`

            Name of the MCP tool to configure. 1-128 characters.

            minLength: 1, maxLength: 128

          - `enabled: optional boolean or null`

            Whether this tool is enabled. Overrides the `default_config` setting.

          - `permission_policy: optional BetaManagedAgentsAlwaysAllowPolicy or BetaManagedAgentsAlwaysAskPolicy or BetaManagedAgentsAutoPolicy or null`

            Permission policy for this tool. Overrides the `default_config` setting.

            - `BetaManagedAgentsAlwaysAllowPolicy object`

              Tool calls are automatically approved without user confirmation.

            - `BetaManagedAgentsAlwaysAskPolicy object`

              Tool calls require user confirmation before execution.

            - `BetaManagedAgentsAutoPolicy object`

              The server decides each tool call individually: it judges, from the tool, its input, and the session content so far, whether the call is safe to execute or high-risk, and evaluates it to allow when judged safe and to deny when judged high-risk. A call the server cannot reach a judgement on evaluates to ask, or for some causes to deny, for example when the organization is out of credits or has reached a spend limit.

        - `default_config: optional BetaManagedAgentsMCPToolsetDefaultConfigParams or null`

          Default configuration for all tools from this server.

          - `enabled: optional boolean or null`

            Whether tools are enabled by default. Defaults to true if not specified.

          - `permission_policy: optional BetaManagedAgentsAlwaysAllowPolicy or BetaManagedAgentsAlwaysAskPolicy or BetaManagedAgentsAutoPolicy or null`

            Default permission policy for tools from this server.

            - `BetaManagedAgentsAlwaysAllowPolicy object`

              Tool calls are automatically approved without user confirmation.

            - `BetaManagedAgentsAlwaysAskPolicy object`

              Tool calls require user confirmation before execution.

            - `BetaManagedAgentsAutoPolicy object`

              The server decides each tool call individually: it judges, from the tool, its input, and the session content so far, whether the call is safe to execute or high-risk, and evaluates it to allow when judged safe and to deny when judged high-risk. A call the server cannot reach a judgement on evaluates to ask, or for some causes to deny, for example when the organization is out of credits or has reached a spend limit.

      - `BetaManagedAgentsCustomToolParams object`

        A custom tool that the API client runs rather than the agent. Calls reach the client as `agent.custom_tool_use` events, and each event says what the client does next. The tool's `permission_policy` sets how the server decides each call: it allows the call (`always_allow`), asks for a `user.tool_confirmation` first (`always_ask`), or judges each call and can allow it, ask or refuse it (`auto`).

        - `type: "custom"`

        - `description: string`

          Description of what the tool does, shown to the agent to help it decide when to use the tool.

          minLength: 1

        - `input_schema: BetaManagedAgentsCustomToolInputSchema`

          JSON Schema defining the expected input parameters for the tool.

          - `type: "object"`

          - `properties: optional map[unknown] or null`

          - `required: optional array of string or null`

        - `name: string`

          Unique name for the tool. 1-128 characters; letters, digits, underscores, and hyphens.

          minLength: 1, maxLength: 128, pattern: ^[a-zA-Z0-9_-]{1,128}$

        - `permission_policy: optional BetaManagedAgentsAlwaysAllowPolicy or BetaManagedAgentsAlwaysAskPolicy or BetaManagedAgentsAutoPolicy or null`

          Permission policy for this tool, evaluated by the server for each call. The decision is in `evaluated_permission` on the call's `agent.custom_tool_use` event. On allow the client runs the tool and sends `user.custom_tool_result`. On ask the client first answers with `user.tool_confirmation` naming the event id and, if it allowed the call, runs the tool and sends `user.custom_tool_result` for the same id. On deny the client does not run the tool: the server closes the call with an error result itself, any result the client sends for that id has no effect, and the agent continues. Defaults to always_allow.

          - `BetaManagedAgentsAlwaysAllowPolicy object`

            Tool calls are automatically approved without user confirmation.

          - `BetaManagedAgentsAlwaysAskPolicy object`

            Tool calls require user confirmation before execution.

          - `BetaManagedAgentsAutoPolicy object`

            The server decides each tool call individually: it judges, from the tool, its input, and the session content so far, whether the call is safe to execute or high-risk, and evaluates it to allow when judged safe and to deny when judged high-risk. A call the server cannot reach a judgement on evaluates to ask, or for some causes to deny, for example when the organization is out of credits or has reached a spend limit.

    - `version: optional number`

      The specific `agent` version to use. Omit to use the latest version.

      format: int32

- `environment_id: string`

  ID of the `environment` defining the container configuration for this session.

  minLength: 1, maxLength: 128

- `async_tools: optional BetaManagedAgentsSessionAsyncToolsParams`

  Whether the agent can keep working and respond to messages while its tool calls run. Defaults to disabled. Supported on select models; with `enabled`, session creation fails with an error if the model does not support async tools.

  - `BetaManagedAgentsSessionAsyncToolsEnabledParams object`

    The agent can keep working while its tool calls run.

    - `type: "enabled"`

  - `BetaManagedAgentsSessionAsyncToolsDisabledParams object`

    The agent waits for the results of its tool calls before resuming work.

    - `type: "disabled"`

- `budget: optional BetaManagedAgentsBudgetLimit`

  Enforced spend ceiling for the session. Omit to create an uncapped session. Every model the session can run — the agent's model and each callable agent's model — must have a public list price, or the request is rejected with reason `model_not_budgetable`.

  - `type: "limit"`

  - `max_list_cost: BetaMonetaryAmount`

    Maximum list cost the session may accrue. List price is used regardless of any negotiated discount, so the cap fires at or before the actual charge.

    - `amount: string`

      Amount in minor units of the currency, as an integer decimal string with no leading zeros: "2500" is $25.00 and "50" is fifty cents. A string rather than a number so no float rounding is ever applied.

      maxLength: 19, pattern: ^(0|[1-9]\d*)$

    - `currency: BetaCurrency`

      Uppercase ISO-4217 currency code. `USD` is the only currency currently supported; the accepted set is closed and grows only when a new currency is priced.

- `initial_events: optional array of BetaManagedAgentsUserMessageEventParams or BetaManagedAgentsUserDefineOutcomeEventParams`

  Initial events to send to the `session` at creation, processed in order. Supports `user.message` and `user.define_outcome` events. Maximum 50 events.

  - `BetaManagedAgentsUserMessageEventParams object`

    Parameters for sending a user message to the session.

    - `type: "user.message"`

    - `content: array of BetaManagedAgentsTextBlock or BetaManagedAgentsImageBlock or BetaManagedAgentsDocumentBlock or BetaManagedAgentsRedactedBlock`

      Array of content blocks for the user message.

      - `BetaManagedAgentsTextBlock object`

        Regular text content.

        - `type: "text"`

        - `text: string`

          The text content.

          minLength: 1

      - `BetaManagedAgentsImageBlock object`

        Image content specified directly as base64 data or as a reference via a URL.

        - `type: "image"`

        - `source: BetaManagedAgentsBase64ImageSource or BetaManagedAgentsURLImageSource or BetaManagedAgentsFileImageSource`

          The source of the image data.

          - `BetaManagedAgentsBase64ImageSource object`

            Base64-encoded image data.

            - `type: "base64"`

            - `data: string`

              Base64-encoded image data.

              minLength: 1

            - `media_type: string`

              MIME type of the image (e.g., "image/png", "image/jpeg", "image/gif", "image/webp").

              minLength: 1

          - `BetaManagedAgentsURLImageSource object`

            Image referenced by URL.

            - `type: "url"`

            - `url: string`

              URL of the image to fetch.

              minLength: 1

          - `BetaManagedAgentsFileImageSource object`

            Image referenced by file ID.

            - `type: "file"`

            - `file_id: string`

              ID of a previously uploaded file.

              minLength: 1

      - `BetaManagedAgentsDocumentBlock object`

        Document content, either specified directly as base64 data, as text, or as a reference via a URL.

        - `type: "document"`

        - `source: BetaManagedAgentsBase64DocumentSource or BetaManagedAgentsPlainTextDocumentSource or BetaManagedAgentsURLDocumentSource or BetaManagedAgentsFileDocumentSource`

          The source of the document data.

          - `BetaManagedAgentsBase64DocumentSource object`

            Base64-encoded document data.

            - `type: "base64"`

            - `data: string`

              Base64-encoded document data.

              minLength: 1

            - `media_type: string`

              MIME type of the document (e.g., "application/pdf").

              minLength: 1

          - `BetaManagedAgentsPlainTextDocumentSource object`

            Plain text document content.

            - `type: "text"`

            - `data: string`

              The plain text content.

              minLength: 1

            - `media_type: "text/plain"`

              MIME type of the text content. Must be "text/plain".

          - `BetaManagedAgentsURLDocumentSource object`

            Document referenced by URL.

            - `type: "url"`

            - `url: string`

              URL of the document to fetch.

              minLength: 1

          - `BetaManagedAgentsFileDocumentSource object`

            Document referenced by file ID.

            - `type: "file"`

            - `file_id: string`

              ID of a previously uploaded file.

              minLength: 1

        - `context: optional string or null`

          Additional context about the document for the model.

        - `title: optional string or null`

          The title of the document.

      - `BetaManagedAgentsRedactedBlock object`

        Placeholder for content withheld by Anthropic model policy.

        - `type: "redacted"`

  - `BetaManagedAgentsUserDefineOutcomeEventParams object`

    Parameters for defining an outcome the agent should work toward. The agent begins work on receipt.

    - `type: "user.define_outcome"`

    - `description: string`

      What the agent should produce. This is the task specification.

    - `rubric: BetaManagedAgentsFileRubricParams or BetaManagedAgentsTextRubricParams`

      How to grade the outcome. Text or file reference.

      - `BetaManagedAgentsFileRubricParams object`

        Rubric referenced by a file uploaded via the Files API.

        - `type: "file"`

        - `file_id: string`

          ID of the rubric file.

      - `BetaManagedAgentsTextRubricParams object`

        Rubric content provided inline as text.

        - `type: "text"`

        - `content: string`

          Rubric content. Plain text or markdown — the grader treats it as freeform text. Maximum 262144 characters.

          maxLength: 262144

    - `max_iterations: optional number or null`

      Eval→revision cycles before giving up. Default 3, max 20.

      format: int32

- `metadata: optional map[string]`

  Arbitrary key-value metadata attached to the session. Maximum 16 pairs, keys up to 64 chars, values up to 512 chars.

- `resources: optional array of BetaManagedAgentsGitHubRepositoryResourceParams or BetaManagedAgentsFileResourceParams or BetaManagedAgentsMemoryStoreResourceParam`

  Resources (e.g. repositories, files) to mount into the session's container.

  - `BetaManagedAgentsGitHubRepositoryResourceParams object`

    Mount a GitHub repository into the session's container.

    - `type: "github_repository"`

    - `url: string`

      Github URL of the repository

      minLength: 1, maxLength: 2048

    - `authorization_token: optional string`

      GitHub authorization token used to clone the repository. Required for private repositories; optional for public ones.

      minLength: 1, maxLength: 4096

    - `checkout: optional BetaManagedAgentsBranchCheckout or BetaManagedAgentsCommitCheckout or null`

      Branch or commit to check out. Defaults to the repository's default branch.

      - `BetaManagedAgentsBranchCheckout object`

        - `type: "branch"`

        - `name: string`

          Branch name to check out.

          minLength: 1, maxLength: 255

      - `BetaManagedAgentsCommitCheckout object`

        - `type: "commit"`

        - `sha: string`

          Full commit SHA to check out.

          minLength: 7, maxLength: 64, pattern: ^[0-9a-fA-F]+$

    - `mount_path: optional string or null`

      Mount path in the container. Defaults to `/workspace/<repo-name>`.

      minLength: 1, maxLength: 4096

  - `BetaManagedAgentsFileResourceParams object`

    Mount a file uploaded via the Files API into the session.

    - `type: "file"`

    - `file_id: string`

      ID of a previously uploaded file.

      minLength: 1, maxLength: 128

    - `mount_path: optional string or null`

      Mount path in the container. Defaults to `/mnt/session/uploads/<file_id>`.

      minLength: 1, maxLength: 4096

  - `BetaManagedAgentsMemoryStoreResourceParam object`

    Parameters for attaching a memory store to an agent session.

    - `type: "memory_store"`

    - `memory_store_id: string`

      The memory store ID (memstore_...). Must belong to the caller's organization and workspace.

      pattern: ^memstore_[a-zA-Z0-9_]+$

    - `access: optional "read_write" or "read_only" or null`

      Access mode for the mounted store. Defaults to read_write. read_only mounts the store as a read-only filesystem.

      - `"read_write"`

      - `"read_only"`

    - `instructions: optional string or null`

      Per-attachment guidance for the agent on how to use this store. Rendered into the memory section of the system prompt. Max 4096 chars.

      maxLength: 4096

- `title: optional string or null`

  Human-readable session title.

  maxLength: 500

- `vault_ids: optional array of string`

  Vault IDs for stored credentials the agent can use during the session.

### Returns

- `BetaManagedAgentsSession object`

  A Managed Agents `session`.

  - `type: "session"`

  - `id: string`

  - `agent: BetaManagedAgentsSessionAgent`

    Resolved `agent` definition for a `session`. Snapshot of the `agent` at `session` creation time.

    - `type: "agent"`

    - `id: string`

    - `description: string or null`

    - `execution_identity: BetaManagedAgentsExecutionIdentity`

      Execution principal snapshotted from the agent at session creation. Always present; `{"type": "service_account"}` when runs carry no customer-named principal.

      - `BetaManagedAgentsAWSRoleExecutionIdentity object`

        An AWS IAM role principal as returned in API responses.

        - `type: "aws_role"`

        - `role_arn: string`

          The IAM role's ARN.

      - `BetaManagedAgentsServiceAccountExecutionIdentity object`

        The Anthropic-managed service account as returned in API responses.

        - `type: "service_account"`

    - `mcp_servers: array of BetaManagedAgentsMCPServerURLDefinition`

      - `type: "url"`

      - `name: string`

      - `url: string`

    - `model: BetaManagedAgentsModelConfig`

      Model identifier and configuration.

      - `id: BetaManagedAgentsModel`

        The model that will power your agent.

        See [models](https://docs.anthropic.com/en/docs/models-overview) for additional details and options.

        - `"claude-opus-5-6"`

          Powerful intelligence for coding, knowledge work, and long-running agents

        - `"claude-sonnet-5-6"`

          Efficient model for coding and agents

        - `"claude-fable-5-2"`

          Built for the most ambitious work in coding, enterprise workflows, and the sciences

        - `"claude-haiku-5-5"`

          Fastest model for high-volume, real-time tasks

        - `"claude-sonnet-5-5"`

          Efficient model for coding and agents

        - `"claude-opus-5-5"`

          Powerful intelligence for coding, knowledge work, and long-running agents

        - `"claude-fable-5-1"`

          Frontier intelligence for ambitious tasks across coding, scientific discovery, and enterprise workflows

        - `"claude-sonnet-5"`

          Efficient model for coding and agents

        - `"claude-fable-5"`

          Next generation of intelligence for the hardest knowledge work and coding problems

        - `"claude-opus-5"`

          Powerful intelligence for long-running agents and coding

        - `"claude-opus-4-8"`

          Powerful intelligence for long-running agents and coding

        - `"claude-opus-4-7"`

          Powerful intelligence for long-running agents and coding

        - `"claude-opus-4-6"`

          Powerful intelligence for long-running agents and coding

        - `"claude-sonnet-4-6"`

          Best combination of speed and intelligence

        - `"claude-haiku-4-5"`

        - `"claude-haiku-4-5-20251001"`

        - `"claude-opus-4-5"`

          **Deprecated**: Will reach end-of-life on January 22, 2027. Please migrate to claude-opus-5-5. Visit https://docs.anthropic.com/en/docs/resources/model-deprecations for more information.

          Powerful intelligence for long-running agents and coding

        - `"claude-opus-4-5-20251101"`

          **Deprecated**: Will reach end-of-life on January 22, 2027. Please migrate to claude-opus-5-5. Visit https://docs.anthropic.com/en/docs/resources/model-deprecations for more information.

          Powerful intelligence for long-running agents and coding

        - `string`

      - `effort: optional BetaManagedAgentsEffortLow or BetaManagedAgentsEffortMedium or BetaManagedAgentsEffortHigh or 2 more`

        How hard Claude works on each inference call. One of `low`, `medium`, `high`, `xhigh`, `max`. Always present; resolved to the per-model default at save time when not supplied.

        - `BetaManagedAgentsEffortLow object`

          Low effort. Favors latency over reasoning depth.

          - `type: "low"`

        - `BetaManagedAgentsEffortMedium object`

          Medium effort. Balances latency and reasoning depth.

          - `type: "medium"`

        - `BetaManagedAgentsEffortHigh object`

          High effort. Favors reasoning depth.

          - `type: "high"`

        - `BetaManagedAgentsEffortXHigh object`

          Extra-high effort. Not all models accept this level.

          - `type: "xhigh"`

        - `BetaManagedAgentsEffortMax object`

          Maximum effort. Favors reasoning depth over latency.

          - `type: "max"`

      - `inference_geo: optional string`

        Geographic region for model inference. When unset, requests fall through to the workspace's default_inference_geo.

      - `speed: optional "standard" or "fast"`

        Inference speed mode. `fast` provides significantly faster output token generation at premium pricing. Defaults to `standard`. Not all models support `fast`; invalid combinations are rejected at create time.

        - `"standard"`

        - `"fast"`

    - `multiagent: BetaManagedAgentsSessionMultiagent or null`

      Resolved multiagent orchestration configuration. Null when the agent is single-threaded.

      - `BetaManagedAgentsSessionMultiagentCoordinator object`

        Resolved coordinator topology with full agent definitions for each roster member.

        - `type: "coordinator"`

        - `agents: array of BetaManagedAgentsSessionThreadAgent or BetaManagedAgentsAdvisor`

          Full `agent` definitions the coordinator may spawn as session threads.

          - `BetaManagedAgentsSessionThreadAgent object`

            Resolved `agent` definition for a single `session_thread`. Snapshot of the agent at thread creation time. The multiagent roster is not repeated here; read it from `Session.agent`.

            - `type: "agent"`

            - `id: string`

            - `description: string or null`

            - `execution_identity: BetaManagedAgentsExecutionIdentity`

              Execution principal snapshotted from the agent at session creation. Always present; `{"type": "service_account"}` when runs carry no customer-named principal.

            - `mcp_servers: array of BetaManagedAgentsMCPServerURLDefinition`

              - `type: "url"`

              - `name: string`

              - `url: string`

            - `model: BetaManagedAgentsModelConfig`

              Model identifier and configuration.

            - `name: string`

            - `skills: array of BetaManagedAgentsAnthropicSkill or BetaManagedAgentsCustomSkill`

              - `BetaManagedAgentsAnthropicSkill object`

                A resolved Anthropic-managed skill.

                - `type: "anthropic"`

                - `skill_id: string`

                - `version: string`

              - `BetaManagedAgentsCustomSkill object`

                A resolved user-created custom skill.

                - `type: "custom"`

                - `skill_id: string`

                - `version: string`

            - `system: string or null`

            - `tools: array of BetaManagedAgentsAgentToolset20260401 or BetaManagedAgentsMCPToolset or BetaManagedAgentsCustomTool`

              - `BetaManagedAgentsAgentToolset20260401 object`

                - `type: "agent_toolset_20260401"`

                - `configs: array of BetaManagedAgentsAgentToolConfig`

                  - `BetaManagedAgentsBashToolConfig object`

                    Configuration for the bash tool.

                    - `type: "bash"`

                    - `enabled: boolean`

                    - `name: "bash"`

                    - `permission_policy: BetaManagedAgentsAlwaysAllowPolicy or BetaManagedAgentsAlwaysAskPolicy or BetaManagedAgentsAutoPolicy`

                      Permission policy for tool execution.

                      - `BetaManagedAgentsAlwaysAllowPolicy object`

                        Tool calls are automatically approved without user confirmation.

                        - `type: "always_allow"`

                      - `BetaManagedAgentsAlwaysAskPolicy object`

                        Tool calls require user confirmation before execution.

                        - `type: "always_ask"`

                      - `BetaManagedAgentsAutoPolicy object`

                        The server decides each tool call individually: it judges, from the tool, its input, and the session content so far, whether the call is safe to execute or high-risk, and evaluates it to allow when judged safe and to deny when judged high-risk. A call the server cannot reach a judgement on evaluates to ask, or for some causes to deny, for example when the organization is out of credits or has reached a spend limit.

                        - `type: "auto"`

                  - `BetaManagedAgentsEditToolConfig object`

                    Configuration for the edit tool.

                    - `type: "edit"`

                    - `enabled: boolean`

                    - `name: "edit"`

                    - `permission_policy: BetaManagedAgentsAlwaysAllowPolicy or BetaManagedAgentsAlwaysAskPolicy or BetaManagedAgentsAutoPolicy`

                      Permission policy for tool execution.

                      - `BetaManagedAgentsAlwaysAllowPolicy object`

                        Tool calls are automatically approved without user confirmation.

                      - `BetaManagedAgentsAlwaysAskPolicy object`

                        Tool calls require user confirmation before execution.

                      - `BetaManagedAgentsAutoPolicy object`

                        The server decides each tool call individually: it judges, from the tool, its input, and the session content so far, whether the call is safe to execute or high-risk, and evaluates it to allow when judged safe and to deny when judged high-risk. A call the server cannot reach a judgement on evaluates to ask, or for some causes to deny, for example when the organization is out of credits or has reached a spend limit.

                  - `BetaManagedAgentsReadToolConfig object`

                    Configuration for the read tool.

                    - `type: "read"`

                    - `enabled: boolean`

                    - `name: "read"`

                    - `permission_policy: BetaManagedAgentsAlwaysAllowPolicy or BetaManagedAgentsAlwaysAskPolicy or BetaManagedAgentsAutoPolicy`

                      Permission policy for tool execution.

                      - `BetaManagedAgentsAlwaysAllowPolicy object`

                        Tool calls are automatically approved without user confirmation.

                      - `BetaManagedAgentsAlwaysAskPolicy object`

                        Tool calls require user confirmation before execution.

                      - `BetaManagedAgentsAutoPolicy object`

                        The server decides each tool call individually: it judges, from the tool, its input, and the session content so far, whether the call is safe to execute or high-risk, and evaluates it to allow when judged safe and to deny when judged high-risk. A call the server cannot reach a judgement on evaluates to ask, or for some causes to deny, for example when the organization is out of credits or has reached a spend limit.

                  - `BetaManagedAgentsWriteToolConfig object`

                    Configuration for the write tool.

                    - `type: "write"`

                    - `enabled: boolean`

                    - `name: "write"`

                    - `permission_policy: BetaManagedAgentsAlwaysAllowPolicy or BetaManagedAgentsAlwaysAskPolicy or BetaManagedAgentsAutoPolicy`

                      Permission policy for tool execution.

                      - `BetaManagedAgentsAlwaysAllowPolicy object`

                        Tool calls are automatically approved without user confirmation.

                      - `BetaManagedAgentsAlwaysAskPolicy object`

                        Tool calls require user confirmation before execution.

                      - `BetaManagedAgentsAutoPolicy object`

                        The server decides each tool call individually: it judges, from the tool, its input, and the session content so far, whether the call is safe to execute or high-risk, and evaluates it to allow when judged safe and to deny when judged high-risk. A call the server cannot reach a judgement on evaluates to ask, or for some causes to deny, for example when the organization is out of credits or has reached a spend limit.

                  - `BetaManagedAgentsGlobToolConfig object`

                    Configuration for the glob tool.

                    - `type: "glob"`

                    - `enabled: boolean`

                    - `name: "glob"`

                    - `permission_policy: BetaManagedAgentsAlwaysAllowPolicy or BetaManagedAgentsAlwaysAskPolicy or BetaManagedAgentsAutoPolicy`

                      Permission policy for tool execution.

                      - `BetaManagedAgentsAlwaysAllowPolicy object`

                        Tool calls are automatically approved without user confirmation.

                      - `BetaManagedAgentsAlwaysAskPolicy object`

                        Tool calls require user confirmation before execution.

                      - `BetaManagedAgentsAutoPolicy object`

                        The server decides each tool call individually: it judges, from the tool, its input, and the session content so far, whether the call is safe to execute or high-risk, and evaluates it to allow when judged safe and to deny when judged high-risk. A call the server cannot reach a judgement on evaluates to ask, or for some causes to deny, for example when the organization is out of credits or has reached a spend limit.

                  - `BetaManagedAgentsGrepToolConfig object`

                    Configuration for the grep tool.

                    - `type: "grep"`

                    - `enabled: boolean`

                    - `name: "grep"`

                    - `permission_policy: BetaManagedAgentsAlwaysAllowPolicy or BetaManagedAgentsAlwaysAskPolicy or BetaManagedAgentsAutoPolicy`

                      Permission policy for tool execution.

                      - `BetaManagedAgentsAlwaysAllowPolicy object`

                        Tool calls are automatically approved without user confirmation.

                      - `BetaManagedAgentsAlwaysAskPolicy object`

                        Tool calls require user confirmation before execution.

                      - `BetaManagedAgentsAutoPolicy object`

                        The server decides each tool call individually: it judges, from the tool, its input, and the session content so far, whether the call is safe to execute or high-risk, and evaluates it to allow when judged safe and to deny when judged high-risk. A call the server cannot reach a judgement on evaluates to ask, or for some causes to deny, for example when the organization is out of credits or has reached a spend limit.

                  - `BetaManagedAgentsWebFetchToolConfig object`

                    Configuration for the web_fetch tool.

                    - `type: "web_fetch"`

                    - `enabled: boolean`

                    - `name: "web_fetch"`

                    - `permission_policy: BetaManagedAgentsAlwaysAllowPolicy or BetaManagedAgentsAlwaysAskPolicy or BetaManagedAgentsAutoPolicy`

                      Permission policy for tool execution.

                      - `BetaManagedAgentsAlwaysAllowPolicy object`

                        Tool calls are automatically approved without user confirmation.

                      - `BetaManagedAgentsAlwaysAskPolicy object`

                        Tool calls require user confirmation before execution.

                      - `BetaManagedAgentsAutoPolicy object`

                        The server decides each tool call individually: it judges, from the tool, its input, and the session content so far, whether the call is safe to execute or high-risk, and evaluates it to allow when judged safe and to deny when judged high-risk. A call the server cannot reach a judgement on evaluates to ask, or for some causes to deny, for example when the organization is out of credits or has reached a spend limit.

                    - `url_sources: BetaManagedAgentsWebFetchURLSources or null`

                      Which sources contribute URLs the tool may fetch, always in the object form. Null when not set, which allows every source.

                      - `client_tool_results: BetaManagedAgentsWebFetchURLSourceToolFilter or null`

                        Which custom tools' results contribute URLs that may be fetched. Null when not set, which allows every custom tool's results.

                        - `BetaManagedAgentsWebFetchURLSourceAll object`

                          Every URL from this source may be fetched. This is the default.

                          - `type: "all"`

                        - `BetaManagedAgentsWebFetchURLSourceNone object`

                          This source contributes no URLs that may be fetched.

                          - `type: "none"`

                        - `BetaManagedAgentsWebFetchURLSourceOnly object`

                          Only the named tools' results contribute URLs that may be fetched.

                          - `type: "only"`

                          - `tools: array of BetaManagedAgentsWebFetchURLSourceToolReference`

                            The tools whose results contribute. Between 1 and 128 entries, each with a different name. An empty list is rejected; use "none" to allow no tool's results.

                            - `type: "tool_reference"`

                              Must be "tool_reference".

                            - `name: string`

                              Name of the tool. Compared exactly, so upper and lower case letters are different.

                              minLength: 1, maxLength: 128

                        - `BetaManagedAgentsWebFetchURLSourceExcept object`

                          Every tool's results contribute URLs that may be fetched, except the named tools' results.

                          - `type: "except"`

                          - `tools: array of BetaManagedAgentsWebFetchURLSourceToolReference`

                            The tools whose results do not contribute. Between 1 and 128 entries, each with a different name. An empty list is rejected; use "all" to leave out no tool's results.

                            - `type: "tool_reference"`

                              Must be "tool_reference".

                            - `name: string`

                              Name of the tool. Compared exactly, so upper and lower case letters are different.

                              minLength: 1, maxLength: 128

                      - `server_tool_results: BetaManagedAgentsWebFetchURLSourceToolFilter or null`

                        Which of the web_search and web_fetch tools' results contribute URLs that may be fetched. Null when not set, which allows both.

                      - `user_input: BetaManagedAgentsWebFetchURLSourceUserInput or null`

                        Whether URLs in the text of user messages may be fetched. Null when not set, which allows them.

                        - `BetaManagedAgentsWebFetchURLSourceAll object`

                          Every URL from this source may be fetched. This is the default.

                        - `BetaManagedAgentsWebFetchURLSourceNone object`

                          This source contributes no URLs that may be fetched.

                    - `allowed_domains: optional array of string`

                    - `blocked_domains: optional array of string`

                    - `max_content_tokens: optional number or null`

                      format: int32

                  - `BetaManagedAgentsWebSearchToolConfig object`

                    Configuration for the web_search tool.

                    - `type: "web_search"`

                    - `enabled: boolean`

                    - `name: "web_search"`

                    - `permission_policy: BetaManagedAgentsAlwaysAllowPolicy or BetaManagedAgentsAlwaysAskPolicy or BetaManagedAgentsAutoPolicy`

                      Permission policy for tool execution.

                      - `BetaManagedAgentsAlwaysAllowPolicy object`

                        Tool calls are automatically approved without user confirmation.

                      - `BetaManagedAgentsAlwaysAskPolicy object`

                        Tool calls require user confirmation before execution.

                      - `BetaManagedAgentsAutoPolicy object`

                        The server decides each tool call individually: it judges, from the tool, its input, and the session content so far, whether the call is safe to execute or high-risk, and evaluates it to allow when judged safe and to deny when judged high-risk. A call the server cannot reach a judgement on evaluates to ask, or for some causes to deny, for example when the organization is out of credits or has reached a spend limit.

                    - `allowed_domains: optional array of string`

                    - `blocked_domains: optional array of string`

                    - `user_location: optional BetaManagedAgentsUserLocation or null`

                      Approximate user location for search result localization.

                      - `type: "approximate"`

                        Location precision. Only "approximate" is supported.

                      - `city: optional string or null`

                        City name.

                        minLength: 1, maxLength: 255

                      - `country: optional string or null`

                        Two-letter ISO 3166-1 country code, uppercase.

                        pattern: ^[A-Z]{2}$

                      - `region: optional string or null`

                        Region or state name.

                        minLength: 1, maxLength: 255

                      - `timezone: optional string or null`

                        IANA timezone identifier, e.g. "America/Los_Angeles".

                        minLength: 1, maxLength: 255

                - `default_config: BetaManagedAgentsAgentToolsetDefaultConfig`

                  Resolved default configuration for agent tools.

                  - `enabled: boolean`

                  - `permission_policy: BetaManagedAgentsAlwaysAllowPolicy or BetaManagedAgentsAlwaysAskPolicy or BetaManagedAgentsAutoPolicy`

                    Permission policy for tool execution.

                    - `BetaManagedAgentsAlwaysAllowPolicy object`

                      Tool calls are automatically approved without user confirmation.

                    - `BetaManagedAgentsAlwaysAskPolicy object`

                      Tool calls require user confirmation before execution.

                    - `BetaManagedAgentsAutoPolicy object`

                      The server decides each tool call individually: it judges, from the tool, its input, and the session content so far, whether the call is safe to execute or high-risk, and evaluates it to allow when judged safe and to deny when judged high-risk. A call the server cannot reach a judgement on evaluates to ask, or for some causes to deny, for example when the organization is out of credits or has reached a spend limit.

              - `BetaManagedAgentsMCPToolset object`

                - `type: "mcp_toolset"`

                - `configs: array of BetaManagedAgentsMCPToolConfig`

                  - `enabled: boolean`

                  - `name: string`

                  - `permission_policy: BetaManagedAgentsAlwaysAllowPolicy or BetaManagedAgentsAlwaysAskPolicy or BetaManagedAgentsAutoPolicy`

                    Permission policy for tool execution.

                    - `BetaManagedAgentsAlwaysAllowPolicy object`

                      Tool calls are automatically approved without user confirmation.

                    - `BetaManagedAgentsAlwaysAskPolicy object`

                      Tool calls require user confirmation before execution.

                    - `BetaManagedAgentsAutoPolicy object`

                      The server decides each tool call individually: it judges, from the tool, its input, and the session content so far, whether the call is safe to execute or high-risk, and evaluates it to allow when judged safe and to deny when judged high-risk. A call the server cannot reach a judgement on evaluates to ask, or for some causes to deny, for example when the organization is out of credits or has reached a spend limit.

                - `default_config: BetaManagedAgentsMCPToolsetDefaultConfig`

                  Resolved default configuration for all tools from an MCP server.

                  - `enabled: boolean`

                  - `permission_policy: BetaManagedAgentsAlwaysAllowPolicy or BetaManagedAgentsAlwaysAskPolicy or BetaManagedAgentsAutoPolicy`

                    Permission policy for tool execution.

                    - `BetaManagedAgentsAlwaysAllowPolicy object`

                      Tool calls are automatically approved without user confirmation.

                    - `BetaManagedAgentsAlwaysAskPolicy object`

                      Tool calls require user confirmation before execution.

                    - `BetaManagedAgentsAutoPolicy object`

                      The server decides each tool call individually: it judges, from the tool, its input, and the session content so far, whether the call is safe to execute or high-risk, and evaluates it to allow when judged safe and to deny when judged high-risk. A call the server cannot reach a judgement on evaluates to ask, or for some causes to deny, for example when the organization is out of credits or has reached a spend limit.

                - `mcp_server_name: string`

              - `BetaManagedAgentsCustomTool object`

                A custom tool as returned in API responses.

                - `type: "custom"`

                - `description: string`

                - `input_schema: BetaManagedAgentsCustomToolInputSchema`

                  JSON Schema for custom tool input parameters.

                  - `type: "object"`

                  - `properties: optional map[unknown] or null`

                  - `required: optional array of string or null`

                - `name: string`

                - `permission_policy: optional BetaManagedAgentsAlwaysAllowPolicy or BetaManagedAgentsAlwaysAskPolicy or BetaManagedAgentsAutoPolicy`

                  Permission policy for this tool. Can be absent when none was set, which means always_allow.

                  - `BetaManagedAgentsAlwaysAllowPolicy object`

                    Tool calls are automatically approved without user confirmation.

                  - `BetaManagedAgentsAlwaysAskPolicy object`

                    Tool calls require user confirmation before execution.

                  - `BetaManagedAgentsAutoPolicy object`

                    The server decides each tool call individually: it judges, from the tool, its input, and the session content so far, whether the call is safe to execute or high-risk, and evaluates it to allow when judged safe and to deny when judged high-risk. A call the server cannot reach a judgement on evaluates to ask, or for some causes to deny, for example when the organization is out of credits or has reached a spend limit.

            - `version: number`

              format: int32

          - `BetaManagedAgentsAdvisor object`

            Platform advisor roster entry: a model the session's primary thread may consult mid-turn.

            - `type: "advisor"`

            - `model: string`

              The advisor model id.

      - `BetaManagedAgentsSessionMultiagent20261001 object`

        Resolved multiagent configuration with three members, as copied to the `session` at creation.

        - `type: "multiagent_20261001"`

        - `advisor: BetaManagedAgentsMultiagentAdvisor`

          Whether the session's primary thread can consult an advisor model.

          - `BetaManagedAgentsMultiagentAdvisorEnabled object`

            The session's primary thread can consult `model` mid-turn.

            - `type: "enabled"`

            - `model: string`

              The advisor model id.

          - `BetaManagedAgentsMultiagentAdvisorDisabled object`

            The agent has no advisor.

            - `type: "disabled"`

        - `subagents: BetaManagedAgentsSessionMultiagentSubagents`

          Whether the agent can spawn session threads.

          - `BetaManagedAgentsSessionMultiagentSubagentsEnabled object`

            The agent can spawn session threads.

            - `type: "enabled"`

            - `inline_agents: BetaManagedAgentsMultiagentInlineAgents`

              Whether the agent can define inline agents, which are not saved, when it spawns session threads.

              - `BetaManagedAgentsMultiagentInlineAgentsEnabled object`

                The agent can define inline agents.

                - `type: "enabled"`

              - `BetaManagedAgentsMultiagentInlineAgentsDisabled object`

                The agent cannot define inline agents.

                - `type: "disabled"`

            - `predefined_agents: array of BetaManagedAgentsSessionThreadAgent`

              Full `agent` definitions of the predefined agents, which are saved agents that this agent can spawn as session threads.

              - `type: "agent"`

              - `id: string`

              - `description: string or null`

              - `execution_identity: BetaManagedAgentsExecutionIdentity`

                Execution principal snapshotted from the agent at session creation. Always present; `{"type": "service_account"}` when runs carry no customer-named principal.

              - `mcp_servers: array of BetaManagedAgentsMCPServerURLDefinition`

              - `model: BetaManagedAgentsModelConfig`

                Model identifier and configuration.

              - `name: string`

              - `skills: array of BetaManagedAgentsAnthropicSkill or BetaManagedAgentsCustomSkill`

              - `system: string or null`

              - `tools: array of BetaManagedAgentsAgentToolset20260401 or BetaManagedAgentsMCPToolset or BetaManagedAgentsCustomTool`

              - `version: number`

                format: int32

          - `BetaManagedAgentsMultiagentSubagentsDisabled object`

            The agent cannot spawn session threads.

            - `type: "disabled"`

        - `workflows: BetaManagedAgentsSessionMultiagentWorkflows`

          Whether the agent can start workflow runs.

          - `BetaManagedAgentsSessionMultiagentWorkflowsEnabled object`

            The agent can start workflow runs.

            - `type: "enabled"`

            - `inline_agents: BetaManagedAgentsMultiagentInlineAgents`

              Whether a run's plan can define inline agents, which are not saved.

            - `predefined_agents: array of BetaManagedAgentsSessionThreadAgent`

              Full `agent` definitions of the predefined agents, which are saved agents that a run's plan can use.

              - `type: "agent"`

              - `id: string`

              - `description: string or null`

              - `execution_identity: BetaManagedAgentsExecutionIdentity`

                Execution principal snapshotted from the agent at session creation. Always present; `{"type": "service_account"}` when runs carry no customer-named principal.

              - `mcp_servers: array of BetaManagedAgentsMCPServerURLDefinition`

              - `model: BetaManagedAgentsModelConfig`

                Model identifier and configuration.

              - `name: string`

              - `skills: array of BetaManagedAgentsAnthropicSkill or BetaManagedAgentsCustomSkill`

              - `system: string or null`

              - `tools: array of BetaManagedAgentsAgentToolset20260401 or BetaManagedAgentsMCPToolset or BetaManagedAgentsCustomTool`

              - `version: number`

                format: int32

          - `BetaManagedAgentsMultiagentWorkflowsDisabled object`

            The agent cannot start workflow runs.

            - `type: "disabled"`

    - `name: string`

    - `skills: array of BetaManagedAgentsAnthropicSkill or BetaManagedAgentsCustomSkill`

      - `BetaManagedAgentsAnthropicSkill object`

        A resolved Anthropic-managed skill.

      - `BetaManagedAgentsCustomSkill object`

        A resolved user-created custom skill.

    - `system: string or null`

    - `tools: array of BetaManagedAgentsAgentToolset20260401 or BetaManagedAgentsMCPToolset or BetaManagedAgentsCustomTool`

      - `BetaManagedAgentsAgentToolset20260401 object`

      - `BetaManagedAgentsMCPToolset object`

      - `BetaManagedAgentsCustomTool object`

        A custom tool as returned in API responses.

    - `version: number`

      format: int32

  - `archived_at: string or null`

    When the session was archived. Null if not archived.

    format: date-time

  - `async_tools: BetaManagedAgentsSessionAsyncTools`

    Whether the agent can keep working and respond to messages while its tool calls run.

    - `BetaManagedAgentsSessionAsyncToolsEnabled object`

      The agent can keep working while its tool calls run.

      - `type: "enabled"`

    - `BetaManagedAgentsSessionAsyncToolsDisabled object`

      The agent waits for the results of its tool calls before resuming work.

      - `type: "disabled"`

  - `budget: BetaManagedAgentsBudgetLimit or null`

    The session's enforced spend ceiling, or null when no budget is set.

    - `type: "limit"`

    - `max_list_cost: BetaMonetaryAmount`

      Maximum list cost the session may accrue. List price is used regardless of any negotiated discount, so the cap fires at or before the actual charge.

      - `amount: string`

        Amount in minor units of the currency, as an integer decimal string with no leading zeros: "2500" is $25.00 and "50" is fifty cents. A string rather than a number so no float rounding is ever applied.

        maxLength: 19, pattern: ^(0|[1-9]\d*)$

      - `currency: BetaCurrency`

        Uppercase ISO-4217 currency code. `USD` is the only currency currently supported; the accepted set is closed and grows only when a new currency is priced.

  - `created_at: string`

    A timestamp in RFC 3339 format

    format: date-time

  - `environment_id: string`

  - `metadata: map[string]`

  - `outcome_evaluations: array of BetaManagedAgentsOutcomeEvaluationResource`

    Per-outcome evaluation state. One entry per `define_outcome` event sent to the session.

    - `type: "outcome_evaluation"`

    - `completed_at: string or null`

      When the outcome reached a terminal result. Null while `pending`/`running`/`evaluating`.

      format: date-time

    - `description: string`

      What the agent should produce.

    - `explanation: string or null`

      Grader's verdict text from the most recent evaluation. For `satisfied`, explains why criteria are met; for `needs_revision` (intermediate), what's missing; for `failed`, why unrecoverable.

    - `iteration: number`

      0-indexed revision cycle the outcome is currently on.

      format: int32

    - `outcome_id: string`

      Server-generated outc_ ID for this outcome.

    - `result: string`

      Current evaluation state. `pending` before the agent begins work; `running` while producing or revising; `evaluating` while the grader scores; `satisfied`/`max_iterations_reached`/`failed`/`interrupted` are terminal.

  - `resources: array of BetaManagedAgentsSessionResource`

    - `BetaManagedAgentsGitHubRepositoryResource object`

      - `type: "github_repository"`

      - `id: string`

      - `created_at: string`

        A timestamp in RFC 3339 format

        format: date-time

      - `mount_path: string`

      - `updated_at: string`

        A timestamp in RFC 3339 format

        format: date-time

      - `url: string`

      - `checkout: optional BetaManagedAgentsBranchCheckout or BetaManagedAgentsCommitCheckout or null`

        - `BetaManagedAgentsBranchCheckout object`

          - `type: "branch"`

          - `name: string`

            Branch name to check out.

            minLength: 1, maxLength: 255

        - `BetaManagedAgentsCommitCheckout object`

          - `type: "commit"`

          - `sha: string`

            Full commit SHA to check out.

            minLength: 7, maxLength: 64, pattern: ^[0-9a-fA-F]+$

    - `BetaManagedAgentsFileResource object`

      - `type: "file"`

      - `id: string`

      - `created_at: string`

        A timestamp in RFC 3339 format

        format: date-time

      - `file_id: string`

      - `mount_path: string`

      - `updated_at: string`

        A timestamp in RFC 3339 format

        format: date-time

    - `BetaManagedAgentsMemoryStoreResource object`

      A memory store attached to an agent session.

      - `type: "memory_store"`

      - `memory_store_id: string`

        The memory store ID (memstore_...). Must belong to the caller's organization and workspace.

        pattern: ^memstore_[a-zA-Z0-9_]+$

      - `access: optional "read_write" or "read_only" or null`

        Access mode for the mounted store. Defaults to `read_write`. `read_only` mounts the store as a read-only filesystem.

        - `"read_write"`

        - `"read_only"`

      - `description: optional string`

        Description of the memory store, snapshotted at attach time. Rendered into the agent's system prompt. Empty string when the store has no description.

      - `instructions: optional string or null`

        Per-attachment guidance for the agent on how to use this store. Rendered into the memory section of the system prompt. Max 4096 chars.

        maxLength: 4096

      - `mount_path: optional string or null`

        Filesystem path where the store is mounted in the session container, e.g. /mnt/memory/user-preferences. Derived from the store's name. Output-only.

      - `name: optional string or null`

        Display name of the memory store, snapshotted at attach time. Later edits to the store's name do not propagate to this resource.

  - `stats: BetaManagedAgentsSessionStats`

    Timing statistics for the session.

    - `active_seconds: optional number`

      Cumulative time in seconds the session spent in `running` status. Excludes idle time.

      format: double

    - `duration_seconds: optional number`

      Elapsed time since session creation in seconds. For terminated sessions, frozen at the final update.

      format: double

  - `status: "rescheduling" or "running" or "idle" or "terminated"`

    - `"rescheduling"`

      Transient error occurred, retrying automatically.

    - `"running"`

      Agent is actively executing.

    - `"idle"`

      Agent is waiting for input, including user messages or tool confirmations. Sessions start in idle.

    - `"terminated"`

      Session has ended, either due to an error or completion.

  - `title: string or null`

  - `updated_at: string`

    A timestamp in RFC 3339 format

    format: date-time

  - `usage: BetaManagedAgentsSessionUsage`

    Cumulative token usage for the session.

    - `active_seconds: optional number`

      Cumulative time in seconds during which the session had at least one thread in running status. Overlapping activity from concurrent threads is counted once, unlike `stats.active_seconds`, which sums each thread's own active time. This is the duration the session's runtime cost is priced on.

      format: double

    - `cache_creation: optional BetaManagedAgentsCacheCreationUsage`

      Tokens used to create prompt cache entries, broken down by cache TTL.

      - `ephemeral_1h_input_tokens: optional number`

        Tokens used to create 1-hour ephemeral cache entries.

        format: int64

      - `ephemeral_5m_input_tokens: optional number`

        Tokens used to create 5-minute ephemeral cache entries.

        format: int64

    - `cache_read_input_tokens: optional number`

      Total tokens read from prompt cache.

      format: int64

    - `input_tokens: optional number`

      Total input tokens consumed across all turns.

      format: int64

    - `list_cost: optional BetaMonetaryAmount or null`

      Cumulative list cost of the session across all turns, priced at public list rates. Absent until cost tracking is available for the session.

    - `output_tokens: optional number`

      Total output tokens generated across all turns.

      format: int64

    - `server_tool_use: optional BetaManagedAgentsServerToolUsage or null`

      Cumulative server-executed tool usage across all turns. Absent until server-tool tracking is available for the session.

      - `web_fetch_requests: optional number`

        Number of server-executed web fetch requests.

        format: int32

      - `web_search_requests: optional number`

        Number of server-executed web search requests.

        format: int32

  - `vault_ids: array of string`

    Vault IDs attached to the session at creation. Empty when no vaults were supplied.

  - `deployment_id: optional string or null`

    Deployment ID when the session was created from a deployment reference. Null otherwise.

### Example

```bash
curl https://api.anthropic.com/v1/sessions \
    -H 'Content-Type: application/json' \
    -H 'anthropic-version: 2026-10-21' \
    -H 'anthropic-beta: managed-agents-2026-04-01' \
    -H "Authorization: Bearer $ANTHROPIC_API_KEY" \
    -d '{
          "agent": "agent_011CZkYpogX7uDKUyvBTophP",
          "environment_id": "env_011CZkZ9X2dpNyB7HsEFoRfW",
          "initial_events": [
            {
              "content": [
                {
                  "text": "Where is my order #1234?",
                  "type": "text"
                }
              ],
              "type": "user.message"
            }
          ],
          "title": "Order #1234 inquiry"
        }'
```

#### Response (200)

```json
{
  "id": "sesn_011CZkZAtmR3yMPDzynEDxu7",
  "agent": {
    "id": "agent_011CZkYpogX7uDKUyvBTophP",
    "description": "A general-purpose starter agent.",
    "execution_identity": {
      "type": "service_account"
    },
    "mcp_servers": [
      {
        "name": "example-mcp",
        "type": "url",
        "url": "https://example-server.modelcontextprotocol.io/sse"
      }
    ],
    "model": {
      "id": "claude-opus-5-5",
      "effort": {
        "type": "low"
      },
      "inference_geo": "inference_geo",
      "speed": "standard"
    },
    "multiagent": null,
    "name": "My First Agent",
    "skills": [
      {
        "skill_id": "xlsx",
        "type": "anthropic",
        "version": "1"
      },
      {
        "skill_id": "skill_011CZkZFNu9hAbo3jZPRgTmx",
        "type": "custom",
        "version": "2"
      }
    ],
    "system": "You are a general-purpose agent that can research, write code, run commands, and use connected tools to complete the user's task end to end.",
    "tools": [
      {
        "configs": [],
        "default_config": {
          "enabled": true,
          "permission_policy": {
            "type": "always_ask"
          }
        },
        "type": "agent_toolset_20260401"
      }
    ],
    "type": "agent",
    "version": 1
  },
  "archived_at": null,
  "async_tools": {
    "type": "disabled"
  },
  "budget": null,
  "created_at": "2026-03-15T10:00:00Z",
  "environment_id": "env_011CZkZ9X2dpNyB7HsEFoRfW",
  "metadata": {},
  "outcome_evaluations": [
    {
      "completed_at": "2026-03-15T10:02:31Z",
      "description": "Produce a 2-page summary as summary.md",
      "explanation": "All five sections present with inline citations.",
      "iteration": 0,
      "outcome_id": "outc_011CZkZRSw2kEfs6ncTVmjxP",
      "result": "satisfied",
      "type": "outcome_evaluation"
    }
  ],
  "resources": [
    {
      "id": "sesrsc_011CZkZBJq5dWxk9fVLNcPht",
      "created_at": "2026-03-15T10:00:00Z",
      "file_id": "file_011CNha8iCJcU1wXNR6q4V8w",
      "mount_path": "/uploads/receipt.pdf",
      "type": "file",
      "updated_at": "2026-03-15T10:00:00Z"
    },
    {
      "id": "sesrsc_011CZkZCKr6eXym1gWMPdQiu",
      "created_at": "2026-03-15T10:00:00Z",
      "mount_path": "/workspace/example-repo",
      "type": "github_repository",
      "updated_at": "2026-03-15T10:00:00Z",
      "url": "https://github.com/example-org/example-repo",
      "checkout": {
        "name": "main",
        "type": "branch"
      }
    }
  ],
  "stats": {
    "active_seconds": 0,
    "duration_seconds": 0
  },
  "status": "idle",
  "title": "Order #1234 inquiry",
  "type": "session",
  "updated_at": "2026-03-15T10:00:00Z",
  "usage": {
    "active_seconds": 0,
    "cache_creation": {
      "ephemeral_1h_input_tokens": 0,
      "ephemeral_5m_input_tokens": 0
    },
    "cache_read_input_tokens": 0,
    "input_tokens": 0,
    "list_cost": {
      "amount": "2500",
      "currency": "USD"
    },
    "output_tokens": 0,
    "server_tool_use": {
      "web_fetch_requests": 0,
      "web_search_requests": 3
    }
  },
  "vault_ids": [
    "vlt_011CZkZDLs7fYzm1hXNPeRjv"
  ],
  "deployment_id": "deployment_id"
}
```

### Example (Claude Platform on AWS)

```bash
curl https://aws-external-anthropic.$AWS_REGION.api.aws/v1/sessions \
    -H 'Content-Type: application/json' \
    -H 'anthropic-version: 2026-10-21' \
    -H 'anthropic-beta: managed-agents-2026-04-01' \
    --aws-sigv4 "aws:amz:$AWS_REGION:aws-external-anthropic" \
    --user "$AWS_ACCESS_KEY_ID:$AWS_SECRET_ACCESS_KEY" \
    -H "x-amz-security-token: $AWS_SESSION_TOKEN" \
    -H "anthropic-workspace-id: $ANTHROPIC_AWS_WORKSPACE_ID" \
    -d '{
          "agent": "agent_011CZkYpogX7uDKUyvBTophP",
          "environment_id": "env_011CZkZ9X2dpNyB7HsEFoRfW",
          "initial_events": [
            {
              "content": [
                {
                  "text": "Where is my order #1234?",
                  "type": "text"
                }
              ],
              "type": "user.message"
            }
          ],
          "title": "Order #1234 inquiry"
        }'
```

### Example (Google Cloud, Anthropic managed)

```bash
curl https://claude.googleapis.com/v1/projects/$ANTHROPIC_GOOGLE_CLOUD_PROJECT/locations/global/workspaces/$ANTHROPIC_GOOGLE_CLOUD_WORKSPACE_ID/invoke/v1/sessions \
    -H 'Content-Type: application/json' \
    -H 'anthropic-version: 2026-10-21' \
    -H 'anthropic-beta: managed-agents-2026-04-01' \
    -H "Authorization: Bearer $(gcloud auth application-default print-access-token)" \
    -d '{
          "agent": "agent_011CZkYpogX7uDKUyvBTophP",
          "environment_id": "env_011CZkZ9X2dpNyB7HsEFoRfW",
          "initial_events": [
            {
              "content": [
                {
                  "text": "Where is my order #1234?",
                  "type": "text"
                }
              ],
              "type": "user.message"
            }
          ],
          "title": "Order #1234 inquiry"
        }'
```

## List Sessions

**GET** `/v1/sessions`

List Sessions

### Query parameters

- `agent_id: optional string`

  Filter sessions created with this agent ID.

- `agent_version: optional number`

  Filter by agent version. Only applies when `agent_id` is also set.

  format: int32

- `"created_at[gt]": optional string`

  Return sessions created after this time (exclusive).

  format: date-time

- `"created_at[gte]": optional string`

  Return sessions created at or after this time (inclusive).

  format: date-time

- `"created_at[lt]": optional string`

  Return sessions created before this time (exclusive).

  format: date-time

- `"created_at[lte]": optional string`

  Return sessions created at or before this time (inclusive).

  format: date-time

- `deployment_id: optional string`

  Filter sessions created by this deployment ID.

- `include_archived: optional boolean`

  When true, includes archived sessions. Default: false (exclude archived).

- `limit: optional number`

  Maximum number of results to return.

  format: int32, maximum: 100

- `memory_store_id: optional string`

  Filter sessions whose resources contain a `memory_store` with this memory store ID.

- `order: optional "asc" or "desc"`

  Sort direction for results, ordered by `created_at`. Defaults to `desc` (newest first).

  - `"asc"`

  - `"desc"`

- `page: optional string`

  Opaque pagination cursor from a previous response.

- `"statuses[]": optional array of "rescheduling" or "running" or "idle" or "terminated"`

  Filter by session status. Repeat the parameter to match any of multiple statuses.

  - `"rescheduling"`

    Transient error occurred, retrying automatically.

  - `"running"`

    Agent is actively executing.

  - `"idle"`

    Agent is waiting for input, including user messages or tool confirmations. Sessions start in idle.

  - `"terminated"`

    Session has ended, either due to an error or completion.

### Headers

- `"anthropic-version": optional string`

  The version of the Claude API you want to use.

  Read more about versioning and our version history [here](https://platform.claude.com/docs/en/api/versioning?sdk=http).

- `"anthropic-beta": optional array of AnthropicBeta`

  This endpoint is in beta: requests must send `managed-agents-2026-04-01` in this header.

  - `string`

  - `"computer-use-2024-10-22"`

  - `"computer-use-2025-01-24"`

  - `"output-128k-2025-02-19"`

  - `"mcp-client-2025-04-04"`

  - `"mcp-client-2025-11-20"`

  - `"dev-full-thinking-2025-05-14"`

  - `"interleaved-thinking-2025-05-14"`

  - `"code-execution-2025-05-22"`

  - `"context-1m-2025-08-07"`

  - `"context-management-2025-06-27"`

  - `"model-context-window-exceeded-2025-08-26"`

  - `"fast-mode-2026-02-01"`

  - `"output-300k-2026-03-24"`

  - `"user-profiles-2026-03-24"`

  - `"user-profiles-2026-08-18"`

  - `"user-profiles-2026-09-04"`

  - `"advisor-tool-2026-03-01"`

  - `"managed-agents-2026-04-01"`

  - `"dreaming-2026-04-21"`

  - `"thinking-token-count-2026-05-13"`

  - `"server-side-fallback-2026-06-01"`

  - `"server-side-fallback-2026-07-01"`

  - `"fallback-credit-2026-06-01"`

  - `"fallback-credit-2026-07-01"`

  - `"agent-memory-2026-07-22"`

  - `"mid-conversation-tool-changes-2026-07-01"`

  - `"compact-2026-01-12"`

  - `"computer-use-2025-11-24"`

  - `"mcp-tunnels-2026-06-22"`

  - `"structured-outputs-2025-11-13"`

  - `"task-budgets-2026-03-13"`

  - `"thinking-display-updates-2026-08-18"`

  - `"mid-conversation-output-config-2026-07-01"`

  - `"thinking-binding-controls-2026-08-01"`

  - `"mid-conversation-system-clear-at-2026-08-21"`

  - `"compact-2026-09-04"`

  - `"inline-tools-2026-09-15"`

  - `"mcp-client-2026-09-15"`

  - `"ce-plugins-2026-09-01"`

  - `"spend-limit-reads-2026-09-26"`

  - `"telemetry-destinations-2026-08-11"`

  - `"webhooks-2026-10-07"`

  - `"admin-user-sign-out-2026-10-08"`

  - `"message-threads-2026-08-12"`

  - `"analytics-usage-cost-2026-08-24"`

  - `"experimental-claude-tag-2026-10-21"`

  - `"admin-ip-allowlist-2026-10-22"`

  - `"ce-claude-code-managed-settings-2026-10-06"`

  - `"ce-connectors-2026-09-16"`

  - `"ce-project-tags-2026-10-09"`

  - `"efs-2026-10-01"`

  - `"google-managed-data-controls-2026-09-01"`

  - `"mcp-client-2026-11-21"`

  - `"platform-efs-attestation-2026-11-05"`

  - `"resumption-2026-10-08"`

  - `"thinking-display-titles-2026-12-01"`

  - `"user-profiles-billing-2026-10-01"`

- `"anthropic-workspace-id": optional string`

  Optional header to select the Workspace for this request. The value is a Workspace ID (for example, `wrkspc_011CZkZaBF1tNoB5wlCeusgy`).

  Only needed for credentials that can act on more than one Workspace. A credential that belongs to a specific Workspace may omit it; if sent, it must match that Workspace.

### Returns

- `data: optional array of BetaManagedAgentsSession`

  List of sessions.

  - `type: "session"`

  - `id: string`

  - `agent: BetaManagedAgentsSessionAgent`

    Resolved `agent` definition for a `session`. Snapshot of the `agent` at `session` creation time.

    - `type: "agent"`

    - `id: string`

    - `description: string or null`

    - `execution_identity: BetaManagedAgentsExecutionIdentity`

      Execution principal snapshotted from the agent at session creation. Always present; `{"type": "service_account"}` when runs carry no customer-named principal.

      - `BetaManagedAgentsAWSRoleExecutionIdentity object`

        An AWS IAM role principal as returned in API responses.

        - `type: "aws_role"`

        - `role_arn: string`

          The IAM role's ARN.

      - `BetaManagedAgentsServiceAccountExecutionIdentity object`

        The Anthropic-managed service account as returned in API responses.

        - `type: "service_account"`

    - `mcp_servers: array of BetaManagedAgentsMCPServerURLDefinition`

      - `type: "url"`

      - `name: string`

      - `url: string`

    - `model: BetaManagedAgentsModelConfig`

      Model identifier and configuration.

      - `id: BetaManagedAgentsModel`

        The model that will power your agent.

        See [models](https://docs.anthropic.com/en/docs/models-overview) for additional details and options.

        - `"claude-opus-5-6"`

          Powerful intelligence for coding, knowledge work, and long-running agents

        - `"claude-sonnet-5-6"`

          Efficient model for coding and agents

        - `"claude-fable-5-2"`

          Built for the most ambitious work in coding, enterprise workflows, and the sciences

        - `"claude-haiku-5-5"`

          Fastest model for high-volume, real-time tasks

        - `"claude-sonnet-5-5"`

          Efficient model for coding and agents

        - `"claude-opus-5-5"`

          Powerful intelligence for coding, knowledge work, and long-running agents

        - `"claude-fable-5-1"`

          Frontier intelligence for ambitious tasks across coding, scientific discovery, and enterprise workflows

        - `"claude-sonnet-5"`

          Efficient model for coding and agents

        - `"claude-fable-5"`

          Next generation of intelligence for the hardest knowledge work and coding problems

        - `"claude-opus-5"`

          Powerful intelligence for long-running agents and coding

        - `"claude-opus-4-8"`

          Powerful intelligence for long-running agents and coding

        - `"claude-opus-4-7"`

          Powerful intelligence for long-running agents and coding

        - `"claude-opus-4-6"`

          Powerful intelligence for long-running agents and coding

        - `"claude-sonnet-4-6"`

          Best combination of speed and intelligence

        - `"claude-haiku-4-5"`

        - `"claude-haiku-4-5-20251001"`

        - `"claude-opus-4-5"`

          **Deprecated**: Will reach end-of-life on January 22, 2027. Please migrate to claude-opus-5-5. Visit https://docs.anthropic.com/en/docs/resources/model-deprecations for more information.

          Powerful intelligence for long-running agents and coding

        - `"claude-opus-4-5-20251101"`

          **Deprecated**: Will reach end-of-life on January 22, 2027. Please migrate to claude-opus-5-5. Visit https://docs.anthropic.com/en/docs/resources/model-deprecations for more information.

          Powerful intelligence for long-running agents and coding

        - `string`

      - `effort: optional BetaManagedAgentsEffortLow or BetaManagedAgentsEffortMedium or BetaManagedAgentsEffortHigh or 2 more`

        How hard Claude works on each inference call. One of `low`, `medium`, `high`, `xhigh`, `max`. Always present; resolved to the per-model default at save time when not supplied.

        - `BetaManagedAgentsEffortLow object`

          Low effort. Favors latency over reasoning depth.

          - `type: "low"`

        - `BetaManagedAgentsEffortMedium object`

          Medium effort. Balances latency and reasoning depth.

          - `type: "medium"`

        - `BetaManagedAgentsEffortHigh object`

          High effort. Favors reasoning depth.

          - `type: "high"`

        - `BetaManagedAgentsEffortXHigh object`

          Extra-high effort. Not all models accept this level.

          - `type: "xhigh"`

        - `BetaManagedAgentsEffortMax object`

          Maximum effort. Favors reasoning depth over latency.

          - `type: "max"`

      - `inference_geo: optional string`

        Geographic region for model inference. When unset, requests fall through to the workspace's default_inference_geo.

      - `speed: optional "standard" or "fast"`

        Inference speed mode. `fast` provides significantly faster output token generation at premium pricing. Defaults to `standard`. Not all models support `fast`; invalid combinations are rejected at create time.

        - `"standard"`

        - `"fast"`

    - `multiagent: BetaManagedAgentsSessionMultiagent or null`

      Resolved multiagent orchestration configuration. Null when the agent is single-threaded.

      - `BetaManagedAgentsSessionMultiagentCoordinator object`

        Resolved coordinator topology with full agent definitions for each roster member.

        - `type: "coordinator"`

        - `agents: array of BetaManagedAgentsSessionThreadAgent or BetaManagedAgentsAdvisor`

          Full `agent` definitions the coordinator may spawn as session threads.

          - `BetaManagedAgentsSessionThreadAgent object`

            Resolved `agent` definition for a single `session_thread`. Snapshot of the agent at thread creation time. The multiagent roster is not repeated here; read it from `Session.agent`.

            - `type: "agent"`

            - `id: string`

            - `description: string or null`

            - `execution_identity: BetaManagedAgentsExecutionIdentity`

              Execution principal snapshotted from the agent at session creation. Always present; `{"type": "service_account"}` when runs carry no customer-named principal.

            - `mcp_servers: array of BetaManagedAgentsMCPServerURLDefinition`

              - `type: "url"`

              - `name: string`

              - `url: string`

            - `model: BetaManagedAgentsModelConfig`

              Model identifier and configuration.

            - `name: string`

            - `skills: array of BetaManagedAgentsAnthropicSkill or BetaManagedAgentsCustomSkill`

              - `BetaManagedAgentsAnthropicSkill object`

                A resolved Anthropic-managed skill.

                - `type: "anthropic"`

                - `skill_id: string`

                - `version: string`

              - `BetaManagedAgentsCustomSkill object`

                A resolved user-created custom skill.

                - `type: "custom"`

                - `skill_id: string`

                - `version: string`

            - `system: string or null`

            - `tools: array of BetaManagedAgentsAgentToolset20260401 or BetaManagedAgentsMCPToolset or BetaManagedAgentsCustomTool`

              - `BetaManagedAgentsAgentToolset20260401 object`

                - `type: "agent_toolset_20260401"`

                - `configs: array of BetaManagedAgentsAgentToolConfig`

                  - `BetaManagedAgentsBashToolConfig object`

                    Configuration for the bash tool.

                    - `type: "bash"`

                    - `enabled: boolean`

                    - `name: "bash"`

                    - `permission_policy: BetaManagedAgentsAlwaysAllowPolicy or BetaManagedAgentsAlwaysAskPolicy or BetaManagedAgentsAutoPolicy`

                      Permission policy for tool execution.

                      - `BetaManagedAgentsAlwaysAllowPolicy object`

                        Tool calls are automatically approved without user confirmation.

                        - `type: "always_allow"`

                      - `BetaManagedAgentsAlwaysAskPolicy object`

                        Tool calls require user confirmation before execution.

                        - `type: "always_ask"`

                      - `BetaManagedAgentsAutoPolicy object`

                        The server decides each tool call individually: it judges, from the tool, its input, and the session content so far, whether the call is safe to execute or high-risk, and evaluates it to allow when judged safe and to deny when judged high-risk. A call the server cannot reach a judgement on evaluates to ask, or for some causes to deny, for example when the organization is out of credits or has reached a spend limit.

                        - `type: "auto"`

                  - `BetaManagedAgentsEditToolConfig object`

                    Configuration for the edit tool.

                    - `type: "edit"`

                    - `enabled: boolean`

                    - `name: "edit"`

                    - `permission_policy: BetaManagedAgentsAlwaysAllowPolicy or BetaManagedAgentsAlwaysAskPolicy or BetaManagedAgentsAutoPolicy`

                      Permission policy for tool execution.

                      - `BetaManagedAgentsAlwaysAllowPolicy object`

                        Tool calls are automatically approved without user confirmation.

                      - `BetaManagedAgentsAlwaysAskPolicy object`

                        Tool calls require user confirmation before execution.

                      - `BetaManagedAgentsAutoPolicy object`

                        The server decides each tool call individually: it judges, from the tool, its input, and the session content so far, whether the call is safe to execute or high-risk, and evaluates it to allow when judged safe and to deny when judged high-risk. A call the server cannot reach a judgement on evaluates to ask, or for some causes to deny, for example when the organization is out of credits or has reached a spend limit.

                  - `BetaManagedAgentsReadToolConfig object`

                    Configuration for the read tool.

                    - `type: "read"`

                    - `enabled: boolean`

                    - `name: "read"`

                    - `permission_policy: BetaManagedAgentsAlwaysAllowPolicy or BetaManagedAgentsAlwaysAskPolicy or BetaManagedAgentsAutoPolicy`

                      Permission policy for tool execution.

                      - `BetaManagedAgentsAlwaysAllowPolicy object`

                        Tool calls are automatically approved without user confirmation.

                      - `BetaManagedAgentsAlwaysAskPolicy object`

                        Tool calls require user confirmation before execution.

                      - `BetaManagedAgentsAutoPolicy object`

                        The server decides each tool call individually: it judges, from the tool, its input, and the session content so far, whether the call is safe to execute or high-risk, and evaluates it to allow when judged safe and to deny when judged high-risk. A call the server cannot reach a judgement on evaluates to ask, or for some causes to deny, for example when the organization is out of credits or has reached a spend limit.

                  - `BetaManagedAgentsWriteToolConfig object`

                    Configuration for the write tool.

                    - `type: "write"`

                    - `enabled: boolean`

                    - `name: "write"`

                    - `permission_policy: BetaManagedAgentsAlwaysAllowPolicy or BetaManagedAgentsAlwaysAskPolicy or BetaManagedAgentsAutoPolicy`

                      Permission policy for tool execution.

                      - `BetaManagedAgentsAlwaysAllowPolicy object`

                        Tool calls are automatically approved without user confirmation.

                      - `BetaManagedAgentsAlwaysAskPolicy object`

                        Tool calls require user confirmation before execution.

                      - `BetaManagedAgentsAutoPolicy object`

                        The server decides each tool call individually: it judges, from the tool, its input, and the session content so far, whether the call is safe to execute or high-risk, and evaluates it to allow when judged safe and to deny when judged high-risk. A call the server cannot reach a judgement on evaluates to ask, or for some causes to deny, for example when the organization is out of credits or has reached a spend limit.

                  - `BetaManagedAgentsGlobToolConfig object`

                    Configuration for the glob tool.

                    - `type: "glob"`

                    - `enabled: boolean`

                    - `name: "glob"`

                    - `permission_policy: BetaManagedAgentsAlwaysAllowPolicy or BetaManagedAgentsAlwaysAskPolicy or BetaManagedAgentsAutoPolicy`

                      Permission policy for tool execution.

                      - `BetaManagedAgentsAlwaysAllowPolicy object`

                        Tool calls are automatically approved without user confirmation.

                      - `BetaManagedAgentsAlwaysAskPolicy object`

                        Tool calls require user confirmation before execution.

                      - `BetaManagedAgentsAutoPolicy object`

                        The server decides each tool call individually: it judges, from the tool, its input, and the session content so far, whether the call is safe to execute or high-risk, and evaluates it to allow when judged safe and to deny when judged high-risk. A call the server cannot reach a judgement on evaluates to ask, or for some causes to deny, for example when the organization is out of credits or has reached a spend limit.

                  - `BetaManagedAgentsGrepToolConfig object`

                    Configuration for the grep tool.

                    - `type: "grep"`

                    - `enabled: boolean`

                    - `name: "grep"`

                    - `permission_policy: BetaManagedAgentsAlwaysAllowPolicy or BetaManagedAgentsAlwaysAskPolicy or BetaManagedAgentsAutoPolicy`

                      Permission policy for tool execution.

                      - `BetaManagedAgentsAlwaysAllowPolicy object`

                        Tool calls are automatically approved without user confirmation.

                      - `BetaManagedAgentsAlwaysAskPolicy object`

                        Tool calls require user confirmation before execution.

                      - `BetaManagedAgentsAutoPolicy object`

                        The server decides each tool call individually: it judges, from the tool, its input, and the session content so far, whether the call is safe to execute or high-risk, and evaluates it to allow when judged safe and to deny when judged high-risk. A call the server cannot reach a judgement on evaluates to ask, or for some causes to deny, for example when the organization is out of credits or has reached a spend limit.

                  - `BetaManagedAgentsWebFetchToolConfig object`

                    Configuration for the web_fetch tool.

                    - `type: "web_fetch"`

                    - `enabled: boolean`

                    - `name: "web_fetch"`

                    - `permission_policy: BetaManagedAgentsAlwaysAllowPolicy or BetaManagedAgentsAlwaysAskPolicy or BetaManagedAgentsAutoPolicy`

                      Permission policy for tool execution.

                      - `BetaManagedAgentsAlwaysAllowPolicy object`

                        Tool calls are automatically approved without user confirmation.

                      - `BetaManagedAgentsAlwaysAskPolicy object`

                        Tool calls require user confirmation before execution.

                      - `BetaManagedAgentsAutoPolicy object`

                        The server decides each tool call individually: it judges, from the tool, its input, and the session content so far, whether the call is safe to execute or high-risk, and evaluates it to allow when judged safe and to deny when judged high-risk. A call the server cannot reach a judgement on evaluates to ask, or for some causes to deny, for example when the organization is out of credits or has reached a spend limit.

                    - `url_sources: BetaManagedAgentsWebFetchURLSources or null`

                      Which sources contribute URLs the tool may fetch, always in the object form. Null when not set, which allows every source.

                      - `client_tool_results: BetaManagedAgentsWebFetchURLSourceToolFilter or null`

                        Which custom tools' results contribute URLs that may be fetched. Null when not set, which allows every custom tool's results.

                        - `BetaManagedAgentsWebFetchURLSourceAll object`

                          Every URL from this source may be fetched. This is the default.

                          - `type: "all"`

                        - `BetaManagedAgentsWebFetchURLSourceNone object`

                          This source contributes no URLs that may be fetched.

                          - `type: "none"`

                        - `BetaManagedAgentsWebFetchURLSourceOnly object`

                          Only the named tools' results contribute URLs that may be fetched.

                          - `type: "only"`

                          - `tools: array of BetaManagedAgentsWebFetchURLSourceToolReference`

                            The tools whose results contribute. Between 1 and 128 entries, each with a different name. An empty list is rejected; use "none" to allow no tool's results.

                            - `type: "tool_reference"`

                              Must be "tool_reference".

                            - `name: string`

                              Name of the tool. Compared exactly, so upper and lower case letters are different.

                              minLength: 1, maxLength: 128

                        - `BetaManagedAgentsWebFetchURLSourceExcept object`

                          Every tool's results contribute URLs that may be fetched, except the named tools' results.

                          - `type: "except"`

                          - `tools: array of BetaManagedAgentsWebFetchURLSourceToolReference`

                            The tools whose results do not contribute. Between 1 and 128 entries, each with a different name. An empty list is rejected; use "all" to leave out no tool's results.

                            - `type: "tool_reference"`

                              Must be "tool_reference".

                            - `name: string`

                              Name of the tool. Compared exactly, so upper and lower case letters are different.

                              minLength: 1, maxLength: 128

                      - `server_tool_results: BetaManagedAgentsWebFetchURLSourceToolFilter or null`

                        Which of the web_search and web_fetch tools' results contribute URLs that may be fetched. Null when not set, which allows both.

                      - `user_input: BetaManagedAgentsWebFetchURLSourceUserInput or null`

                        Whether URLs in the text of user messages may be fetched. Null when not set, which allows them.

                        - `BetaManagedAgentsWebFetchURLSourceAll object`

                          Every URL from this source may be fetched. This is the default.

                        - `BetaManagedAgentsWebFetchURLSourceNone object`

                          This source contributes no URLs that may be fetched.

                    - `allowed_domains: optional array of string`

                    - `blocked_domains: optional array of string`

                    - `max_content_tokens: optional number or null`

                      format: int32

                  - `BetaManagedAgentsWebSearchToolConfig object`

                    Configuration for the web_search tool.

                    - `type: "web_search"`

                    - `enabled: boolean`

                    - `name: "web_search"`

                    - `permission_policy: BetaManagedAgentsAlwaysAllowPolicy or BetaManagedAgentsAlwaysAskPolicy or BetaManagedAgentsAutoPolicy`

                      Permission policy for tool execution.

                      - `BetaManagedAgentsAlwaysAllowPolicy object`

                        Tool calls are automatically approved without user confirmation.

                      - `BetaManagedAgentsAlwaysAskPolicy object`

                        Tool calls require user confirmation before execution.

                      - `BetaManagedAgentsAutoPolicy object`

                        The server decides each tool call individually: it judges, from the tool, its input, and the session content so far, whether the call is safe to execute or high-risk, and evaluates it to allow when judged safe and to deny when judged high-risk. A call the server cannot reach a judgement on evaluates to ask, or for some causes to deny, for example when the organization is out of credits or has reached a spend limit.

                    - `allowed_domains: optional array of string`

                    - `blocked_domains: optional array of string`

                    - `user_location: optional BetaManagedAgentsUserLocation or null`

                      Approximate user location for search result localization.

                      - `type: "approximate"`

                        Location precision. Only "approximate" is supported.

                      - `city: optional string or null`

                        City name.

                        minLength: 1, maxLength: 255

                      - `country: optional string or null`

                        Two-letter ISO 3166-1 country code, uppercase.

                        pattern: ^[A-Z]{2}$

                      - `region: optional string or null`

                        Region or state name.

                        minLength: 1, maxLength: 255

                      - `timezone: optional string or null`

                        IANA timezone identifier, e.g. "America/Los_Angeles".

                        minLength: 1, maxLength: 255

                - `default_config: BetaManagedAgentsAgentToolsetDefaultConfig`

                  Resolved default configuration for agent tools.

                  - `enabled: boolean`

                  - `permission_policy: BetaManagedAgentsAlwaysAllowPolicy or BetaManagedAgentsAlwaysAskPolicy or BetaManagedAgentsAutoPolicy`

                    Permission policy for tool execution.

                    - `BetaManagedAgentsAlwaysAllowPolicy object`

                      Tool calls are automatically approved without user confirmation.

                    - `BetaManagedAgentsAlwaysAskPolicy object`

                      Tool calls require user confirmation before execution.

                    - `BetaManagedAgentsAutoPolicy object`

                      The server decides each tool call individually: it judges, from the tool, its input, and the session content so far, whether the call is safe to execute or high-risk, and evaluates it to allow when judged safe and to deny when judged high-risk. A call the server cannot reach a judgement on evaluates to ask, or for some causes to deny, for example when the organization is out of credits or has reached a spend limit.

              - `BetaManagedAgentsMCPToolset object`

                - `type: "mcp_toolset"`

                - `configs: array of BetaManagedAgentsMCPToolConfig`

                  - `enabled: boolean`

                  - `name: string`

                  - `permission_policy: BetaManagedAgentsAlwaysAllowPolicy or BetaManagedAgentsAlwaysAskPolicy or BetaManagedAgentsAutoPolicy`

                    Permission policy for tool execution.

                    - `BetaManagedAgentsAlwaysAllowPolicy object`

                      Tool calls are automatically approved without user confirmation.

                    - `BetaManagedAgentsAlwaysAskPolicy object`

                      Tool calls require user confirmation before execution.

                    - `BetaManagedAgentsAutoPolicy object`

                      The server decides each tool call individually: it judges, from the tool, its input, and the session content so far, whether the call is safe to execute or high-risk, and evaluates it to allow when judged safe and to deny when judged high-risk. A call the server cannot reach a judgement on evaluates to ask, or for some causes to deny, for example when the organization is out of credits or has reached a spend limit.

                - `default_config: BetaManagedAgentsMCPToolsetDefaultConfig`

                  Resolved default configuration for all tools from an MCP server.

                  - `enabled: boolean`

                  - `permission_policy: BetaManagedAgentsAlwaysAllowPolicy or BetaManagedAgentsAlwaysAskPolicy or BetaManagedAgentsAutoPolicy`

                    Permission policy for tool execution.

                    - `BetaManagedAgentsAlwaysAllowPolicy object`

                      Tool calls are automatically approved without user confirmation.

                    - `BetaManagedAgentsAlwaysAskPolicy object`

                      Tool calls require user confirmation before execution.

                    - `BetaManagedAgentsAutoPolicy object`

                      The server decides each tool call individually: it judges, from the tool, its input, and the session content so far, whether the call is safe to execute or high-risk, and evaluates it to allow when judged safe and to deny when judged high-risk. A call the server cannot reach a judgement on evaluates to ask, or for some causes to deny, for example when the organization is out of credits or has reached a spend limit.

                - `mcp_server_name: string`

              - `BetaManagedAgentsCustomTool object`

                A custom tool as returned in API responses.

                - `type: "custom"`

                - `description: string`

                - `input_schema: BetaManagedAgentsCustomToolInputSchema`

                  JSON Schema for custom tool input parameters.

                  - `type: "object"`

                  - `properties: optional map[unknown] or null`

                  - `required: optional array of string or null`

                - `name: string`

                - `permission_policy: optional BetaManagedAgentsAlwaysAllowPolicy or BetaManagedAgentsAlwaysAskPolicy or BetaManagedAgentsAutoPolicy`

                  Permission policy for this tool. Can be absent when none was set, which means always_allow.

                  - `BetaManagedAgentsAlwaysAllowPolicy object`

                    Tool calls are automatically approved without user confirmation.

                  - `BetaManagedAgentsAlwaysAskPolicy object`

                    Tool calls require user confirmation before execution.

                  - `BetaManagedAgentsAutoPolicy object`

                    The server decides each tool call individually: it judges, from the tool, its input, and the session content so far, whether the call is safe to execute or high-risk, and evaluates it to allow when judged safe and to deny when judged high-risk. A call the server cannot reach a judgement on evaluates to ask, or for some causes to deny, for example when the organization is out of credits or has reached a spend limit.

            - `version: number`

              format: int32

          - `BetaManagedAgentsAdvisor object`

            Platform advisor roster entry: a model the session's primary thread may consult mid-turn.

            - `type: "advisor"`

            - `model: string`

              The advisor model id.

      - `BetaManagedAgentsSessionMultiagent20261001 object`

        Resolved multiagent configuration with three members, as copied to the `session` at creation.

        - `type: "multiagent_20261001"`

        - `advisor: BetaManagedAgentsMultiagentAdvisor`

          Whether the session's primary thread can consult an advisor model.

          - `BetaManagedAgentsMultiagentAdvisorEnabled object`

            The session's primary thread can consult `model` mid-turn.

            - `type: "enabled"`

            - `model: string`

              The advisor model id.

          - `BetaManagedAgentsMultiagentAdvisorDisabled object`

            The agent has no advisor.

            - `type: "disabled"`

        - `subagents: BetaManagedAgentsSessionMultiagentSubagents`

          Whether the agent can spawn session threads.

          - `BetaManagedAgentsSessionMultiagentSubagentsEnabled object`

            The agent can spawn session threads.

            - `type: "enabled"`

            - `inline_agents: BetaManagedAgentsMultiagentInlineAgents`

              Whether the agent can define inline agents, which are not saved, when it spawns session threads.

              - `BetaManagedAgentsMultiagentInlineAgentsEnabled object`

                The agent can define inline agents.

                - `type: "enabled"`

              - `BetaManagedAgentsMultiagentInlineAgentsDisabled object`

                The agent cannot define inline agents.

                - `type: "disabled"`

            - `predefined_agents: array of BetaManagedAgentsSessionThreadAgent`

              Full `agent` definitions of the predefined agents, which are saved agents that this agent can spawn as session threads.

              - `type: "agent"`

              - `id: string`

              - `description: string or null`

              - `execution_identity: BetaManagedAgentsExecutionIdentity`

                Execution principal snapshotted from the agent at session creation. Always present; `{"type": "service_account"}` when runs carry no customer-named principal.

              - `mcp_servers: array of BetaManagedAgentsMCPServerURLDefinition`

              - `model: BetaManagedAgentsModelConfig`

                Model identifier and configuration.

              - `name: string`

              - `skills: array of BetaManagedAgentsAnthropicSkill or BetaManagedAgentsCustomSkill`

              - `system: string or null`

              - `tools: array of BetaManagedAgentsAgentToolset20260401 or BetaManagedAgentsMCPToolset or BetaManagedAgentsCustomTool`

              - `version: number`

                format: int32

          - `BetaManagedAgentsMultiagentSubagentsDisabled object`

            The agent cannot spawn session threads.

            - `type: "disabled"`

        - `workflows: BetaManagedAgentsSessionMultiagentWorkflows`

          Whether the agent can start workflow runs.

          - `BetaManagedAgentsSessionMultiagentWorkflowsEnabled object`

            The agent can start workflow runs.

            - `type: "enabled"`

            - `inline_agents: BetaManagedAgentsMultiagentInlineAgents`

              Whether a run's plan can define inline agents, which are not saved.

            - `predefined_agents: array of BetaManagedAgentsSessionThreadAgent`

              Full `agent` definitions of the predefined agents, which are saved agents that a run's plan can use.

              - `type: "agent"`

              - `id: string`

              - `description: string or null`

              - `execution_identity: BetaManagedAgentsExecutionIdentity`

                Execution principal snapshotted from the agent at session creation. Always present; `{"type": "service_account"}` when runs carry no customer-named principal.

              - `mcp_servers: array of BetaManagedAgentsMCPServerURLDefinition`

              - `model: BetaManagedAgentsModelConfig`

                Model identifier and configuration.

              - `name: string`

              - `skills: array of BetaManagedAgentsAnthropicSkill or BetaManagedAgentsCustomSkill`

              - `system: string or null`

              - `tools: array of BetaManagedAgentsAgentToolset20260401 or BetaManagedAgentsMCPToolset or BetaManagedAgentsCustomTool`

              - `version: number`

                format: int32

          - `BetaManagedAgentsMultiagentWorkflowsDisabled object`

            The agent cannot start workflow runs.

            - `type: "disabled"`

    - `name: string`

    - `skills: array of BetaManagedAgentsAnthropicSkill or BetaManagedAgentsCustomSkill`

      - `BetaManagedAgentsAnthropicSkill object`

        A resolved Anthropic-managed skill.

      - `BetaManagedAgentsCustomSkill object`

        A resolved user-created custom skill.

    - `system: string or null`

    - `tools: array of BetaManagedAgentsAgentToolset20260401 or BetaManagedAgentsMCPToolset or BetaManagedAgentsCustomTool`

      - `BetaManagedAgentsAgentToolset20260401 object`

      - `BetaManagedAgentsMCPToolset object`

      - `BetaManagedAgentsCustomTool object`

        A custom tool as returned in API responses.

    - `version: number`

      format: int32

  - `archived_at: string or null`

    When the session was archived. Null if not archived.

    format: date-time

  - `async_tools: BetaManagedAgentsSessionAsyncTools`

    Whether the agent can keep working and respond to messages while its tool calls run.

    - `BetaManagedAgentsSessionAsyncToolsEnabled object`

      The agent can keep working while its tool calls run.

      - `type: "enabled"`

    - `BetaManagedAgentsSessionAsyncToolsDisabled object`

      The agent waits for the results of its tool calls before resuming work.

      - `type: "disabled"`

  - `budget: BetaManagedAgentsBudgetLimit or null`

    The session's enforced spend ceiling, or null when no budget is set.

    - `type: "limit"`

    - `max_list_cost: BetaMonetaryAmount`

      Maximum list cost the session may accrue. List price is used regardless of any negotiated discount, so the cap fires at or before the actual charge.

      - `amount: string`

        Amount in minor units of the currency, as an integer decimal string with no leading zeros: "2500" is $25.00 and "50" is fifty cents. A string rather than a number so no float rounding is ever applied.

        maxLength: 19, pattern: ^(0|[1-9]\d*)$

      - `currency: BetaCurrency`

        Uppercase ISO-4217 currency code. `USD` is the only currency currently supported; the accepted set is closed and grows only when a new currency is priced.

  - `created_at: string`

    A timestamp in RFC 3339 format

    format: date-time

  - `environment_id: string`

  - `metadata: map[string]`

  - `outcome_evaluations: array of BetaManagedAgentsOutcomeEvaluationResource`

    Per-outcome evaluation state. One entry per `define_outcome` event sent to the session.

    - `type: "outcome_evaluation"`

    - `completed_at: string or null`

      When the outcome reached a terminal result. Null while `pending`/`running`/`evaluating`.

      format: date-time

    - `description: string`

      What the agent should produce.

    - `explanation: string or null`

      Grader's verdict text from the most recent evaluation. For `satisfied`, explains why criteria are met; for `needs_revision` (intermediate), what's missing; for `failed`, why unrecoverable.

    - `iteration: number`

      0-indexed revision cycle the outcome is currently on.

      format: int32

    - `outcome_id: string`

      Server-generated outc_ ID for this outcome.

    - `result: string`

      Current evaluation state. `pending` before the agent begins work; `running` while producing or revising; `evaluating` while the grader scores; `satisfied`/`max_iterations_reached`/`failed`/`interrupted` are terminal.

  - `resources: array of BetaManagedAgentsSessionResource`

    - `BetaManagedAgentsGitHubRepositoryResource object`

      - `type: "github_repository"`

      - `id: string`

      - `created_at: string`

        A timestamp in RFC 3339 format

        format: date-time

      - `mount_path: string`

      - `updated_at: string`

        A timestamp in RFC 3339 format

        format: date-time

      - `url: string`

      - `checkout: optional BetaManagedAgentsBranchCheckout or BetaManagedAgentsCommitCheckout or null`

        - `BetaManagedAgentsBranchCheckout object`

          - `type: "branch"`

          - `name: string`

            Branch name to check out.

            minLength: 1, maxLength: 255

        - `BetaManagedAgentsCommitCheckout object`

          - `type: "commit"`

          - `sha: string`

            Full commit SHA to check out.

            minLength: 7, maxLength: 64, pattern: ^[0-9a-fA-F]+$

    - `BetaManagedAgentsFileResource object`

      - `type: "file"`

      - `id: string`

      - `created_at: string`

        A timestamp in RFC 3339 format

        format: date-time

      - `file_id: string`

      - `mount_path: string`

      - `updated_at: string`

        A timestamp in RFC 3339 format

        format: date-time

    - `BetaManagedAgentsMemoryStoreResource object`

      A memory store attached to an agent session.

      - `type: "memory_store"`

      - `memory_store_id: string`

        The memory store ID (memstore_...). Must belong to the caller's organization and workspace.

        pattern: ^memstore_[a-zA-Z0-9_]+$

      - `access: optional "read_write" or "read_only" or null`

        Access mode for the mounted store. Defaults to `read_write`. `read_only` mounts the store as a read-only filesystem.

        - `"read_write"`

        - `"read_only"`

      - `description: optional string`

        Description of the memory store, snapshotted at attach time. Rendered into the agent's system prompt. Empty string when the store has no description.

      - `instructions: optional string or null`

        Per-attachment guidance for the agent on how to use this store. Rendered into the memory section of the system prompt. Max 4096 chars.

        maxLength: 4096

      - `mount_path: optional string or null`

        Filesystem path where the store is mounted in the session container, e.g. /mnt/memory/user-preferences. Derived from the store's name. Output-only.

      - `name: optional string or null`

        Display name of the memory store, snapshotted at attach time. Later edits to the store's name do not propagate to this resource.

  - `stats: BetaManagedAgentsSessionStats`

    Timing statistics for the session.

    - `active_seconds: optional number`

      Cumulative time in seconds the session spent in `running` status. Excludes idle time.

      format: double

    - `duration_seconds: optional number`

      Elapsed time since session creation in seconds. For terminated sessions, frozen at the final update.

      format: double

  - `status: "rescheduling" or "running" or "idle" or "terminated"`

    - `"rescheduling"`

      Transient error occurred, retrying automatically.

    - `"running"`

      Agent is actively executing.

    - `"idle"`

      Agent is waiting for input, including user messages or tool confirmations. Sessions start in idle.

    - `"terminated"`

      Session has ended, either due to an error or completion.

  - `title: string or null`

  - `updated_at: string`

    A timestamp in RFC 3339 format

    format: date-time

  - `usage: BetaManagedAgentsSessionUsage`

    Cumulative token usage for the session.

    - `active_seconds: optional number`

      Cumulative time in seconds during which the session had at least one thread in running status. Overlapping activity from concurrent threads is counted once, unlike `stats.active_seconds`, which sums each thread's own active time. This is the duration the session's runtime cost is priced on.

      format: double

    - `cache_creation: optional BetaManagedAgentsCacheCreationUsage`

      Tokens used to create prompt cache entries, broken down by cache TTL.

      - `ephemeral_1h_input_tokens: optional number`

        Tokens used to create 1-hour ephemeral cache entries.

        format: int64

      - `ephemeral_5m_input_tokens: optional number`

        Tokens used to create 5-minute ephemeral cache entries.

        format: int64

    - `cache_read_input_tokens: optional number`

      Total tokens read from prompt cache.

      format: int64

    - `input_tokens: optional number`

      Total input tokens consumed across all turns.

      format: int64

    - `list_cost: optional BetaMonetaryAmount or null`

      Cumulative list cost of the session across all turns, priced at public list rates. Absent until cost tracking is available for the session.

    - `output_tokens: optional number`

      Total output tokens generated across all turns.

      format: int64

    - `server_tool_use: optional BetaManagedAgentsServerToolUsage or null`

      Cumulative server-executed tool usage across all turns. Absent until server-tool tracking is available for the session.

      - `web_fetch_requests: optional number`

        Number of server-executed web fetch requests.

        format: int32

      - `web_search_requests: optional number`

        Number of server-executed web search requests.

        format: int32

  - `vault_ids: array of string`

    Vault IDs attached to the session at creation. Empty when no vaults were supplied.

  - `deployment_id: optional string or null`

    Deployment ID when the session was created from a deployment reference. Null otherwise.

- `next_page: optional string or null`

  Opaque cursor for the next page. Null when no more results.

- `prev_page: optional string or null`

  Opaque cursor for the previous page. Null when on the first page. Pass as the `page` parameter to navigate backward.

### Example

```bash
curl https://api.anthropic.com/v1/sessions \
    -H 'anthropic-version: 2026-10-21' \
    -H 'anthropic-beta: managed-agents-2026-04-01' \
    -H "Authorization: Bearer $ANTHROPIC_API_KEY"
```

#### Response (200)

```json
{
  "data": [
    {
      "id": "sesn_011CZkZAtmR3yMPDzynEDxu7",
      "agent": {
        "id": "agent_011CZkYpogX7uDKUyvBTophP",
        "description": "A general-purpose starter agent.",
        "execution_identity": {
          "type": "service_account"
        },
        "mcp_servers": [
          {
            "name": "example-mcp",
            "type": "url",
            "url": "https://example-server.modelcontextprotocol.io/sse"
          }
        ],
        "model": {
          "id": "claude-opus-5-5",
          "effort": {
            "type": "low"
          },
          "inference_geo": "inference_geo",
          "speed": "standard"
        },
        "multiagent": null,
        "name": "My First Agent",
        "skills": [
          {
            "skill_id": "xlsx",
            "type": "anthropic",
            "version": "1"
          },
          {
            "skill_id": "skill_011CZkZFNu9hAbo3jZPRgTmx",
            "type": "custom",
            "version": "2"
          }
        ],
        "system": "You are a general-purpose agent that can research, write code, run commands, and use connected tools to complete the user's task end to end.",
        "tools": [
          {
            "configs": [],
            "default_config": {
              "enabled": true,
              "permission_policy": {
                "type": "always_ask"
              }
            },
            "type": "agent_toolset_20260401"
          }
        ],
        "type": "agent",
        "version": 1
      },
      "archived_at": null,
      "async_tools": {
        "type": "disabled"
      },
      "budget": null,
      "created_at": "2026-03-15T10:00:00Z",
      "environment_id": "env_011CZkZ9X2dpNyB7HsEFoRfW",
      "metadata": {},
      "outcome_evaluations": [
        {
          "completed_at": "2026-03-15T10:02:31Z",
          "description": "Produce a 2-page summary as summary.md",
          "explanation": "All five sections present with inline citations.",
          "iteration": 0,
          "outcome_id": "outc_011CZkZRSw2kEfs6ncTVmjxP",
          "result": "satisfied",
          "type": "outcome_evaluation"
        }
      ],
      "resources": [
        {
          "id": "sesrsc_011CZkZBJq5dWxk9fVLNcPht",
          "created_at": "2026-03-15T10:00:00Z",
          "file_id": "file_011CNha8iCJcU1wXNR6q4V8w",
          "mount_path": "/uploads/receipt.pdf",
          "type": "file",
          "updated_at": "2026-03-15T10:00:00Z"
        },
        {
          "id": "sesrsc_011CZkZCKr6eXym1gWMPdQiu",
          "created_at": "2026-03-15T10:00:00Z",
          "mount_path": "/workspace/example-repo",
          "type": "github_repository",
          "updated_at": "2026-03-15T10:00:00Z",
          "url": "https://github.com/example-org/example-repo",
          "checkout": {
            "name": "main",
            "type": "branch"
          }
        }
      ],
      "stats": {
        "active_seconds": 0,
        "duration_seconds": 0
      },
      "status": "idle",
      "title": "Order #1234 inquiry",
      "type": "session",
      "updated_at": "2026-03-15T10:00:00Z",
      "usage": {
        "active_seconds": 0,
        "cache_creation": {
          "ephemeral_1h_input_tokens": 0,
          "ephemeral_5m_input_tokens": 0
        },
        "cache_read_input_tokens": 0,
        "input_tokens": 0,
        "list_cost": {
          "amount": "2500",
          "currency": "USD"
        },
        "output_tokens": 0,
        "server_tool_use": {
          "web_fetch_requests": 0,
          "web_search_requests": 3
        }
      },
      "vault_ids": [
        "vlt_011CZkZDLs7fYzm1hXNPeRjv"
      ],
      "deployment_id": "deployment_id"
    }
  ],
  "next_page": "page_MjAyNS0wNS0xNFQwMDowMDowMFo=",
  "prev_page": "page_MjAyNS0wNS0xM1QwMDowMDowMFo="
}
```

### Example (Claude Platform on AWS)

```bash
curl https://aws-external-anthropic.$AWS_REGION.api.aws/v1/sessions \
    -H 'anthropic-version: 2026-10-21' \
    -H 'anthropic-beta: managed-agents-2026-04-01' \
    --aws-sigv4 "aws:amz:$AWS_REGION:aws-external-anthropic" \
    --user "$AWS_ACCESS_KEY_ID:$AWS_SECRET_ACCESS_KEY" \
    -H "x-amz-security-token: $AWS_SESSION_TOKEN" \
    -H "anthropic-workspace-id: $ANTHROPIC_AWS_WORKSPACE_ID"
```

### Example (Google Cloud, Anthropic managed)

```bash
curl https://claude.googleapis.com/v1/projects/$ANTHROPIC_GOOGLE_CLOUD_PROJECT/locations/global/workspaces/$ANTHROPIC_GOOGLE_CLOUD_WORKSPACE_ID/invoke/v1/sessions \
    -H 'anthropic-version: 2026-10-21' \
    -H 'anthropic-beta: managed-agents-2026-04-01' \
    -H "Authorization: Bearer $(gcloud auth application-default print-access-token)"
```

## Get Session

**GET** `/v1/sessions/{session_id}`

Get Session

### Path parameters

- `session_id: string`

### Headers

- `"anthropic-version": optional string`

  The version of the Claude API you want to use.

  Read more about versioning and our version history [here](https://platform.claude.com/docs/en/api/versioning?sdk=http).

- `"anthropic-beta": optional array of AnthropicBeta`

  This endpoint is in beta: requests must send `managed-agents-2026-04-01` in this header.

  - `string`

  - `"computer-use-2024-10-22"`

  - `"computer-use-2025-01-24"`

  - `"output-128k-2025-02-19"`

  - `"mcp-client-2025-04-04"`

  - `"mcp-client-2025-11-20"`

  - `"dev-full-thinking-2025-05-14"`

  - `"interleaved-thinking-2025-05-14"`

  - `"code-execution-2025-05-22"`

  - `"context-1m-2025-08-07"`

  - `"context-management-2025-06-27"`

  - `"model-context-window-exceeded-2025-08-26"`

  - `"fast-mode-2026-02-01"`

  - `"output-300k-2026-03-24"`

  - `"user-profiles-2026-03-24"`

  - `"user-profiles-2026-08-18"`

  - `"user-profiles-2026-09-04"`

  - `"advisor-tool-2026-03-01"`

  - `"managed-agents-2026-04-01"`

  - `"dreaming-2026-04-21"`

  - `"thinking-token-count-2026-05-13"`

  - `"server-side-fallback-2026-06-01"`

  - `"server-side-fallback-2026-07-01"`

  - `"fallback-credit-2026-06-01"`

  - `"fallback-credit-2026-07-01"`

  - `"agent-memory-2026-07-22"`

  - `"mid-conversation-tool-changes-2026-07-01"`

  - `"compact-2026-01-12"`

  - `"computer-use-2025-11-24"`

  - `"mcp-tunnels-2026-06-22"`

  - `"structured-outputs-2025-11-13"`

  - `"task-budgets-2026-03-13"`

  - `"thinking-display-updates-2026-08-18"`

  - `"mid-conversation-output-config-2026-07-01"`

  - `"thinking-binding-controls-2026-08-01"`

  - `"mid-conversation-system-clear-at-2026-08-21"`

  - `"compact-2026-09-04"`

  - `"inline-tools-2026-09-15"`

  - `"mcp-client-2026-09-15"`

  - `"ce-plugins-2026-09-01"`

  - `"spend-limit-reads-2026-09-26"`

  - `"telemetry-destinations-2026-08-11"`

  - `"webhooks-2026-10-07"`

  - `"admin-user-sign-out-2026-10-08"`

  - `"message-threads-2026-08-12"`

  - `"analytics-usage-cost-2026-08-24"`

  - `"experimental-claude-tag-2026-10-21"`

  - `"admin-ip-allowlist-2026-10-22"`

  - `"ce-claude-code-managed-settings-2026-10-06"`

  - `"ce-connectors-2026-09-16"`

  - `"ce-project-tags-2026-10-09"`

  - `"efs-2026-10-01"`

  - `"google-managed-data-controls-2026-09-01"`

  - `"mcp-client-2026-11-21"`

  - `"platform-efs-attestation-2026-11-05"`

  - `"resumption-2026-10-08"`

  - `"thinking-display-titles-2026-12-01"`

  - `"user-profiles-billing-2026-10-01"`

- `"anthropic-workspace-id": optional string`

  Optional header to select the Workspace for this request. The value is a Workspace ID (for example, `wrkspc_011CZkZaBF1tNoB5wlCeusgy`).

  Only needed for credentials that can act on more than one Workspace. A credential that belongs to a specific Workspace may omit it; if sent, it must match that Workspace.

### Returns

- `BetaManagedAgentsSession object`

  A Managed Agents `session`.

  - `type: "session"`

  - `id: string`

  - `agent: BetaManagedAgentsSessionAgent`

    Resolved `agent` definition for a `session`. Snapshot of the `agent` at `session` creation time.

    - `type: "agent"`

    - `id: string`

    - `description: string or null`

    - `execution_identity: BetaManagedAgentsExecutionIdentity`

      Execution principal snapshotted from the agent at session creation. Always present; `{"type": "service_account"}` when runs carry no customer-named principal.

      - `BetaManagedAgentsAWSRoleExecutionIdentity object`

        An AWS IAM role principal as returned in API responses.

        - `type: "aws_role"`

        - `role_arn: string`

          The IAM role's ARN.

      - `BetaManagedAgentsServiceAccountExecutionIdentity object`

        The Anthropic-managed service account as returned in API responses.

        - `type: "service_account"`

    - `mcp_servers: array of BetaManagedAgentsMCPServerURLDefinition`

      - `type: "url"`

      - `name: string`

      - `url: string`

    - `model: BetaManagedAgentsModelConfig`

      Model identifier and configuration.

      - `id: BetaManagedAgentsModel`

        The model that will power your agent.

        See [models](https://docs.anthropic.com/en/docs/models-overview) for additional details and options.

        - `"claude-opus-5-6"`

          Powerful intelligence for coding, knowledge work, and long-running agents

        - `"claude-sonnet-5-6"`

          Efficient model for coding and agents

        - `"claude-fable-5-2"`

          Built for the most ambitious work in coding, enterprise workflows, and the sciences

        - `"claude-haiku-5-5"`

          Fastest model for high-volume, real-time tasks

        - `"claude-sonnet-5-5"`

          Efficient model for coding and agents

        - `"claude-opus-5-5"`

          Powerful intelligence for coding, knowledge work, and long-running agents

        - `"claude-fable-5-1"`

          Frontier intelligence for ambitious tasks across coding, scientific discovery, and enterprise workflows

        - `"claude-sonnet-5"`

          Efficient model for coding and agents

        - `"claude-fable-5"`

          Next generation of intelligence for the hardest knowledge work and coding problems

        - `"claude-opus-5"`

          Powerful intelligence for long-running agents and coding

        - `"claude-opus-4-8"`

          Powerful intelligence for long-running agents and coding

        - `"claude-opus-4-7"`

          Powerful intelligence for long-running agents and coding

        - `"claude-opus-4-6"`

          Powerful intelligence for long-running agents and coding

        - `"claude-sonnet-4-6"`

          Best combination of speed and intelligence

        - `"claude-haiku-4-5"`

        - `"claude-haiku-4-5-20251001"`

        - `"claude-opus-4-5"`

          **Deprecated**: Will reach end-of-life on January 22, 2027. Please migrate to claude-opus-5-5. Visit https://docs.anthropic.com/en/docs/resources/model-deprecations for more information.

          Powerful intelligence for long-running agents and coding

        - `"claude-opus-4-5-20251101"`

          **Deprecated**: Will reach end-of-life on January 22, 2027. Please migrate to claude-opus-5-5. Visit https://docs.anthropic.com/en/docs/resources/model-deprecations for more information.

          Powerful intelligence for long-running agents and coding

        - `string`

      - `effort: optional BetaManagedAgentsEffortLow or BetaManagedAgentsEffortMedium or BetaManagedAgentsEffortHigh or 2 more`

        How hard Claude works on each inference call. One of `low`, `medium`, `high`, `xhigh`, `max`. Always present; resolved to the per-model default at save time when not supplied.

        - `BetaManagedAgentsEffortLow object`

          Low effort. Favors latency over reasoning depth.

          - `type: "low"`

        - `BetaManagedAgentsEffortMedium object`

          Medium effort. Balances latency and reasoning depth.

          - `type: "medium"`

        - `BetaManagedAgentsEffortHigh object`

          High effort. Favors reasoning depth.

          - `type: "high"`

        - `BetaManagedAgentsEffortXHigh object`

          Extra-high effort. Not all models accept this level.

          - `type: "xhigh"`

        - `BetaManagedAgentsEffortMax object`

          Maximum effort. Favors reasoning depth over latency.

          - `type: "max"`

      - `inference_geo: optional string`

        Geographic region for model inference. When unset, requests fall through to the workspace's default_inference_geo.

      - `speed: optional "standard" or "fast"`

        Inference speed mode. `fast` provides significantly faster output token generation at premium pricing. Defaults to `standard`. Not all models support `fast`; invalid combinations are rejected at create time.

        - `"standard"`

        - `"fast"`

    - `multiagent: BetaManagedAgentsSessionMultiagent or null`

      Resolved multiagent orchestration configuration. Null when the agent is single-threaded.

      - `BetaManagedAgentsSessionMultiagentCoordinator object`

        Resolved coordinator topology with full agent definitions for each roster member.

        - `type: "coordinator"`

        - `agents: array of BetaManagedAgentsSessionThreadAgent or BetaManagedAgentsAdvisor`

          Full `agent` definitions the coordinator may spawn as session threads.

          - `BetaManagedAgentsSessionThreadAgent object`

            Resolved `agent` definition for a single `session_thread`. Snapshot of the agent at thread creation time. The multiagent roster is not repeated here; read it from `Session.agent`.

            - `type: "agent"`

            - `id: string`

            - `description: string or null`

            - `execution_identity: BetaManagedAgentsExecutionIdentity`

              Execution principal snapshotted from the agent at session creation. Always present; `{"type": "service_account"}` when runs carry no customer-named principal.

            - `mcp_servers: array of BetaManagedAgentsMCPServerURLDefinition`

              - `type: "url"`

              - `name: string`

              - `url: string`

            - `model: BetaManagedAgentsModelConfig`

              Model identifier and configuration.

            - `name: string`

            - `skills: array of BetaManagedAgentsAnthropicSkill or BetaManagedAgentsCustomSkill`

              - `BetaManagedAgentsAnthropicSkill object`

                A resolved Anthropic-managed skill.

                - `type: "anthropic"`

                - `skill_id: string`

                - `version: string`

              - `BetaManagedAgentsCustomSkill object`

                A resolved user-created custom skill.

                - `type: "custom"`

                - `skill_id: string`

                - `version: string`

            - `system: string or null`

            - `tools: array of BetaManagedAgentsAgentToolset20260401 or BetaManagedAgentsMCPToolset or BetaManagedAgentsCustomTool`

              - `BetaManagedAgentsAgentToolset20260401 object`

                - `type: "agent_toolset_20260401"`

                - `configs: array of BetaManagedAgentsAgentToolConfig`

                  - `BetaManagedAgentsBashToolConfig object`

                    Configuration for the bash tool.

                    - `type: "bash"`

                    - `enabled: boolean`

                    - `name: "bash"`

                    - `permission_policy: BetaManagedAgentsAlwaysAllowPolicy or BetaManagedAgentsAlwaysAskPolicy or BetaManagedAgentsAutoPolicy`

                      Permission policy for tool execution.

                      - `BetaManagedAgentsAlwaysAllowPolicy object`

                        Tool calls are automatically approved without user confirmation.

                        - `type: "always_allow"`

                      - `BetaManagedAgentsAlwaysAskPolicy object`

                        Tool calls require user confirmation before execution.

                        - `type: "always_ask"`

                      - `BetaManagedAgentsAutoPolicy object`

                        The server decides each tool call individually: it judges, from the tool, its input, and the session content so far, whether the call is safe to execute or high-risk, and evaluates it to allow when judged safe and to deny when judged high-risk. A call the server cannot reach a judgement on evaluates to ask, or for some causes to deny, for example when the organization is out of credits or has reached a spend limit.

                        - `type: "auto"`

                  - `BetaManagedAgentsEditToolConfig object`

                    Configuration for the edit tool.

                    - `type: "edit"`

                    - `enabled: boolean`

                    - `name: "edit"`

                    - `permission_policy: BetaManagedAgentsAlwaysAllowPolicy or BetaManagedAgentsAlwaysAskPolicy or BetaManagedAgentsAutoPolicy`

                      Permission policy for tool execution.

                      - `BetaManagedAgentsAlwaysAllowPolicy object`

                        Tool calls are automatically approved without user confirmation.

                      - `BetaManagedAgentsAlwaysAskPolicy object`

                        Tool calls require user confirmation before execution.

                      - `BetaManagedAgentsAutoPolicy object`

                        The server decides each tool call individually: it judges, from the tool, its input, and the session content so far, whether the call is safe to execute or high-risk, and evaluates it to allow when judged safe and to deny when judged high-risk. A call the server cannot reach a judgement on evaluates to ask, or for some causes to deny, for example when the organization is out of credits or has reached a spend limit.

                  - `BetaManagedAgentsReadToolConfig object`

                    Configuration for the read tool.

                    - `type: "read"`

                    - `enabled: boolean`

                    - `name: "read"`

                    - `permission_policy: BetaManagedAgentsAlwaysAllowPolicy or BetaManagedAgentsAlwaysAskPolicy or BetaManagedAgentsAutoPolicy`

                      Permission policy for tool execution.

                      - `BetaManagedAgentsAlwaysAllowPolicy object`

                        Tool calls are automatically approved without user confirmation.

                      - `BetaManagedAgentsAlwaysAskPolicy object`

                        Tool calls require user confirmation before execution.

                      - `BetaManagedAgentsAutoPolicy object`

                        The server decides each tool call individually: it judges, from the tool, its input, and the session content so far, whether the call is safe to execute or high-risk, and evaluates it to allow when judged safe and to deny when judged high-risk. A call the server cannot reach a judgement on evaluates to ask, or for some causes to deny, for example when the organization is out of credits or has reached a spend limit.

                  - `BetaManagedAgentsWriteToolConfig object`

                    Configuration for the write tool.

                    - `type: "write"`

                    - `enabled: boolean`

                    - `name: "write"`

                    - `permission_policy: BetaManagedAgentsAlwaysAllowPolicy or BetaManagedAgentsAlwaysAskPolicy or BetaManagedAgentsAutoPolicy`

                      Permission policy for tool execution.

                      - `BetaManagedAgentsAlwaysAllowPolicy object`

                        Tool calls are automatically approved without user confirmation.

                      - `BetaManagedAgentsAlwaysAskPolicy object`

                        Tool calls require user confirmation before execution.

                      - `BetaManagedAgentsAutoPolicy object`

                        The server decides each tool call individually: it judges, from the tool, its input, and the session content so far, whether the call is safe to execute or high-risk, and evaluates it to allow when judged safe and to deny when judged high-risk. A call the server cannot reach a judgement on evaluates to ask, or for some causes to deny, for example when the organization is out of credits or has reached a spend limit.

                  - `BetaManagedAgentsGlobToolConfig object`

                    Configuration for the glob tool.

                    - `type: "glob"`

                    - `enabled: boolean`

                    - `name: "glob"`

                    - `permission_policy: BetaManagedAgentsAlwaysAllowPolicy or BetaManagedAgentsAlwaysAskPolicy or BetaManagedAgentsAutoPolicy`

                      Permission policy for tool execution.

                      - `BetaManagedAgentsAlwaysAllowPolicy object`

                        Tool calls are automatically approved without user confirmation.

                      - `BetaManagedAgentsAlwaysAskPolicy object`

                        Tool calls require user confirmation before execution.

                      - `BetaManagedAgentsAutoPolicy object`

                        The server decides each tool call individually: it judges, from the tool, its input, and the session content so far, whether the call is safe to execute or high-risk, and evaluates it to allow when judged safe and to deny when judged high-risk. A call the server cannot reach a judgement on evaluates to ask, or for some causes to deny, for example when the organization is out of credits or has reached a spend limit.

                  - `BetaManagedAgentsGrepToolConfig object`

                    Configuration for the grep tool.

                    - `type: "grep"`

                    - `enabled: boolean`

                    - `name: "grep"`

                    - `permission_policy: BetaManagedAgentsAlwaysAllowPolicy or BetaManagedAgentsAlwaysAskPolicy or BetaManagedAgentsAutoPolicy`

                      Permission policy for tool execution.

                      - `BetaManagedAgentsAlwaysAllowPolicy object`

                        Tool calls are automatically approved without user confirmation.

                      - `BetaManagedAgentsAlwaysAskPolicy object`

                        Tool calls require user confirmation before execution.

                      - `BetaManagedAgentsAutoPolicy object`

                        The server decides each tool call individually: it judges, from the tool, its input, and the session content so far, whether the call is safe to execute or high-risk, and evaluates it to allow when judged safe and to deny when judged high-risk. A call the server cannot reach a judgement on evaluates to ask, or for some causes to deny, for example when the organization is out of credits or has reached a spend limit.

                  - `BetaManagedAgentsWebFetchToolConfig object`

                    Configuration for the web_fetch tool.

                    - `type: "web_fetch"`

                    - `enabled: boolean`

                    - `name: "web_fetch"`

                    - `permission_policy: BetaManagedAgentsAlwaysAllowPolicy or BetaManagedAgentsAlwaysAskPolicy or BetaManagedAgentsAutoPolicy`

                      Permission policy for tool execution.

                      - `BetaManagedAgentsAlwaysAllowPolicy object`

                        Tool calls are automatically approved without user confirmation.

                      - `BetaManagedAgentsAlwaysAskPolicy object`

                        Tool calls require user confirmation before execution.

                      - `BetaManagedAgentsAutoPolicy object`

                        The server decides each tool call individually: it judges, from the tool, its input, and the session content so far, whether the call is safe to execute or high-risk, and evaluates it to allow when judged safe and to deny when judged high-risk. A call the server cannot reach a judgement on evaluates to ask, or for some causes to deny, for example when the organization is out of credits or has reached a spend limit.

                    - `url_sources: BetaManagedAgentsWebFetchURLSources or null`

                      Which sources contribute URLs the tool may fetch, always in the object form. Null when not set, which allows every source.

                      - `client_tool_results: BetaManagedAgentsWebFetchURLSourceToolFilter or null`

                        Which custom tools' results contribute URLs that may be fetched. Null when not set, which allows every custom tool's results.

                        - `BetaManagedAgentsWebFetchURLSourceAll object`

                          Every URL from this source may be fetched. This is the default.

                          - `type: "all"`

                        - `BetaManagedAgentsWebFetchURLSourceNone object`

                          This source contributes no URLs that may be fetched.

                          - `type: "none"`

                        - `BetaManagedAgentsWebFetchURLSourceOnly object`

                          Only the named tools' results contribute URLs that may be fetched.

                          - `type: "only"`

                          - `tools: array of BetaManagedAgentsWebFetchURLSourceToolReference`

                            The tools whose results contribute. Between 1 and 128 entries, each with a different name. An empty list is rejected; use "none" to allow no tool's results.

                            - `type: "tool_reference"`

                              Must be "tool_reference".

                            - `name: string`

                              Name of the tool. Compared exactly, so upper and lower case letters are different.

                              minLength: 1, maxLength: 128

                        - `BetaManagedAgentsWebFetchURLSourceExcept object`

                          Every tool's results contribute URLs that may be fetched, except the named tools' results.

                          - `type: "except"`

                          - `tools: array of BetaManagedAgentsWebFetchURLSourceToolReference`

                            The tools whose results do not contribute. Between 1 and 128 entries, each with a different name. An empty list is rejected; use "all" to leave out no tool's results.

                            - `type: "tool_reference"`

                              Must be "tool_reference".

                            - `name: string`

                              Name of the tool. Compared exactly, so upper and lower case letters are different.

                              minLength: 1, maxLength: 128

                      - `server_tool_results: BetaManagedAgentsWebFetchURLSourceToolFilter or null`

                        Which of the web_search and web_fetch tools' results contribute URLs that may be fetched. Null when not set, which allows both.

                      - `user_input: BetaManagedAgentsWebFetchURLSourceUserInput or null`

                        Whether URLs in the text of user messages may be fetched. Null when not set, which allows them.

                        - `BetaManagedAgentsWebFetchURLSourceAll object`

                          Every URL from this source may be fetched. This is the default.

                        - `BetaManagedAgentsWebFetchURLSourceNone object`

                          This source contributes no URLs that may be fetched.

                    - `allowed_domains: optional array of string`

                    - `blocked_domains: optional array of string`

                    - `max_content_tokens: optional number or null`

                      format: int32

                  - `BetaManagedAgentsWebSearchToolConfig object`

                    Configuration for the web_search tool.

                    - `type: "web_search"`

                    - `enabled: boolean`

                    - `name: "web_search"`

                    - `permission_policy: BetaManagedAgentsAlwaysAllowPolicy or BetaManagedAgentsAlwaysAskPolicy or BetaManagedAgentsAutoPolicy`

                      Permission policy for tool execution.

                      - `BetaManagedAgentsAlwaysAllowPolicy object`

                        Tool calls are automatically approved without user confirmation.

                      - `BetaManagedAgentsAlwaysAskPolicy object`

                        Tool calls require user confirmation before execution.

                      - `BetaManagedAgentsAutoPolicy object`

                        The server decides each tool call individually: it judges, from the tool, its input, and the session content so far, whether the call is safe to execute or high-risk, and evaluates it to allow when judged safe and to deny when judged high-risk. A call the server cannot reach a judgement on evaluates to ask, or for some causes to deny, for example when the organization is out of credits or has reached a spend limit.

                    - `allowed_domains: optional array of string`

                    - `blocked_domains: optional array of string`

                    - `user_location: optional BetaManagedAgentsUserLocation or null`

                      Approximate user location for search result localization.

                      - `type: "approximate"`

                        Location precision. Only "approximate" is supported.

                      - `city: optional string or null`

                        City name.

                        minLength: 1, maxLength: 255

                      - `country: optional string or null`

                        Two-letter ISO 3166-1 country code, uppercase.

                        pattern: ^[A-Z]{2}$

                      - `region: optional string or null`

                        Region or state name.

                        minLength: 1, maxLength: 255

                      - `timezone: optional string or null`

                        IANA timezone identifier, e.g. "America/Los_Angeles".

                        minLength: 1, maxLength: 255

                - `default_config: BetaManagedAgentsAgentToolsetDefaultConfig`

                  Resolved default configuration for agent tools.

                  - `enabled: boolean`

                  - `permission_policy: BetaManagedAgentsAlwaysAllowPolicy or BetaManagedAgentsAlwaysAskPolicy or BetaManagedAgentsAutoPolicy`

                    Permission policy for tool execution.

                    - `BetaManagedAgentsAlwaysAllowPolicy object`

                      Tool calls are automatically approved without user confirmation.

                    - `BetaManagedAgentsAlwaysAskPolicy object`

                      Tool calls require user confirmation before execution.

                    - `BetaManagedAgentsAutoPolicy object`

                      The server decides each tool call individually: it judges, from the tool, its input, and the session content so far, whether the call is safe to execute or high-risk, and evaluates it to allow when judged safe and to deny when judged high-risk. A call the server cannot reach a judgement on evaluates to ask, or for some causes to deny, for example when the organization is out of credits or has reached a spend limit.

              - `BetaManagedAgentsMCPToolset object`

                - `type: "mcp_toolset"`

                - `configs: array of BetaManagedAgentsMCPToolConfig`

                  - `enabled: boolean`

                  - `name: string`

                  - `permission_policy: BetaManagedAgentsAlwaysAllowPolicy or BetaManagedAgentsAlwaysAskPolicy or BetaManagedAgentsAutoPolicy`

                    Permission policy for tool execution.

                    - `BetaManagedAgentsAlwaysAllowPolicy object`

                      Tool calls are automatically approved without user confirmation.

                    - `BetaManagedAgentsAlwaysAskPolicy object`

                      Tool calls require user confirmation before execution.

                    - `BetaManagedAgentsAutoPolicy object`

                      The server decides each tool call individually: it judges, from the tool, its input, and the session content so far, whether the call is safe to execute or high-risk, and evaluates it to allow when judged safe and to deny when judged high-risk. A call the server cannot reach a judgement on evaluates to ask, or for some causes to deny, for example when the organization is out of credits or has reached a spend limit.

                - `default_config: BetaManagedAgentsMCPToolsetDefaultConfig`

                  Resolved default configuration for all tools from an MCP server.

                  - `enabled: boolean`

                  - `permission_policy: BetaManagedAgentsAlwaysAllowPolicy or BetaManagedAgentsAlwaysAskPolicy or BetaManagedAgentsAutoPolicy`

                    Permission policy for tool execution.

                    - `BetaManagedAgentsAlwaysAllowPolicy object`

                      Tool calls are automatically approved without user confirmation.

                    - `BetaManagedAgentsAlwaysAskPolicy object`

                      Tool calls require user confirmation before execution.

                    - `BetaManagedAgentsAutoPolicy object`

                      The server decides each tool call individually: it judges, from the tool, its input, and the session content so far, whether the call is safe to execute or high-risk, and evaluates it to allow when judged safe and to deny when judged high-risk. A call the server cannot reach a judgement on evaluates to ask, or for some causes to deny, for example when the organization is out of credits or has reached a spend limit.

                - `mcp_server_name: string`

              - `BetaManagedAgentsCustomTool object`

                A custom tool as returned in API responses.

                - `type: "custom"`

                - `description: string`

                - `input_schema: BetaManagedAgentsCustomToolInputSchema`

                  JSON Schema for custom tool input parameters.

                  - `type: "object"`

                  - `properties: optional map[unknown] or null`

                  - `required: optional array of string or null`

                - `name: string`

                - `permission_policy: optional BetaManagedAgentsAlwaysAllowPolicy or BetaManagedAgentsAlwaysAskPolicy or BetaManagedAgentsAutoPolicy`

                  Permission policy for this tool. Can be absent when none was set, which means always_allow.

                  - `BetaManagedAgentsAlwaysAllowPolicy object`

                    Tool calls are automatically approved without user confirmation.

                  - `BetaManagedAgentsAlwaysAskPolicy object`

                    Tool calls require user confirmation before execution.

                  - `BetaManagedAgentsAutoPolicy object`

                    The server decides each tool call individually: it judges, from the tool, its input, and the session content so far, whether the call is safe to execute or high-risk, and evaluates it to allow when judged safe and to deny when judged high-risk. A call the server cannot reach a judgement on evaluates to ask, or for some causes to deny, for example when the organization is out of credits or has reached a spend limit.

            - `version: number`

              format: int32

          - `BetaManagedAgentsAdvisor object`

            Platform advisor roster entry: a model the session's primary thread may consult mid-turn.

            - `type: "advisor"`

            - `model: string`

              The advisor model id.

      - `BetaManagedAgentsSessionMultiagent20261001 object`

        Resolved multiagent configuration with three members, as copied to the `session` at creation.

        - `type: "multiagent_20261001"`

        - `advisor: BetaManagedAgentsMultiagentAdvisor`

          Whether the session's primary thread can consult an advisor model.

          - `BetaManagedAgentsMultiagentAdvisorEnabled object`

            The session's primary thread can consult `model` mid-turn.

            - `type: "enabled"`

            - `model: string`

              The advisor model id.

          - `BetaManagedAgentsMultiagentAdvisorDisabled object`

            The agent has no advisor.

            - `type: "disabled"`

        - `subagents: BetaManagedAgentsSessionMultiagentSubagents`

          Whether the agent can spawn session threads.

          - `BetaManagedAgentsSessionMultiagentSubagentsEnabled object`

            The agent can spawn session threads.

            - `type: "enabled"`

            - `inline_agents: BetaManagedAgentsMultiagentInlineAgents`

              Whether the agent can define inline agents, which are not saved, when it spawns session threads.

              - `BetaManagedAgentsMultiagentInlineAgentsEnabled object`

                The agent can define inline agents.

                - `type: "enabled"`

              - `BetaManagedAgentsMultiagentInlineAgentsDisabled object`

                The agent cannot define inline agents.

                - `type: "disabled"`

            - `predefined_agents: array of BetaManagedAgentsSessionThreadAgent`

              Full `agent` definitions of the predefined agents, which are saved agents that this agent can spawn as session threads.

              - `type: "agent"`

              - `id: string`

              - `description: string or null`

              - `execution_identity: BetaManagedAgentsExecutionIdentity`

                Execution principal snapshotted from the agent at session creation. Always present; `{"type": "service_account"}` when runs carry no customer-named principal.

              - `mcp_servers: array of BetaManagedAgentsMCPServerURLDefinition`

              - `model: BetaManagedAgentsModelConfig`

                Model identifier and configuration.

              - `name: string`

              - `skills: array of BetaManagedAgentsAnthropicSkill or BetaManagedAgentsCustomSkill`

              - `system: string or null`

              - `tools: array of BetaManagedAgentsAgentToolset20260401 or BetaManagedAgentsMCPToolset or BetaManagedAgentsCustomTool`

              - `version: number`

                format: int32

          - `BetaManagedAgentsMultiagentSubagentsDisabled object`

            The agent cannot spawn session threads.

            - `type: "disabled"`

        - `workflows: BetaManagedAgentsSessionMultiagentWorkflows`

          Whether the agent can start workflow runs.

          - `BetaManagedAgentsSessionMultiagentWorkflowsEnabled object`

            The agent can start workflow runs.

            - `type: "enabled"`

            - `inline_agents: BetaManagedAgentsMultiagentInlineAgents`

              Whether a run's plan can define inline agents, which are not saved.

            - `predefined_agents: array of BetaManagedAgentsSessionThreadAgent`

              Full `agent` definitions of the predefined agents, which are saved agents that a run's plan can use.

              - `type: "agent"`

              - `id: string`

              - `description: string or null`

              - `execution_identity: BetaManagedAgentsExecutionIdentity`

                Execution principal snapshotted from the agent at session creation. Always present; `{"type": "service_account"}` when runs carry no customer-named principal.

              - `mcp_servers: array of BetaManagedAgentsMCPServerURLDefinition`

              - `model: BetaManagedAgentsModelConfig`

                Model identifier and configuration.

              - `name: string`

              - `skills: array of BetaManagedAgentsAnthropicSkill or BetaManagedAgentsCustomSkill`

              - `system: string or null`

              - `tools: array of BetaManagedAgentsAgentToolset20260401 or BetaManagedAgentsMCPToolset or BetaManagedAgentsCustomTool`

              - `version: number`

                format: int32

          - `BetaManagedAgentsMultiagentWorkflowsDisabled object`

            The agent cannot start workflow runs.

            - `type: "disabled"`

    - `name: string`

    - `skills: array of BetaManagedAgentsAnthropicSkill or BetaManagedAgentsCustomSkill`

      - `BetaManagedAgentsAnthropicSkill object`

        A resolved Anthropic-managed skill.

      - `BetaManagedAgentsCustomSkill object`

        A resolved user-created custom skill.

    - `system: string or null`

    - `tools: array of BetaManagedAgentsAgentToolset20260401 or BetaManagedAgentsMCPToolset or BetaManagedAgentsCustomTool`

      - `BetaManagedAgentsAgentToolset20260401 object`

      - `BetaManagedAgentsMCPToolset object`

      - `BetaManagedAgentsCustomTool object`

        A custom tool as returned in API responses.

    - `version: number`

      format: int32

  - `archived_at: string or null`

    When the session was archived. Null if not archived.

    format: date-time

  - `async_tools: BetaManagedAgentsSessionAsyncTools`

    Whether the agent can keep working and respond to messages while its tool calls run.

    - `BetaManagedAgentsSessionAsyncToolsEnabled object`

      The agent can keep working while its tool calls run.

      - `type: "enabled"`

    - `BetaManagedAgentsSessionAsyncToolsDisabled object`

      The agent waits for the results of its tool calls before resuming work.

      - `type: "disabled"`

  - `budget: BetaManagedAgentsBudgetLimit or null`

    The session's enforced spend ceiling, or null when no budget is set.

    - `type: "limit"`

    - `max_list_cost: BetaMonetaryAmount`

      Maximum list cost the session may accrue. List price is used regardless of any negotiated discount, so the cap fires at or before the actual charge.

      - `amount: string`

        Amount in minor units of the currency, as an integer decimal string with no leading zeros: "2500" is $25.00 and "50" is fifty cents. A string rather than a number so no float rounding is ever applied.

        maxLength: 19, pattern: ^(0|[1-9]\d*)$

      - `currency: BetaCurrency`

        Uppercase ISO-4217 currency code. `USD` is the only currency currently supported; the accepted set is closed and grows only when a new currency is priced.

  - `created_at: string`

    A timestamp in RFC 3339 format

    format: date-time

  - `environment_id: string`

  - `metadata: map[string]`

  - `outcome_evaluations: array of BetaManagedAgentsOutcomeEvaluationResource`

    Per-outcome evaluation state. One entry per `define_outcome` event sent to the session.

    - `type: "outcome_evaluation"`

    - `completed_at: string or null`

      When the outcome reached a terminal result. Null while `pending`/`running`/`evaluating`.

      format: date-time

    - `description: string`

      What the agent should produce.

    - `explanation: string or null`

      Grader's verdict text from the most recent evaluation. For `satisfied`, explains why criteria are met; for `needs_revision` (intermediate), what's missing; for `failed`, why unrecoverable.

    - `iteration: number`

      0-indexed revision cycle the outcome is currently on.

      format: int32

    - `outcome_id: string`

      Server-generated outc_ ID for this outcome.

    - `result: string`

      Current evaluation state. `pending` before the agent begins work; `running` while producing or revising; `evaluating` while the grader scores; `satisfied`/`max_iterations_reached`/`failed`/`interrupted` are terminal.

  - `resources: array of BetaManagedAgentsSessionResource`

    - `BetaManagedAgentsGitHubRepositoryResource object`

      - `type: "github_repository"`

      - `id: string`

      - `created_at: string`

        A timestamp in RFC 3339 format

        format: date-time

      - `mount_path: string`

      - `updated_at: string`

        A timestamp in RFC 3339 format

        format: date-time

      - `url: string`

      - `checkout: optional BetaManagedAgentsBranchCheckout or BetaManagedAgentsCommitCheckout or null`

        - `BetaManagedAgentsBranchCheckout object`

          - `type: "branch"`

          - `name: string`

            Branch name to check out.

            minLength: 1, maxLength: 255

        - `BetaManagedAgentsCommitCheckout object`

          - `type: "commit"`

          - `sha: string`

            Full commit SHA to check out.

            minLength: 7, maxLength: 64, pattern: ^[0-9a-fA-F]+$

    - `BetaManagedAgentsFileResource object`

      - `type: "file"`

      - `id: string`

      - `created_at: string`

        A timestamp in RFC 3339 format

        format: date-time

      - `file_id: string`

      - `mount_path: string`

      - `updated_at: string`

        A timestamp in RFC 3339 format

        format: date-time

    - `BetaManagedAgentsMemoryStoreResource object`

      A memory store attached to an agent session.

      - `type: "memory_store"`

      - `memory_store_id: string`

        The memory store ID (memstore_...). Must belong to the caller's organization and workspace.

        pattern: ^memstore_[a-zA-Z0-9_]+$

      - `access: optional "read_write" or "read_only" or null`

        Access mode for the mounted store. Defaults to `read_write`. `read_only` mounts the store as a read-only filesystem.

        - `"read_write"`

        - `"read_only"`

      - `description: optional string`

        Description of the memory store, snapshotted at attach time. Rendered into the agent's system prompt. Empty string when the store has no description.

      - `instructions: optional string or null`

        Per-attachment guidance for the agent on how to use this store. Rendered into the memory section of the system prompt. Max 4096 chars.

        maxLength: 4096

      - `mount_path: optional string or null`

        Filesystem path where the store is mounted in the session container, e.g. /mnt/memory/user-preferences. Derived from the store's name. Output-only.

      - `name: optional string or null`

        Display name of the memory store, snapshotted at attach time. Later edits to the store's name do not propagate to this resource.

  - `stats: BetaManagedAgentsSessionStats`

    Timing statistics for the session.

    - `active_seconds: optional number`

      Cumulative time in seconds the session spent in `running` status. Excludes idle time.

      format: double

    - `duration_seconds: optional number`

      Elapsed time since session creation in seconds. For terminated sessions, frozen at the final update.

      format: double

  - `status: "rescheduling" or "running" or "idle" or "terminated"`

    - `"rescheduling"`

      Transient error occurred, retrying automatically.

    - `"running"`

      Agent is actively executing.

    - `"idle"`

      Agent is waiting for input, including user messages or tool confirmations. Sessions start in idle.

    - `"terminated"`

      Session has ended, either due to an error or completion.

  - `title: string or null`

  - `updated_at: string`

    A timestamp in RFC 3339 format

    format: date-time

  - `usage: BetaManagedAgentsSessionUsage`

    Cumulative token usage for the session.

    - `active_seconds: optional number`

      Cumulative time in seconds during which the session had at least one thread in running status. Overlapping activity from concurrent threads is counted once, unlike `stats.active_seconds`, which sums each thread's own active time. This is the duration the session's runtime cost is priced on.

      format: double

    - `cache_creation: optional BetaManagedAgentsCacheCreationUsage`

      Tokens used to create prompt cache entries, broken down by cache TTL.

      - `ephemeral_1h_input_tokens: optional number`

        Tokens used to create 1-hour ephemeral cache entries.

        format: int64

      - `ephemeral_5m_input_tokens: optional number`

        Tokens used to create 5-minute ephemeral cache entries.

        format: int64

    - `cache_read_input_tokens: optional number`

      Total tokens read from prompt cache.

      format: int64

    - `input_tokens: optional number`

      Total input tokens consumed across all turns.

      format: int64

    - `list_cost: optional BetaMonetaryAmount or null`

      Cumulative list cost of the session across all turns, priced at public list rates. Absent until cost tracking is available for the session.

    - `output_tokens: optional number`

      Total output tokens generated across all turns.

      format: int64

    - `server_tool_use: optional BetaManagedAgentsServerToolUsage or null`

      Cumulative server-executed tool usage across all turns. Absent until server-tool tracking is available for the session.

      - `web_fetch_requests: optional number`

        Number of server-executed web fetch requests.

        format: int32

      - `web_search_requests: optional number`

        Number of server-executed web search requests.

        format: int32

  - `vault_ids: array of string`

    Vault IDs attached to the session at creation. Empty when no vaults were supplied.

  - `deployment_id: optional string or null`

    Deployment ID when the session was created from a deployment reference. Null otherwise.

### Example

```bash
curl https://api.anthropic.com/v1/sessions/$SESSION_ID \
    -H 'anthropic-version: 2026-10-21' \
    -H 'anthropic-beta: managed-agents-2026-04-01' \
    -H "Authorization: Bearer $ANTHROPIC_API_KEY"
```

#### Response (200)

```json
{
  "id": "sesn_011CZkZAtmR3yMPDzynEDxu7",
  "agent": {
    "id": "agent_011CZkYpogX7uDKUyvBTophP",
    "description": "A general-purpose starter agent.",
    "execution_identity": {
      "type": "service_account"
    },
    "mcp_servers": [
      {
        "name": "example-mcp",
        "type": "url",
        "url": "https://example-server.modelcontextprotocol.io/sse"
      }
    ],
    "model": {
      "id": "claude-opus-5-5",
      "effort": {
        "type": "low"
      },
      "inference_geo": "inference_geo",
      "speed": "standard"
    },
    "multiagent": null,
    "name": "My First Agent",
    "skills": [
      {
        "skill_id": "xlsx",
        "type": "anthropic",
        "version": "1"
      },
      {
        "skill_id": "skill_011CZkZFNu9hAbo3jZPRgTmx",
        "type": "custom",
        "version": "2"
      }
    ],
    "system": "You are a general-purpose agent that can research, write code, run commands, and use connected tools to complete the user's task end to end.",
    "tools": [
      {
        "configs": [],
        "default_config": {
          "enabled": true,
          "permission_policy": {
            "type": "always_ask"
          }
        },
        "type": "agent_toolset_20260401"
      }
    ],
    "type": "agent",
    "version": 1
  },
  "archived_at": null,
  "async_tools": {
    "type": "disabled"
  },
  "budget": null,
  "created_at": "2026-03-15T10:00:00Z",
  "environment_id": "env_011CZkZ9X2dpNyB7HsEFoRfW",
  "metadata": {},
  "outcome_evaluations": [
    {
      "completed_at": "2026-03-15T10:02:31Z",
      "description": "Produce a 2-page summary as summary.md",
      "explanation": "All five sections present with inline citations.",
      "iteration": 0,
      "outcome_id": "outc_011CZkZRSw2kEfs6ncTVmjxP",
      "result": "satisfied",
      "type": "outcome_evaluation"
    }
  ],
  "resources": [
    {
      "id": "sesrsc_011CZkZBJq5dWxk9fVLNcPht",
      "created_at": "2026-03-15T10:00:00Z",
      "file_id": "file_011CNha8iCJcU1wXNR6q4V8w",
      "mount_path": "/uploads/receipt.pdf",
      "type": "file",
      "updated_at": "2026-03-15T10:00:00Z"
    },
    {
      "id": "sesrsc_011CZkZCKr6eXym1gWMPdQiu",
      "created_at": "2026-03-15T10:00:00Z",
      "mount_path": "/workspace/example-repo",
      "type": "github_repository",
      "updated_at": "2026-03-15T10:00:00Z",
      "url": "https://github.com/example-org/example-repo",
      "checkout": {
        "name": "main",
        "type": "branch"
      }
    }
  ],
  "stats": {
    "active_seconds": 0,
    "duration_seconds": 0
  },
  "status": "idle",
  "title": "Order #1234 inquiry",
  "type": "session",
  "updated_at": "2026-03-15T10:00:00Z",
  "usage": {
    "active_seconds": 0,
    "cache_creation": {
      "ephemeral_1h_input_tokens": 0,
      "ephemeral_5m_input_tokens": 0
    },
    "cache_read_input_tokens": 0,
    "input_tokens": 0,
    "list_cost": {
      "amount": "2500",
      "currency": "USD"
    },
    "output_tokens": 0,
    "server_tool_use": {
      "web_fetch_requests": 0,
      "web_search_requests": 3
    }
  },
  "vault_ids": [
    "vlt_011CZkZDLs7fYzm1hXNPeRjv"
  ],
  "deployment_id": "deployment_id"
}
```

### Example (Claude Platform on AWS)

```bash
curl https://aws-external-anthropic.$AWS_REGION.api.aws/v1/sessions/$SESSION_ID \
    -H 'anthropic-version: 2026-10-21' \
    -H 'anthropic-beta: managed-agents-2026-04-01' \
    --aws-sigv4 "aws:amz:$AWS_REGION:aws-external-anthropic" \
    --user "$AWS_ACCESS_KEY_ID:$AWS_SECRET_ACCESS_KEY" \
    -H "x-amz-security-token: $AWS_SESSION_TOKEN" \
    -H "anthropic-workspace-id: $ANTHROPIC_AWS_WORKSPACE_ID"
```

### Example (Google Cloud, Anthropic managed)

```bash
curl https://claude.googleapis.com/v1/projects/$ANTHROPIC_GOOGLE_CLOUD_PROJECT/locations/global/workspaces/$ANTHROPIC_GOOGLE_CLOUD_WORKSPACE_ID/invoke/v1/sessions/$SESSION_ID \
    -H 'anthropic-version: 2026-10-21' \
    -H 'anthropic-beta: managed-agents-2026-04-01' \
    -H "Authorization: Bearer $(gcloud auth application-default print-access-token)"
```

## Update Session

**POST** `/v1/sessions/{session_id}`

Update Session

### Path parameters

- `session_id: string`

### Headers

- `"anthropic-version": optional string`

  The version of the Claude API you want to use.

  Read more about versioning and our version history [here](https://platform.claude.com/docs/en/api/versioning?sdk=http).

- `"anthropic-beta": optional array of AnthropicBeta`

  This endpoint is in beta: requests must send `managed-agents-2026-04-01` in this header.

  - `string`

  - `"computer-use-2024-10-22"`

  - `"computer-use-2025-01-24"`

  - `"output-128k-2025-02-19"`

  - `"mcp-client-2025-04-04"`

  - `"mcp-client-2025-11-20"`

  - `"dev-full-thinking-2025-05-14"`

  - `"interleaved-thinking-2025-05-14"`

  - `"code-execution-2025-05-22"`

  - `"context-1m-2025-08-07"`

  - `"context-management-2025-06-27"`

  - `"model-context-window-exceeded-2025-08-26"`

  - `"fast-mode-2026-02-01"`

  - `"output-300k-2026-03-24"`

  - `"user-profiles-2026-03-24"`

  - `"user-profiles-2026-08-18"`

  - `"user-profiles-2026-09-04"`

  - `"advisor-tool-2026-03-01"`

  - `"managed-agents-2026-04-01"`

  - `"dreaming-2026-04-21"`

  - `"thinking-token-count-2026-05-13"`

  - `"server-side-fallback-2026-06-01"`

  - `"server-side-fallback-2026-07-01"`

  - `"fallback-credit-2026-06-01"`

  - `"fallback-credit-2026-07-01"`

  - `"agent-memory-2026-07-22"`

  - `"mid-conversation-tool-changes-2026-07-01"`

  - `"compact-2026-01-12"`

  - `"computer-use-2025-11-24"`

  - `"mcp-tunnels-2026-06-22"`

  - `"structured-outputs-2025-11-13"`

  - `"task-budgets-2026-03-13"`

  - `"thinking-display-updates-2026-08-18"`

  - `"mid-conversation-output-config-2026-07-01"`

  - `"thinking-binding-controls-2026-08-01"`

  - `"mid-conversation-system-clear-at-2026-08-21"`

  - `"compact-2026-09-04"`

  - `"inline-tools-2026-09-15"`

  - `"mcp-client-2026-09-15"`

  - `"ce-plugins-2026-09-01"`

  - `"spend-limit-reads-2026-09-26"`

  - `"telemetry-destinations-2026-08-11"`

  - `"webhooks-2026-10-07"`

  - `"admin-user-sign-out-2026-10-08"`

  - `"message-threads-2026-08-12"`

  - `"analytics-usage-cost-2026-08-24"`

  - `"experimental-claude-tag-2026-10-21"`

  - `"admin-ip-allowlist-2026-10-22"`

  - `"ce-claude-code-managed-settings-2026-10-06"`

  - `"ce-connectors-2026-09-16"`

  - `"ce-project-tags-2026-10-09"`

  - `"efs-2026-10-01"`

  - `"google-managed-data-controls-2026-09-01"`

  - `"mcp-client-2026-11-21"`

  - `"platform-efs-attestation-2026-11-05"`

  - `"resumption-2026-10-08"`

  - `"thinking-display-titles-2026-12-01"`

  - `"user-profiles-billing-2026-10-01"`

- `"anthropic-workspace-id": optional string`

  Optional header to select the Workspace for this request. The value is a Workspace ID (for example, `wrkspc_011CZkZaBF1tNoB5wlCeusgy`).

  Only needed for credentials that can act on more than one Workspace. A credential that belongs to a specific Workspace may omit it; if sent, it must match that Workspace.

### Body parameters

- `agent: optional BetaManagedAgentsSessionAgentUpdate`

  Agent configuration update. Only `tools` and `mcp_servers` are updatable mid-session. Only valid for sessions created from an agent or deployment reference. The session must not be running.

  - `mcp_servers: optional array of BetaManagedAgentsURLMCPServerParams`

    Replacement MCP server list. Full replacement: the provided array becomes the new value. Send an empty array to clear; omit to preserve.

    - `type: "url"`

    - `name: string`

      Unique name for this server, referenced by mcp_toolset configurations. 1-255 characters.

      minLength: 1, maxLength: 255

    - `url: string`

      Endpoint URL for the MCP server.

      maxLength: 2048

  - `tools: optional array of BetaManagedAgentsAgentToolset20260401Params or BetaManagedAgentsMCPToolsetParams or BetaManagedAgentsCustomToolParams`

    Replacement tool list. Full replacement: the provided array becomes the new value. Send an empty array to clear; omit to preserve.

    - `BetaManagedAgentsAgentToolset20260401Params object`

      Configuration for built-in agent tools. Use this to enable or disable groups of tools available to the agent.

      - `type: "agent_toolset_20260401"`

      - `configs: optional array of BetaManagedAgentsAgentToolConfigParams`

        Per-tool configuration overrides.

        - `BetaManagedAgentsBashToolConfigParams object`

          Configuration override for the bash tool.

          - `type: optional "bash"`

          - `name: "bash"`

            Must be "bash".

          - `enabled: optional boolean or null`

            Whether this tool is enabled and available to Claude. Overrides the default_config setting.

          - `permission_policy: optional BetaManagedAgentsAlwaysAllowPolicy or BetaManagedAgentsAlwaysAskPolicy or BetaManagedAgentsAutoPolicy or null`

            Permission policy for this tool. Controls whether tool calls are auto-approved or require confirmation.

            - `BetaManagedAgentsAlwaysAllowPolicy object`

              Tool calls are automatically approved without user confirmation.

              - `type: "always_allow"`

            - `BetaManagedAgentsAlwaysAskPolicy object`

              Tool calls require user confirmation before execution.

              - `type: "always_ask"`

            - `BetaManagedAgentsAutoPolicy object`

              The server decides each tool call individually: it judges, from the tool, its input, and the session content so far, whether the call is safe to execute or high-risk, and evaluates it to allow when judged safe and to deny when judged high-risk. A call the server cannot reach a judgement on evaluates to ask, or for some causes to deny, for example when the organization is out of credits or has reached a spend limit.

              - `type: "auto"`

        - `BetaManagedAgentsEditToolConfigParams object`

          Configuration override for the edit tool.

          - `type: optional "edit"`

          - `name: "edit"`

            Must be "edit".

          - `enabled: optional boolean or null`

            Whether this tool is enabled and available to Claude. Overrides the default_config setting.

          - `permission_policy: optional BetaManagedAgentsAlwaysAllowPolicy or BetaManagedAgentsAlwaysAskPolicy or BetaManagedAgentsAutoPolicy or null`

            Permission policy for this tool. Controls whether tool calls are auto-approved or require confirmation.

            - `BetaManagedAgentsAlwaysAllowPolicy object`

              Tool calls are automatically approved without user confirmation.

            - `BetaManagedAgentsAlwaysAskPolicy object`

              Tool calls require user confirmation before execution.

            - `BetaManagedAgentsAutoPolicy object`

              The server decides each tool call individually: it judges, from the tool, its input, and the session content so far, whether the call is safe to execute or high-risk, and evaluates it to allow when judged safe and to deny when judged high-risk. A call the server cannot reach a judgement on evaluates to ask, or for some causes to deny, for example when the organization is out of credits or has reached a spend limit.

        - `BetaManagedAgentsReadToolConfigParams object`

          Configuration override for the read tool.

          - `type: optional "read"`

          - `name: "read"`

            Must be "read".

          - `enabled: optional boolean or null`

            Whether this tool is enabled and available to Claude. Overrides the default_config setting.

          - `permission_policy: optional BetaManagedAgentsAlwaysAllowPolicy or BetaManagedAgentsAlwaysAskPolicy or BetaManagedAgentsAutoPolicy or null`

            Permission policy for this tool. Controls whether tool calls are auto-approved or require confirmation.

            - `BetaManagedAgentsAlwaysAllowPolicy object`

              Tool calls are automatically approved without user confirmation.

            - `BetaManagedAgentsAlwaysAskPolicy object`

              Tool calls require user confirmation before execution.

            - `BetaManagedAgentsAutoPolicy object`

              The server decides each tool call individually: it judges, from the tool, its input, and the session content so far, whether the call is safe to execute or high-risk, and evaluates it to allow when judged safe and to deny when judged high-risk. A call the server cannot reach a judgement on evaluates to ask, or for some causes to deny, for example when the organization is out of credits or has reached a spend limit.

        - `BetaManagedAgentsWriteToolConfigParams object`

          Configuration override for the write tool.

          - `type: optional "write"`

          - `name: "write"`

            Must be "write".

          - `enabled: optional boolean or null`

            Whether this tool is enabled and available to Claude. Overrides the default_config setting.

          - `permission_policy: optional BetaManagedAgentsAlwaysAllowPolicy or BetaManagedAgentsAlwaysAskPolicy or BetaManagedAgentsAutoPolicy or null`

            Permission policy for this tool. Controls whether tool calls are auto-approved or require confirmation.

            - `BetaManagedAgentsAlwaysAllowPolicy object`

              Tool calls are automatically approved without user confirmation.

            - `BetaManagedAgentsAlwaysAskPolicy object`

              Tool calls require user confirmation before execution.

            - `BetaManagedAgentsAutoPolicy object`

              The server decides each tool call individually: it judges, from the tool, its input, and the session content so far, whether the call is safe to execute or high-risk, and evaluates it to allow when judged safe and to deny when judged high-risk. A call the server cannot reach a judgement on evaluates to ask, or for some causes to deny, for example when the organization is out of credits or has reached a spend limit.

        - `BetaManagedAgentsGlobToolConfigParams object`

          Configuration override for the glob tool.

          - `type: optional "glob"`

          - `name: "glob"`

            Must be "glob".

          - `enabled: optional boolean or null`

            Whether this tool is enabled and available to Claude. Overrides the default_config setting.

          - `permission_policy: optional BetaManagedAgentsAlwaysAllowPolicy or BetaManagedAgentsAlwaysAskPolicy or BetaManagedAgentsAutoPolicy or null`

            Permission policy for this tool. Controls whether tool calls are auto-approved or require confirmation.

            - `BetaManagedAgentsAlwaysAllowPolicy object`

              Tool calls are automatically approved without user confirmation.

            - `BetaManagedAgentsAlwaysAskPolicy object`

              Tool calls require user confirmation before execution.

            - `BetaManagedAgentsAutoPolicy object`

              The server decides each tool call individually: it judges, from the tool, its input, and the session content so far, whether the call is safe to execute or high-risk, and evaluates it to allow when judged safe and to deny when judged high-risk. A call the server cannot reach a judgement on evaluates to ask, or for some causes to deny, for example when the organization is out of credits or has reached a spend limit.

        - `BetaManagedAgentsGrepToolConfigParams object`

          Configuration override for the grep tool.

          - `type: optional "grep"`

          - `name: "grep"`

            Must be "grep".

          - `enabled: optional boolean or null`

            Whether this tool is enabled and available to Claude. Overrides the default_config setting.

          - `permission_policy: optional BetaManagedAgentsAlwaysAllowPolicy or BetaManagedAgentsAlwaysAskPolicy or BetaManagedAgentsAutoPolicy or null`

            Permission policy for this tool. Controls whether tool calls are auto-approved or require confirmation.

            - `BetaManagedAgentsAlwaysAllowPolicy object`

              Tool calls are automatically approved without user confirmation.

            - `BetaManagedAgentsAlwaysAskPolicy object`

              Tool calls require user confirmation before execution.

            - `BetaManagedAgentsAutoPolicy object`

              The server decides each tool call individually: it judges, from the tool, its input, and the session content so far, whether the call is safe to execute or high-risk, and evaluates it to allow when judged safe and to deny when judged high-risk. A call the server cannot reach a judgement on evaluates to ask, or for some causes to deny, for example when the organization is out of credits or has reached a spend limit.

        - `BetaManagedAgentsWebFetchToolConfigParams object`

          Configuration override for the web_fetch tool.

          - `type: optional "web_fetch"`

          - `name: "web_fetch"`

            Must be "web_fetch".

          - `allowed_domains: optional array of string`

            Only fetch URLs whose host is one of these domains or a subdomain of one. Each entry is a plain hostname like "docs.example.com" (no scheme, port, or path). At most 64 entries; an empty list is rejected (omit the field instead). Cannot be combined with blocked_domains.

          - `blocked_domains: optional array of string`

            Never fetch URLs whose host is one of these domains or a subdomain of one. Each entry is a plain hostname like "ads.example.com" (no scheme, port, or path). At most 64 entries; an empty list is rejected (omit the field instead). Cannot be combined with allowed_domains.

          - `enabled: optional boolean or null`

            Whether this tool is enabled and available to Claude. Overrides the default_config setting.

          - `max_content_tokens: optional number or null`

            Maximum number of tokens of fetched text content to include in context per call. Does not apply to binary content such as PDFs.

            format: int32

          - `permission_policy: optional BetaManagedAgentsAlwaysAllowPolicy or BetaManagedAgentsAlwaysAskPolicy or BetaManagedAgentsAutoPolicy or null`

            Permission policy for this tool. Controls whether tool calls are auto-approved or require confirmation.

            - `BetaManagedAgentsAlwaysAllowPolicy object`

              Tool calls are automatically approved without user confirmation.

            - `BetaManagedAgentsAlwaysAskPolicy object`

              Tool calls require user confirmation before execution.

            - `BetaManagedAgentsAutoPolicy object`

              The server decides each tool call individually: it judges, from the tool, its input, and the session content so far, whether the call is safe to execute or high-risk, and evaluates it to allow when judged safe and to deny when judged high-risk. A call the server cannot reach a judgement on evaluates to ask, or for some causes to deny, for example when the organization is out of credits or has reached a spend limit.

          - `url_sources: optional BetaManagedAgentsWebFetchURLSourcesParams or null`

            Which sources contribute URLs the tool may fetch. Omit to allow every source.

            - `client_tool_results: optional BetaManagedAgentsWebFetchURLSourceToolFilterParams or null`

              Which custom tools' results contribute URLs that may be fetched: "all" (the default), "none", or an only or except list. Each name in a list must be a custom tool in the same tools array.

              - `BetaManagedAgentsWebFetchURLSourceShorthand = "all" or "none"`

                String form of a url_sources value that has no field other than its type: "all" means {"type": "all"} and "none" means {"type": "none"}.

                - `"all"`

                - `"none"`

              - `BetaManagedAgentsWebFetchURLSourceToolFilter = BetaManagedAgentsWebFetchURLSourceAll or BetaManagedAgentsWebFetchURLSourceNone or BetaManagedAgentsWebFetchURLSourceOnly or BetaManagedAgentsWebFetchURLSourceExcept`

                Which tools' results contribute URLs that may be fetched.

                - `BetaManagedAgentsWebFetchURLSourceAll object`

                  Every URL from this source may be fetched. This is the default.

                  - `type: "all"`

                - `BetaManagedAgentsWebFetchURLSourceNone object`

                  This source contributes no URLs that may be fetched.

                  - `type: "none"`

                - `BetaManagedAgentsWebFetchURLSourceOnly object`

                  Only the named tools' results contribute URLs that may be fetched.

                  - `type: "only"`

                  - `tools: array of BetaManagedAgentsWebFetchURLSourceToolReference`

                    The tools whose results contribute. Between 1 and 128 entries, each with a different name. An empty list is rejected; use "none" to allow no tool's results.

                    - `type: "tool_reference"`

                      Must be "tool_reference".

                    - `name: string`

                      Name of the tool. Compared exactly, so upper and lower case letters are different.

                      minLength: 1, maxLength: 128

                - `BetaManagedAgentsWebFetchURLSourceExcept object`

                  Every tool's results contribute URLs that may be fetched, except the named tools' results.

                  - `type: "except"`

                  - `tools: array of BetaManagedAgentsWebFetchURLSourceToolReference`

                    The tools whose results do not contribute. Between 1 and 128 entries, each with a different name. An empty list is rejected; use "all" to leave out no tool's results.

                    - `type: "tool_reference"`

                      Must be "tool_reference".

                    - `name: string`

                      Name of the tool. Compared exactly, so upper and lower case letters are different.

                      minLength: 1, maxLength: 128

            - `server_tool_results: optional BetaManagedAgentsWebFetchURLSourceToolFilterParams or null`

              Which of the web_search and web_fetch tools' results contribute URLs that may be fetched: "all" (the default), "none", or an only or except list. Each name in a list must be "web_search" or "web_fetch".

            - `user_input: optional BetaManagedAgentsWebFetchURLSourceUserInputParams or null`

              Whether URLs in the text of user messages may be fetched: "all" (the default) or "none".

              - `BetaManagedAgentsWebFetchURLSourceShorthand = "all" or "none"`

                String form of a url_sources value that has no field other than its type: "all" means {"type": "all"} and "none" means {"type": "none"}.

              - `BetaManagedAgentsWebFetchURLSourceUserInput = BetaManagedAgentsWebFetchURLSourceAll or BetaManagedAgentsWebFetchURLSourceNone`

                Whether URLs in the text of user messages may be fetched.

                - `BetaManagedAgentsWebFetchURLSourceAll object`

                  Every URL from this source may be fetched. This is the default.

                - `BetaManagedAgentsWebFetchURLSourceNone object`

                  This source contributes no URLs that may be fetched.

        - `BetaManagedAgentsWebSearchToolConfigParams object`

          Configuration override for the web_search tool.

          - `type: optional "web_search"`

          - `name: "web_search"`

            Must be "web_search".

          - `allowed_domains: optional array of string`

            Only return search results whose host is one of these domains or a subdomain of one. Each entry is a plain hostname like "docs.example.com" (no scheme or port; an optional path suffix is accepted). At most 64 entries; an empty list is rejected (omit the field instead). Cannot be combined with blocked_domains.

          - `blocked_domains: optional array of string`

            Never return search results whose host is one of these domains or a subdomain of one. Each entry is a plain hostname like "ads.example.com" (no scheme or port; an optional path suffix is accepted). At most 64 entries; an empty list is rejected (omit the field instead). Cannot be combined with allowed_domains.

          - `enabled: optional boolean or null`

            Whether this tool is enabled and available to Claude. Overrides the default_config setting.

          - `permission_policy: optional BetaManagedAgentsAlwaysAllowPolicy or BetaManagedAgentsAlwaysAskPolicy or BetaManagedAgentsAutoPolicy or null`

            Permission policy for this tool. Controls whether tool calls are auto-approved or require confirmation.

            - `BetaManagedAgentsAlwaysAllowPolicy object`

              Tool calls are automatically approved without user confirmation.

            - `BetaManagedAgentsAlwaysAskPolicy object`

              Tool calls require user confirmation before execution.

            - `BetaManagedAgentsAutoPolicy object`

              The server decides each tool call individually: it judges, from the tool, its input, and the session content so far, whether the call is safe to execute or high-risk, and evaluates it to allow when judged safe and to deny when judged high-risk. A call the server cannot reach a judgement on evaluates to ask, or for some causes to deny, for example when the organization is out of credits or has reached a spend limit.

          - `user_location: optional BetaManagedAgentsUserLocation or null`

            Approximate user location for search result localization.

            - `type: "approximate"`

              Location precision. Only "approximate" is supported.

            - `city: optional string or null`

              City name.

              minLength: 1, maxLength: 255

            - `country: optional string or null`

              Two-letter ISO 3166-1 country code, uppercase.

              pattern: ^[A-Z]{2}$

            - `region: optional string or null`

              Region or state name.

              minLength: 1, maxLength: 255

            - `timezone: optional string or null`

              IANA timezone identifier, e.g. "America/Los_Angeles".

              minLength: 1, maxLength: 255

      - `default_config: optional BetaManagedAgentsAgentToolsetDefaultConfigParams or null`

        Default configuration applied to all tools in this set.

        - `enabled: optional boolean or null`

          Whether tools are enabled and available to Claude by default. Defaults to true if not specified.

        - `permission_policy: optional BetaManagedAgentsAlwaysAllowPolicy or BetaManagedAgentsAlwaysAskPolicy or BetaManagedAgentsAutoPolicy or null`

          Default permission policy for tools. Controls whether tool calls are auto-approved or require confirmation.

          - `BetaManagedAgentsAlwaysAllowPolicy object`

            Tool calls are automatically approved without user confirmation.

          - `BetaManagedAgentsAlwaysAskPolicy object`

            Tool calls require user confirmation before execution.

          - `BetaManagedAgentsAutoPolicy object`

            The server decides each tool call individually: it judges, from the tool, its input, and the session content so far, whether the call is safe to execute or high-risk, and evaluates it to allow when judged safe and to deny when judged high-risk. A call the server cannot reach a judgement on evaluates to ask, or for some causes to deny, for example when the organization is out of credits or has reached a spend limit.

    - `BetaManagedAgentsMCPToolsetParams object`

      Configuration for tools from an MCP server defined in `mcp_servers`.

      - `type: "mcp_toolset"`

      - `mcp_server_name: string`

        Name of the MCP server. Must match a server name from the mcp_servers array. 1-255 characters.

        minLength: 1, maxLength: 255

      - `configs: optional array of BetaManagedAgentsMCPToolConfigParams`

        Per-tool configuration overrides.

        - `name: string`

          Name of the MCP tool to configure. 1-128 characters.

          minLength: 1, maxLength: 128

        - `enabled: optional boolean or null`

          Whether this tool is enabled. Overrides the `default_config` setting.

        - `permission_policy: optional BetaManagedAgentsAlwaysAllowPolicy or BetaManagedAgentsAlwaysAskPolicy or BetaManagedAgentsAutoPolicy or null`

          Permission policy for this tool. Overrides the `default_config` setting.

          - `BetaManagedAgentsAlwaysAllowPolicy object`

            Tool calls are automatically approved without user confirmation.

          - `BetaManagedAgentsAlwaysAskPolicy object`

            Tool calls require user confirmation before execution.

          - `BetaManagedAgentsAutoPolicy object`

            The server decides each tool call individually: it judges, from the tool, its input, and the session content so far, whether the call is safe to execute or high-risk, and evaluates it to allow when judged safe and to deny when judged high-risk. A call the server cannot reach a judgement on evaluates to ask, or for some causes to deny, for example when the organization is out of credits or has reached a spend limit.

      - `default_config: optional BetaManagedAgentsMCPToolsetDefaultConfigParams or null`

        Default configuration for all tools from this server.

        - `enabled: optional boolean or null`

          Whether tools are enabled by default. Defaults to true if not specified.

        - `permission_policy: optional BetaManagedAgentsAlwaysAllowPolicy or BetaManagedAgentsAlwaysAskPolicy or BetaManagedAgentsAutoPolicy or null`

          Default permission policy for tools from this server.

          - `BetaManagedAgentsAlwaysAllowPolicy object`

            Tool calls are automatically approved without user confirmation.

          - `BetaManagedAgentsAlwaysAskPolicy object`

            Tool calls require user confirmation before execution.

          - `BetaManagedAgentsAutoPolicy object`

            The server decides each tool call individually: it judges, from the tool, its input, and the session content so far, whether the call is safe to execute or high-risk, and evaluates it to allow when judged safe and to deny when judged high-risk. A call the server cannot reach a judgement on evaluates to ask, or for some causes to deny, for example when the organization is out of credits or has reached a spend limit.

    - `BetaManagedAgentsCustomToolParams object`

      A custom tool that the API client runs rather than the agent. Calls reach the client as `agent.custom_tool_use` events, and each event says what the client does next. The tool's `permission_policy` sets how the server decides each call: it allows the call (`always_allow`), asks for a `user.tool_confirmation` first (`always_ask`), or judges each call and can allow it, ask or refuse it (`auto`).

      - `type: "custom"`

      - `description: string`

        Description of what the tool does, shown to the agent to help it decide when to use the tool.

        minLength: 1

      - `input_schema: BetaManagedAgentsCustomToolInputSchema`

        JSON Schema defining the expected input parameters for the tool.

        - `type: "object"`

        - `properties: optional map[unknown] or null`

        - `required: optional array of string or null`

      - `name: string`

        Unique name for the tool. 1-128 characters; letters, digits, underscores, and hyphens.

        minLength: 1, maxLength: 128, pattern: ^[a-zA-Z0-9_-]{1,128}$

      - `permission_policy: optional BetaManagedAgentsAlwaysAllowPolicy or BetaManagedAgentsAlwaysAskPolicy or BetaManagedAgentsAutoPolicy or null`

        Permission policy for this tool, evaluated by the server for each call. The decision is in `evaluated_permission` on the call's `agent.custom_tool_use` event. On allow the client runs the tool and sends `user.custom_tool_result`. On ask the client first answers with `user.tool_confirmation` naming the event id and, if it allowed the call, runs the tool and sends `user.custom_tool_result` for the same id. On deny the client does not run the tool: the server closes the call with an error result itself, any result the client sends for that id has no effect, and the agent continues. Defaults to always_allow.

        - `BetaManagedAgentsAlwaysAllowPolicy object`

          Tool calls are automatically approved without user confirmation.

        - `BetaManagedAgentsAlwaysAskPolicy object`

          Tool calls require user confirmation before execution.

        - `BetaManagedAgentsAutoPolicy object`

          The server decides each tool call individually: it judges, from the tool, its input, and the session content so far, whether the call is safe to execute or high-risk, and evaluates it to allow when judged safe and to deny when judged high-risk. A call the server cannot reach a judgement on evaluates to ask, or for some causes to deny, for example when the organization is out of credits or has reached a spend limit.

- `budget: optional BetaManagedAgentsBudgetLimit or null`

  Enforced spend ceiling for the session. Set an object to replace the budget of a session that was created with one, or `null` to remove it; omit to preserve. A budget cannot be added to a session created without one (rejected with reason `budget_create_only`), and a removed budget cannot be re-added. Allowed in any non-terminated status. Lowering `max_list_cost` to at or below the session's consumed list cost is rejected with reason `budget_not_raised`, and every model the session can run must have a public list price or the request is rejected with reason `model_not_budgetable`.

  - `type: "limit"`

  - `max_list_cost: BetaMonetaryAmount`

    Maximum list cost the session may accrue. List price is used regardless of any negotiated discount, so the cap fires at or before the actual charge.

    - `amount: string`

      Amount in minor units of the currency, as an integer decimal string with no leading zeros: "2500" is $25.00 and "50" is fifty cents. A string rather than a number so no float rounding is ever applied.

      maxLength: 19, pattern: ^(0|[1-9]\d*)$

    - `currency: BetaCurrency`

      Uppercase ISO-4217 currency code. `USD` is the only currency currently supported; the accepted set is closed and grows only when a new currency is priced.

- `metadata: optional map[string] or null`

  Metadata patch. Set a key to a string to upsert it, or to null to delete it. Omit the field to preserve.

- `title: optional string or null`

  Human-readable session title.

  minLength: 1, maxLength: 500

- `vault_ids: optional array of string`

  Vault IDs (`vlt_*`) to attach to the session. Not yet supported; requests setting this field are rejected. Reserved for future use.

### Returns

- `BetaManagedAgentsSession object`

  A Managed Agents `session`.

  - `type: "session"`

  - `id: string`

  - `agent: BetaManagedAgentsSessionAgent`

    Resolved `agent` definition for a `session`. Snapshot of the `agent` at `session` creation time.

    - `type: "agent"`

    - `id: string`

    - `description: string or null`

    - `execution_identity: BetaManagedAgentsExecutionIdentity`

      Execution principal snapshotted from the agent at session creation. Always present; `{"type": "service_account"}` when runs carry no customer-named principal.

      - `BetaManagedAgentsAWSRoleExecutionIdentity object`

        An AWS IAM role principal as returned in API responses.

        - `type: "aws_role"`

        - `role_arn: string`

          The IAM role's ARN.

      - `BetaManagedAgentsServiceAccountExecutionIdentity object`

        The Anthropic-managed service account as returned in API responses.

        - `type: "service_account"`

    - `mcp_servers: array of BetaManagedAgentsMCPServerURLDefinition`

      - `type: "url"`

      - `name: string`

      - `url: string`

    - `model: BetaManagedAgentsModelConfig`

      Model identifier and configuration.

      - `id: BetaManagedAgentsModel`

        The model that will power your agent.

        See [models](https://docs.anthropic.com/en/docs/models-overview) for additional details and options.

        - `"claude-opus-5-6"`

          Powerful intelligence for coding, knowledge work, and long-running agents

        - `"claude-sonnet-5-6"`

          Efficient model for coding and agents

        - `"claude-fable-5-2"`

          Built for the most ambitious work in coding, enterprise workflows, and the sciences

        - `"claude-haiku-5-5"`

          Fastest model for high-volume, real-time tasks

        - `"claude-sonnet-5-5"`

          Efficient model for coding and agents

        - `"claude-opus-5-5"`

          Powerful intelligence for coding, knowledge work, and long-running agents

        - `"claude-fable-5-1"`

          Frontier intelligence for ambitious tasks across coding, scientific discovery, and enterprise workflows

        - `"claude-sonnet-5"`

          Efficient model for coding and agents

        - `"claude-fable-5"`

          Next generation of intelligence for the hardest knowledge work and coding problems

        - `"claude-opus-5"`

          Powerful intelligence for long-running agents and coding

        - `"claude-opus-4-8"`

          Powerful intelligence for long-running agents and coding

        - `"claude-opus-4-7"`

          Powerful intelligence for long-running agents and coding

        - `"claude-opus-4-6"`

          Powerful intelligence for long-running agents and coding

        - `"claude-sonnet-4-6"`

          Best combination of speed and intelligence

        - `"claude-haiku-4-5"`

        - `"claude-haiku-4-5-20251001"`

        - `"claude-opus-4-5"`

          **Deprecated**: Will reach end-of-life on January 22, 2027. Please migrate to claude-opus-5-5. Visit https://docs.anthropic.com/en/docs/resources/model-deprecations for more information.

          Powerful intelligence for long-running agents and coding

        - `"claude-opus-4-5-20251101"`

          **Deprecated**: Will reach end-of-life on January 22, 2027. Please migrate to claude-opus-5-5. Visit https://docs.anthropic.com/en/docs/resources/model-deprecations for more information.

          Powerful intelligence for long-running agents and coding

        - `string`

      - `effort: optional BetaManagedAgentsEffortLow or BetaManagedAgentsEffortMedium or BetaManagedAgentsEffortHigh or 2 more`

        How hard Claude works on each inference call. One of `low`, `medium`, `high`, `xhigh`, `max`. Always present; resolved to the per-model default at save time when not supplied.

        - `BetaManagedAgentsEffortLow object`

          Low effort. Favors latency over reasoning depth.

          - `type: "low"`

        - `BetaManagedAgentsEffortMedium object`

          Medium effort. Balances latency and reasoning depth.

          - `type: "medium"`

        - `BetaManagedAgentsEffortHigh object`

          High effort. Favors reasoning depth.

          - `type: "high"`

        - `BetaManagedAgentsEffortXHigh object`

          Extra-high effort. Not all models accept this level.

          - `type: "xhigh"`

        - `BetaManagedAgentsEffortMax object`

          Maximum effort. Favors reasoning depth over latency.

          - `type: "max"`

      - `inference_geo: optional string`

        Geographic region for model inference. When unset, requests fall through to the workspace's default_inference_geo.

      - `speed: optional "standard" or "fast"`

        Inference speed mode. `fast` provides significantly faster output token generation at premium pricing. Defaults to `standard`. Not all models support `fast`; invalid combinations are rejected at create time.

        - `"standard"`

        - `"fast"`

    - `multiagent: BetaManagedAgentsSessionMultiagent or null`

      Resolved multiagent orchestration configuration. Null when the agent is single-threaded.

      - `BetaManagedAgentsSessionMultiagentCoordinator object`

        Resolved coordinator topology with full agent definitions for each roster member.

        - `type: "coordinator"`

        - `agents: array of BetaManagedAgentsSessionThreadAgent or BetaManagedAgentsAdvisor`

          Full `agent` definitions the coordinator may spawn as session threads.

          - `BetaManagedAgentsSessionThreadAgent object`

            Resolved `agent` definition for a single `session_thread`. Snapshot of the agent at thread creation time. The multiagent roster is not repeated here; read it from `Session.agent`.

            - `type: "agent"`

            - `id: string`

            - `description: string or null`

            - `execution_identity: BetaManagedAgentsExecutionIdentity`

              Execution principal snapshotted from the agent at session creation. Always present; `{"type": "service_account"}` when runs carry no customer-named principal.

            - `mcp_servers: array of BetaManagedAgentsMCPServerURLDefinition`

              - `type: "url"`

              - `name: string`

              - `url: string`

            - `model: BetaManagedAgentsModelConfig`

              Model identifier and configuration.

            - `name: string`

            - `skills: array of BetaManagedAgentsAnthropicSkill or BetaManagedAgentsCustomSkill`

              - `BetaManagedAgentsAnthropicSkill object`

                A resolved Anthropic-managed skill.

                - `type: "anthropic"`

                - `skill_id: string`

                - `version: string`

              - `BetaManagedAgentsCustomSkill object`

                A resolved user-created custom skill.

                - `type: "custom"`

                - `skill_id: string`

                - `version: string`

            - `system: string or null`

            - `tools: array of BetaManagedAgentsAgentToolset20260401 or BetaManagedAgentsMCPToolset or BetaManagedAgentsCustomTool`

              - `BetaManagedAgentsAgentToolset20260401 object`

                - `type: "agent_toolset_20260401"`

                - `configs: array of BetaManagedAgentsAgentToolConfig`

                  - `BetaManagedAgentsBashToolConfig object`

                    Configuration for the bash tool.

                    - `type: "bash"`

                    - `enabled: boolean`

                    - `name: "bash"`

                    - `permission_policy: BetaManagedAgentsAlwaysAllowPolicy or BetaManagedAgentsAlwaysAskPolicy or BetaManagedAgentsAutoPolicy`

                      Permission policy for tool execution.

                      - `BetaManagedAgentsAlwaysAllowPolicy object`

                        Tool calls are automatically approved without user confirmation.

                        - `type: "always_allow"`

                      - `BetaManagedAgentsAlwaysAskPolicy object`

                        Tool calls require user confirmation before execution.

                        - `type: "always_ask"`

                      - `BetaManagedAgentsAutoPolicy object`

                        The server decides each tool call individually: it judges, from the tool, its input, and the session content so far, whether the call is safe to execute or high-risk, and evaluates it to allow when judged safe and to deny when judged high-risk. A call the server cannot reach a judgement on evaluates to ask, or for some causes to deny, for example when the organization is out of credits or has reached a spend limit.

                        - `type: "auto"`

                  - `BetaManagedAgentsEditToolConfig object`

                    Configuration for the edit tool.

                    - `type: "edit"`

                    - `enabled: boolean`

                    - `name: "edit"`

                    - `permission_policy: BetaManagedAgentsAlwaysAllowPolicy or BetaManagedAgentsAlwaysAskPolicy or BetaManagedAgentsAutoPolicy`

                      Permission policy for tool execution.

                      - `BetaManagedAgentsAlwaysAllowPolicy object`

                        Tool calls are automatically approved without user confirmation.

                      - `BetaManagedAgentsAlwaysAskPolicy object`

                        Tool calls require user confirmation before execution.

                      - `BetaManagedAgentsAutoPolicy object`

                        The server decides each tool call individually: it judges, from the tool, its input, and the session content so far, whether the call is safe to execute or high-risk, and evaluates it to allow when judged safe and to deny when judged high-risk. A call the server cannot reach a judgement on evaluates to ask, or for some causes to deny, for example when the organization is out of credits or has reached a spend limit.

                  - `BetaManagedAgentsReadToolConfig object`

                    Configuration for the read tool.

                    - `type: "read"`

                    - `enabled: boolean`

                    - `name: "read"`

                    - `permission_policy: BetaManagedAgentsAlwaysAllowPolicy or BetaManagedAgentsAlwaysAskPolicy or BetaManagedAgentsAutoPolicy`

                      Permission policy for tool execution.

                      - `BetaManagedAgentsAlwaysAllowPolicy object`

                        Tool calls are automatically approved without user confirmation.

                      - `BetaManagedAgentsAlwaysAskPolicy object`

                        Tool calls require user confirmation before execution.

                      - `BetaManagedAgentsAutoPolicy object`

                        The server decides each tool call individually: it judges, from the tool, its input, and the session content so far, whether the call is safe to execute or high-risk, and evaluates it to allow when judged safe and to deny when judged high-risk. A call the server cannot reach a judgement on evaluates to ask, or for some causes to deny, for example when the organization is out of credits or has reached a spend limit.

                  - `BetaManagedAgentsWriteToolConfig object`

                    Configuration for the write tool.

                    - `type: "write"`

                    - `enabled: boolean`

                    - `name: "write"`

                    - `permission_policy: BetaManagedAgentsAlwaysAllowPolicy or BetaManagedAgentsAlwaysAskPolicy or BetaManagedAgentsAutoPolicy`

                      Permission policy for tool execution.

                      - `BetaManagedAgentsAlwaysAllowPolicy object`

                        Tool calls are automatically approved without user confirmation.

                      - `BetaManagedAgentsAlwaysAskPolicy object`

                        Tool calls require user confirmation before execution.

                      - `BetaManagedAgentsAutoPolicy object`

                        The server decides each tool call individually: it judges, from the tool, its input, and the session content so far, whether the call is safe to execute or high-risk, and evaluates it to allow when judged safe and to deny when judged high-risk. A call the server cannot reach a judgement on evaluates to ask, or for some causes to deny, for example when the organization is out of credits or has reached a spend limit.

                  - `BetaManagedAgentsGlobToolConfig object`

                    Configuration for the glob tool.

                    - `type: "glob"`

                    - `enabled: boolean`

                    - `name: "glob"`

                    - `permission_policy: BetaManagedAgentsAlwaysAllowPolicy or BetaManagedAgentsAlwaysAskPolicy or BetaManagedAgentsAutoPolicy`

                      Permission policy for tool execution.

                      - `BetaManagedAgentsAlwaysAllowPolicy object`

                        Tool calls are automatically approved without user confirmation.

                      - `BetaManagedAgentsAlwaysAskPolicy object`

                        Tool calls require user confirmation before execution.

                      - `BetaManagedAgentsAutoPolicy object`

                        The server decides each tool call individually: it judges, from the tool, its input, and the session content so far, whether the call is safe to execute or high-risk, and evaluates it to allow when judged safe and to deny when judged high-risk. A call the server cannot reach a judgement on evaluates to ask, or for some causes to deny, for example when the organization is out of credits or has reached a spend limit.

                  - `BetaManagedAgentsGrepToolConfig object`

                    Configuration for the grep tool.

                    - `type: "grep"`

                    - `enabled: boolean`

                    - `name: "grep"`

                    - `permission_policy: BetaManagedAgentsAlwaysAllowPolicy or BetaManagedAgentsAlwaysAskPolicy or BetaManagedAgentsAutoPolicy`

                      Permission policy for tool execution.

                      - `BetaManagedAgentsAlwaysAllowPolicy object`

                        Tool calls are automatically approved without user confirmation.

                      - `BetaManagedAgentsAlwaysAskPolicy object`

                        Tool calls require user confirmation before execution.

                      - `BetaManagedAgentsAutoPolicy object`

                        The server decides each tool call individually: it judges, from the tool, its input, and the session content so far, whether the call is safe to execute or high-risk, and evaluates it to allow when judged safe and to deny when judged high-risk. A call the server cannot reach a judgement on evaluates to ask, or for some causes to deny, for example when the organization is out of credits or has reached a spend limit.

                  - `BetaManagedAgentsWebFetchToolConfig object`

                    Configuration for the web_fetch tool.

                    - `type: "web_fetch"`

                    - `enabled: boolean`

                    - `name: "web_fetch"`

                    - `permission_policy: BetaManagedAgentsAlwaysAllowPolicy or BetaManagedAgentsAlwaysAskPolicy or BetaManagedAgentsAutoPolicy`

                      Permission policy for tool execution.

                      - `BetaManagedAgentsAlwaysAllowPolicy object`

                        Tool calls are automatically approved without user confirmation.

                      - `BetaManagedAgentsAlwaysAskPolicy object`

                        Tool calls require user confirmation before execution.

                      - `BetaManagedAgentsAutoPolicy object`

                        The server decides each tool call individually: it judges, from the tool, its input, and the session content so far, whether the call is safe to execute or high-risk, and evaluates it to allow when judged safe and to deny when judged high-risk. A call the server cannot reach a judgement on evaluates to ask, or for some causes to deny, for example when the organization is out of credits or has reached a spend limit.

                    - `url_sources: BetaManagedAgentsWebFetchURLSources or null`

                      Which sources contribute URLs the tool may fetch, always in the object form. Null when not set, which allows every source.

                      - `client_tool_results: BetaManagedAgentsWebFetchURLSourceToolFilter or null`

                        Which custom tools' results contribute URLs that may be fetched. Null when not set, which allows every custom tool's results.

                        - `BetaManagedAgentsWebFetchURLSourceAll object`

                          Every URL from this source may be fetched. This is the default.

                          - `type: "all"`

                        - `BetaManagedAgentsWebFetchURLSourceNone object`

                          This source contributes no URLs that may be fetched.

                          - `type: "none"`

                        - `BetaManagedAgentsWebFetchURLSourceOnly object`

                          Only the named tools' results contribute URLs that may be fetched.

                          - `type: "only"`

                          - `tools: array of BetaManagedAgentsWebFetchURLSourceToolReference`

                            The tools whose results contribute. Between 1 and 128 entries, each with a different name. An empty list is rejected; use "none" to allow no tool's results.

                            - `type: "tool_reference"`

                              Must be "tool_reference".

                            - `name: string`

                              Name of the tool. Compared exactly, so upper and lower case letters are different.

                              minLength: 1, maxLength: 128

                        - `BetaManagedAgentsWebFetchURLSourceExcept object`

                          Every tool's results contribute URLs that may be fetched, except the named tools' results.

                          - `type: "except"`

                          - `tools: array of BetaManagedAgentsWebFetchURLSourceToolReference`

                            The tools whose results do not contribute. Between 1 and 128 entries, each with a different name. An empty list is rejected; use "all" to leave out no tool's results.

                            - `type: "tool_reference"`

                              Must be "tool_reference".

                            - `name: string`

                              Name of the tool. Compared exactly, so upper and lower case letters are different.

                              minLength: 1, maxLength: 128

                      - `server_tool_results: BetaManagedAgentsWebFetchURLSourceToolFilter or null`

                        Which of the web_search and web_fetch tools' results contribute URLs that may be fetched. Null when not set, which allows both.

                      - `user_input: BetaManagedAgentsWebFetchURLSourceUserInput or null`

                        Whether URLs in the text of user messages may be fetched. Null when not set, which allows them.

                        - `BetaManagedAgentsWebFetchURLSourceAll object`

                          Every URL from this source may be fetched. This is the default.

                        - `BetaManagedAgentsWebFetchURLSourceNone object`

                          This source contributes no URLs that may be fetched.

                    - `allowed_domains: optional array of string`

                    - `blocked_domains: optional array of string`

                    - `max_content_tokens: optional number or null`

                      format: int32

                  - `BetaManagedAgentsWebSearchToolConfig object`

                    Configuration for the web_search tool.

                    - `type: "web_search"`

                    - `enabled: boolean`

                    - `name: "web_search"`

                    - `permission_policy: BetaManagedAgentsAlwaysAllowPolicy or BetaManagedAgentsAlwaysAskPolicy or BetaManagedAgentsAutoPolicy`

                      Permission policy for tool execution.

                      - `BetaManagedAgentsAlwaysAllowPolicy object`

                        Tool calls are automatically approved without user confirmation.

                      - `BetaManagedAgentsAlwaysAskPolicy object`

                        Tool calls require user confirmation before execution.

                      - `BetaManagedAgentsAutoPolicy object`

                        The server decides each tool call individually: it judges, from the tool, its input, and the session content so far, whether the call is safe to execute or high-risk, and evaluates it to allow when judged safe and to deny when judged high-risk. A call the server cannot reach a judgement on evaluates to ask, or for some causes to deny, for example when the organization is out of credits or has reached a spend limit.

                    - `allowed_domains: optional array of string`

                    - `blocked_domains: optional array of string`

                    - `user_location: optional BetaManagedAgentsUserLocation or null`

                      Approximate user location for search result localization.

                      - `type: "approximate"`

                        Location precision. Only "approximate" is supported.

                      - `city: optional string or null`

                        City name.

                        minLength: 1, maxLength: 255

                      - `country: optional string or null`

                        Two-letter ISO 3166-1 country code, uppercase.

                        pattern: ^[A-Z]{2}$

                      - `region: optional string or null`

                        Region or state name.

                        minLength: 1, maxLength: 255

                      - `timezone: optional string or null`

                        IANA timezone identifier, e.g. "America/Los_Angeles".

                        minLength: 1, maxLength: 255

                - `default_config: BetaManagedAgentsAgentToolsetDefaultConfig`

                  Resolved default configuration for agent tools.

                  - `enabled: boolean`

                  - `permission_policy: BetaManagedAgentsAlwaysAllowPolicy or BetaManagedAgentsAlwaysAskPolicy or BetaManagedAgentsAutoPolicy`

                    Permission policy for tool execution.

                    - `BetaManagedAgentsAlwaysAllowPolicy object`

                      Tool calls are automatically approved without user confirmation.

                    - `BetaManagedAgentsAlwaysAskPolicy object`

                      Tool calls require user confirmation before execution.

                    - `BetaManagedAgentsAutoPolicy object`

                      The server decides each tool call individually: it judges, from the tool, its input, and the session content so far, whether the call is safe to execute or high-risk, and evaluates it to allow when judged safe and to deny when judged high-risk. A call the server cannot reach a judgement on evaluates to ask, or for some causes to deny, for example when the organization is out of credits or has reached a spend limit.

              - `BetaManagedAgentsMCPToolset object`

                - `type: "mcp_toolset"`

                - `configs: array of BetaManagedAgentsMCPToolConfig`

                  - `enabled: boolean`

                  - `name: string`

                  - `permission_policy: BetaManagedAgentsAlwaysAllowPolicy or BetaManagedAgentsAlwaysAskPolicy or BetaManagedAgentsAutoPolicy`

                    Permission policy for tool execution.

                    - `BetaManagedAgentsAlwaysAllowPolicy object`

                      Tool calls are automatically approved without user confirmation.

                    - `BetaManagedAgentsAlwaysAskPolicy object`

                      Tool calls require user confirmation before execution.

                    - `BetaManagedAgentsAutoPolicy object`

                      The server decides each tool call individually: it judges, from the tool, its input, and the session content so far, whether the call is safe to execute or high-risk, and evaluates it to allow when judged safe and to deny when judged high-risk. A call the server cannot reach a judgement on evaluates to ask, or for some causes to deny, for example when the organization is out of credits or has reached a spend limit.

                - `default_config: BetaManagedAgentsMCPToolsetDefaultConfig`

                  Resolved default configuration for all tools from an MCP server.

                  - `enabled: boolean`

                  - `permission_policy: BetaManagedAgentsAlwaysAllowPolicy or BetaManagedAgentsAlwaysAskPolicy or BetaManagedAgentsAutoPolicy`

                    Permission policy for tool execution.

                    - `BetaManagedAgentsAlwaysAllowPolicy object`

                      Tool calls are automatically approved without user confirmation.

                    - `BetaManagedAgentsAlwaysAskPolicy object`

                      Tool calls require user confirmation before execution.

                    - `BetaManagedAgentsAutoPolicy object`

                      The server decides each tool call individually: it judges, from the tool, its input, and the session content so far, whether the call is safe to execute or high-risk, and evaluates it to allow when judged safe and to deny when judged high-risk. A call the server cannot reach a judgement on evaluates to ask, or for some causes to deny, for example when the organization is out of credits or has reached a spend limit.

                - `mcp_server_name: string`

              - `BetaManagedAgentsCustomTool object`

                A custom tool as returned in API responses.

                - `type: "custom"`

                - `description: string`

                - `input_schema: BetaManagedAgentsCustomToolInputSchema`

                  JSON Schema for custom tool input parameters.

                  - `type: "object"`

                  - `properties: optional map[unknown] or null`

                  - `required: optional array of string or null`

                - `name: string`

                - `permission_policy: optional BetaManagedAgentsAlwaysAllowPolicy or BetaManagedAgentsAlwaysAskPolicy or BetaManagedAgentsAutoPolicy`

                  Permission policy for this tool. Can be absent when none was set, which means always_allow.

                  - `BetaManagedAgentsAlwaysAllowPolicy object`

                    Tool calls are automatically approved without user confirmation.

                  - `BetaManagedAgentsAlwaysAskPolicy object`

                    Tool calls require user confirmation before execution.

                  - `BetaManagedAgentsAutoPolicy object`

                    The server decides each tool call individually: it judges, from the tool, its input, and the session content so far, whether the call is safe to execute or high-risk, and evaluates it to allow when judged safe and to deny when judged high-risk. A call the server cannot reach a judgement on evaluates to ask, or for some causes to deny, for example when the organization is out of credits or has reached a spend limit.

            - `version: number`

              format: int32

          - `BetaManagedAgentsAdvisor object`

            Platform advisor roster entry: a model the session's primary thread may consult mid-turn.

            - `type: "advisor"`

            - `model: string`

              The advisor model id.

      - `BetaManagedAgentsSessionMultiagent20261001 object`

        Resolved multiagent configuration with three members, as copied to the `session` at creation.

        - `type: "multiagent_20261001"`

        - `advisor: BetaManagedAgentsMultiagentAdvisor`

          Whether the session's primary thread can consult an advisor model.

          - `BetaManagedAgentsMultiagentAdvisorEnabled object`

            The session's primary thread can consult `model` mid-turn.

            - `type: "enabled"`

            - `model: string`

              The advisor model id.

          - `BetaManagedAgentsMultiagentAdvisorDisabled object`

            The agent has no advisor.

            - `type: "disabled"`

        - `subagents: BetaManagedAgentsSessionMultiagentSubagents`

          Whether the agent can spawn session threads.

          - `BetaManagedAgentsSessionMultiagentSubagentsEnabled object`

            The agent can spawn session threads.

            - `type: "enabled"`

            - `inline_agents: BetaManagedAgentsMultiagentInlineAgents`

              Whether the agent can define inline agents, which are not saved, when it spawns session threads.

              - `BetaManagedAgentsMultiagentInlineAgentsEnabled object`

                The agent can define inline agents.

                - `type: "enabled"`

              - `BetaManagedAgentsMultiagentInlineAgentsDisabled object`

                The agent cannot define inline agents.

                - `type: "disabled"`

            - `predefined_agents: array of BetaManagedAgentsSessionThreadAgent`

              Full `agent` definitions of the predefined agents, which are saved agents that this agent can spawn as session threads.

              - `type: "agent"`

              - `id: string`

              - `description: string or null`

              - `execution_identity: BetaManagedAgentsExecutionIdentity`

                Execution principal snapshotted from the agent at session creation. Always present; `{"type": "service_account"}` when runs carry no customer-named principal.

              - `mcp_servers: array of BetaManagedAgentsMCPServerURLDefinition`

              - `model: BetaManagedAgentsModelConfig`

                Model identifier and configuration.

              - `name: string`

              - `skills: array of BetaManagedAgentsAnthropicSkill or BetaManagedAgentsCustomSkill`

              - `system: string or null`

              - `tools: array of BetaManagedAgentsAgentToolset20260401 or BetaManagedAgentsMCPToolset or BetaManagedAgentsCustomTool`

              - `version: number`

                format: int32

          - `BetaManagedAgentsMultiagentSubagentsDisabled object`

            The agent cannot spawn session threads.

            - `type: "disabled"`

        - `workflows: BetaManagedAgentsSessionMultiagentWorkflows`

          Whether the agent can start workflow runs.

          - `BetaManagedAgentsSessionMultiagentWorkflowsEnabled object`

            The agent can start workflow runs.

            - `type: "enabled"`

            - `inline_agents: BetaManagedAgentsMultiagentInlineAgents`

              Whether a run's plan can define inline agents, which are not saved.

            - `predefined_agents: array of BetaManagedAgentsSessionThreadAgent`

              Full `agent` definitions of the predefined agents, which are saved agents that a run's plan can use.

              - `type: "agent"`

              - `id: string`

              - `description: string or null`

              - `execution_identity: BetaManagedAgentsExecutionIdentity`

                Execution principal snapshotted from the agent at session creation. Always present; `{"type": "service_account"}` when runs carry no customer-named principal.

              - `mcp_servers: array of BetaManagedAgentsMCPServerURLDefinition`

              - `model: BetaManagedAgentsModelConfig`

                Model identifier and configuration.

              - `name: string`

              - `skills: array of BetaManagedAgentsAnthropicSkill or BetaManagedAgentsCustomSkill`

              - `system: string or null`

              - `tools: array of BetaManagedAgentsAgentToolset20260401 or BetaManagedAgentsMCPToolset or BetaManagedAgentsCustomTool`

              - `version: number`

                format: int32

          - `BetaManagedAgentsMultiagentWorkflowsDisabled object`

            The agent cannot start workflow runs.

            - `type: "disabled"`

    - `name: string`

    - `skills: array of BetaManagedAgentsAnthropicSkill or BetaManagedAgentsCustomSkill`

      - `BetaManagedAgentsAnthropicSkill object`

        A resolved Anthropic-managed skill.

      - `BetaManagedAgentsCustomSkill object`

        A resolved user-created custom skill.

    - `system: string or null`

    - `tools: array of BetaManagedAgentsAgentToolset20260401 or BetaManagedAgentsMCPToolset or BetaManagedAgentsCustomTool`

      - `BetaManagedAgentsAgentToolset20260401 object`

      - `BetaManagedAgentsMCPToolset object`

      - `BetaManagedAgentsCustomTool object`

        A custom tool as returned in API responses.

    - `version: number`

      format: int32

  - `archived_at: string or null`

    When the session was archived. Null if not archived.

    format: date-time

  - `async_tools: BetaManagedAgentsSessionAsyncTools`

    Whether the agent can keep working and respond to messages while its tool calls run.

    - `BetaManagedAgentsSessionAsyncToolsEnabled object`

      The agent can keep working while its tool calls run.

      - `type: "enabled"`

    - `BetaManagedAgentsSessionAsyncToolsDisabled object`

      The agent waits for the results of its tool calls before resuming work.

      - `type: "disabled"`

  - `budget: BetaManagedAgentsBudgetLimit or null`

    The session's enforced spend ceiling, or null when no budget is set.

    - `type: "limit"`

    - `max_list_cost: BetaMonetaryAmount`

      Maximum list cost the session may accrue. List price is used regardless of any negotiated discount, so the cap fires at or before the actual charge.

      - `amount: string`

        Amount in minor units of the currency, as an integer decimal string with no leading zeros: "2500" is $25.00 and "50" is fifty cents. A string rather than a number so no float rounding is ever applied.

        maxLength: 19, pattern: ^(0|[1-9]\d*)$

      - `currency: BetaCurrency`

        Uppercase ISO-4217 currency code. `USD` is the only currency currently supported; the accepted set is closed and grows only when a new currency is priced.

  - `created_at: string`

    A timestamp in RFC 3339 format

    format: date-time

  - `environment_id: string`

  - `metadata: map[string]`

  - `outcome_evaluations: array of BetaManagedAgentsOutcomeEvaluationResource`

    Per-outcome evaluation state. One entry per `define_outcome` event sent to the session.

    - `type: "outcome_evaluation"`

    - `completed_at: string or null`

      When the outcome reached a terminal result. Null while `pending`/`running`/`evaluating`.

      format: date-time

    - `description: string`

      What the agent should produce.

    - `explanation: string or null`

      Grader's verdict text from the most recent evaluation. For `satisfied`, explains why criteria are met; for `needs_revision` (intermediate), what's missing; for `failed`, why unrecoverable.

    - `iteration: number`

      0-indexed revision cycle the outcome is currently on.

      format: int32

    - `outcome_id: string`

      Server-generated outc_ ID for this outcome.

    - `result: string`

      Current evaluation state. `pending` before the agent begins work; `running` while producing or revising; `evaluating` while the grader scores; `satisfied`/`max_iterations_reached`/`failed`/`interrupted` are terminal.

  - `resources: array of BetaManagedAgentsSessionResource`

    - `BetaManagedAgentsGitHubRepositoryResource object`

      - `type: "github_repository"`

      - `id: string`

      - `created_at: string`

        A timestamp in RFC 3339 format

        format: date-time

      - `mount_path: string`

      - `updated_at: string`

        A timestamp in RFC 3339 format

        format: date-time

      - `url: string`

      - `checkout: optional BetaManagedAgentsBranchCheckout or BetaManagedAgentsCommitCheckout or null`

        - `BetaManagedAgentsBranchCheckout object`

          - `type: "branch"`

          - `name: string`

            Branch name to check out.

            minLength: 1, maxLength: 255

        - `BetaManagedAgentsCommitCheckout object`

          - `type: "commit"`

          - `sha: string`

            Full commit SHA to check out.

            minLength: 7, maxLength: 64, pattern: ^[0-9a-fA-F]+$

    - `BetaManagedAgentsFileResource object`

      - `type: "file"`

      - `id: string`

      - `created_at: string`

        A timestamp in RFC 3339 format

        format: date-time

      - `file_id: string`

      - `mount_path: string`

      - `updated_at: string`

        A timestamp in RFC 3339 format

        format: date-time

    - `BetaManagedAgentsMemoryStoreResource object`

      A memory store attached to an agent session.

      - `type: "memory_store"`

      - `memory_store_id: string`

        The memory store ID (memstore_...). Must belong to the caller's organization and workspace.

        pattern: ^memstore_[a-zA-Z0-9_]+$

      - `access: optional "read_write" or "read_only" or null`

        Access mode for the mounted store. Defaults to `read_write`. `read_only` mounts the store as a read-only filesystem.

        - `"read_write"`

        - `"read_only"`

      - `description: optional string`

        Description of the memory store, snapshotted at attach time. Rendered into the agent's system prompt. Empty string when the store has no description.

      - `instructions: optional string or null`

        Per-attachment guidance for the agent on how to use this store. Rendered into the memory section of the system prompt. Max 4096 chars.

        maxLength: 4096

      - `mount_path: optional string or null`

        Filesystem path where the store is mounted in the session container, e.g. /mnt/memory/user-preferences. Derived from the store's name. Output-only.

      - `name: optional string or null`

        Display name of the memory store, snapshotted at attach time. Later edits to the store's name do not propagate to this resource.

  - `stats: BetaManagedAgentsSessionStats`

    Timing statistics for the session.

    - `active_seconds: optional number`

      Cumulative time in seconds the session spent in `running` status. Excludes idle time.

      format: double

    - `duration_seconds: optional number`

      Elapsed time since session creation in seconds. For terminated sessions, frozen at the final update.

      format: double

  - `status: "rescheduling" or "running" or "idle" or "terminated"`

    - `"rescheduling"`

      Transient error occurred, retrying automatically.

    - `"running"`

      Agent is actively executing.

    - `"idle"`

      Agent is waiting for input, including user messages or tool confirmations. Sessions start in idle.

    - `"terminated"`

      Session has ended, either due to an error or completion.

  - `title: string or null`

  - `updated_at: string`

    A timestamp in RFC 3339 format

    format: date-time

  - `usage: BetaManagedAgentsSessionUsage`

    Cumulative token usage for the session.

    - `active_seconds: optional number`

      Cumulative time in seconds during which the session had at least one thread in running status. Overlapping activity from concurrent threads is counted once, unlike `stats.active_seconds`, which sums each thread's own active time. This is the duration the session's runtime cost is priced on.

      format: double

    - `cache_creation: optional BetaManagedAgentsCacheCreationUsage`

      Tokens used to create prompt cache entries, broken down by cache TTL.

      - `ephemeral_1h_input_tokens: optional number`

        Tokens used to create 1-hour ephemeral cache entries.

        format: int64

      - `ephemeral_5m_input_tokens: optional number`

        Tokens used to create 5-minute ephemeral cache entries.

        format: int64

    - `cache_read_input_tokens: optional number`

      Total tokens read from prompt cache.

      format: int64

    - `input_tokens: optional number`

      Total input tokens consumed across all turns.

      format: int64

    - `list_cost: optional BetaMonetaryAmount or null`

      Cumulative list cost of the session across all turns, priced at public list rates. Absent until cost tracking is available for the session.

    - `output_tokens: optional number`

      Total output tokens generated across all turns.

      format: int64

    - `server_tool_use: optional BetaManagedAgentsServerToolUsage or null`

      Cumulative server-executed tool usage across all turns. Absent until server-tool tracking is available for the session.

      - `web_fetch_requests: optional number`

        Number of server-executed web fetch requests.

        format: int32

      - `web_search_requests: optional number`

        Number of server-executed web search requests.

        format: int32

  - `vault_ids: array of string`

    Vault IDs attached to the session at creation. Empty when no vaults were supplied.

  - `deployment_id: optional string or null`

    Deployment ID when the session was created from a deployment reference. Null otherwise.

### Example

```bash
curl https://api.anthropic.com/v1/sessions/$SESSION_ID \
    -H 'Content-Type: application/json' \
    -H 'anthropic-version: 2026-10-21' \
    -H 'anthropic-beta: managed-agents-2026-04-01' \
    -H "Authorization: Bearer $ANTHROPIC_API_KEY" \
    -d '{
          "title": "Order #1234 inquiry"
        }'
```

#### Response (200)

```json
{
  "id": "sesn_011CZkZAtmR3yMPDzynEDxu7",
  "agent": {
    "id": "agent_011CZkYpogX7uDKUyvBTophP",
    "description": "A general-purpose starter agent.",
    "execution_identity": {
      "type": "service_account"
    },
    "mcp_servers": [
      {
        "name": "example-mcp",
        "type": "url",
        "url": "https://example-server.modelcontextprotocol.io/sse"
      }
    ],
    "model": {
      "id": "claude-opus-5-5",
      "effort": {
        "type": "low"
      },
      "inference_geo": "inference_geo",
      "speed": "standard"
    },
    "multiagent": null,
    "name": "My First Agent",
    "skills": [
      {
        "skill_id": "xlsx",
        "type": "anthropic",
        "version": "1"
      },
      {
        "skill_id": "skill_011CZkZFNu9hAbo3jZPRgTmx",
        "type": "custom",
        "version": "2"
      }
    ],
    "system": "You are a general-purpose agent that can research, write code, run commands, and use connected tools to complete the user's task end to end.",
    "tools": [
      {
        "configs": [],
        "default_config": {
          "enabled": true,
          "permission_policy": {
            "type": "always_ask"
          }
        },
        "type": "agent_toolset_20260401"
      }
    ],
    "type": "agent",
    "version": 1
  },
  "archived_at": null,
  "async_tools": {
    "type": "disabled"
  },
  "budget": null,
  "created_at": "2026-03-15T10:00:00Z",
  "environment_id": "env_011CZkZ9X2dpNyB7HsEFoRfW",
  "metadata": {},
  "outcome_evaluations": [
    {
      "completed_at": "2026-03-15T10:02:31Z",
      "description": "Produce a 2-page summary as summary.md",
      "explanation": "All five sections present with inline citations.",
      "iteration": 0,
      "outcome_id": "outc_011CZkZRSw2kEfs6ncTVmjxP",
      "result": "satisfied",
      "type": "outcome_evaluation"
    }
  ],
  "resources": [
    {
      "id": "sesrsc_011CZkZBJq5dWxk9fVLNcPht",
      "created_at": "2026-03-15T10:00:00Z",
      "file_id": "file_011CNha8iCJcU1wXNR6q4V8w",
      "mount_path": "/uploads/receipt.pdf",
      "type": "file",
      "updated_at": "2026-03-15T10:00:00Z"
    },
    {
      "id": "sesrsc_011CZkZCKr6eXym1gWMPdQiu",
      "created_at": "2026-03-15T10:00:00Z",
      "mount_path": "/workspace/example-repo",
      "type": "github_repository",
      "updated_at": "2026-03-15T10:00:00Z",
      "url": "https://github.com/example-org/example-repo",
      "checkout": {
        "name": "main",
        "type": "branch"
      }
    }
  ],
  "stats": {
    "active_seconds": 0,
    "duration_seconds": 0
  },
  "status": "idle",
  "title": "Order #1234 inquiry",
  "type": "session",
  "updated_at": "2026-03-15T10:00:00Z",
  "usage": {
    "active_seconds": 0,
    "cache_creation": {
      "ephemeral_1h_input_tokens": 0,
      "ephemeral_5m_input_tokens": 0
    },
    "cache_read_input_tokens": 0,
    "input_tokens": 0,
    "list_cost": {
      "amount": "2500",
      "currency": "USD"
    },
    "output_tokens": 0,
    "server_tool_use": {
      "web_fetch_requests": 0,
      "web_search_requests": 3
    }
  },
  "vault_ids": [
    "vlt_011CZkZDLs7fYzm1hXNPeRjv"
  ],
  "deployment_id": "deployment_id"
}
```

### Example (Claude Platform on AWS)

```bash
curl https://aws-external-anthropic.$AWS_REGION.api.aws/v1/sessions/$SESSION_ID \
    -H 'Content-Type: application/json' \
    -H 'anthropic-version: 2026-10-21' \
    -H 'anthropic-beta: managed-agents-2026-04-01' \
    --aws-sigv4 "aws:amz:$AWS_REGION:aws-external-anthropic" \
    --user "$AWS_ACCESS_KEY_ID:$AWS_SECRET_ACCESS_KEY" \
    -H "x-amz-security-token: $AWS_SESSION_TOKEN" \
    -H "anthropic-workspace-id: $ANTHROPIC_AWS_WORKSPACE_ID" \
    -d '{
          "title": "Order #1234 inquiry"
        }'
```

### Example (Google Cloud, Anthropic managed)

```bash
curl https://claude.googleapis.com/v1/projects/$ANTHROPIC_GOOGLE_CLOUD_PROJECT/locations/global/workspaces/$ANTHROPIC_GOOGLE_CLOUD_WORKSPACE_ID/invoke/v1/sessions/$SESSION_ID \
    -H 'Content-Type: application/json' \
    -H 'anthropic-version: 2026-10-21' \
    -H 'anthropic-beta: managed-agents-2026-04-01' \
    -H "Authorization: Bearer $(gcloud auth application-default print-access-token)" \
    -d '{
          "title": "Order #1234 inquiry"
        }'
```

## Delete Session

**DELETE** `/v1/sessions/{session_id}`

Delete Session

### Path parameters

- `session_id: string`

### Headers

- `"anthropic-version": optional string`

  The version of the Claude API you want to use.

  Read more about versioning and our version history [here](https://platform.claude.com/docs/en/api/versioning?sdk=http).

- `"anthropic-beta": optional array of AnthropicBeta`

  This endpoint is in beta: requests must send `managed-agents-2026-04-01` in this header.

  - `string`

  - `"computer-use-2024-10-22"`

  - `"computer-use-2025-01-24"`

  - `"output-128k-2025-02-19"`

  - `"mcp-client-2025-04-04"`

  - `"mcp-client-2025-11-20"`

  - `"dev-full-thinking-2025-05-14"`

  - `"interleaved-thinking-2025-05-14"`

  - `"code-execution-2025-05-22"`

  - `"context-1m-2025-08-07"`

  - `"context-management-2025-06-27"`

  - `"model-context-window-exceeded-2025-08-26"`

  - `"fast-mode-2026-02-01"`

  - `"output-300k-2026-03-24"`

  - `"user-profiles-2026-03-24"`

  - `"user-profiles-2026-08-18"`

  - `"user-profiles-2026-09-04"`

  - `"advisor-tool-2026-03-01"`

  - `"managed-agents-2026-04-01"`

  - `"dreaming-2026-04-21"`

  - `"thinking-token-count-2026-05-13"`

  - `"server-side-fallback-2026-06-01"`

  - `"server-side-fallback-2026-07-01"`

  - `"fallback-credit-2026-06-01"`

  - `"fallback-credit-2026-07-01"`

  - `"agent-memory-2026-07-22"`

  - `"mid-conversation-tool-changes-2026-07-01"`

  - `"compact-2026-01-12"`

  - `"computer-use-2025-11-24"`

  - `"mcp-tunnels-2026-06-22"`

  - `"structured-outputs-2025-11-13"`

  - `"task-budgets-2026-03-13"`

  - `"thinking-display-updates-2026-08-18"`

  - `"mid-conversation-output-config-2026-07-01"`

  - `"thinking-binding-controls-2026-08-01"`

  - `"mid-conversation-system-clear-at-2026-08-21"`

  - `"compact-2026-09-04"`

  - `"inline-tools-2026-09-15"`

  - `"mcp-client-2026-09-15"`

  - `"ce-plugins-2026-09-01"`

  - `"spend-limit-reads-2026-09-26"`

  - `"telemetry-destinations-2026-08-11"`

  - `"webhooks-2026-10-07"`

  - `"admin-user-sign-out-2026-10-08"`

  - `"message-threads-2026-08-12"`

  - `"analytics-usage-cost-2026-08-24"`

  - `"experimental-claude-tag-2026-10-21"`

  - `"admin-ip-allowlist-2026-10-22"`

  - `"ce-claude-code-managed-settings-2026-10-06"`

  - `"ce-connectors-2026-09-16"`

  - `"ce-project-tags-2026-10-09"`

  - `"efs-2026-10-01"`

  - `"google-managed-data-controls-2026-09-01"`

  - `"mcp-client-2026-11-21"`

  - `"platform-efs-attestation-2026-11-05"`

  - `"resumption-2026-10-08"`

  - `"thinking-display-titles-2026-12-01"`

  - `"user-profiles-billing-2026-10-01"`

- `"anthropic-workspace-id": optional string`

  Optional header to select the Workspace for this request. The value is a Workspace ID (for example, `wrkspc_011CZkZaBF1tNoB5wlCeusgy`).

  Only needed for credentials that can act on more than one Workspace. A credential that belongs to a specific Workspace may omit it; if sent, it must match that Workspace.

### Returns

- `BetaManagedAgentsDeletedSession object`

  Confirmation that a `session` has been permanently deleted.

  - `type: "session_deleted"`

  - `session_id: string`

    ID of the deleted session.

  - `id: string`

    **Deprecated**: Use `session_id` instead.

### Example

```bash
curl https://api.anthropic.com/v1/sessions/$SESSION_ID \
    -X DELETE \
    -H 'anthropic-version: 2026-10-21' \
    -H 'anthropic-beta: managed-agents-2026-04-01' \
    -H "Authorization: Bearer $ANTHROPIC_API_KEY"
```

#### Response (200)

```json
{
  "id": "sesn_011CZkZAtmR3yMPDzynEDxu7",
  "session_id": "sesn_011CZkZAtmR3yMPDzynEDxu7",
  "type": "session_deleted"
}
```

### Example (Claude Platform on AWS)

```bash
curl https://aws-external-anthropic.$AWS_REGION.api.aws/v1/sessions/$SESSION_ID \
    -X DELETE \
    -H 'anthropic-version: 2026-10-21' \
    -H 'anthropic-beta: managed-agents-2026-04-01' \
    --aws-sigv4 "aws:amz:$AWS_REGION:aws-external-anthropic" \
    --user "$AWS_ACCESS_KEY_ID:$AWS_SECRET_ACCESS_KEY" \
    -H "x-amz-security-token: $AWS_SESSION_TOKEN" \
    -H "anthropic-workspace-id: $ANTHROPIC_AWS_WORKSPACE_ID"
```

### Example (Google Cloud, Anthropic managed)

```bash
curl https://claude.googleapis.com/v1/projects/$ANTHROPIC_GOOGLE_CLOUD_PROJECT/locations/global/workspaces/$ANTHROPIC_GOOGLE_CLOUD_WORKSPACE_ID/invoke/v1/sessions/$SESSION_ID \
    -X DELETE \
    -H 'anthropic-version: 2026-10-21' \
    -H 'anthropic-beta: managed-agents-2026-04-01' \
    -H "Authorization: Bearer $(gcloud auth application-default print-access-token)"
```

## Archive Session

**POST** `/v1/sessions/{session_id}/archive`

Archive Session

### Path parameters

- `session_id: string`

### Headers

- `"anthropic-version": optional string`

  The version of the Claude API you want to use.

  Read more about versioning and our version history [here](https://platform.claude.com/docs/en/api/versioning?sdk=http).

- `"anthropic-beta": optional array of AnthropicBeta`

  This endpoint is in beta: requests must send `managed-agents-2026-04-01` in this header.

  - `string`

  - `"computer-use-2024-10-22"`

  - `"computer-use-2025-01-24"`

  - `"output-128k-2025-02-19"`

  - `"mcp-client-2025-04-04"`

  - `"mcp-client-2025-11-20"`

  - `"dev-full-thinking-2025-05-14"`

  - `"interleaved-thinking-2025-05-14"`

  - `"code-execution-2025-05-22"`

  - `"context-1m-2025-08-07"`

  - `"context-management-2025-06-27"`

  - `"model-context-window-exceeded-2025-08-26"`

  - `"fast-mode-2026-02-01"`

  - `"output-300k-2026-03-24"`

  - `"user-profiles-2026-03-24"`

  - `"user-profiles-2026-08-18"`

  - `"user-profiles-2026-09-04"`

  - `"advisor-tool-2026-03-01"`

  - `"managed-agents-2026-04-01"`

  - `"dreaming-2026-04-21"`

  - `"thinking-token-count-2026-05-13"`

  - `"server-side-fallback-2026-06-01"`

  - `"server-side-fallback-2026-07-01"`

  - `"fallback-credit-2026-06-01"`

  - `"fallback-credit-2026-07-01"`

  - `"agent-memory-2026-07-22"`

  - `"mid-conversation-tool-changes-2026-07-01"`

  - `"compact-2026-01-12"`

  - `"computer-use-2025-11-24"`

  - `"mcp-tunnels-2026-06-22"`

  - `"structured-outputs-2025-11-13"`

  - `"task-budgets-2026-03-13"`

  - `"thinking-display-updates-2026-08-18"`

  - `"mid-conversation-output-config-2026-07-01"`

  - `"thinking-binding-controls-2026-08-01"`

  - `"mid-conversation-system-clear-at-2026-08-21"`

  - `"compact-2026-09-04"`

  - `"inline-tools-2026-09-15"`

  - `"mcp-client-2026-09-15"`

  - `"ce-plugins-2026-09-01"`

  - `"spend-limit-reads-2026-09-26"`

  - `"telemetry-destinations-2026-08-11"`

  - `"webhooks-2026-10-07"`

  - `"admin-user-sign-out-2026-10-08"`

  - `"message-threads-2026-08-12"`

  - `"analytics-usage-cost-2026-08-24"`

  - `"experimental-claude-tag-2026-10-21"`

  - `"admin-ip-allowlist-2026-10-22"`

  - `"ce-claude-code-managed-settings-2026-10-06"`

  - `"ce-connectors-2026-09-16"`

  - `"ce-project-tags-2026-10-09"`

  - `"efs-2026-10-01"`

  - `"google-managed-data-controls-2026-09-01"`

  - `"mcp-client-2026-11-21"`

  - `"platform-efs-attestation-2026-11-05"`

  - `"resumption-2026-10-08"`

  - `"thinking-display-titles-2026-12-01"`

  - `"user-profiles-billing-2026-10-01"`

- `"anthropic-workspace-id": optional string`

  Optional header to select the Workspace for this request. The value is a Workspace ID (for example, `wrkspc_011CZkZaBF1tNoB5wlCeusgy`).

  Only needed for credentials that can act on more than one Workspace. A credential that belongs to a specific Workspace may omit it; if sent, it must match that Workspace.

### Returns

- `BetaManagedAgentsSession object`

  A Managed Agents `session`.

  - `type: "session"`

  - `id: string`

  - `agent: BetaManagedAgentsSessionAgent`

    Resolved `agent` definition for a `session`. Snapshot of the `agent` at `session` creation time.

    - `type: "agent"`

    - `id: string`

    - `description: string or null`

    - `execution_identity: BetaManagedAgentsExecutionIdentity`

      Execution principal snapshotted from the agent at session creation. Always present; `{"type": "service_account"}` when runs carry no customer-named principal.

      - `BetaManagedAgentsAWSRoleExecutionIdentity object`

        An AWS IAM role principal as returned in API responses.

        - `type: "aws_role"`

        - `role_arn: string`

          The IAM role's ARN.

      - `BetaManagedAgentsServiceAccountExecutionIdentity object`

        The Anthropic-managed service account as returned in API responses.

        - `type: "service_account"`

    - `mcp_servers: array of BetaManagedAgentsMCPServerURLDefinition`

      - `type: "url"`

      - `name: string`

      - `url: string`

    - `model: BetaManagedAgentsModelConfig`

      Model identifier and configuration.

      - `id: BetaManagedAgentsModel`

        The model that will power your agent.

        See [models](https://docs.anthropic.com/en/docs/models-overview) for additional details and options.

        - `"claude-opus-5-6"`

          Powerful intelligence for coding, knowledge work, and long-running agents

        - `"claude-sonnet-5-6"`

          Efficient model for coding and agents

        - `"claude-fable-5-2"`

          Built for the most ambitious work in coding, enterprise workflows, and the sciences

        - `"claude-haiku-5-5"`

          Fastest model for high-volume, real-time tasks

        - `"claude-sonnet-5-5"`

          Efficient model for coding and agents

        - `"claude-opus-5-5"`

          Powerful intelligence for coding, knowledge work, and long-running agents

        - `"claude-fable-5-1"`

          Frontier intelligence for ambitious tasks across coding, scientific discovery, and enterprise workflows

        - `"claude-sonnet-5"`

          Efficient model for coding and agents

        - `"claude-fable-5"`

          Next generation of intelligence for the hardest knowledge work and coding problems

        - `"claude-opus-5"`

          Powerful intelligence for long-running agents and coding

        - `"claude-opus-4-8"`

          Powerful intelligence for long-running agents and coding

        - `"claude-opus-4-7"`

          Powerful intelligence for long-running agents and coding

        - `"claude-opus-4-6"`

          Powerful intelligence for long-running agents and coding

        - `"claude-sonnet-4-6"`

          Best combination of speed and intelligence

        - `"claude-haiku-4-5"`

        - `"claude-haiku-4-5-20251001"`

        - `"claude-opus-4-5"`

          **Deprecated**: Will reach end-of-life on January 22, 2027. Please migrate to claude-opus-5-5. Visit https://docs.anthropic.com/en/docs/resources/model-deprecations for more information.

          Powerful intelligence for long-running agents and coding

        - `"claude-opus-4-5-20251101"`

          **Deprecated**: Will reach end-of-life on January 22, 2027. Please migrate to claude-opus-5-5. Visit https://docs.anthropic.com/en/docs/resources/model-deprecations for more information.

          Powerful intelligence for long-running agents and coding

        - `string`

      - `effort: optional BetaManagedAgentsEffortLow or BetaManagedAgentsEffortMedium or BetaManagedAgentsEffortHigh or 2 more`

        How hard Claude works on each inference call. One of `low`, `medium`, `high`, `xhigh`, `max`. Always present; resolved to the per-model default at save time when not supplied.

        - `BetaManagedAgentsEffortLow object`

          Low effort. Favors latency over reasoning depth.

          - `type: "low"`

        - `BetaManagedAgentsEffortMedium object`

          Medium effort. Balances latency and reasoning depth.

          - `type: "medium"`

        - `BetaManagedAgentsEffortHigh object`

          High effort. Favors reasoning depth.

          - `type: "high"`

        - `BetaManagedAgentsEffortXHigh object`

          Extra-high effort. Not all models accept this level.

          - `type: "xhigh"`

        - `BetaManagedAgentsEffortMax object`

          Maximum effort. Favors reasoning depth over latency.

          - `type: "max"`

      - `inference_geo: optional string`

        Geographic region for model inference. When unset, requests fall through to the workspace's default_inference_geo.

      - `speed: optional "standard" or "fast"`

        Inference speed mode. `fast` provides significantly faster output token generation at premium pricing. Defaults to `standard`. Not all models support `fast`; invalid combinations are rejected at create time.

        - `"standard"`

        - `"fast"`

    - `multiagent: BetaManagedAgentsSessionMultiagent or null`

      Resolved multiagent orchestration configuration. Null when the agent is single-threaded.

      - `BetaManagedAgentsSessionMultiagentCoordinator object`

        Resolved coordinator topology with full agent definitions for each roster member.

        - `type: "coordinator"`

        - `agents: array of BetaManagedAgentsSessionThreadAgent or BetaManagedAgentsAdvisor`

          Full `agent` definitions the coordinator may spawn as session threads.

          - `BetaManagedAgentsSessionThreadAgent object`

            Resolved `agent` definition for a single `session_thread`. Snapshot of the agent at thread creation time. The multiagent roster is not repeated here; read it from `Session.agent`.

            - `type: "agent"`

            - `id: string`

            - `description: string or null`

            - `execution_identity: BetaManagedAgentsExecutionIdentity`

              Execution principal snapshotted from the agent at session creation. Always present; `{"type": "service_account"}` when runs carry no customer-named principal.

            - `mcp_servers: array of BetaManagedAgentsMCPServerURLDefinition`

              - `type: "url"`

              - `name: string`

              - `url: string`

            - `model: BetaManagedAgentsModelConfig`

              Model identifier and configuration.

            - `name: string`

            - `skills: array of BetaManagedAgentsAnthropicSkill or BetaManagedAgentsCustomSkill`

              - `BetaManagedAgentsAnthropicSkill object`

                A resolved Anthropic-managed skill.

                - `type: "anthropic"`

                - `skill_id: string`

                - `version: string`

              - `BetaManagedAgentsCustomSkill object`

                A resolved user-created custom skill.

                - `type: "custom"`

                - `skill_id: string`

                - `version: string`

            - `system: string or null`

            - `tools: array of BetaManagedAgentsAgentToolset20260401 or BetaManagedAgentsMCPToolset or BetaManagedAgentsCustomTool`

              - `BetaManagedAgentsAgentToolset20260401 object`

                - `type: "agent_toolset_20260401"`

                - `configs: array of BetaManagedAgentsAgentToolConfig`

                  - `BetaManagedAgentsBashToolConfig object`

                    Configuration for the bash tool.

                    - `type: "bash"`

                    - `enabled: boolean`

                    - `name: "bash"`

                    - `permission_policy: BetaManagedAgentsAlwaysAllowPolicy or BetaManagedAgentsAlwaysAskPolicy or BetaManagedAgentsAutoPolicy`

                      Permission policy for tool execution.

                      - `BetaManagedAgentsAlwaysAllowPolicy object`

                        Tool calls are automatically approved without user confirmation.

                        - `type: "always_allow"`

                      - `BetaManagedAgentsAlwaysAskPolicy object`

                        Tool calls require user confirmation before execution.

                        - `type: "always_ask"`

                      - `BetaManagedAgentsAutoPolicy object`

                        The server decides each tool call individually: it judges, from the tool, its input, and the session content so far, whether the call is safe to execute or high-risk, and evaluates it to allow when judged safe and to deny when judged high-risk. A call the server cannot reach a judgement on evaluates to ask, or for some causes to deny, for example when the organization is out of credits or has reached a spend limit.

                        - `type: "auto"`

                  - `BetaManagedAgentsEditToolConfig object`

                    Configuration for the edit tool.

                    - `type: "edit"`

                    - `enabled: boolean`

                    - `name: "edit"`

                    - `permission_policy: BetaManagedAgentsAlwaysAllowPolicy or BetaManagedAgentsAlwaysAskPolicy or BetaManagedAgentsAutoPolicy`

                      Permission policy for tool execution.

                      - `BetaManagedAgentsAlwaysAllowPolicy object`

                        Tool calls are automatically approved without user confirmation.

                      - `BetaManagedAgentsAlwaysAskPolicy object`

                        Tool calls require user confirmation before execution.

                      - `BetaManagedAgentsAutoPolicy object`

                        The server decides each tool call individually: it judges, from the tool, its input, and the session content so far, whether the call is safe to execute or high-risk, and evaluates it to allow when judged safe and to deny when judged high-risk. A call the server cannot reach a judgement on evaluates to ask, or for some causes to deny, for example when the organization is out of credits or has reached a spend limit.

                  - `BetaManagedAgentsReadToolConfig object`

                    Configuration for the read tool.

                    - `type: "read"`

                    - `enabled: boolean`

                    - `name: "read"`

                    - `permission_policy: BetaManagedAgentsAlwaysAllowPolicy or BetaManagedAgentsAlwaysAskPolicy or BetaManagedAgentsAutoPolicy`

                      Permission policy for tool execution.

                      - `BetaManagedAgentsAlwaysAllowPolicy object`

                        Tool calls are automatically approved without user confirmation.

                      - `BetaManagedAgentsAlwaysAskPolicy object`

                        Tool calls require user confirmation before execution.

                      - `BetaManagedAgentsAutoPolicy object`

                        The server decides each tool call individually: it judges, from the tool, its input, and the session content so far, whether the call is safe to execute or high-risk, and evaluates it to allow when judged safe and to deny when judged high-risk. A call the server cannot reach a judgement on evaluates to ask, or for some causes to deny, for example when the organization is out of credits or has reached a spend limit.

                  - `BetaManagedAgentsWriteToolConfig object`

                    Configuration for the write tool.

                    - `type: "write"`

                    - `enabled: boolean`

                    - `name: "write"`

                    - `permission_policy: BetaManagedAgentsAlwaysAllowPolicy or BetaManagedAgentsAlwaysAskPolicy or BetaManagedAgentsAutoPolicy`

                      Permission policy for tool execution.

                      - `BetaManagedAgentsAlwaysAllowPolicy object`

                        Tool calls are automatically approved without user confirmation.

                      - `BetaManagedAgentsAlwaysAskPolicy object`

                        Tool calls require user confirmation before execution.

                      - `BetaManagedAgentsAutoPolicy object`

                        The server decides each tool call individually: it judges, from the tool, its input, and the session content so far, whether the call is safe to execute or high-risk, and evaluates it to allow when judged safe and to deny when judged high-risk. A call the server cannot reach a judgement on evaluates to ask, or for some causes to deny, for example when the organization is out of credits or has reached a spend limit.

                  - `BetaManagedAgentsGlobToolConfig object`

                    Configuration for the glob tool.

                    - `type: "glob"`

                    - `enabled: boolean`

                    - `name: "glob"`

                    - `permission_policy: BetaManagedAgentsAlwaysAllowPolicy or BetaManagedAgentsAlwaysAskPolicy or BetaManagedAgentsAutoPolicy`

                      Permission policy for tool execution.

                      - `BetaManagedAgentsAlwaysAllowPolicy object`

                        Tool calls are automatically approved without user confirmation.

                      - `BetaManagedAgentsAlwaysAskPolicy object`

                        Tool calls require user confirmation before execution.

                      - `BetaManagedAgentsAutoPolicy object`

                        The server decides each tool call individually: it judges, from the tool, its input, and the session content so far, whether the call is safe to execute or high-risk, and evaluates it to allow when judged safe and to deny when judged high-risk. A call the server cannot reach a judgement on evaluates to ask, or for some causes to deny, for example when the organization is out of credits or has reached a spend limit.

                  - `BetaManagedAgentsGrepToolConfig object`

                    Configuration for the grep tool.

                    - `type: "grep"`

                    - `enabled: boolean`

                    - `name: "grep"`

                    - `permission_policy: BetaManagedAgentsAlwaysAllowPolicy or BetaManagedAgentsAlwaysAskPolicy or BetaManagedAgentsAutoPolicy`

                      Permission policy for tool execution.

                      - `BetaManagedAgentsAlwaysAllowPolicy object`

                        Tool calls are automatically approved without user confirmation.

                      - `BetaManagedAgentsAlwaysAskPolicy object`

                        Tool calls require user confirmation before execution.

                      - `BetaManagedAgentsAutoPolicy object`

                        The server decides each tool call individually: it judges, from the tool, its input, and the session content so far, whether the call is safe to execute or high-risk, and evaluates it to allow when judged safe and to deny when judged high-risk. A call the server cannot reach a judgement on evaluates to ask, or for some causes to deny, for example when the organization is out of credits or has reached a spend limit.

                  - `BetaManagedAgentsWebFetchToolConfig object`

                    Configuration for the web_fetch tool.

                    - `type: "web_fetch"`

                    - `enabled: boolean`

                    - `name: "web_fetch"`

                    - `permission_policy: BetaManagedAgentsAlwaysAllowPolicy or BetaManagedAgentsAlwaysAskPolicy or BetaManagedAgentsAutoPolicy`

                      Permission policy for tool execution.

                      - `BetaManagedAgentsAlwaysAllowPolicy object`

                        Tool calls are automatically approved without user confirmation.

                      - `BetaManagedAgentsAlwaysAskPolicy object`

                        Tool calls require user confirmation before execution.

                      - `BetaManagedAgentsAutoPolicy object`

                        The server decides each tool call individually: it judges, from the tool, its input, and the session content so far, whether the call is safe to execute or high-risk, and evaluates it to allow when judged safe and to deny when judged high-risk. A call the server cannot reach a judgement on evaluates to ask, or for some causes to deny, for example when the organization is out of credits or has reached a spend limit.

                    - `url_sources: BetaManagedAgentsWebFetchURLSources or null`

                      Which sources contribute URLs the tool may fetch, always in the object form. Null when not set, which allows every source.

                      - `client_tool_results: BetaManagedAgentsWebFetchURLSourceToolFilter or null`

                        Which custom tools' results contribute URLs that may be fetched. Null when not set, which allows every custom tool's results.

                        - `BetaManagedAgentsWebFetchURLSourceAll object`

                          Every URL from this source may be fetched. This is the default.

                          - `type: "all"`

                        - `BetaManagedAgentsWebFetchURLSourceNone object`

                          This source contributes no URLs that may be fetched.

                          - `type: "none"`

                        - `BetaManagedAgentsWebFetchURLSourceOnly object`

                          Only the named tools' results contribute URLs that may be fetched.

                          - `type: "only"`

                          - `tools: array of BetaManagedAgentsWebFetchURLSourceToolReference`

                            The tools whose results contribute. Between 1 and 128 entries, each with a different name. An empty list is rejected; use "none" to allow no tool's results.

                            - `type: "tool_reference"`

                              Must be "tool_reference".

                            - `name: string`

                              Name of the tool. Compared exactly, so upper and lower case letters are different.

                              minLength: 1, maxLength: 128

                        - `BetaManagedAgentsWebFetchURLSourceExcept object`

                          Every tool's results contribute URLs that may be fetched, except the named tools' results.

                          - `type: "except"`

                          - `tools: array of BetaManagedAgentsWebFetchURLSourceToolReference`

                            The tools whose results do not contribute. Between 1 and 128 entries, each with a different name. An empty list is rejected; use "all" to leave out no tool's results.

                            - `type: "tool_reference"`

                              Must be "tool_reference".

                            - `name: string`

                              Name of the tool. Compared exactly, so upper and lower case letters are different.

                              minLength: 1, maxLength: 128

                      - `server_tool_results: BetaManagedAgentsWebFetchURLSourceToolFilter or null`

                        Which of the web_search and web_fetch tools' results contribute URLs that may be fetched. Null when not set, which allows both.

                      - `user_input: BetaManagedAgentsWebFetchURLSourceUserInput or null`

                        Whether URLs in the text of user messages may be fetched. Null when not set, which allows them.

                        - `BetaManagedAgentsWebFetchURLSourceAll object`

                          Every URL from this source may be fetched. This is the default.

                        - `BetaManagedAgentsWebFetchURLSourceNone object`

                          This source contributes no URLs that may be fetched.

                    - `allowed_domains: optional array of string`

                    - `blocked_domains: optional array of string`

                    - `max_content_tokens: optional number or null`

                      format: int32

                  - `BetaManagedAgentsWebSearchToolConfig object`

                    Configuration for the web_search tool.

                    - `type: "web_search"`

                    - `enabled: boolean`

                    - `name: "web_search"`

                    - `permission_policy: BetaManagedAgentsAlwaysAllowPolicy or BetaManagedAgentsAlwaysAskPolicy or BetaManagedAgentsAutoPolicy`

                      Permission policy for tool execution.

                      - `BetaManagedAgentsAlwaysAllowPolicy object`

                        Tool calls are automatically approved without user confirmation.

                      - `BetaManagedAgentsAlwaysAskPolicy object`

                        Tool calls require user confirmation before execution.

                      - `BetaManagedAgentsAutoPolicy object`

                        The server decides each tool call individually: it judges, from the tool, its input, and the session content so far, whether the call is safe to execute or high-risk, and evaluates it to allow when judged safe and to deny when judged high-risk. A call the server cannot reach a judgement on evaluates to ask, or for some causes to deny, for example when the organization is out of credits or has reached a spend limit.

                    - `allowed_domains: optional array of string`

                    - `blocked_domains: optional array of string`

                    - `user_location: optional BetaManagedAgentsUserLocation or null`

                      Approximate user location for search result localization.

                      - `type: "approximate"`

                        Location precision. Only "approximate" is supported.

                      - `city: optional string or null`

                        City name.

                        minLength: 1, maxLength: 255

                      - `country: optional string or null`

                        Two-letter ISO 3166-1 country code, uppercase.

                        pattern: ^[A-Z]{2}$

                      - `region: optional string or null`

                        Region or state name.

                        minLength: 1, maxLength: 255

                      - `timezone: optional string or null`

                        IANA timezone identifier, e.g. "America/Los_Angeles".

                        minLength: 1, maxLength: 255

                - `default_config: BetaManagedAgentsAgentToolsetDefaultConfig`

                  Resolved default configuration for agent tools.

                  - `enabled: boolean`

                  - `permission_policy: BetaManagedAgentsAlwaysAllowPolicy or BetaManagedAgentsAlwaysAskPolicy or BetaManagedAgentsAutoPolicy`

                    Permission policy for tool execution.

                    - `BetaManagedAgentsAlwaysAllowPolicy object`

                      Tool calls are automatically approved without user confirmation.

                    - `BetaManagedAgentsAlwaysAskPolicy object`

                      Tool calls require user confirmation before execution.

                    - `BetaManagedAgentsAutoPolicy object`

                      The server decides each tool call individually: it judges, from the tool, its input, and the session content so far, whether the call is safe to execute or high-risk, and evaluates it to allow when judged safe and to deny when judged high-risk. A call the server cannot reach a judgement on evaluates to ask, or for some causes to deny, for example when the organization is out of credits or has reached a spend limit.

              - `BetaManagedAgentsMCPToolset object`

                - `type: "mcp_toolset"`

                - `configs: array of BetaManagedAgentsMCPToolConfig`

                  - `enabled: boolean`

                  - `name: string`

                  - `permission_policy: BetaManagedAgentsAlwaysAllowPolicy or BetaManagedAgentsAlwaysAskPolicy or BetaManagedAgentsAutoPolicy`

                    Permission policy for tool execution.

                    - `BetaManagedAgentsAlwaysAllowPolicy object`

                      Tool calls are automatically approved without user confirmation.

                    - `BetaManagedAgentsAlwaysAskPolicy object`

                      Tool calls require user confirmation before execution.

                    - `BetaManagedAgentsAutoPolicy object`

                      The server decides each tool call individually: it judges, from the tool, its input, and the session content so far, whether the call is safe to execute or high-risk, and evaluates it to allow when judged safe and to deny when judged high-risk. A call the server cannot reach a judgement on evaluates to ask, or for some causes to deny, for example when the organization is out of credits or has reached a spend limit.

                - `default_config: BetaManagedAgentsMCPToolsetDefaultConfig`

                  Resolved default configuration for all tools from an MCP server.

                  - `enabled: boolean`

                  - `permission_policy: BetaManagedAgentsAlwaysAllowPolicy or BetaManagedAgentsAlwaysAskPolicy or BetaManagedAgentsAutoPolicy`

                    Permission policy for tool execution.

                    - `BetaManagedAgentsAlwaysAllowPolicy object`

                      Tool calls are automatically approved without user confirmation.

                    - `BetaManagedAgentsAlwaysAskPolicy object`

                      Tool calls require user confirmation before execution.

                    - `BetaManagedAgentsAutoPolicy object`

                      The server decides each tool call individually: it judges, from the tool, its input, and the session content so far, whether the call is safe to execute or high-risk, and evaluates it to allow when judged safe and to deny when judged high-risk. A call the server cannot reach a judgement on evaluates to ask, or for some causes to deny, for example when the organization is out of credits or has reached a spend limit.

                - `mcp_server_name: string`

              - `BetaManagedAgentsCustomTool object`

                A custom tool as returned in API responses.

                - `type: "custom"`

                - `description: string`

                - `input_schema: BetaManagedAgentsCustomToolInputSchema`

                  JSON Schema for custom tool input parameters.

                  - `type: "object"`

                  - `properties: optional map[unknown] or null`

                  - `required: optional array of string or null`

                - `name: string`

                - `permission_policy: optional BetaManagedAgentsAlwaysAllowPolicy or BetaManagedAgentsAlwaysAskPolicy or BetaManagedAgentsAutoPolicy`

                  Permission policy for this tool. Can be absent when none was set, which means always_allow.

                  - `BetaManagedAgentsAlwaysAllowPolicy object`

                    Tool calls are automatically approved without user confirmation.

                  - `BetaManagedAgentsAlwaysAskPolicy object`

                    Tool calls require user confirmation before execution.

                  - `BetaManagedAgentsAutoPolicy object`

                    The server decides each tool call individually: it judges, from the tool, its input, and the session content so far, whether the call is safe to execute or high-risk, and evaluates it to allow when judged safe and to deny when judged high-risk. A call the server cannot reach a judgement on evaluates to ask, or for some causes to deny, for example when the organization is out of credits or has reached a spend limit.

            - `version: number`

              format: int32

          - `BetaManagedAgentsAdvisor object`

            Platform advisor roster entry: a model the session's primary thread may consult mid-turn.

            - `type: "advisor"`

            - `model: string`

              The advisor model id.

      - `BetaManagedAgentsSessionMultiagent20261001 object`

        Resolved multiagent configuration with three members, as copied to the `session` at creation.

        - `type: "multiagent_20261001"`

        - `advisor: BetaManagedAgentsMultiagentAdvisor`

          Whether the session's primary thread can consult an advisor model.

          - `BetaManagedAgentsMultiagentAdvisorEnabled object`

            The session's primary thread can consult `model` mid-turn.

            - `type: "enabled"`

            - `model: string`

              The advisor model id.

          - `BetaManagedAgentsMultiagentAdvisorDisabled object`

            The agent has no advisor.

            - `type: "disabled"`

        - `subagents: BetaManagedAgentsSessionMultiagentSubagents`

          Whether the agent can spawn session threads.

          - `BetaManagedAgentsSessionMultiagentSubagentsEnabled object`

            The agent can spawn session threads.

            - `type: "enabled"`

            - `inline_agents: BetaManagedAgentsMultiagentInlineAgents`

              Whether the agent can define inline agents, which are not saved, when it spawns session threads.

              - `BetaManagedAgentsMultiagentInlineAgentsEnabled object`

                The agent can define inline agents.

                - `type: "enabled"`

              - `BetaManagedAgentsMultiagentInlineAgentsDisabled object`

                The agent cannot define inline agents.

                - `type: "disabled"`

            - `predefined_agents: array of BetaManagedAgentsSessionThreadAgent`

              Full `agent` definitions of the predefined agents, which are saved agents that this agent can spawn as session threads.

              - `type: "agent"`

              - `id: string`

              - `description: string or null`

              - `execution_identity: BetaManagedAgentsExecutionIdentity`

                Execution principal snapshotted from the agent at session creation. Always present; `{"type": "service_account"}` when runs carry no customer-named principal.

              - `mcp_servers: array of BetaManagedAgentsMCPServerURLDefinition`

              - `model: BetaManagedAgentsModelConfig`

                Model identifier and configuration.

              - `name: string`

              - `skills: array of BetaManagedAgentsAnthropicSkill or BetaManagedAgentsCustomSkill`

              - `system: string or null`

              - `tools: array of BetaManagedAgentsAgentToolset20260401 or BetaManagedAgentsMCPToolset or BetaManagedAgentsCustomTool`

              - `version: number`

                format: int32

          - `BetaManagedAgentsMultiagentSubagentsDisabled object`

            The agent cannot spawn session threads.

            - `type: "disabled"`

        - `workflows: BetaManagedAgentsSessionMultiagentWorkflows`

          Whether the agent can start workflow runs.

          - `BetaManagedAgentsSessionMultiagentWorkflowsEnabled object`

            The agent can start workflow runs.

            - `type: "enabled"`

            - `inline_agents: BetaManagedAgentsMultiagentInlineAgents`

              Whether a run's plan can define inline agents, which are not saved.

            - `predefined_agents: array of BetaManagedAgentsSessionThreadAgent`

              Full `agent` definitions of the predefined agents, which are saved agents that a run's plan can use.

              - `type: "agent"`

              - `id: string`

              - `description: string or null`

              - `execution_identity: BetaManagedAgentsExecutionIdentity`

                Execution principal snapshotted from the agent at session creation. Always present; `{"type": "service_account"}` when runs carry no customer-named principal.

              - `mcp_servers: array of BetaManagedAgentsMCPServerURLDefinition`

              - `model: BetaManagedAgentsModelConfig`

                Model identifier and configuration.

              - `name: string`

              - `skills: array of BetaManagedAgentsAnthropicSkill or BetaManagedAgentsCustomSkill`

              - `system: string or null`

              - `tools: array of BetaManagedAgentsAgentToolset20260401 or BetaManagedAgentsMCPToolset or BetaManagedAgentsCustomTool`

              - `version: number`

                format: int32

          - `BetaManagedAgentsMultiagentWorkflowsDisabled object`

            The agent cannot start workflow runs.

            - `type: "disabled"`

    - `name: string`

    - `skills: array of BetaManagedAgentsAnthropicSkill or BetaManagedAgentsCustomSkill`

      - `BetaManagedAgentsAnthropicSkill object`

        A resolved Anthropic-managed skill.

      - `BetaManagedAgentsCustomSkill object`

        A resolved user-created custom skill.

    - `system: string or null`

    - `tools: array of BetaManagedAgentsAgentToolset20260401 or BetaManagedAgentsMCPToolset or BetaManagedAgentsCustomTool`

      - `BetaManagedAgentsAgentToolset20260401 object`

      - `BetaManagedAgentsMCPToolset object`

      - `BetaManagedAgentsCustomTool object`

        A custom tool as returned in API responses.

    - `version: number`

      format: int32

  - `archived_at: string or null`

    When the session was archived. Null if not archived.

    format: date-time

  - `async_tools: BetaManagedAgentsSessionAsyncTools`

    Whether the agent can keep working and respond to messages while its tool calls run.

    - `BetaManagedAgentsSessionAsyncToolsEnabled object`

      The agent can keep working while its tool calls run.

      - `type: "enabled"`

    - `BetaManagedAgentsSessionAsyncToolsDisabled object`

      The agent waits for the results of its tool calls before resuming work.

      - `type: "disabled"`

  - `budget: BetaManagedAgentsBudgetLimit or null`

    The session's enforced spend ceiling, or null when no budget is set.

    - `type: "limit"`

    - `max_list_cost: BetaMonetaryAmount`

      Maximum list cost the session may accrue. List price is used regardless of any negotiated discount, so the cap fires at or before the actual charge.

      - `amount: string`

        Amount in minor units of the currency, as an integer decimal string with no leading zeros: "2500" is $25.00 and "50" is fifty cents. A string rather than a number so no float rounding is ever applied.

        maxLength: 19, pattern: ^(0|[1-9]\d*)$

      - `currency: BetaCurrency`

        Uppercase ISO-4217 currency code. `USD` is the only currency currently supported; the accepted set is closed and grows only when a new currency is priced.

  - `created_at: string`

    A timestamp in RFC 3339 format

    format: date-time

  - `environment_id: string`

  - `metadata: map[string]`

  - `outcome_evaluations: array of BetaManagedAgentsOutcomeEvaluationResource`

    Per-outcome evaluation state. One entry per `define_outcome` event sent to the session.

    - `type: "outcome_evaluation"`

    - `completed_at: string or null`

      When the outcome reached a terminal result. Null while `pending`/`running`/`evaluating`.

      format: date-time

    - `description: string`

      What the agent should produce.

    - `explanation: string or null`

      Grader's verdict text from the most recent evaluation. For `satisfied`, explains why criteria are met; for `needs_revision` (intermediate), what's missing; for `failed`, why unrecoverable.

    - `iteration: number`

      0-indexed revision cycle the outcome is currently on.

      format: int32

    - `outcome_id: string`

      Server-generated outc_ ID for this outcome.

    - `result: string`

      Current evaluation state. `pending` before the agent begins work; `running` while producing or revising; `evaluating` while the grader scores; `satisfied`/`max_iterations_reached`/`failed`/`interrupted` are terminal.

  - `resources: array of BetaManagedAgentsSessionResource`

    - `BetaManagedAgentsGitHubRepositoryResource object`

      - `type: "github_repository"`

      - `id: string`

      - `created_at: string`

        A timestamp in RFC 3339 format

        format: date-time

      - `mount_path: string`

      - `updated_at: string`

        A timestamp in RFC 3339 format

        format: date-time

      - `url: string`

      - `checkout: optional BetaManagedAgentsBranchCheckout or BetaManagedAgentsCommitCheckout or null`

        - `BetaManagedAgentsBranchCheckout object`

          - `type: "branch"`

          - `name: string`

            Branch name to check out.

            minLength: 1, maxLength: 255

        - `BetaManagedAgentsCommitCheckout object`

          - `type: "commit"`

          - `sha: string`

            Full commit SHA to check out.

            minLength: 7, maxLength: 64, pattern: ^[0-9a-fA-F]+$

    - `BetaManagedAgentsFileResource object`

      - `type: "file"`

      - `id: string`

      - `created_at: string`

        A timestamp in RFC 3339 format

        format: date-time

      - `file_id: string`

      - `mount_path: string`

      - `updated_at: string`

        A timestamp in RFC 3339 format

        format: date-time

    - `BetaManagedAgentsMemoryStoreResource object`

      A memory store attached to an agent session.

      - `type: "memory_store"`

      - `memory_store_id: string`

        The memory store ID (memstore_...). Must belong to the caller's organization and workspace.

        pattern: ^memstore_[a-zA-Z0-9_]+$

      - `access: optional "read_write" or "read_only" or null`

        Access mode for the mounted store. Defaults to `read_write`. `read_only` mounts the store as a read-only filesystem.

        - `"read_write"`

        - `"read_only"`

      - `description: optional string`

        Description of the memory store, snapshotted at attach time. Rendered into the agent's system prompt. Empty string when the store has no description.

      - `instructions: optional string or null`

        Per-attachment guidance for the agent on how to use this store. Rendered into the memory section of the system prompt. Max 4096 chars.

        maxLength: 4096

      - `mount_path: optional string or null`

        Filesystem path where the store is mounted in the session container, e.g. /mnt/memory/user-preferences. Derived from the store's name. Output-only.

      - `name: optional string or null`

        Display name of the memory store, snapshotted at attach time. Later edits to the store's name do not propagate to this resource.

  - `stats: BetaManagedAgentsSessionStats`

    Timing statistics for the session.

    - `active_seconds: optional number`

      Cumulative time in seconds the session spent in `running` status. Excludes idle time.

      format: double

    - `duration_seconds: optional number`

      Elapsed time since session creation in seconds. For terminated sessions, frozen at the final update.

      format: double

  - `status: "rescheduling" or "running" or "idle" or "terminated"`

    - `"rescheduling"`

      Transient error occurred, retrying automatically.

    - `"running"`

      Agent is actively executing.

    - `"idle"`

      Agent is waiting for input, including user messages or tool confirmations. Sessions start in idle.

    - `"terminated"`

      Session has ended, either due to an error or completion.

  - `title: string or null`

  - `updated_at: string`

    A timestamp in RFC 3339 format

    format: date-time

  - `usage: BetaManagedAgentsSessionUsage`

    Cumulative token usage for the session.

    - `active_seconds: optional number`

      Cumulative time in seconds during which the session had at least one thread in running status. Overlapping activity from concurrent threads is counted once, unlike `stats.active_seconds`, which sums each thread's own active time. This is the duration the session's runtime cost is priced on.

      format: double

    - `cache_creation: optional BetaManagedAgentsCacheCreationUsage`

      Tokens used to create prompt cache entries, broken down by cache TTL.

      - `ephemeral_1h_input_tokens: optional number`

        Tokens used to create 1-hour ephemeral cache entries.

        format: int64

      - `ephemeral_5m_input_tokens: optional number`

        Tokens used to create 5-minute ephemeral cache entries.

        format: int64

    - `cache_read_input_tokens: optional number`

      Total tokens read from prompt cache.

      format: int64

    - `input_tokens: optional number`

      Total input tokens consumed across all turns.

      format: int64

    - `list_cost: optional BetaMonetaryAmount or null`

      Cumulative list cost of the session across all turns, priced at public list rates. Absent until cost tracking is available for the session.

    - `output_tokens: optional number`

      Total output tokens generated across all turns.

      format: int64

    - `server_tool_use: optional BetaManagedAgentsServerToolUsage or null`

      Cumulative server-executed tool usage across all turns. Absent until server-tool tracking is available for the session.

      - `web_fetch_requests: optional number`

        Number of server-executed web fetch requests.

        format: int32

      - `web_search_requests: optional number`

        Number of server-executed web search requests.

        format: int32

  - `vault_ids: array of string`

    Vault IDs attached to the session at creation. Empty when no vaults were supplied.

  - `deployment_id: optional string or null`

    Deployment ID when the session was created from a deployment reference. Null otherwise.

### Example

```bash
curl https://api.anthropic.com/v1/sessions/$SESSION_ID/archive \
    -X POST \
    -H 'Content-Length: 0' \
    -H 'anthropic-version: 2026-10-21' \
    -H 'anthropic-beta: managed-agents-2026-04-01' \
    -H "Authorization: Bearer $ANTHROPIC_API_KEY"
```

#### Response (200)

```json
{
  "id": "sesn_011CZkZAtmR3yMPDzynEDxu7",
  "agent": {
    "id": "agent_011CZkYpogX7uDKUyvBTophP",
    "description": "A general-purpose starter agent.",
    "execution_identity": {
      "type": "service_account"
    },
    "mcp_servers": [
      {
        "name": "example-mcp",
        "type": "url",
        "url": "https://example-server.modelcontextprotocol.io/sse"
      }
    ],
    "model": {
      "id": "claude-opus-5-5",
      "effort": {
        "type": "low"
      },
      "inference_geo": "inference_geo",
      "speed": "standard"
    },
    "multiagent": null,
    "name": "My First Agent",
    "skills": [
      {
        "skill_id": "xlsx",
        "type": "anthropic",
        "version": "1"
      },
      {
        "skill_id": "skill_011CZkZFNu9hAbo3jZPRgTmx",
        "type": "custom",
        "version": "2"
      }
    ],
    "system": "You are a general-purpose agent that can research, write code, run commands, and use connected tools to complete the user's task end to end.",
    "tools": [
      {
        "configs": [],
        "default_config": {
          "enabled": true,
          "permission_policy": {
            "type": "always_ask"
          }
        },
        "type": "agent_toolset_20260401"
      }
    ],
    "type": "agent",
    "version": 1
  },
  "archived_at": null,
  "async_tools": {
    "type": "disabled"
  },
  "budget": null,
  "created_at": "2026-03-15T10:00:00Z",
  "environment_id": "env_011CZkZ9X2dpNyB7HsEFoRfW",
  "metadata": {},
  "outcome_evaluations": [
    {
      "completed_at": "2026-03-15T10:02:31Z",
      "description": "Produce a 2-page summary as summary.md",
      "explanation": "All five sections present with inline citations.",
      "iteration": 0,
      "outcome_id": "outc_011CZkZRSw2kEfs6ncTVmjxP",
      "result": "satisfied",
      "type": "outcome_evaluation"
    }
  ],
  "resources": [
    {
      "id": "sesrsc_011CZkZBJq5dWxk9fVLNcPht",
      "created_at": "2026-03-15T10:00:00Z",
      "file_id": "file_011CNha8iCJcU1wXNR6q4V8w",
      "mount_path": "/uploads/receipt.pdf",
      "type": "file",
      "updated_at": "2026-03-15T10:00:00Z"
    },
    {
      "id": "sesrsc_011CZkZCKr6eXym1gWMPdQiu",
      "created_at": "2026-03-15T10:00:00Z",
      "mount_path": "/workspace/example-repo",
      "type": "github_repository",
      "updated_at": "2026-03-15T10:00:00Z",
      "url": "https://github.com/example-org/example-repo",
      "checkout": {
        "name": "main",
        "type": "branch"
      }
    }
  ],
  "stats": {
    "active_seconds": 0,
    "duration_seconds": 0
  },
  "status": "idle",
  "title": "Order #1234 inquiry",
  "type": "session",
  "updated_at": "2026-03-15T10:00:00Z",
  "usage": {
    "active_seconds": 0,
    "cache_creation": {
      "ephemeral_1h_input_tokens": 0,
      "ephemeral_5m_input_tokens": 0
    },
    "cache_read_input_tokens": 0,
    "input_tokens": 0,
    "list_cost": {
      "amount": "2500",
      "currency": "USD"
    },
    "output_tokens": 0,
    "server_tool_use": {
      "web_fetch_requests": 0,
      "web_search_requests": 3
    }
  },
  "vault_ids": [
    "vlt_011CZkZDLs7fYzm1hXNPeRjv"
  ],
  "deployment_id": "deployment_id"
}
```

### Example (Claude Platform on AWS)

```bash
curl https://aws-external-anthropic.$AWS_REGION.api.aws/v1/sessions/$SESSION_ID/archive \
    -X POST \
    -H 'anthropic-version: 2026-10-21' \
    -H 'anthropic-beta: managed-agents-2026-04-01' \
    --aws-sigv4 "aws:amz:$AWS_REGION:aws-external-anthropic" \
    --user "$AWS_ACCESS_KEY_ID:$AWS_SECRET_ACCESS_KEY" \
    -H "x-amz-security-token: $AWS_SESSION_TOKEN" \
    -H "anthropic-workspace-id: $ANTHROPIC_AWS_WORKSPACE_ID"
```

### Example (Google Cloud, Anthropic managed)

```bash
curl https://claude.googleapis.com/v1/projects/$ANTHROPIC_GOOGLE_CLOUD_PROJECT/locations/global/workspaces/$ANTHROPIC_GOOGLE_CLOUD_WORKSPACE_ID/invoke/v1/sessions/$SESSION_ID/archive \
    -X POST \
    -H 'Content-Length: 0' \
    -H 'anthropic-version: 2026-10-21' \
    -H 'anthropic-beta: managed-agents-2026-04-01' \
    -H "Authorization: Bearer $(gcloud auth application-default print-access-token)"
```

## Domain types

### Beta Managed Agents Advisor Params

- `BetaManagedAgentsAdvisorParams object`

  Platform advisor roster entry: a model the session's primary thread may consult mid-turn. At most one per roster; the entry occupies the roster name `anthropic.advisor`.

  - `type: "advisor"`

  - `model: string`

    A Claude model id. The model must be permitted as an advisor for this agent's model.

    minLength: 1, maxLength: 256

### Beta Managed Agents Agent Message Preview

- `BetaManagedAgentsAgentMessagePreview object`

  - `type: "agent.message"`

  - `id: string`

    The id the buffered agent.message will carry if it is emitted. Matches the event_id on this preview's event_delta events.

### Beta Managed Agents Agent Params

- `BetaManagedAgentsAgentParams object`

  Specification for an Agent. Provide a specific `version` or use the short-form `agent="agent_id"` for the most recent version

  - `type: "agent"`

  - `id: string`

    The `agent` ID.

    minLength: 1, maxLength: 128

  - `version: optional number`

    The specific `agent` version to use. Omit to use the latest version. Must be at least 1 if specified.

    format: int32

### Beta Managed Agents Agent Thinking Preview

- `BetaManagedAgentsAgentThinkingPreview object`

  - `type: "agent.thinking"`

  - `id: string`

    The id the buffered agent.thinking will carry if it is emitted. Start-only — no event_delta events follow.

### Beta Managed Agents Agent With Overrides Params

- `BetaManagedAgentsAgentWithOverridesParams object`

  Reference to an `agent` plus optional configuration overrides. Each provided field replaces the agent's value for the caller's use; the agent resource is unchanged.

  - `type: "agent_with_overrides"`

  - `id: string`

    The `agent` ID.

    minLength: 1, maxLength: 128

  - `mcp_servers: optional array of BetaManagedAgentsURLMCPServerParams`

    Replacement MCP server list. Full replacement: the provided array becomes the MCP servers. Send an empty array to clear; omit to preserve the agent's servers.

    - `type: "url"`

    - `name: string`

      Unique name for this server, referenced by mcp_toolset configurations. 1-255 characters.

      minLength: 1, maxLength: 255

    - `url: string`

      Endpoint URL for the MCP server.

      maxLength: 2048

  - `model: optional BetaManagedAgentsModel or BetaManagedAgentsModelConfigParams`

    Replacement model. Accepts the model string, e.g. `claude-opus-5-5`, or a `model_config` object. Omit to use the agent's model.

    - `BetaManagedAgentsModel = "claude-opus-5-6" or "claude-sonnet-5-6" or "claude-fable-5-2" or 15 more or string`

      The model that will power your agent.

      See [models](https://docs.anthropic.com/en/docs/models-overview) for additional details and options.

      - `"claude-opus-5-6"`

        Powerful intelligence for coding, knowledge work, and long-running agents

      - `"claude-sonnet-5-6"`

        Efficient model for coding and agents

      - `"claude-fable-5-2"`

        Built for the most ambitious work in coding, enterprise workflows, and the sciences

      - `"claude-haiku-5-5"`

        Fastest model for high-volume, real-time tasks

      - `"claude-sonnet-5-5"`

        Efficient model for coding and agents

      - `"claude-opus-5-5"`

        Powerful intelligence for coding, knowledge work, and long-running agents

      - `"claude-fable-5-1"`

        Frontier intelligence for ambitious tasks across coding, scientific discovery, and enterprise workflows

      - `"claude-sonnet-5"`

        Efficient model for coding and agents

      - `"claude-fable-5"`

        Next generation of intelligence for the hardest knowledge work and coding problems

      - `"claude-opus-5"`

        Powerful intelligence for long-running agents and coding

      - `"claude-opus-4-8"`

        Powerful intelligence for long-running agents and coding

      - `"claude-opus-4-7"`

        Powerful intelligence for long-running agents and coding

      - `"claude-opus-4-6"`

        Powerful intelligence for long-running agents and coding

      - `"claude-sonnet-4-6"`

        Best combination of speed and intelligence

      - `"claude-haiku-4-5"`

      - `"claude-haiku-4-5-20251001"`

      - `"claude-opus-4-5"`

        **Deprecated**: Will reach end-of-life on January 22, 2027. Please migrate to claude-opus-5-5. Visit https://docs.anthropic.com/en/docs/resources/model-deprecations for more information.

        Powerful intelligence for long-running agents and coding

      - `"claude-opus-4-5-20251101"`

        **Deprecated**: Will reach end-of-life on January 22, 2027. Please migrate to claude-opus-5-5. Visit https://docs.anthropic.com/en/docs/resources/model-deprecations for more information.

        Powerful intelligence for long-running agents and coding

      - `string`

    - `BetaManagedAgentsModelConfigParams object`

      An object that defines additional configuration control over model use

      - `id: BetaManagedAgentsModel`

        The model that will power your agent.

        See [models](https://docs.anthropic.com/en/docs/models-overview) for additional details and options.

      - `effort: optional "low" or "medium" or "high" or 2 more or BetaManagedAgentsEffortLow or BetaManagedAgentsEffortMedium or 3 more or null`

        How hard Claude works on each inference call. Accepts a bare level string (`"high"`) or `{"type": "high"}`. On create, omitting it resolves the per-model default; on update, omitting it leaves the stored value unchanged.

        - `"low"`

          Low effort. Favors latency over reasoning depth.

        - `"medium"`

          Medium effort. Balances latency and reasoning depth.

        - `"high"`

          High effort. Favors reasoning depth.

        - `"xhigh"`

          Extra-high effort. Not all models accept this level.

        - `"max"`

          Maximum effort. Favors reasoning depth over latency.

        - `BetaManagedAgentsEffortLow object`

          Low effort. Favors latency over reasoning depth.

          - `type: "low"`

        - `BetaManagedAgentsEffortMedium object`

          Medium effort. Balances latency and reasoning depth.

          - `type: "medium"`

        - `BetaManagedAgentsEffortHigh object`

          High effort. Favors reasoning depth.

          - `type: "high"`

        - `BetaManagedAgentsEffortXHigh object`

          Extra-high effort. Not all models accept this level.

          - `type: "xhigh"`

        - `BetaManagedAgentsEffortMax object`

          Maximum effort. Favors reasoning depth over latency.

          - `type: "max"`

      - `inference_geo: optional string or null`

        Geographic region for model inference. When unset, requests fall through to the workspace's default_inference_geo. On update, `model` is whole-object replacement — omitting inference_geo clears it.

      - `speed: optional "standard" or "fast" or null`

        Inference speed mode. `fast` provides significantly faster output token generation at premium pricing. Defaults to `standard`. Not all models support `fast`; invalid combinations are rejected at create time.

        - `"standard"`

        - `"fast"`

  - `skills: optional array of BetaManagedAgentsSkillParams`

    Replacement skill list. Full replacement: the provided array becomes the skills. Send an empty array to clear; omit to preserve the agent's skills.

    - `BetaManagedAgentsAnthropicSkillParams object`

      An Anthropic-managed skill.

      - `type: "anthropic"`

      - `skill_id: string`

        Identifier of the Anthropic skill (e.g., "xlsx").

        minLength: 1, maxLength: 64

      - `version: optional string or null`

        Version to pin. Defaults to latest if omitted.

        minLength: 1, maxLength: 64

    - `BetaManagedAgentsCustomSkillParams object`

      A user-created custom skill.

      - `type: "custom"`

      - `skill_id: string`

        Tagged ID of the custom skill (e.g., "skill_01XJ5...").

        minLength: 1, maxLength: 64

      - `version: optional string or null`

        Version to pin. Defaults to latest if omitted.

        minLength: 1, maxLength: 64

  - `system: optional string or null`

    Replacement system prompt. Up to 400,000 bytes of UTF-8 text. Set to null to clear the agent's system prompt; omit to preserve it.

  - `tools: optional array of BetaManagedAgentsAgentToolset20260401Params or BetaManagedAgentsMCPToolsetParams or BetaManagedAgentsCustomToolParams`

    Replacement tool list. Full replacement: the provided array becomes the tool configuration. Send an empty array to clear; omit to preserve the agent's tools.

    - `BetaManagedAgentsAgentToolset20260401Params object`

      Configuration for built-in agent tools. Use this to enable or disable groups of tools available to the agent.

      - `type: "agent_toolset_20260401"`

      - `configs: optional array of BetaManagedAgentsAgentToolConfigParams`

        Per-tool configuration overrides.

        - `BetaManagedAgentsBashToolConfigParams object`

          Configuration override for the bash tool.

          - `type: optional "bash"`

          - `name: "bash"`

            Must be "bash".

          - `enabled: optional boolean or null`

            Whether this tool is enabled and available to Claude. Overrides the default_config setting.

          - `permission_policy: optional BetaManagedAgentsAlwaysAllowPolicy or BetaManagedAgentsAlwaysAskPolicy or BetaManagedAgentsAutoPolicy or null`

            Permission policy for this tool. Controls whether tool calls are auto-approved or require confirmation.

            - `BetaManagedAgentsAlwaysAllowPolicy object`

              Tool calls are automatically approved without user confirmation.

              - `type: "always_allow"`

            - `BetaManagedAgentsAlwaysAskPolicy object`

              Tool calls require user confirmation before execution.

              - `type: "always_ask"`

            - `BetaManagedAgentsAutoPolicy object`

              The server decides each tool call individually: it judges, from the tool, its input, and the session content so far, whether the call is safe to execute or high-risk, and evaluates it to allow when judged safe and to deny when judged high-risk. A call the server cannot reach a judgement on evaluates to ask, or for some causes to deny, for example when the organization is out of credits or has reached a spend limit.

              - `type: "auto"`

        - `BetaManagedAgentsEditToolConfigParams object`

          Configuration override for the edit tool.

          - `type: optional "edit"`

          - `name: "edit"`

            Must be "edit".

          - `enabled: optional boolean or null`

            Whether this tool is enabled and available to Claude. Overrides the default_config setting.

          - `permission_policy: optional BetaManagedAgentsAlwaysAllowPolicy or BetaManagedAgentsAlwaysAskPolicy or BetaManagedAgentsAutoPolicy or null`

            Permission policy for this tool. Controls whether tool calls are auto-approved or require confirmation.

            - `BetaManagedAgentsAlwaysAllowPolicy object`

              Tool calls are automatically approved without user confirmation.

            - `BetaManagedAgentsAlwaysAskPolicy object`

              Tool calls require user confirmation before execution.

            - `BetaManagedAgentsAutoPolicy object`

              The server decides each tool call individually: it judges, from the tool, its input, and the session content so far, whether the call is safe to execute or high-risk, and evaluates it to allow when judged safe and to deny when judged high-risk. A call the server cannot reach a judgement on evaluates to ask, or for some causes to deny, for example when the organization is out of credits or has reached a spend limit.

        - `BetaManagedAgentsReadToolConfigParams object`

          Configuration override for the read tool.

          - `type: optional "read"`

          - `name: "read"`

            Must be "read".

          - `enabled: optional boolean or null`

            Whether this tool is enabled and available to Claude. Overrides the default_config setting.

          - `permission_policy: optional BetaManagedAgentsAlwaysAllowPolicy or BetaManagedAgentsAlwaysAskPolicy or BetaManagedAgentsAutoPolicy or null`

            Permission policy for this tool. Controls whether tool calls are auto-approved or require confirmation.

            - `BetaManagedAgentsAlwaysAllowPolicy object`

              Tool calls are automatically approved without user confirmation.

            - `BetaManagedAgentsAlwaysAskPolicy object`

              Tool calls require user confirmation before execution.

            - `BetaManagedAgentsAutoPolicy object`

              The server decides each tool call individually: it judges, from the tool, its input, and the session content so far, whether the call is safe to execute or high-risk, and evaluates it to allow when judged safe and to deny when judged high-risk. A call the server cannot reach a judgement on evaluates to ask, or for some causes to deny, for example when the organization is out of credits or has reached a spend limit.

        - `BetaManagedAgentsWriteToolConfigParams object`

          Configuration override for the write tool.

          - `type: optional "write"`

          - `name: "write"`

            Must be "write".

          - `enabled: optional boolean or null`

            Whether this tool is enabled and available to Claude. Overrides the default_config setting.

          - `permission_policy: optional BetaManagedAgentsAlwaysAllowPolicy or BetaManagedAgentsAlwaysAskPolicy or BetaManagedAgentsAutoPolicy or null`

            Permission policy for this tool. Controls whether tool calls are auto-approved or require confirmation.

            - `BetaManagedAgentsAlwaysAllowPolicy object`

              Tool calls are automatically approved without user confirmation.

            - `BetaManagedAgentsAlwaysAskPolicy object`

              Tool calls require user confirmation before execution.

            - `BetaManagedAgentsAutoPolicy object`

              The server decides each tool call individually: it judges, from the tool, its input, and the session content so far, whether the call is safe to execute or high-risk, and evaluates it to allow when judged safe and to deny when judged high-risk. A call the server cannot reach a judgement on evaluates to ask, or for some causes to deny, for example when the organization is out of credits or has reached a spend limit.

        - `BetaManagedAgentsGlobToolConfigParams object`

          Configuration override for the glob tool.

          - `type: optional "glob"`

          - `name: "glob"`

            Must be "glob".

          - `enabled: optional boolean or null`

            Whether this tool is enabled and available to Claude. Overrides the default_config setting.

          - `permission_policy: optional BetaManagedAgentsAlwaysAllowPolicy or BetaManagedAgentsAlwaysAskPolicy or BetaManagedAgentsAutoPolicy or null`

            Permission policy for this tool. Controls whether tool calls are auto-approved or require confirmation.

            - `BetaManagedAgentsAlwaysAllowPolicy object`

              Tool calls are automatically approved without user confirmation.

            - `BetaManagedAgentsAlwaysAskPolicy object`

              Tool calls require user confirmation before execution.

            - `BetaManagedAgentsAutoPolicy object`

              The server decides each tool call individually: it judges, from the tool, its input, and the session content so far, whether the call is safe to execute or high-risk, and evaluates it to allow when judged safe and to deny when judged high-risk. A call the server cannot reach a judgement on evaluates to ask, or for some causes to deny, for example when the organization is out of credits or has reached a spend limit.

        - `BetaManagedAgentsGrepToolConfigParams object`

          Configuration override for the grep tool.

          - `type: optional "grep"`

          - `name: "grep"`

            Must be "grep".

          - `enabled: optional boolean or null`

            Whether this tool is enabled and available to Claude. Overrides the default_config setting.

          - `permission_policy: optional BetaManagedAgentsAlwaysAllowPolicy or BetaManagedAgentsAlwaysAskPolicy or BetaManagedAgentsAutoPolicy or null`

            Permission policy for this tool. Controls whether tool calls are auto-approved or require confirmation.

            - `BetaManagedAgentsAlwaysAllowPolicy object`

              Tool calls are automatically approved without user confirmation.

            - `BetaManagedAgentsAlwaysAskPolicy object`

              Tool calls require user confirmation before execution.

            - `BetaManagedAgentsAutoPolicy object`

              The server decides each tool call individually: it judges, from the tool, its input, and the session content so far, whether the call is safe to execute or high-risk, and evaluates it to allow when judged safe and to deny when judged high-risk. A call the server cannot reach a judgement on evaluates to ask, or for some causes to deny, for example when the organization is out of credits or has reached a spend limit.

        - `BetaManagedAgentsWebFetchToolConfigParams object`

          Configuration override for the web_fetch tool.

          - `type: optional "web_fetch"`

          - `name: "web_fetch"`

            Must be "web_fetch".

          - `allowed_domains: optional array of string`

            Only fetch URLs whose host is one of these domains or a subdomain of one. Each entry is a plain hostname like "docs.example.com" (no scheme, port, or path). At most 64 entries; an empty list is rejected (omit the field instead). Cannot be combined with blocked_domains.

          - `blocked_domains: optional array of string`

            Never fetch URLs whose host is one of these domains or a subdomain of one. Each entry is a plain hostname like "ads.example.com" (no scheme, port, or path). At most 64 entries; an empty list is rejected (omit the field instead). Cannot be combined with allowed_domains.

          - `enabled: optional boolean or null`

            Whether this tool is enabled and available to Claude. Overrides the default_config setting.

          - `max_content_tokens: optional number or null`

            Maximum number of tokens of fetched text content to include in context per call. Does not apply to binary content such as PDFs.

            format: int32

          - `permission_policy: optional BetaManagedAgentsAlwaysAllowPolicy or BetaManagedAgentsAlwaysAskPolicy or BetaManagedAgentsAutoPolicy or null`

            Permission policy for this tool. Controls whether tool calls are auto-approved or require confirmation.

            - `BetaManagedAgentsAlwaysAllowPolicy object`

              Tool calls are automatically approved without user confirmation.

            - `BetaManagedAgentsAlwaysAskPolicy object`

              Tool calls require user confirmation before execution.

            - `BetaManagedAgentsAutoPolicy object`

              The server decides each tool call individually: it judges, from the tool, its input, and the session content so far, whether the call is safe to execute or high-risk, and evaluates it to allow when judged safe and to deny when judged high-risk. A call the server cannot reach a judgement on evaluates to ask, or for some causes to deny, for example when the organization is out of credits or has reached a spend limit.

          - `url_sources: optional BetaManagedAgentsWebFetchURLSourcesParams or null`

            Which sources contribute URLs the tool may fetch. Omit to allow every source.

            - `client_tool_results: optional BetaManagedAgentsWebFetchURLSourceToolFilterParams or null`

              Which custom tools' results contribute URLs that may be fetched: "all" (the default), "none", or an only or except list. Each name in a list must be a custom tool in the same tools array.

              - `BetaManagedAgentsWebFetchURLSourceShorthand = "all" or "none"`

                String form of a url_sources value that has no field other than its type: "all" means {"type": "all"} and "none" means {"type": "none"}.

                - `"all"`

                - `"none"`

              - `BetaManagedAgentsWebFetchURLSourceToolFilter = BetaManagedAgentsWebFetchURLSourceAll or BetaManagedAgentsWebFetchURLSourceNone or BetaManagedAgentsWebFetchURLSourceOnly or BetaManagedAgentsWebFetchURLSourceExcept`

                Which tools' results contribute URLs that may be fetched.

                - `BetaManagedAgentsWebFetchURLSourceAll object`

                  Every URL from this source may be fetched. This is the default.

                  - `type: "all"`

                - `BetaManagedAgentsWebFetchURLSourceNone object`

                  This source contributes no URLs that may be fetched.

                  - `type: "none"`

                - `BetaManagedAgentsWebFetchURLSourceOnly object`

                  Only the named tools' results contribute URLs that may be fetched.

                  - `type: "only"`

                  - `tools: array of BetaManagedAgentsWebFetchURLSourceToolReference`

                    The tools whose results contribute. Between 1 and 128 entries, each with a different name. An empty list is rejected; use "none" to allow no tool's results.

                    - `type: "tool_reference"`

                      Must be "tool_reference".

                    - `name: string`

                      Name of the tool. Compared exactly, so upper and lower case letters are different.

                      minLength: 1, maxLength: 128

                - `BetaManagedAgentsWebFetchURLSourceExcept object`

                  Every tool's results contribute URLs that may be fetched, except the named tools' results.

                  - `type: "except"`

                  - `tools: array of BetaManagedAgentsWebFetchURLSourceToolReference`

                    The tools whose results do not contribute. Between 1 and 128 entries, each with a different name. An empty list is rejected; use "all" to leave out no tool's results.

                    - `type: "tool_reference"`

                      Must be "tool_reference".

                    - `name: string`

                      Name of the tool. Compared exactly, so upper and lower case letters are different.

                      minLength: 1, maxLength: 128

            - `server_tool_results: optional BetaManagedAgentsWebFetchURLSourceToolFilterParams or null`

              Which of the web_search and web_fetch tools' results contribute URLs that may be fetched: "all" (the default), "none", or an only or except list. Each name in a list must be "web_search" or "web_fetch".

            - `user_input: optional BetaManagedAgentsWebFetchURLSourceUserInputParams or null`

              Whether URLs in the text of user messages may be fetched: "all" (the default) or "none".

              - `BetaManagedAgentsWebFetchURLSourceShorthand = "all" or "none"`

                String form of a url_sources value that has no field other than its type: "all" means {"type": "all"} and "none" means {"type": "none"}.

              - `BetaManagedAgentsWebFetchURLSourceUserInput = BetaManagedAgentsWebFetchURLSourceAll or BetaManagedAgentsWebFetchURLSourceNone`

                Whether URLs in the text of user messages may be fetched.

                - `BetaManagedAgentsWebFetchURLSourceAll object`

                  Every URL from this source may be fetched. This is the default.

                - `BetaManagedAgentsWebFetchURLSourceNone object`

                  This source contributes no URLs that may be fetched.

        - `BetaManagedAgentsWebSearchToolConfigParams object`

          Configuration override for the web_search tool.

          - `type: optional "web_search"`

          - `name: "web_search"`

            Must be "web_search".

          - `allowed_domains: optional array of string`

            Only return search results whose host is one of these domains or a subdomain of one. Each entry is a plain hostname like "docs.example.com" (no scheme or port; an optional path suffix is accepted). At most 64 entries; an empty list is rejected (omit the field instead). Cannot be combined with blocked_domains.

          - `blocked_domains: optional array of string`

            Never return search results whose host is one of these domains or a subdomain of one. Each entry is a plain hostname like "ads.example.com" (no scheme or port; an optional path suffix is accepted). At most 64 entries; an empty list is rejected (omit the field instead). Cannot be combined with allowed_domains.

          - `enabled: optional boolean or null`

            Whether this tool is enabled and available to Claude. Overrides the default_config setting.

          - `permission_policy: optional BetaManagedAgentsAlwaysAllowPolicy or BetaManagedAgentsAlwaysAskPolicy or BetaManagedAgentsAutoPolicy or null`

            Permission policy for this tool. Controls whether tool calls are auto-approved or require confirmation.

            - `BetaManagedAgentsAlwaysAllowPolicy object`

              Tool calls are automatically approved without user confirmation.

            - `BetaManagedAgentsAlwaysAskPolicy object`

              Tool calls require user confirmation before execution.

            - `BetaManagedAgentsAutoPolicy object`

              The server decides each tool call individually: it judges, from the tool, its input, and the session content so far, whether the call is safe to execute or high-risk, and evaluates it to allow when judged safe and to deny when judged high-risk. A call the server cannot reach a judgement on evaluates to ask, or for some causes to deny, for example when the organization is out of credits or has reached a spend limit.

          - `user_location: optional BetaManagedAgentsUserLocation or null`

            Approximate user location for search result localization.

            - `type: "approximate"`

              Location precision. Only "approximate" is supported.

            - `city: optional string or null`

              City name.

              minLength: 1, maxLength: 255

            - `country: optional string or null`

              Two-letter ISO 3166-1 country code, uppercase.

              pattern: ^[A-Z]{2}$

            - `region: optional string or null`

              Region or state name.

              minLength: 1, maxLength: 255

            - `timezone: optional string or null`

              IANA timezone identifier, e.g. "America/Los_Angeles".

              minLength: 1, maxLength: 255

      - `default_config: optional BetaManagedAgentsAgentToolsetDefaultConfigParams or null`

        Default configuration applied to all tools in this set.

        - `enabled: optional boolean or null`

          Whether tools are enabled and available to Claude by default. Defaults to true if not specified.

        - `permission_policy: optional BetaManagedAgentsAlwaysAllowPolicy or BetaManagedAgentsAlwaysAskPolicy or BetaManagedAgentsAutoPolicy or null`

          Default permission policy for tools. Controls whether tool calls are auto-approved or require confirmation.

          - `BetaManagedAgentsAlwaysAllowPolicy object`

            Tool calls are automatically approved without user confirmation.

          - `BetaManagedAgentsAlwaysAskPolicy object`

            Tool calls require user confirmation before execution.

          - `BetaManagedAgentsAutoPolicy object`

            The server decides each tool call individually: it judges, from the tool, its input, and the session content so far, whether the call is safe to execute or high-risk, and evaluates it to allow when judged safe and to deny when judged high-risk. A call the server cannot reach a judgement on evaluates to ask, or for some causes to deny, for example when the organization is out of credits or has reached a spend limit.

    - `BetaManagedAgentsMCPToolsetParams object`

      Configuration for tools from an MCP server defined in `mcp_servers`.

      - `type: "mcp_toolset"`

      - `mcp_server_name: string`

        Name of the MCP server. Must match a server name from the mcp_servers array. 1-255 characters.

        minLength: 1, maxLength: 255

      - `configs: optional array of BetaManagedAgentsMCPToolConfigParams`

        Per-tool configuration overrides.

        - `name: string`

          Name of the MCP tool to configure. 1-128 characters.

          minLength: 1, maxLength: 128

        - `enabled: optional boolean or null`

          Whether this tool is enabled. Overrides the `default_config` setting.

        - `permission_policy: optional BetaManagedAgentsAlwaysAllowPolicy or BetaManagedAgentsAlwaysAskPolicy or BetaManagedAgentsAutoPolicy or null`

          Permission policy for this tool. Overrides the `default_config` setting.

          - `BetaManagedAgentsAlwaysAllowPolicy object`

            Tool calls are automatically approved without user confirmation.

          - `BetaManagedAgentsAlwaysAskPolicy object`

            Tool calls require user confirmation before execution.

          - `BetaManagedAgentsAutoPolicy object`

            The server decides each tool call individually: it judges, from the tool, its input, and the session content so far, whether the call is safe to execute or high-risk, and evaluates it to allow when judged safe and to deny when judged high-risk. A call the server cannot reach a judgement on evaluates to ask, or for some causes to deny, for example when the organization is out of credits or has reached a spend limit.

      - `default_config: optional BetaManagedAgentsMCPToolsetDefaultConfigParams or null`

        Default configuration for all tools from this server.

        - `enabled: optional boolean or null`

          Whether tools are enabled by default. Defaults to true if not specified.

        - `permission_policy: optional BetaManagedAgentsAlwaysAllowPolicy or BetaManagedAgentsAlwaysAskPolicy or BetaManagedAgentsAutoPolicy or null`

          Default permission policy for tools from this server.

          - `BetaManagedAgentsAlwaysAllowPolicy object`

            Tool calls are automatically approved without user confirmation.

          - `BetaManagedAgentsAlwaysAskPolicy object`

            Tool calls require user confirmation before execution.

          - `BetaManagedAgentsAutoPolicy object`

            The server decides each tool call individually: it judges, from the tool, its input, and the session content so far, whether the call is safe to execute or high-risk, and evaluates it to allow when judged safe and to deny when judged high-risk. A call the server cannot reach a judgement on evaluates to ask, or for some causes to deny, for example when the organization is out of credits or has reached a spend limit.

    - `BetaManagedAgentsCustomToolParams object`

      A custom tool that the API client runs rather than the agent. Calls reach the client as `agent.custom_tool_use` events, and each event says what the client does next. The tool's `permission_policy` sets how the server decides each call: it allows the call (`always_allow`), asks for a `user.tool_confirmation` first (`always_ask`), or judges each call and can allow it, ask or refuse it (`auto`).

      - `type: "custom"`

      - `description: string`

        Description of what the tool does, shown to the agent to help it decide when to use the tool.

        minLength: 1

      - `input_schema: BetaManagedAgentsCustomToolInputSchema`

        JSON Schema defining the expected input parameters for the tool.

        - `type: "object"`

        - `properties: optional map[unknown] or null`

        - `required: optional array of string or null`

      - `name: string`

        Unique name for the tool. 1-128 characters; letters, digits, underscores, and hyphens.

        minLength: 1, maxLength: 128, pattern: ^[a-zA-Z0-9_-]{1,128}$

      - `permission_policy: optional BetaManagedAgentsAlwaysAllowPolicy or BetaManagedAgentsAlwaysAskPolicy or BetaManagedAgentsAutoPolicy or null`

        Permission policy for this tool, evaluated by the server for each call. The decision is in `evaluated_permission` on the call's `agent.custom_tool_use` event. On allow the client runs the tool and sends `user.custom_tool_result`. On ask the client first answers with `user.tool_confirmation` naming the event id and, if it allowed the call, runs the tool and sends `user.custom_tool_result` for the same id. On deny the client does not run the tool: the server closes the call with an error result itself, any result the client sends for that id has no effect, and the agent continues. Defaults to always_allow.

        - `BetaManagedAgentsAlwaysAllowPolicy object`

          Tool calls are automatically approved without user confirmation.

        - `BetaManagedAgentsAlwaysAskPolicy object`

          Tool calls require user confirmation before execution.

        - `BetaManagedAgentsAutoPolicy object`

          The server decides each tool call individually: it judges, from the tool, its input, and the session content so far, whether the call is safe to execute or high-risk, and evaluates it to allow when judged safe and to deny when judged high-risk. A call the server cannot reach a judgement on evaluates to ask, or for some causes to deny, for example when the organization is out of credits or has reached a spend limit.

  - `version: optional number`

    The specific `agent` version to use. Omit to use the latest version.

    format: int32

### Beta Managed Agents Branch Checkout

- `BetaManagedAgentsBranchCheckout object`

  - `type: "branch"`

  - `name: string`

    Branch name to check out.

    minLength: 1, maxLength: 255

### Beta Managed Agents Budget Limit

- `BetaManagedAgentsBudgetLimit object`

  A hard spend ceiling. The session stops issuing new model requests once the tracked list cost reaches `max_list_cost`.

  - `type: "limit"`

  - `max_list_cost: BetaMonetaryAmount`

    Maximum list cost the session may accrue. List price is used regardless of any negotiated discount, so the cap fires at or before the actual charge.

    - `amount: string`

      Amount in minor units of the currency, as an integer decimal string with no leading zeros: "2500" is $25.00 and "50" is fifty cents. A string rather than a number so no float rounding is ever applied.

      maxLength: 19, pattern: ^(0|[1-9]\d*)$

    - `currency: BetaCurrency`

      Uppercase ISO-4217 currency code. `USD` is the only currency currently supported; the accepted set is closed and grows only when a new currency is priced.

### Beta Managed Agents Cache Creation Usage

- `BetaManagedAgentsCacheCreationUsage object`

  Prompt-cache creation token usage broken down by cache lifetime.

  - `ephemeral_1h_input_tokens: optional number`

    Tokens used to create 1-hour ephemeral cache entries.

    format: int64

  - `ephemeral_5m_input_tokens: optional number`

    Tokens used to create 5-minute ephemeral cache entries.

    format: int64

### Beta Managed Agents Commit Checkout

- `BetaManagedAgentsCommitCheckout object`

  - `type: "commit"`

  - `sha: string`

    Full commit SHA to check out.

    minLength: 7, maxLength: 64, pattern: ^[0-9a-fA-F]+$

### Beta Managed Agents Deleted Session

- `BetaManagedAgentsDeletedSession object`

  Confirmation that a `session` has been permanently deleted.

  - `type: "session_deleted"`

  - `session_id: string`

    ID of the deleted session.

  - `id: string`

    **Deprecated**: Use `session_id` instead.

### Beta Managed Agents Delta Content

- `BetaManagedAgentsDeltaContent object`

  - `type: "content_delta"`

  - `content: BetaManagedAgentsTextBlock`

    A partial element of the content array at index, typed like the element itself — the same shape the buffered agent.message carries in content.

    - `type: "text"`

    - `text: string`

      The text content.

      minLength: 1

  - `index: optional number`

    Which entry in the previewed event's content array this fragment lands in. Insert content as that entry when the index is new; append to the existing entry otherwise.

### Beta Managed Agents Delta Event

- `BetaManagedAgentsDeltaEvent object`

  An incremental update to an event that is still being streamed. Deltas are best-effort and may stop early; when the buffered event with id == event_id is produced it carries the complete content. A model request that ends early (an error or interrupt) produces no buffered event — its terminal span.model_request_end closes the preview. Only sent on stream connections that opt in via event_deltas; never appears in event history.

  - `type: "event_delta"`

  - `delta: BetaManagedAgentsDeltaContent`

    One fragment of the previewed event. The delta type is named for the previewed event's field it streams into: agent.message events stream content_delta fragments, each a partial element of the content array.

    - `type: "content_delta"`

    - `content: BetaManagedAgentsTextBlock`

      A partial element of the content array at index, typed like the element itself — the same shape the buffered agent.message carries in content.

      - `type: "text"`

      - `text: string`

        The text content.

        minLength: 1

    - `index: optional number`

      Which entry in the previewed event's content array this fragment lands in. Insert content as that entry when the index is new; append to the existing entry otherwise.

  - `event_id: string`

    The id of the event being previewed. Matches event.id on the corresponding event_start and the buffered event that reconciles the preview.

### Beta Managed Agents Delta Type

- `BetaManagedAgentsDeltaType = "agent.message" or "agent.thinking"`

  - `"agent.message"`

  - `"agent.thinking"`

### Beta Managed Agents File Resource Params

- `BetaManagedAgentsFileResourceParams object`

  Mount a file uploaded via the Files API into the session.

  - `type: "file"`

  - `file_id: string`

    ID of a previously uploaded file.

    minLength: 1, maxLength: 128

  - `mount_path: optional string or null`

    Mount path in the container. Defaults to `/mnt/session/uploads/<file_id>`.

    minLength: 1, maxLength: 4096

### Beta Managed Agents GitHub Repository Resource Params

- `BetaManagedAgentsGitHubRepositoryResourceParams object`

  Mount a GitHub repository into the session's container.

  - `type: "github_repository"`

  - `url: string`

    Github URL of the repository

    minLength: 1, maxLength: 2048

  - `authorization_token: optional string`

    GitHub authorization token used to clone the repository. Required for private repositories; optional for public ones.

    minLength: 1, maxLength: 4096

  - `checkout: optional BetaManagedAgentsBranchCheckout or BetaManagedAgentsCommitCheckout or null`

    Branch or commit to check out. Defaults to the repository's default branch.

    - `BetaManagedAgentsBranchCheckout object`

      - `type: "branch"`

      - `name: string`

        Branch name to check out.

        minLength: 1, maxLength: 255

    - `BetaManagedAgentsCommitCheckout object`

      - `type: "commit"`

      - `sha: string`

        Full commit SHA to check out.

        minLength: 7, maxLength: 64, pattern: ^[0-9a-fA-F]+$

  - `mount_path: optional string or null`

    Mount path in the container. Defaults to `/workspace/<repo-name>`.

    minLength: 1, maxLength: 4096

### Beta Managed Agents Memory Store Resource Param

- `BetaManagedAgentsMemoryStoreResourceParam object`

  Parameters for attaching a memory store to an agent session.

  - `type: "memory_store"`

  - `memory_store_id: string`

    The memory store ID (memstore_...). Must belong to the caller's organization and workspace.

    pattern: ^memstore_[a-zA-Z0-9_]+$

  - `access: optional "read_write" or "read_only" or null`

    Access mode for the mounted store. Defaults to read_write. read_only mounts the store as a read-only filesystem.

    - `"read_write"`

    - `"read_only"`

  - `instructions: optional string or null`

    Per-attachment guidance for the agent on how to use this store. Rendered into the memory section of the system prompt. Max 4096 chars.

    maxLength: 4096

### Beta Managed Agents Multiagent

- `BetaManagedAgentsMultiagent = BetaManagedAgentsMultiagentCoordinator or BetaManagedAgentsMultiagent20261001`

  Resolved multiagent orchestration configuration as returned in API responses.

  - `BetaManagedAgentsMultiagentCoordinator object`

    Resolved coordinator topology with a concrete agent roster.

    - `type: "coordinator"`

    - `agents: array of BetaManagedAgentsAgentReference or BetaManagedAgentsAdvisor`

      Agents the coordinator may spawn as session threads, each resolved to a specific version.

      - `BetaManagedAgentsAgentReference object`

        A resolved agent reference with a concrete version.

        - `type: "agent"`

        - `id: string`

        - `version: number`

          format: int32

      - `BetaManagedAgentsAdvisor object`

        Platform advisor roster entry: a model the session's primary thread may consult mid-turn.

        - `type: "advisor"`

        - `model: string`

          The advisor model id.

  - `BetaManagedAgentsMultiagent20261001 object`

    Resolved multiagent configuration with three members, each enabled or disabled on its own.

    - `type: "multiagent_20261001"`

    - `advisor: BetaManagedAgentsMultiagentAdvisor`

      Whether the session's primary thread can consult an advisor model.

      - `BetaManagedAgentsMultiagentAdvisorEnabled object`

        The session's primary thread can consult `model` mid-turn.

        - `type: "enabled"`

        - `model: string`

          The advisor model id.

      - `BetaManagedAgentsMultiagentAdvisorDisabled object`

        The agent has no advisor.

        - `type: "disabled"`

    - `subagents: BetaManagedAgentsMultiagentSubagents`

      Whether the agent can spawn session threads.

      - `BetaManagedAgentsMultiagentSubagentsEnabled object`

        The agent can spawn session threads.

        - `type: "enabled"`

        - `inline_agents: BetaManagedAgentsMultiagentInlineAgents`

          Whether the agent can define inline agents, which are not saved, when it spawns session threads.

          - `BetaManagedAgentsMultiagentInlineAgentsEnabled object`

            The agent can define inline agents.

            - `type: "enabled"`

          - `BetaManagedAgentsMultiagentInlineAgentsDisabled object`

            The agent cannot define inline agents.

            - `type: "disabled"`

        - `predefined_agents: array of BetaManagedAgentsAgentReference`

          Predefined agents, which are saved agents that this agent can spawn as session threads, each resolved to a specific version.

          - `type: "agent"`

          - `id: string`

          - `version: number`

            format: int32

      - `BetaManagedAgentsMultiagentSubagentsDisabled object`

        The agent cannot spawn session threads.

        - `type: "disabled"`

    - `workflows: BetaManagedAgentsMultiagentWorkflows`

      Whether the agent can start workflow runs.

      - `BetaManagedAgentsMultiagentWorkflowsEnabled object`

        The agent can start workflow runs.

        - `type: "enabled"`

        - `inline_agents: BetaManagedAgentsMultiagentInlineAgents`

          Whether a run's plan can define inline agents, which are not saved.

        - `predefined_agents: array of BetaManagedAgentsAgentReference`

          Predefined agents, which are saved agents that a run's plan can use, each resolved to a specific version.

          - `type: "agent"`

          - `id: string`

          - `version: number`

            format: int32

      - `BetaManagedAgentsMultiagentWorkflowsDisabled object`

        The agent cannot start workflow runs.

        - `type: "disabled"`

### Beta Managed Agents Multiagent Params

- `BetaManagedAgentsMultiagentParams = BetaManagedAgentsMultiagentCoordinatorParams or BetaManagedAgentsMultiagent20261001Params`

  Multiagent orchestration configuration.

  - `BetaManagedAgentsMultiagentCoordinatorParams object`

    Recommendation: use `multiagent_20261001` instead of `coordinator`. A coordinator topology: the session's primary thread orchestrates work by spawning session threads, each running an agent drawn from the `agents` roster.

    - `type: "coordinator"`

    - `agents: array of BetaManagedAgentsMultiagentRosterEntryParams`

      Agents the coordinator may spawn as session threads. 1–20 entries. Each entry is an agent ID string, a versioned `{"type":"agent","id","version"}` reference, or `{"type":"self"}` to allow recursive self-invocation. Entries must reference distinct agents (after resolving `self` and string forms); at most one `self`. Referenced agents must exist, must not be archived, and must not themselves have `multiagent` set (depth limit 1).

      - `string`

      - `BetaManagedAgentsAgentParams object`

        Specification for an Agent. Provide a specific `version` or use the short-form `agent="agent_id"` for the most recent version

        - `type: "agent"`

        - `id: string`

          The `agent` ID.

          minLength: 1, maxLength: 128

        - `version: optional number`

          The specific `agent` version to use. Omit to use the latest version. Must be at least 1 if specified.

          format: int32

      - `BetaManagedAgentsMultiagentSelfParams object`

        Sentinel roster entry meaning "the agent that owns this configuration". Resolved server-side to a concrete agent reference.

        - `type: "self"`

      - `BetaManagedAgentsAdvisorParams object`

        Platform advisor roster entry: a model the session's primary thread may consult mid-turn. At most one per roster; the entry occupies the roster name `anthropic.advisor`.

        - `type: "advisor"`

        - `model: string`

          A Claude model id. The model must be permitted as an advisor for this agent's model.

          minLength: 1, maxLength: 256

  - `BetaManagedAgentsMultiagent20261001Params object`

    Multiagent configuration with three members, each enabled or disabled on its own. On an update, if the agent's stored `multiagent` also has type `multiagent_20261001`, this configuration is merged into the stored one, level by level, instead of replacing it. A key that the update omits keeps its stored value. A key sent as null takes its default, on create as well, so `"workflows": null` enables workflows. An object sent with a `type` other than the stored one replaces the stored object, and the keys that it omits take their defaults. A `predefined_agents` list that is sent replaces the stored list. Every object that is sent needs its `type`, and an enabled `advisor` needs its `model`. Other validation applies to the merged result.

    - `type: "multiagent_20261001"`

    - `advisor: optional BetaManagedAgentsMultiagentAdvisorParams or null`

      Whether the session's primary thread can consult an advisor model. Defaults to disabled.

      - `BetaManagedAgentsMultiagentAdvisorEnabledParams object`

        The session's primary thread can consult `model` mid-turn.

        - `type: "enabled"`

        - `model: string`

          A Claude model id. The model must be permitted as an advisor for this agent's model.

          minLength: 1, maxLength: 256

      - `BetaManagedAgentsMultiagentAdvisorDisabledParams object`

        The agent has no advisor.

        - `type: "disabled"`

    - `subagents: optional BetaManagedAgentsMultiagentSubagentsParams or null`

      Whether the agent can spawn session threads. Defaults to enabled.

      - `BetaManagedAgentsMultiagentSubagentsEnabledParams object`

        The agent can spawn session threads. Each thread runs a predefined agent, which is a saved agent in `predefined_agents`, or an inline agent, which the agent defines when it spawns the thread and which is not saved. If `inline_agents` is disabled, `predefined_agents` must name at least one agent.

        - `type: "enabled"`

        - `inline_agents: optional BetaManagedAgentsMultiagentInlineAgentsParams or null`

          Whether the agent can define inline agents when it spawns session threads. Defaults to enabled.

          - `BetaManagedAgentsMultiagentInlineAgentsEnabledParams object`

            The agent can define inline agents.

            - `type: "enabled"`

          - `BetaManagedAgentsMultiagentInlineAgentsDisabledParams object`

            The agent cannot define inline agents.

            - `type: "disabled"`

        - `predefined_agents: optional array of BetaManagedAgentsMultiagentPredefinedAgentParams or null`

          Predefined agents that this agent can spawn as session threads. At most 20. Defaults to null. Null and an empty list both mean no predefined agents. This list is separate from `workflows.predefined_agents`, and an agent in one list is not added to the other.

          - `string`

          - `BetaManagedAgentsAgentParams object`

            Specification for an Agent. Provide a specific `version` or use the short-form `agent="agent_id"` for the most recent version

          - `BetaManagedAgentsMultiagentSelfParams object`

            Sentinel roster entry meaning "the agent that owns this configuration". Resolved server-side to a concrete agent reference.

      - `BetaManagedAgentsMultiagentSubagentsDisabledParams object`

        The agent cannot spawn session threads.

        - `type: "disabled"`

    - `workflows: optional BetaManagedAgentsMultiagentWorkflowsParams or null`

      Whether the agent can start workflow runs. Defaults to enabled.

      - `BetaManagedAgentsMultiagentWorkflowsEnabledParams object`

        The agent can start workflow runs. Each run follows a plan, a program that the agent writes. A plan can use predefined agents, which are the saved agents in `predefined_agents`, and inline agents, which it defines itself and which are not saved. If `inline_agents` is disabled, `predefined_agents` must name at least one agent.

        - `type: "enabled"`

        - `inline_agents: optional BetaManagedAgentsMultiagentInlineAgentsParams or null`

          Whether a run's plan can define inline agents. Defaults to enabled.

        - `predefined_agents: optional array of BetaManagedAgentsMultiagentPredefinedAgentParams or null`

          Predefined agents that a run's plan can use. At most 20. Defaults to null. Null and an empty list both mean no predefined agents. This list is separate from `subagents.predefined_agents`, and an agent in one list is not added to the other.

          - `string`

          - `BetaManagedAgentsAgentParams object`

            Specification for an Agent. Provide a specific `version` or use the short-form `agent="agent_id"` for the most recent version

          - `BetaManagedAgentsMultiagentSelfParams object`

            Sentinel roster entry meaning "the agent that owns this configuration". Resolved server-side to a concrete agent reference.

      - `BetaManagedAgentsMultiagentWorkflowsDisabledParams object`

        The agent cannot start workflow runs.

        - `type: "disabled"`

### Beta Managed Agents Multiagent Roster Entry Params

- `BetaManagedAgentsMultiagentRosterEntryParams = string or BetaManagedAgentsAgentParams or BetaManagedAgentsMultiagentSelfParams or BetaManagedAgentsAdvisorParams`

  An entry in a multiagent roster: an agent ID string, a versioned agent reference, or `self`.

  - `string`

  - `BetaManagedAgentsAgentParams object`

    Specification for an Agent. Provide a specific `version` or use the short-form `agent="agent_id"` for the most recent version

    - `type: "agent"`

    - `id: string`

      The `agent` ID.

      minLength: 1, maxLength: 128

    - `version: optional number`

      The specific `agent` version to use. Omit to use the latest version. Must be at least 1 if specified.

      format: int32

  - `BetaManagedAgentsMultiagentSelfParams object`

    Sentinel roster entry meaning "the agent that owns this configuration". Resolved server-side to a concrete agent reference.

    - `type: "self"`

  - `BetaManagedAgentsAdvisorParams object`

    Platform advisor roster entry: a model the session's primary thread may consult mid-turn. At most one per roster; the entry occupies the roster name `anthropic.advisor`.

    - `type: "advisor"`

    - `model: string`

      A Claude model id. The model must be permitted as an advisor for this agent's model.

      minLength: 1, maxLength: 256

### Beta Managed Agents Outcome Evaluation Resource

- `BetaManagedAgentsOutcomeEvaluationResource object`

  Evaluation state for a single outcome defined via a `define_outcome` event.

  - `type: "outcome_evaluation"`

  - `completed_at: string or null`

    When the outcome reached a terminal result. Null while `pending`/`running`/`evaluating`.

    format: date-time

  - `description: string`

    What the agent should produce.

  - `explanation: string or null`

    Grader's verdict text from the most recent evaluation. For `satisfied`, explains why criteria are met; for `needs_revision` (intermediate), what's missing; for `failed`, why unrecoverable.

  - `iteration: number`

    0-indexed revision cycle the outcome is currently on.

    format: int32

  - `outcome_id: string`

    Server-generated outc_ ID for this outcome.

  - `result: string`

    Current evaluation state. `pending` before the agent begins work; `running` while producing or revising; `evaluating` while the grader scores; `satisfied`/`max_iterations_reached`/`failed`/`interrupted` are terminal.

### Beta Managed Agents Server Tool Usage

- `BetaManagedAgentsServerToolUsage object`

  Cumulative count of server-executed tool invocations, broken down by tool.

  - `web_fetch_requests: optional number`

    Number of server-executed web fetch requests.

    format: int32

  - `web_search_requests: optional number`

    Number of server-executed web search requests.

    format: int32

### Beta Managed Agents Session

- `BetaManagedAgentsSession object`

  A Managed Agents `session`.

  - `type: "session"`

  - `id: string`

  - `agent: BetaManagedAgentsSessionAgent`

    Resolved `agent` definition for a `session`. Snapshot of the `agent` at `session` creation time.

    - `type: "agent"`

    - `id: string`

    - `description: string or null`

    - `execution_identity: BetaManagedAgentsExecutionIdentity`

      Execution principal snapshotted from the agent at session creation. Always present; `{"type": "service_account"}` when runs carry no customer-named principal.

      - `BetaManagedAgentsAWSRoleExecutionIdentity object`

        An AWS IAM role principal as returned in API responses.

        - `type: "aws_role"`

        - `role_arn: string`

          The IAM role's ARN.

      - `BetaManagedAgentsServiceAccountExecutionIdentity object`

        The Anthropic-managed service account as returned in API responses.

        - `type: "service_account"`

    - `mcp_servers: array of BetaManagedAgentsMCPServerURLDefinition`

      - `type: "url"`

      - `name: string`

      - `url: string`

    - `model: BetaManagedAgentsModelConfig`

      Model identifier and configuration.

      - `id: BetaManagedAgentsModel`

        The model that will power your agent.

        See [models](https://docs.anthropic.com/en/docs/models-overview) for additional details and options.

        - `"claude-opus-5-6"`

          Powerful intelligence for coding, knowledge work, and long-running agents

        - `"claude-sonnet-5-6"`

          Efficient model for coding and agents

        - `"claude-fable-5-2"`

          Built for the most ambitious work in coding, enterprise workflows, and the sciences

        - `"claude-haiku-5-5"`

          Fastest model for high-volume, real-time tasks

        - `"claude-sonnet-5-5"`

          Efficient model for coding and agents

        - `"claude-opus-5-5"`

          Powerful intelligence for coding, knowledge work, and long-running agents

        - `"claude-fable-5-1"`

          Frontier intelligence for ambitious tasks across coding, scientific discovery, and enterprise workflows

        - `"claude-sonnet-5"`

          Efficient model for coding and agents

        - `"claude-fable-5"`

          Next generation of intelligence for the hardest knowledge work and coding problems

        - `"claude-opus-5"`

          Powerful intelligence for long-running agents and coding

        - `"claude-opus-4-8"`

          Powerful intelligence for long-running agents and coding

        - `"claude-opus-4-7"`

          Powerful intelligence for long-running agents and coding

        - `"claude-opus-4-6"`

          Powerful intelligence for long-running agents and coding

        - `"claude-sonnet-4-6"`

          Best combination of speed and intelligence

        - `"claude-haiku-4-5"`

        - `"claude-haiku-4-5-20251001"`

        - `"claude-opus-4-5"`

          **Deprecated**: Will reach end-of-life on January 22, 2027. Please migrate to claude-opus-5-5. Visit https://docs.anthropic.com/en/docs/resources/model-deprecations for more information.

          Powerful intelligence for long-running agents and coding

        - `"claude-opus-4-5-20251101"`

          **Deprecated**: Will reach end-of-life on January 22, 2027. Please migrate to claude-opus-5-5. Visit https://docs.anthropic.com/en/docs/resources/model-deprecations for more information.

          Powerful intelligence for long-running agents and coding

        - `string`

      - `effort: optional BetaManagedAgentsEffortLow or BetaManagedAgentsEffortMedium or BetaManagedAgentsEffortHigh or 2 more`

        How hard Claude works on each inference call. One of `low`, `medium`, `high`, `xhigh`, `max`. Always present; resolved to the per-model default at save time when not supplied.

        - `BetaManagedAgentsEffortLow object`

          Low effort. Favors latency over reasoning depth.

          - `type: "low"`

        - `BetaManagedAgentsEffortMedium object`

          Medium effort. Balances latency and reasoning depth.

          - `type: "medium"`

        - `BetaManagedAgentsEffortHigh object`

          High effort. Favors reasoning depth.

          - `type: "high"`

        - `BetaManagedAgentsEffortXHigh object`

          Extra-high effort. Not all models accept this level.

          - `type: "xhigh"`

        - `BetaManagedAgentsEffortMax object`

          Maximum effort. Favors reasoning depth over latency.

          - `type: "max"`

      - `inference_geo: optional string`

        Geographic region for model inference. When unset, requests fall through to the workspace's default_inference_geo.

      - `speed: optional "standard" or "fast"`

        Inference speed mode. `fast` provides significantly faster output token generation at premium pricing. Defaults to `standard`. Not all models support `fast`; invalid combinations are rejected at create time.

        - `"standard"`

        - `"fast"`

    - `multiagent: BetaManagedAgentsSessionMultiagent or null`

      Resolved multiagent orchestration configuration. Null when the agent is single-threaded.

      - `BetaManagedAgentsSessionMultiagentCoordinator object`

        Resolved coordinator topology with full agent definitions for each roster member.

        - `type: "coordinator"`

        - `agents: array of BetaManagedAgentsSessionThreadAgent or BetaManagedAgentsAdvisor`

          Full `agent` definitions the coordinator may spawn as session threads.

          - `BetaManagedAgentsSessionThreadAgent object`

            Resolved `agent` definition for a single `session_thread`. Snapshot of the agent at thread creation time. The multiagent roster is not repeated here; read it from `Session.agent`.

            - `type: "agent"`

            - `id: string`

            - `description: string or null`

            - `execution_identity: BetaManagedAgentsExecutionIdentity`

              Execution principal snapshotted from the agent at session creation. Always present; `{"type": "service_account"}` when runs carry no customer-named principal.

            - `mcp_servers: array of BetaManagedAgentsMCPServerURLDefinition`

              - `type: "url"`

              - `name: string`

              - `url: string`

            - `model: BetaManagedAgentsModelConfig`

              Model identifier and configuration.

            - `name: string`

            - `skills: array of BetaManagedAgentsAnthropicSkill or BetaManagedAgentsCustomSkill`

              - `BetaManagedAgentsAnthropicSkill object`

                A resolved Anthropic-managed skill.

                - `type: "anthropic"`

                - `skill_id: string`

                - `version: string`

              - `BetaManagedAgentsCustomSkill object`

                A resolved user-created custom skill.

                - `type: "custom"`

                - `skill_id: string`

                - `version: string`

            - `system: string or null`

            - `tools: array of BetaManagedAgentsAgentToolset20260401 or BetaManagedAgentsMCPToolset or BetaManagedAgentsCustomTool`

              - `BetaManagedAgentsAgentToolset20260401 object`

                - `type: "agent_toolset_20260401"`

                - `configs: array of BetaManagedAgentsAgentToolConfig`

                  - `BetaManagedAgentsBashToolConfig object`

                    Configuration for the bash tool.

                    - `type: "bash"`

                    - `enabled: boolean`

                    - `name: "bash"`

                    - `permission_policy: BetaManagedAgentsAlwaysAllowPolicy or BetaManagedAgentsAlwaysAskPolicy or BetaManagedAgentsAutoPolicy`

                      Permission policy for tool execution.

                      - `BetaManagedAgentsAlwaysAllowPolicy object`

                        Tool calls are automatically approved without user confirmation.

                        - `type: "always_allow"`

                      - `BetaManagedAgentsAlwaysAskPolicy object`

                        Tool calls require user confirmation before execution.

                        - `type: "always_ask"`

                      - `BetaManagedAgentsAutoPolicy object`

                        The server decides each tool call individually: it judges, from the tool, its input, and the session content so far, whether the call is safe to execute or high-risk, and evaluates it to allow when judged safe and to deny when judged high-risk. A call the server cannot reach a judgement on evaluates to ask, or for some causes to deny, for example when the organization is out of credits or has reached a spend limit.

                        - `type: "auto"`

                  - `BetaManagedAgentsEditToolConfig object`

                    Configuration for the edit tool.

                    - `type: "edit"`

                    - `enabled: boolean`

                    - `name: "edit"`

                    - `permission_policy: BetaManagedAgentsAlwaysAllowPolicy or BetaManagedAgentsAlwaysAskPolicy or BetaManagedAgentsAutoPolicy`

                      Permission policy for tool execution.

                      - `BetaManagedAgentsAlwaysAllowPolicy object`

                        Tool calls are automatically approved without user confirmation.

                      - `BetaManagedAgentsAlwaysAskPolicy object`

                        Tool calls require user confirmation before execution.

                      - `BetaManagedAgentsAutoPolicy object`

                        The server decides each tool call individually: it judges, from the tool, its input, and the session content so far, whether the call is safe to execute or high-risk, and evaluates it to allow when judged safe and to deny when judged high-risk. A call the server cannot reach a judgement on evaluates to ask, or for some causes to deny, for example when the organization is out of credits or has reached a spend limit.

                  - `BetaManagedAgentsReadToolConfig object`

                    Configuration for the read tool.

                    - `type: "read"`

                    - `enabled: boolean`

                    - `name: "read"`

                    - `permission_policy: BetaManagedAgentsAlwaysAllowPolicy or BetaManagedAgentsAlwaysAskPolicy or BetaManagedAgentsAutoPolicy`

                      Permission policy for tool execution.

                      - `BetaManagedAgentsAlwaysAllowPolicy object`

                        Tool calls are automatically approved without user confirmation.

                      - `BetaManagedAgentsAlwaysAskPolicy object`

                        Tool calls require user confirmation before execution.

                      - `BetaManagedAgentsAutoPolicy object`

                        The server decides each tool call individually: it judges, from the tool, its input, and the session content so far, whether the call is safe to execute or high-risk, and evaluates it to allow when judged safe and to deny when judged high-risk. A call the server cannot reach a judgement on evaluates to ask, or for some causes to deny, for example when the organization is out of credits or has reached a spend limit.

                  - `BetaManagedAgentsWriteToolConfig object`

                    Configuration for the write tool.

                    - `type: "write"`

                    - `enabled: boolean`

                    - `name: "write"`

                    - `permission_policy: BetaManagedAgentsAlwaysAllowPolicy or BetaManagedAgentsAlwaysAskPolicy or BetaManagedAgentsAutoPolicy`

                      Permission policy for tool execution.

                      - `BetaManagedAgentsAlwaysAllowPolicy object`

                        Tool calls are automatically approved without user confirmation.

                      - `BetaManagedAgentsAlwaysAskPolicy object`

                        Tool calls require user confirmation before execution.

                      - `BetaManagedAgentsAutoPolicy object`

                        The server decides each tool call individually: it judges, from the tool, its input, and the session content so far, whether the call is safe to execute or high-risk, and evaluates it to allow when judged safe and to deny when judged high-risk. A call the server cannot reach a judgement on evaluates to ask, or for some causes to deny, for example when the organization is out of credits or has reached a spend limit.

                  - `BetaManagedAgentsGlobToolConfig object`

                    Configuration for the glob tool.

                    - `type: "glob"`

                    - `enabled: boolean`

                    - `name: "glob"`

                    - `permission_policy: BetaManagedAgentsAlwaysAllowPolicy or BetaManagedAgentsAlwaysAskPolicy or BetaManagedAgentsAutoPolicy`

                      Permission policy for tool execution.

                      - `BetaManagedAgentsAlwaysAllowPolicy object`

                        Tool calls are automatically approved without user confirmation.

                      - `BetaManagedAgentsAlwaysAskPolicy object`

                        Tool calls require user confirmation before execution.

                      - `BetaManagedAgentsAutoPolicy object`

                        The server decides each tool call individually: it judges, from the tool, its input, and the session content so far, whether the call is safe to execute or high-risk, and evaluates it to allow when judged safe and to deny when judged high-risk. A call the server cannot reach a judgement on evaluates to ask, or for some causes to deny, for example when the organization is out of credits or has reached a spend limit.

                  - `BetaManagedAgentsGrepToolConfig object`

                    Configuration for the grep tool.

                    - `type: "grep"`

                    - `enabled: boolean`

                    - `name: "grep"`

                    - `permission_policy: BetaManagedAgentsAlwaysAllowPolicy or BetaManagedAgentsAlwaysAskPolicy or BetaManagedAgentsAutoPolicy`

                      Permission policy for tool execution.

                      - `BetaManagedAgentsAlwaysAllowPolicy object`

                        Tool calls are automatically approved without user confirmation.

                      - `BetaManagedAgentsAlwaysAskPolicy object`

                        Tool calls require user confirmation before execution.

                      - `BetaManagedAgentsAutoPolicy object`

                        The server decides each tool call individually: it judges, from the tool, its input, and the session content so far, whether the call is safe to execute or high-risk, and evaluates it to allow when judged safe and to deny when judged high-risk. A call the server cannot reach a judgement on evaluates to ask, or for some causes to deny, for example when the organization is out of credits or has reached a spend limit.

                  - `BetaManagedAgentsWebFetchToolConfig object`

                    Configuration for the web_fetch tool.

                    - `type: "web_fetch"`

                    - `enabled: boolean`

                    - `name: "web_fetch"`

                    - `permission_policy: BetaManagedAgentsAlwaysAllowPolicy or BetaManagedAgentsAlwaysAskPolicy or BetaManagedAgentsAutoPolicy`

                      Permission policy for tool execution.

                      - `BetaManagedAgentsAlwaysAllowPolicy object`

                        Tool calls are automatically approved without user confirmation.

                      - `BetaManagedAgentsAlwaysAskPolicy object`

                        Tool calls require user confirmation before execution.

                      - `BetaManagedAgentsAutoPolicy object`

                        The server decides each tool call individually: it judges, from the tool, its input, and the session content so far, whether the call is safe to execute or high-risk, and evaluates it to allow when judged safe and to deny when judged high-risk. A call the server cannot reach a judgement on evaluates to ask, or for some causes to deny, for example when the organization is out of credits or has reached a spend limit.

                    - `url_sources: BetaManagedAgentsWebFetchURLSources or null`

                      Which sources contribute URLs the tool may fetch, always in the object form. Null when not set, which allows every source.

                      - `client_tool_results: BetaManagedAgentsWebFetchURLSourceToolFilter or null`

                        Which custom tools' results contribute URLs that may be fetched. Null when not set, which allows every custom tool's results.

                        - `BetaManagedAgentsWebFetchURLSourceAll object`

                          Every URL from this source may be fetched. This is the default.

                          - `type: "all"`

                        - `BetaManagedAgentsWebFetchURLSourceNone object`

                          This source contributes no URLs that may be fetched.

                          - `type: "none"`

                        - `BetaManagedAgentsWebFetchURLSourceOnly object`

                          Only the named tools' results contribute URLs that may be fetched.

                          - `type: "only"`

                          - `tools: array of BetaManagedAgentsWebFetchURLSourceToolReference`

                            The tools whose results contribute. Between 1 and 128 entries, each with a different name. An empty list is rejected; use "none" to allow no tool's results.

                            - `type: "tool_reference"`

                              Must be "tool_reference".

                            - `name: string`

                              Name of the tool. Compared exactly, so upper and lower case letters are different.

                              minLength: 1, maxLength: 128

                        - `BetaManagedAgentsWebFetchURLSourceExcept object`

                          Every tool's results contribute URLs that may be fetched, except the named tools' results.

                          - `type: "except"`

                          - `tools: array of BetaManagedAgentsWebFetchURLSourceToolReference`

                            The tools whose results do not contribute. Between 1 and 128 entries, each with a different name. An empty list is rejected; use "all" to leave out no tool's results.

                            - `type: "tool_reference"`

                              Must be "tool_reference".

                            - `name: string`

                              Name of the tool. Compared exactly, so upper and lower case letters are different.

                              minLength: 1, maxLength: 128

                      - `server_tool_results: BetaManagedAgentsWebFetchURLSourceToolFilter or null`

                        Which of the web_search and web_fetch tools' results contribute URLs that may be fetched. Null when not set, which allows both.

                      - `user_input: BetaManagedAgentsWebFetchURLSourceUserInput or null`

                        Whether URLs in the text of user messages may be fetched. Null when not set, which allows them.

                        - `BetaManagedAgentsWebFetchURLSourceAll object`

                          Every URL from this source may be fetched. This is the default.

                        - `BetaManagedAgentsWebFetchURLSourceNone object`

                          This source contributes no URLs that may be fetched.

                    - `allowed_domains: optional array of string`

                    - `blocked_domains: optional array of string`

                    - `max_content_tokens: optional number or null`

                      format: int32

                  - `BetaManagedAgentsWebSearchToolConfig object`

                    Configuration for the web_search tool.

                    - `type: "web_search"`

                    - `enabled: boolean`

                    - `name: "web_search"`

                    - `permission_policy: BetaManagedAgentsAlwaysAllowPolicy or BetaManagedAgentsAlwaysAskPolicy or BetaManagedAgentsAutoPolicy`

                      Permission policy for tool execution.

                      - `BetaManagedAgentsAlwaysAllowPolicy object`

                        Tool calls are automatically approved without user confirmation.

                      - `BetaManagedAgentsAlwaysAskPolicy object`

                        Tool calls require user confirmation before execution.

                      - `BetaManagedAgentsAutoPolicy object`

                        The server decides each tool call individually: it judges, from the tool, its input, and the session content so far, whether the call is safe to execute or high-risk, and evaluates it to allow when judged safe and to deny when judged high-risk. A call the server cannot reach a judgement on evaluates to ask, or for some causes to deny, for example when the organization is out of credits or has reached a spend limit.

                    - `allowed_domains: optional array of string`

                    - `blocked_domains: optional array of string`

                    - `user_location: optional BetaManagedAgentsUserLocation or null`

                      Approximate user location for search result localization.

                      - `type: "approximate"`

                        Location precision. Only "approximate" is supported.

                      - `city: optional string or null`

                        City name.

                        minLength: 1, maxLength: 255

                      - `country: optional string or null`

                        Two-letter ISO 3166-1 country code, uppercase.

                        pattern: ^[A-Z]{2}$

                      - `region: optional string or null`

                        Region or state name.

                        minLength: 1, maxLength: 255

                      - `timezone: optional string or null`

                        IANA timezone identifier, e.g. "America/Los_Angeles".

                        minLength: 1, maxLength: 255

                - `default_config: BetaManagedAgentsAgentToolsetDefaultConfig`

                  Resolved default configuration for agent tools.

                  - `enabled: boolean`

                  - `permission_policy: BetaManagedAgentsAlwaysAllowPolicy or BetaManagedAgentsAlwaysAskPolicy or BetaManagedAgentsAutoPolicy`

                    Permission policy for tool execution.

                    - `BetaManagedAgentsAlwaysAllowPolicy object`

                      Tool calls are automatically approved without user confirmation.

                    - `BetaManagedAgentsAlwaysAskPolicy object`

                      Tool calls require user confirmation before execution.

                    - `BetaManagedAgentsAutoPolicy object`

                      The server decides each tool call individually: it judges, from the tool, its input, and the session content so far, whether the call is safe to execute or high-risk, and evaluates it to allow when judged safe and to deny when judged high-risk. A call the server cannot reach a judgement on evaluates to ask, or for some causes to deny, for example when the organization is out of credits or has reached a spend limit.

              - `BetaManagedAgentsMCPToolset object`

                - `type: "mcp_toolset"`

                - `configs: array of BetaManagedAgentsMCPToolConfig`

                  - `enabled: boolean`

                  - `name: string`

                  - `permission_policy: BetaManagedAgentsAlwaysAllowPolicy or BetaManagedAgentsAlwaysAskPolicy or BetaManagedAgentsAutoPolicy`

                    Permission policy for tool execution.

                    - `BetaManagedAgentsAlwaysAllowPolicy object`

                      Tool calls are automatically approved without user confirmation.

                    - `BetaManagedAgentsAlwaysAskPolicy object`

                      Tool calls require user confirmation before execution.

                    - `BetaManagedAgentsAutoPolicy object`

                      The server decides each tool call individually: it judges, from the tool, its input, and the session content so far, whether the call is safe to execute or high-risk, and evaluates it to allow when judged safe and to deny when judged high-risk. A call the server cannot reach a judgement on evaluates to ask, or for some causes to deny, for example when the organization is out of credits or has reached a spend limit.

                - `default_config: BetaManagedAgentsMCPToolsetDefaultConfig`

                  Resolved default configuration for all tools from an MCP server.

                  - `enabled: boolean`

                  - `permission_policy: BetaManagedAgentsAlwaysAllowPolicy or BetaManagedAgentsAlwaysAskPolicy or BetaManagedAgentsAutoPolicy`

                    Permission policy for tool execution.

                    - `BetaManagedAgentsAlwaysAllowPolicy object`

                      Tool calls are automatically approved without user confirmation.

                    - `BetaManagedAgentsAlwaysAskPolicy object`

                      Tool calls require user confirmation before execution.

                    - `BetaManagedAgentsAutoPolicy object`

                      The server decides each tool call individually: it judges, from the tool, its input, and the session content so far, whether the call is safe to execute or high-risk, and evaluates it to allow when judged safe and to deny when judged high-risk. A call the server cannot reach a judgement on evaluates to ask, or for some causes to deny, for example when the organization is out of credits or has reached a spend limit.

                - `mcp_server_name: string`

              - `BetaManagedAgentsCustomTool object`

                A custom tool as returned in API responses.

                - `type: "custom"`

                - `description: string`

                - `input_schema: BetaManagedAgentsCustomToolInputSchema`

                  JSON Schema for custom tool input parameters.

                  - `type: "object"`

                  - `properties: optional map[unknown] or null`

                  - `required: optional array of string or null`

                - `name: string`

                - `permission_policy: optional BetaManagedAgentsAlwaysAllowPolicy or BetaManagedAgentsAlwaysAskPolicy or BetaManagedAgentsAutoPolicy`

                  Permission policy for this tool. Can be absent when none was set, which means always_allow.

                  - `BetaManagedAgentsAlwaysAllowPolicy object`

                    Tool calls are automatically approved without user confirmation.

                  - `BetaManagedAgentsAlwaysAskPolicy object`

                    Tool calls require user confirmation before execution.

                  - `BetaManagedAgentsAutoPolicy object`

                    The server decides each tool call individually: it judges, from the tool, its input, and the session content so far, whether the call is safe to execute or high-risk, and evaluates it to allow when judged safe and to deny when judged high-risk. A call the server cannot reach a judgement on evaluates to ask, or for some causes to deny, for example when the organization is out of credits or has reached a spend limit.

            - `version: number`

              format: int32

          - `BetaManagedAgentsAdvisor object`

            Platform advisor roster entry: a model the session's primary thread may consult mid-turn.

            - `type: "advisor"`

            - `model: string`

              The advisor model id.

      - `BetaManagedAgentsSessionMultiagent20261001 object`

        Resolved multiagent configuration with three members, as copied to the `session` at creation.

        - `type: "multiagent_20261001"`

        - `advisor: BetaManagedAgentsMultiagentAdvisor`

          Whether the session's primary thread can consult an advisor model.

          - `BetaManagedAgentsMultiagentAdvisorEnabled object`

            The session's primary thread can consult `model` mid-turn.

            - `type: "enabled"`

            - `model: string`

              The advisor model id.

          - `BetaManagedAgentsMultiagentAdvisorDisabled object`

            The agent has no advisor.

            - `type: "disabled"`

        - `subagents: BetaManagedAgentsSessionMultiagentSubagents`

          Whether the agent can spawn session threads.

          - `BetaManagedAgentsSessionMultiagentSubagentsEnabled object`

            The agent can spawn session threads.

            - `type: "enabled"`

            - `inline_agents: BetaManagedAgentsMultiagentInlineAgents`

              Whether the agent can define inline agents, which are not saved, when it spawns session threads.

              - `BetaManagedAgentsMultiagentInlineAgentsEnabled object`

                The agent can define inline agents.

                - `type: "enabled"`

              - `BetaManagedAgentsMultiagentInlineAgentsDisabled object`

                The agent cannot define inline agents.

                - `type: "disabled"`

            - `predefined_agents: array of BetaManagedAgentsSessionThreadAgent`

              Full `agent` definitions of the predefined agents, which are saved agents that this agent can spawn as session threads.

              - `type: "agent"`

              - `id: string`

              - `description: string or null`

              - `execution_identity: BetaManagedAgentsExecutionIdentity`

                Execution principal snapshotted from the agent at session creation. Always present; `{"type": "service_account"}` when runs carry no customer-named principal.

              - `mcp_servers: array of BetaManagedAgentsMCPServerURLDefinition`

              - `model: BetaManagedAgentsModelConfig`

                Model identifier and configuration.

              - `name: string`

              - `skills: array of BetaManagedAgentsAnthropicSkill or BetaManagedAgentsCustomSkill`

              - `system: string or null`

              - `tools: array of BetaManagedAgentsAgentToolset20260401 or BetaManagedAgentsMCPToolset or BetaManagedAgentsCustomTool`

              - `version: number`

                format: int32

          - `BetaManagedAgentsMultiagentSubagentsDisabled object`

            The agent cannot spawn session threads.

            - `type: "disabled"`

        - `workflows: BetaManagedAgentsSessionMultiagentWorkflows`

          Whether the agent can start workflow runs.

          - `BetaManagedAgentsSessionMultiagentWorkflowsEnabled object`

            The agent can start workflow runs.

            - `type: "enabled"`

            - `inline_agents: BetaManagedAgentsMultiagentInlineAgents`

              Whether a run's plan can define inline agents, which are not saved.

            - `predefined_agents: array of BetaManagedAgentsSessionThreadAgent`

              Full `agent` definitions of the predefined agents, which are saved agents that a run's plan can use.

              - `type: "agent"`

              - `id: string`

              - `description: string or null`

              - `execution_identity: BetaManagedAgentsExecutionIdentity`

                Execution principal snapshotted from the agent at session creation. Always present; `{"type": "service_account"}` when runs carry no customer-named principal.

              - `mcp_servers: array of BetaManagedAgentsMCPServerURLDefinition`

              - `model: BetaManagedAgentsModelConfig`

                Model identifier and configuration.

              - `name: string`

              - `skills: array of BetaManagedAgentsAnthropicSkill or BetaManagedAgentsCustomSkill`

              - `system: string or null`

              - `tools: array of BetaManagedAgentsAgentToolset20260401 or BetaManagedAgentsMCPToolset or BetaManagedAgentsCustomTool`

              - `version: number`

                format: int32

          - `BetaManagedAgentsMultiagentWorkflowsDisabled object`

            The agent cannot start workflow runs.

            - `type: "disabled"`

    - `name: string`

    - `skills: array of BetaManagedAgentsAnthropicSkill or BetaManagedAgentsCustomSkill`

      - `BetaManagedAgentsAnthropicSkill object`

        A resolved Anthropic-managed skill.

      - `BetaManagedAgentsCustomSkill object`

        A resolved user-created custom skill.

    - `system: string or null`

    - `tools: array of BetaManagedAgentsAgentToolset20260401 or BetaManagedAgentsMCPToolset or BetaManagedAgentsCustomTool`

      - `BetaManagedAgentsAgentToolset20260401 object`

      - `BetaManagedAgentsMCPToolset object`

      - `BetaManagedAgentsCustomTool object`

        A custom tool as returned in API responses.

    - `version: number`

      format: int32

  - `archived_at: string or null`

    When the session was archived. Null if not archived.

    format: date-time

  - `async_tools: BetaManagedAgentsSessionAsyncTools`

    Whether the agent can keep working and respond to messages while its tool calls run.

    - `BetaManagedAgentsSessionAsyncToolsEnabled object`

      The agent can keep working while its tool calls run.

      - `type: "enabled"`

    - `BetaManagedAgentsSessionAsyncToolsDisabled object`

      The agent waits for the results of its tool calls before resuming work.

      - `type: "disabled"`

  - `budget: BetaManagedAgentsBudgetLimit or null`

    The session's enforced spend ceiling, or null when no budget is set.

    - `type: "limit"`

    - `max_list_cost: BetaMonetaryAmount`

      Maximum list cost the session may accrue. List price is used regardless of any negotiated discount, so the cap fires at or before the actual charge.

      - `amount: string`

        Amount in minor units of the currency, as an integer decimal string with no leading zeros: "2500" is $25.00 and "50" is fifty cents. A string rather than a number so no float rounding is ever applied.

        maxLength: 19, pattern: ^(0|[1-9]\d*)$

      - `currency: BetaCurrency`

        Uppercase ISO-4217 currency code. `USD` is the only currency currently supported; the accepted set is closed and grows only when a new currency is priced.

  - `created_at: string`

    A timestamp in RFC 3339 format

    format: date-time

  - `environment_id: string`

  - `metadata: map[string]`

  - `outcome_evaluations: array of BetaManagedAgentsOutcomeEvaluationResource`

    Per-outcome evaluation state. One entry per `define_outcome` event sent to the session.

    - `type: "outcome_evaluation"`

    - `completed_at: string or null`

      When the outcome reached a terminal result. Null while `pending`/`running`/`evaluating`.

      format: date-time

    - `description: string`

      What the agent should produce.

    - `explanation: string or null`

      Grader's verdict text from the most recent evaluation. For `satisfied`, explains why criteria are met; for `needs_revision` (intermediate), what's missing; for `failed`, why unrecoverable.

    - `iteration: number`

      0-indexed revision cycle the outcome is currently on.

      format: int32

    - `outcome_id: string`

      Server-generated outc_ ID for this outcome.

    - `result: string`

      Current evaluation state. `pending` before the agent begins work; `running` while producing or revising; `evaluating` while the grader scores; `satisfied`/`max_iterations_reached`/`failed`/`interrupted` are terminal.

  - `resources: array of BetaManagedAgentsSessionResource`

    - `BetaManagedAgentsGitHubRepositoryResource object`

      - `type: "github_repository"`

      - `id: string`

      - `created_at: string`

        A timestamp in RFC 3339 format

        format: date-time

      - `mount_path: string`

      - `updated_at: string`

        A timestamp in RFC 3339 format

        format: date-time

      - `url: string`

      - `checkout: optional BetaManagedAgentsBranchCheckout or BetaManagedAgentsCommitCheckout or null`

        - `BetaManagedAgentsBranchCheckout object`

          - `type: "branch"`

          - `name: string`

            Branch name to check out.

            minLength: 1, maxLength: 255

        - `BetaManagedAgentsCommitCheckout object`

          - `type: "commit"`

          - `sha: string`

            Full commit SHA to check out.

            minLength: 7, maxLength: 64, pattern: ^[0-9a-fA-F]+$

    - `BetaManagedAgentsFileResource object`

      - `type: "file"`

      - `id: string`

      - `created_at: string`

        A timestamp in RFC 3339 format

        format: date-time

      - `file_id: string`

      - `mount_path: string`

      - `updated_at: string`

        A timestamp in RFC 3339 format

        format: date-time

    - `BetaManagedAgentsMemoryStoreResource object`

      A memory store attached to an agent session.

      - `type: "memory_store"`

      - `memory_store_id: string`

        The memory store ID (memstore_...). Must belong to the caller's organization and workspace.

        pattern: ^memstore_[a-zA-Z0-9_]+$

      - `access: optional "read_write" or "read_only" or null`

        Access mode for the mounted store. Defaults to `read_write`. `read_only` mounts the store as a read-only filesystem.

        - `"read_write"`

        - `"read_only"`

      - `description: optional string`

        Description of the memory store, snapshotted at attach time. Rendered into the agent's system prompt. Empty string when the store has no description.

      - `instructions: optional string or null`

        Per-attachment guidance for the agent on how to use this store. Rendered into the memory section of the system prompt. Max 4096 chars.

        maxLength: 4096

      - `mount_path: optional string or null`

        Filesystem path where the store is mounted in the session container, e.g. /mnt/memory/user-preferences. Derived from the store's name. Output-only.

      - `name: optional string or null`

        Display name of the memory store, snapshotted at attach time. Later edits to the store's name do not propagate to this resource.

  - `stats: BetaManagedAgentsSessionStats`

    Timing statistics for the session.

    - `active_seconds: optional number`

      Cumulative time in seconds the session spent in `running` status. Excludes idle time.

      format: double

    - `duration_seconds: optional number`

      Elapsed time since session creation in seconds. For terminated sessions, frozen at the final update.

      format: double

  - `status: "rescheduling" or "running" or "idle" or "terminated"`

    - `"rescheduling"`

      Transient error occurred, retrying automatically.

    - `"running"`

      Agent is actively executing.

    - `"idle"`

      Agent is waiting for input, including user messages or tool confirmations. Sessions start in idle.

    - `"terminated"`

      Session has ended, either due to an error or completion.

  - `title: string or null`

  - `updated_at: string`

    A timestamp in RFC 3339 format

    format: date-time

  - `usage: BetaManagedAgentsSessionUsage`

    Cumulative token usage for the session.

    - `active_seconds: optional number`

      Cumulative time in seconds during which the session had at least one thread in running status. Overlapping activity from concurrent threads is counted once, unlike `stats.active_seconds`, which sums each thread's own active time. This is the duration the session's runtime cost is priced on.

      format: double

    - `cache_creation: optional BetaManagedAgentsCacheCreationUsage`

      Tokens used to create prompt cache entries, broken down by cache TTL.

      - `ephemeral_1h_input_tokens: optional number`

        Tokens used to create 1-hour ephemeral cache entries.

        format: int64

      - `ephemeral_5m_input_tokens: optional number`

        Tokens used to create 5-minute ephemeral cache entries.

        format: int64

    - `cache_read_input_tokens: optional number`

      Total tokens read from prompt cache.

      format: int64

    - `input_tokens: optional number`

      Total input tokens consumed across all turns.

      format: int64

    - `list_cost: optional BetaMonetaryAmount or null`

      Cumulative list cost of the session across all turns, priced at public list rates. Absent until cost tracking is available for the session.

    - `output_tokens: optional number`

      Total output tokens generated across all turns.

      format: int64

    - `server_tool_use: optional BetaManagedAgentsServerToolUsage or null`

      Cumulative server-executed tool usage across all turns. Absent until server-tool tracking is available for the session.

      - `web_fetch_requests: optional number`

        Number of server-executed web fetch requests.

        format: int32

      - `web_search_requests: optional number`

        Number of server-executed web search requests.

        format: int32

  - `vault_ids: array of string`

    Vault IDs attached to the session at creation. Empty when no vaults were supplied.

  - `deployment_id: optional string or null`

    Deployment ID when the session was created from a deployment reference. Null otherwise.

### Beta Managed Agents Session Agent

- `BetaManagedAgentsSessionAgent object`

  Resolved `agent` definition for a `session`. Snapshot of the `agent` at `session` creation time.

  - `type: "agent"`

  - `id: string`

  - `description: string or null`

  - `execution_identity: BetaManagedAgentsExecutionIdentity`

    Execution principal snapshotted from the agent at session creation. Always present; `{"type": "service_account"}` when runs carry no customer-named principal.

    - `BetaManagedAgentsAWSRoleExecutionIdentity object`

      An AWS IAM role principal as returned in API responses.

      - `type: "aws_role"`

      - `role_arn: string`

        The IAM role's ARN.

    - `BetaManagedAgentsServiceAccountExecutionIdentity object`

      The Anthropic-managed service account as returned in API responses.

      - `type: "service_account"`

  - `mcp_servers: array of BetaManagedAgentsMCPServerURLDefinition`

    - `type: "url"`

    - `name: string`

    - `url: string`

  - `model: BetaManagedAgentsModelConfig`

    Model identifier and configuration.

    - `id: BetaManagedAgentsModel`

      The model that will power your agent.

      See [models](https://docs.anthropic.com/en/docs/models-overview) for additional details and options.

      - `"claude-opus-5-6"`

        Powerful intelligence for coding, knowledge work, and long-running agents

      - `"claude-sonnet-5-6"`

        Efficient model for coding and agents

      - `"claude-fable-5-2"`

        Built for the most ambitious work in coding, enterprise workflows, and the sciences

      - `"claude-haiku-5-5"`

        Fastest model for high-volume, real-time tasks

      - `"claude-sonnet-5-5"`

        Efficient model for coding and agents

      - `"claude-opus-5-5"`

        Powerful intelligence for coding, knowledge work, and long-running agents

      - `"claude-fable-5-1"`

        Frontier intelligence for ambitious tasks across coding, scientific discovery, and enterprise workflows

      - `"claude-sonnet-5"`

        Efficient model for coding and agents

      - `"claude-fable-5"`

        Next generation of intelligence for the hardest knowledge work and coding problems

      - `"claude-opus-5"`

        Powerful intelligence for long-running agents and coding

      - `"claude-opus-4-8"`

        Powerful intelligence for long-running agents and coding

      - `"claude-opus-4-7"`

        Powerful intelligence for long-running agents and coding

      - `"claude-opus-4-6"`

        Powerful intelligence for long-running agents and coding

      - `"claude-sonnet-4-6"`

        Best combination of speed and intelligence

      - `"claude-haiku-4-5"`

      - `"claude-haiku-4-5-20251001"`

      - `"claude-opus-4-5"`

        **Deprecated**: Will reach end-of-life on January 22, 2027. Please migrate to claude-opus-5-5. Visit https://docs.anthropic.com/en/docs/resources/model-deprecations for more information.

        Powerful intelligence for long-running agents and coding

      - `"claude-opus-4-5-20251101"`

        **Deprecated**: Will reach end-of-life on January 22, 2027. Please migrate to claude-opus-5-5. Visit https://docs.anthropic.com/en/docs/resources/model-deprecations for more information.

        Powerful intelligence for long-running agents and coding

      - `string`

    - `effort: optional BetaManagedAgentsEffortLow or BetaManagedAgentsEffortMedium or BetaManagedAgentsEffortHigh or 2 more`

      How hard Claude works on each inference call. One of `low`, `medium`, `high`, `xhigh`, `max`. Always present; resolved to the per-model default at save time when not supplied.

      - `BetaManagedAgentsEffortLow object`

        Low effort. Favors latency over reasoning depth.

        - `type: "low"`

      - `BetaManagedAgentsEffortMedium object`

        Medium effort. Balances latency and reasoning depth.

        - `type: "medium"`

      - `BetaManagedAgentsEffortHigh object`

        High effort. Favors reasoning depth.

        - `type: "high"`

      - `BetaManagedAgentsEffortXHigh object`

        Extra-high effort. Not all models accept this level.

        - `type: "xhigh"`

      - `BetaManagedAgentsEffortMax object`

        Maximum effort. Favors reasoning depth over latency.

        - `type: "max"`

    - `inference_geo: optional string`

      Geographic region for model inference. When unset, requests fall through to the workspace's default_inference_geo.

    - `speed: optional "standard" or "fast"`

      Inference speed mode. `fast` provides significantly faster output token generation at premium pricing. Defaults to `standard`. Not all models support `fast`; invalid combinations are rejected at create time.

      - `"standard"`

      - `"fast"`

  - `multiagent: BetaManagedAgentsSessionMultiagent or null`

    Resolved multiagent orchestration configuration. Null when the agent is single-threaded.

    - `BetaManagedAgentsSessionMultiagentCoordinator object`

      Resolved coordinator topology with full agent definitions for each roster member.

      - `type: "coordinator"`

      - `agents: array of BetaManagedAgentsSessionThreadAgent or BetaManagedAgentsAdvisor`

        Full `agent` definitions the coordinator may spawn as session threads.

        - `BetaManagedAgentsSessionThreadAgent object`

          Resolved `agent` definition for a single `session_thread`. Snapshot of the agent at thread creation time. The multiagent roster is not repeated here; read it from `Session.agent`.

          - `type: "agent"`

          - `id: string`

          - `description: string or null`

          - `execution_identity: BetaManagedAgentsExecutionIdentity`

            Execution principal snapshotted from the agent at session creation. Always present; `{"type": "service_account"}` when runs carry no customer-named principal.

          - `mcp_servers: array of BetaManagedAgentsMCPServerURLDefinition`

            - `type: "url"`

            - `name: string`

            - `url: string`

          - `model: BetaManagedAgentsModelConfig`

            Model identifier and configuration.

          - `name: string`

          - `skills: array of BetaManagedAgentsAnthropicSkill or BetaManagedAgentsCustomSkill`

            - `BetaManagedAgentsAnthropicSkill object`

              A resolved Anthropic-managed skill.

              - `type: "anthropic"`

              - `skill_id: string`

              - `version: string`

            - `BetaManagedAgentsCustomSkill object`

              A resolved user-created custom skill.

              - `type: "custom"`

              - `skill_id: string`

              - `version: string`

          - `system: string or null`

          - `tools: array of BetaManagedAgentsAgentToolset20260401 or BetaManagedAgentsMCPToolset or BetaManagedAgentsCustomTool`

            - `BetaManagedAgentsAgentToolset20260401 object`

              - `type: "agent_toolset_20260401"`

              - `configs: array of BetaManagedAgentsAgentToolConfig`

                - `BetaManagedAgentsBashToolConfig object`

                  Configuration for the bash tool.

                  - `type: "bash"`

                  - `enabled: boolean`

                  - `name: "bash"`

                  - `permission_policy: BetaManagedAgentsAlwaysAllowPolicy or BetaManagedAgentsAlwaysAskPolicy or BetaManagedAgentsAutoPolicy`

                    Permission policy for tool execution.

                    - `BetaManagedAgentsAlwaysAllowPolicy object`

                      Tool calls are automatically approved without user confirmation.

                      - `type: "always_allow"`

                    - `BetaManagedAgentsAlwaysAskPolicy object`

                      Tool calls require user confirmation before execution.

                      - `type: "always_ask"`

                    - `BetaManagedAgentsAutoPolicy object`

                      The server decides each tool call individually: it judges, from the tool, its input, and the session content so far, whether the call is safe to execute or high-risk, and evaluates it to allow when judged safe and to deny when judged high-risk. A call the server cannot reach a judgement on evaluates to ask, or for some causes to deny, for example when the organization is out of credits or has reached a spend limit.

                      - `type: "auto"`

                - `BetaManagedAgentsEditToolConfig object`

                  Configuration for the edit tool.

                  - `type: "edit"`

                  - `enabled: boolean`

                  - `name: "edit"`

                  - `permission_policy: BetaManagedAgentsAlwaysAllowPolicy or BetaManagedAgentsAlwaysAskPolicy or BetaManagedAgentsAutoPolicy`

                    Permission policy for tool execution.

                    - `BetaManagedAgentsAlwaysAllowPolicy object`

                      Tool calls are automatically approved without user confirmation.

                    - `BetaManagedAgentsAlwaysAskPolicy object`

                      Tool calls require user confirmation before execution.

                    - `BetaManagedAgentsAutoPolicy object`

                      The server decides each tool call individually: it judges, from the tool, its input, and the session content so far, whether the call is safe to execute or high-risk, and evaluates it to allow when judged safe and to deny when judged high-risk. A call the server cannot reach a judgement on evaluates to ask, or for some causes to deny, for example when the organization is out of credits or has reached a spend limit.

                - `BetaManagedAgentsReadToolConfig object`

                  Configuration for the read tool.

                  - `type: "read"`

                  - `enabled: boolean`

                  - `name: "read"`

                  - `permission_policy: BetaManagedAgentsAlwaysAllowPolicy or BetaManagedAgentsAlwaysAskPolicy or BetaManagedAgentsAutoPolicy`

                    Permission policy for tool execution.

                    - `BetaManagedAgentsAlwaysAllowPolicy object`

                      Tool calls are automatically approved without user confirmation.

                    - `BetaManagedAgentsAlwaysAskPolicy object`

                      Tool calls require user confirmation before execution.

                    - `BetaManagedAgentsAutoPolicy object`

                      The server decides each tool call individually: it judges, from the tool, its input, and the session content so far, whether the call is safe to execute or high-risk, and evaluates it to allow when judged safe and to deny when judged high-risk. A call the server cannot reach a judgement on evaluates to ask, or for some causes to deny, for example when the organization is out of credits or has reached a spend limit.

                - `BetaManagedAgentsWriteToolConfig object`

                  Configuration for the write tool.

                  - `type: "write"`

                  - `enabled: boolean`

                  - `name: "write"`

                  - `permission_policy: BetaManagedAgentsAlwaysAllowPolicy or BetaManagedAgentsAlwaysAskPolicy or BetaManagedAgentsAutoPolicy`

                    Permission policy for tool execution.

                    - `BetaManagedAgentsAlwaysAllowPolicy object`

                      Tool calls are automatically approved without user confirmation.

                    - `BetaManagedAgentsAlwaysAskPolicy object`

                      Tool calls require user confirmation before execution.

                    - `BetaManagedAgentsAutoPolicy object`

                      The server decides each tool call individually: it judges, from the tool, its input, and the session content so far, whether the call is safe to execute or high-risk, and evaluates it to allow when judged safe and to deny when judged high-risk. A call the server cannot reach a judgement on evaluates to ask, or for some causes to deny, for example when the organization is out of credits or has reached a spend limit.

                - `BetaManagedAgentsGlobToolConfig object`

                  Configuration for the glob tool.

                  - `type: "glob"`

                  - `enabled: boolean`

                  - `name: "glob"`

                  - `permission_policy: BetaManagedAgentsAlwaysAllowPolicy or BetaManagedAgentsAlwaysAskPolicy or BetaManagedAgentsAutoPolicy`

                    Permission policy for tool execution.

                    - `BetaManagedAgentsAlwaysAllowPolicy object`

                      Tool calls are automatically approved without user confirmation.

                    - `BetaManagedAgentsAlwaysAskPolicy object`

                      Tool calls require user confirmation before execution.

                    - `BetaManagedAgentsAutoPolicy object`

                      The server decides each tool call individually: it judges, from the tool, its input, and the session content so far, whether the call is safe to execute or high-risk, and evaluates it to allow when judged safe and to deny when judged high-risk. A call the server cannot reach a judgement on evaluates to ask, or for some causes to deny, for example when the organization is out of credits or has reached a spend limit.

                - `BetaManagedAgentsGrepToolConfig object`

                  Configuration for the grep tool.

                  - `type: "grep"`

                  - `enabled: boolean`

                  - `name: "grep"`

                  - `permission_policy: BetaManagedAgentsAlwaysAllowPolicy or BetaManagedAgentsAlwaysAskPolicy or BetaManagedAgentsAutoPolicy`

                    Permission policy for tool execution.

                    - `BetaManagedAgentsAlwaysAllowPolicy object`

                      Tool calls are automatically approved without user confirmation.

                    - `BetaManagedAgentsAlwaysAskPolicy object`

                      Tool calls require user confirmation before execution.

                    - `BetaManagedAgentsAutoPolicy object`

                      The server decides each tool call individually: it judges, from the tool, its input, and the session content so far, whether the call is safe to execute or high-risk, and evaluates it to allow when judged safe and to deny when judged high-risk. A call the server cannot reach a judgement on evaluates to ask, or for some causes to deny, for example when the organization is out of credits or has reached a spend limit.

                - `BetaManagedAgentsWebFetchToolConfig object`

                  Configuration for the web_fetch tool.

                  - `type: "web_fetch"`

                  - `enabled: boolean`

                  - `name: "web_fetch"`

                  - `permission_policy: BetaManagedAgentsAlwaysAllowPolicy or BetaManagedAgentsAlwaysAskPolicy or BetaManagedAgentsAutoPolicy`

                    Permission policy for tool execution.

                    - `BetaManagedAgentsAlwaysAllowPolicy object`

                      Tool calls are automatically approved without user confirmation.

                    - `BetaManagedAgentsAlwaysAskPolicy object`

                      Tool calls require user confirmation before execution.

                    - `BetaManagedAgentsAutoPolicy object`

                      The server decides each tool call individually: it judges, from the tool, its input, and the session content so far, whether the call is safe to execute or high-risk, and evaluates it to allow when judged safe and to deny when judged high-risk. A call the server cannot reach a judgement on evaluates to ask, or for some causes to deny, for example when the organization is out of credits or has reached a spend limit.

                  - `url_sources: BetaManagedAgentsWebFetchURLSources or null`

                    Which sources contribute URLs the tool may fetch, always in the object form. Null when not set, which allows every source.

                    - `client_tool_results: BetaManagedAgentsWebFetchURLSourceToolFilter or null`

                      Which custom tools' results contribute URLs that may be fetched. Null when not set, which allows every custom tool's results.

                      - `BetaManagedAgentsWebFetchURLSourceAll object`

                        Every URL from this source may be fetched. This is the default.

                        - `type: "all"`

                      - `BetaManagedAgentsWebFetchURLSourceNone object`

                        This source contributes no URLs that may be fetched.

                        - `type: "none"`

                      - `BetaManagedAgentsWebFetchURLSourceOnly object`

                        Only the named tools' results contribute URLs that may be fetched.

                        - `type: "only"`

                        - `tools: array of BetaManagedAgentsWebFetchURLSourceToolReference`

                          The tools whose results contribute. Between 1 and 128 entries, each with a different name. An empty list is rejected; use "none" to allow no tool's results.

                          - `type: "tool_reference"`

                            Must be "tool_reference".

                          - `name: string`

                            Name of the tool. Compared exactly, so upper and lower case letters are different.

                            minLength: 1, maxLength: 128

                      - `BetaManagedAgentsWebFetchURLSourceExcept object`

                        Every tool's results contribute URLs that may be fetched, except the named tools' results.

                        - `type: "except"`

                        - `tools: array of BetaManagedAgentsWebFetchURLSourceToolReference`

                          The tools whose results do not contribute. Between 1 and 128 entries, each with a different name. An empty list is rejected; use "all" to leave out no tool's results.

                          - `type: "tool_reference"`

                            Must be "tool_reference".

                          - `name: string`

                            Name of the tool. Compared exactly, so upper and lower case letters are different.

                            minLength: 1, maxLength: 128

                    - `server_tool_results: BetaManagedAgentsWebFetchURLSourceToolFilter or null`

                      Which of the web_search and web_fetch tools' results contribute URLs that may be fetched. Null when not set, which allows both.

                    - `user_input: BetaManagedAgentsWebFetchURLSourceUserInput or null`

                      Whether URLs in the text of user messages may be fetched. Null when not set, which allows them.

                      - `BetaManagedAgentsWebFetchURLSourceAll object`

                        Every URL from this source may be fetched. This is the default.

                      - `BetaManagedAgentsWebFetchURLSourceNone object`

                        This source contributes no URLs that may be fetched.

                  - `allowed_domains: optional array of string`

                  - `blocked_domains: optional array of string`

                  - `max_content_tokens: optional number or null`

                    format: int32

                - `BetaManagedAgentsWebSearchToolConfig object`

                  Configuration for the web_search tool.

                  - `type: "web_search"`

                  - `enabled: boolean`

                  - `name: "web_search"`

                  - `permission_policy: BetaManagedAgentsAlwaysAllowPolicy or BetaManagedAgentsAlwaysAskPolicy or BetaManagedAgentsAutoPolicy`

                    Permission policy for tool execution.

                    - `BetaManagedAgentsAlwaysAllowPolicy object`

                      Tool calls are automatically approved without user confirmation.

                    - `BetaManagedAgentsAlwaysAskPolicy object`

                      Tool calls require user confirmation before execution.

                    - `BetaManagedAgentsAutoPolicy object`

                      The server decides each tool call individually: it judges, from the tool, its input, and the session content so far, whether the call is safe to execute or high-risk, and evaluates it to allow when judged safe and to deny when judged high-risk. A call the server cannot reach a judgement on evaluates to ask, or for some causes to deny, for example when the organization is out of credits or has reached a spend limit.

                  - `allowed_domains: optional array of string`

                  - `blocked_domains: optional array of string`

                  - `user_location: optional BetaManagedAgentsUserLocation or null`

                    Approximate user location for search result localization.

                    - `type: "approximate"`

                      Location precision. Only "approximate" is supported.

                    - `city: optional string or null`

                      City name.

                      minLength: 1, maxLength: 255

                    - `country: optional string or null`

                      Two-letter ISO 3166-1 country code, uppercase.

                      pattern: ^[A-Z]{2}$

                    - `region: optional string or null`

                      Region or state name.

                      minLength: 1, maxLength: 255

                    - `timezone: optional string or null`

                      IANA timezone identifier, e.g. "America/Los_Angeles".

                      minLength: 1, maxLength: 255

              - `default_config: BetaManagedAgentsAgentToolsetDefaultConfig`

                Resolved default configuration for agent tools.

                - `enabled: boolean`

                - `permission_policy: BetaManagedAgentsAlwaysAllowPolicy or BetaManagedAgentsAlwaysAskPolicy or BetaManagedAgentsAutoPolicy`

                  Permission policy for tool execution.

                  - `BetaManagedAgentsAlwaysAllowPolicy object`

                    Tool calls are automatically approved without user confirmation.

                  - `BetaManagedAgentsAlwaysAskPolicy object`

                    Tool calls require user confirmation before execution.

                  - `BetaManagedAgentsAutoPolicy object`

                    The server decides each tool call individually: it judges, from the tool, its input, and the session content so far, whether the call is safe to execute or high-risk, and evaluates it to allow when judged safe and to deny when judged high-risk. A call the server cannot reach a judgement on evaluates to ask, or for some causes to deny, for example when the organization is out of credits or has reached a spend limit.

            - `BetaManagedAgentsMCPToolset object`

              - `type: "mcp_toolset"`

              - `configs: array of BetaManagedAgentsMCPToolConfig`

                - `enabled: boolean`

                - `name: string`

                - `permission_policy: BetaManagedAgentsAlwaysAllowPolicy or BetaManagedAgentsAlwaysAskPolicy or BetaManagedAgentsAutoPolicy`

                  Permission policy for tool execution.

                  - `BetaManagedAgentsAlwaysAllowPolicy object`

                    Tool calls are automatically approved without user confirmation.

                  - `BetaManagedAgentsAlwaysAskPolicy object`

                    Tool calls require user confirmation before execution.

                  - `BetaManagedAgentsAutoPolicy object`

                    The server decides each tool call individually: it judges, from the tool, its input, and the session content so far, whether the call is safe to execute or high-risk, and evaluates it to allow when judged safe and to deny when judged high-risk. A call the server cannot reach a judgement on evaluates to ask, or for some causes to deny, for example when the organization is out of credits or has reached a spend limit.

              - `default_config: BetaManagedAgentsMCPToolsetDefaultConfig`

                Resolved default configuration for all tools from an MCP server.

                - `enabled: boolean`

                - `permission_policy: BetaManagedAgentsAlwaysAllowPolicy or BetaManagedAgentsAlwaysAskPolicy or BetaManagedAgentsAutoPolicy`

                  Permission policy for tool execution.

                  - `BetaManagedAgentsAlwaysAllowPolicy object`

                    Tool calls are automatically approved without user confirmation.

                  - `BetaManagedAgentsAlwaysAskPolicy object`

                    Tool calls require user confirmation before execution.

                  - `BetaManagedAgentsAutoPolicy object`

                    The server decides each tool call individually: it judges, from the tool, its input, and the session content so far, whether the call is safe to execute or high-risk, and evaluates it to allow when judged safe and to deny when judged high-risk. A call the server cannot reach a judgement on evaluates to ask, or for some causes to deny, for example when the organization is out of credits or has reached a spend limit.

              - `mcp_server_name: string`

            - `BetaManagedAgentsCustomTool object`

              A custom tool as returned in API responses.

              - `type: "custom"`

              - `description: string`

              - `input_schema: BetaManagedAgentsCustomToolInputSchema`

                JSON Schema for custom tool input parameters.

                - `type: "object"`

                - `properties: optional map[unknown] or null`

                - `required: optional array of string or null`

              - `name: string`

              - `permission_policy: optional BetaManagedAgentsAlwaysAllowPolicy or BetaManagedAgentsAlwaysAskPolicy or BetaManagedAgentsAutoPolicy`

                Permission policy for this tool. Can be absent when none was set, which means always_allow.

                - `BetaManagedAgentsAlwaysAllowPolicy object`

                  Tool calls are automatically approved without user confirmation.

                - `BetaManagedAgentsAlwaysAskPolicy object`

                  Tool calls require user confirmation before execution.

                - `BetaManagedAgentsAutoPolicy object`

                  The server decides each tool call individually: it judges, from the tool, its input, and the session content so far, whether the call is safe to execute or high-risk, and evaluates it to allow when judged safe and to deny when judged high-risk. A call the server cannot reach a judgement on evaluates to ask, or for some causes to deny, for example when the organization is out of credits or has reached a spend limit.

          - `version: number`

            format: int32

        - `BetaManagedAgentsAdvisor object`

          Platform advisor roster entry: a model the session's primary thread may consult mid-turn.

          - `type: "advisor"`

          - `model: string`

            The advisor model id.

    - `BetaManagedAgentsSessionMultiagent20261001 object`

      Resolved multiagent configuration with three members, as copied to the `session` at creation.

      - `type: "multiagent_20261001"`

      - `advisor: BetaManagedAgentsMultiagentAdvisor`

        Whether the session's primary thread can consult an advisor model.

        - `BetaManagedAgentsMultiagentAdvisorEnabled object`

          The session's primary thread can consult `model` mid-turn.

          - `type: "enabled"`

          - `model: string`

            The advisor model id.

        - `BetaManagedAgentsMultiagentAdvisorDisabled object`

          The agent has no advisor.

          - `type: "disabled"`

      - `subagents: BetaManagedAgentsSessionMultiagentSubagents`

        Whether the agent can spawn session threads.

        - `BetaManagedAgentsSessionMultiagentSubagentsEnabled object`

          The agent can spawn session threads.

          - `type: "enabled"`

          - `inline_agents: BetaManagedAgentsMultiagentInlineAgents`

            Whether the agent can define inline agents, which are not saved, when it spawns session threads.

            - `BetaManagedAgentsMultiagentInlineAgentsEnabled object`

              The agent can define inline agents.

              - `type: "enabled"`

            - `BetaManagedAgentsMultiagentInlineAgentsDisabled object`

              The agent cannot define inline agents.

              - `type: "disabled"`

          - `predefined_agents: array of BetaManagedAgentsSessionThreadAgent`

            Full `agent` definitions of the predefined agents, which are saved agents that this agent can spawn as session threads.

            - `type: "agent"`

            - `id: string`

            - `description: string or null`

            - `execution_identity: BetaManagedAgentsExecutionIdentity`

              Execution principal snapshotted from the agent at session creation. Always present; `{"type": "service_account"}` when runs carry no customer-named principal.

            - `mcp_servers: array of BetaManagedAgentsMCPServerURLDefinition`

            - `model: BetaManagedAgentsModelConfig`

              Model identifier and configuration.

            - `name: string`

            - `skills: array of BetaManagedAgentsAnthropicSkill or BetaManagedAgentsCustomSkill`

            - `system: string or null`

            - `tools: array of BetaManagedAgentsAgentToolset20260401 or BetaManagedAgentsMCPToolset or BetaManagedAgentsCustomTool`

            - `version: number`

              format: int32

        - `BetaManagedAgentsMultiagentSubagentsDisabled object`

          The agent cannot spawn session threads.

          - `type: "disabled"`

      - `workflows: BetaManagedAgentsSessionMultiagentWorkflows`

        Whether the agent can start workflow runs.

        - `BetaManagedAgentsSessionMultiagentWorkflowsEnabled object`

          The agent can start workflow runs.

          - `type: "enabled"`

          - `inline_agents: BetaManagedAgentsMultiagentInlineAgents`

            Whether a run's plan can define inline agents, which are not saved.

          - `predefined_agents: array of BetaManagedAgentsSessionThreadAgent`

            Full `agent` definitions of the predefined agents, which are saved agents that a run's plan can use.

            - `type: "agent"`

            - `id: string`

            - `description: string or null`

            - `execution_identity: BetaManagedAgentsExecutionIdentity`

              Execution principal snapshotted from the agent at session creation. Always present; `{"type": "service_account"}` when runs carry no customer-named principal.

            - `mcp_servers: array of BetaManagedAgentsMCPServerURLDefinition`

            - `model: BetaManagedAgentsModelConfig`

              Model identifier and configuration.

            - `name: string`

            - `skills: array of BetaManagedAgentsAnthropicSkill or BetaManagedAgentsCustomSkill`

            - `system: string or null`

            - `tools: array of BetaManagedAgentsAgentToolset20260401 or BetaManagedAgentsMCPToolset or BetaManagedAgentsCustomTool`

            - `version: number`

              format: int32

        - `BetaManagedAgentsMultiagentWorkflowsDisabled object`

          The agent cannot start workflow runs.

          - `type: "disabled"`

  - `name: string`

  - `skills: array of BetaManagedAgentsAnthropicSkill or BetaManagedAgentsCustomSkill`

    - `BetaManagedAgentsAnthropicSkill object`

      A resolved Anthropic-managed skill.

    - `BetaManagedAgentsCustomSkill object`

      A resolved user-created custom skill.

  - `system: string or null`

  - `tools: array of BetaManagedAgentsAgentToolset20260401 or BetaManagedAgentsMCPToolset or BetaManagedAgentsCustomTool`

    - `BetaManagedAgentsAgentToolset20260401 object`

    - `BetaManagedAgentsMCPToolset object`

    - `BetaManagedAgentsCustomTool object`

      A custom tool as returned in API responses.

  - `version: number`

    format: int32

### Beta Managed Agents Session Agent Update

- `BetaManagedAgentsSessionAgentUpdate object`

  Mid-session agent configuration update. Only `tools` and `mcp_servers` are updatable. Full replacement: the provided array becomes the new value. To preserve existing entries, GET the session, modify the array, and POST it back.

  - `mcp_servers: optional array of BetaManagedAgentsURLMCPServerParams`

    Replacement MCP server list. Full replacement: the provided array becomes the new value. Send an empty array to clear; omit to preserve.

    - `type: "url"`

    - `name: string`

      Unique name for this server, referenced by mcp_toolset configurations. 1-255 characters.

      minLength: 1, maxLength: 255

    - `url: string`

      Endpoint URL for the MCP server.

      maxLength: 2048

  - `tools: optional array of BetaManagedAgentsAgentToolset20260401Params or BetaManagedAgentsMCPToolsetParams or BetaManagedAgentsCustomToolParams`

    Replacement tool list. Full replacement: the provided array becomes the new value. Send an empty array to clear; omit to preserve.

    - `BetaManagedAgentsAgentToolset20260401Params object`

      Configuration for built-in agent tools. Use this to enable or disable groups of tools available to the agent.

      - `type: "agent_toolset_20260401"`

      - `configs: optional array of BetaManagedAgentsAgentToolConfigParams`

        Per-tool configuration overrides.

        - `BetaManagedAgentsBashToolConfigParams object`

          Configuration override for the bash tool.

          - `type: optional "bash"`

          - `name: "bash"`

            Must be "bash".

          - `enabled: optional boolean or null`

            Whether this tool is enabled and available to Claude. Overrides the default_config setting.

          - `permission_policy: optional BetaManagedAgentsAlwaysAllowPolicy or BetaManagedAgentsAlwaysAskPolicy or BetaManagedAgentsAutoPolicy or null`

            Permission policy for this tool. Controls whether tool calls are auto-approved or require confirmation.

            - `BetaManagedAgentsAlwaysAllowPolicy object`

              Tool calls are automatically approved without user confirmation.

              - `type: "always_allow"`

            - `BetaManagedAgentsAlwaysAskPolicy object`

              Tool calls require user confirmation before execution.

              - `type: "always_ask"`

            - `BetaManagedAgentsAutoPolicy object`

              The server decides each tool call individually: it judges, from the tool, its input, and the session content so far, whether the call is safe to execute or high-risk, and evaluates it to allow when judged safe and to deny when judged high-risk. A call the server cannot reach a judgement on evaluates to ask, or for some causes to deny, for example when the organization is out of credits or has reached a spend limit.

              - `type: "auto"`

        - `BetaManagedAgentsEditToolConfigParams object`

          Configuration override for the edit tool.

          - `type: optional "edit"`

          - `name: "edit"`

            Must be "edit".

          - `enabled: optional boolean or null`

            Whether this tool is enabled and available to Claude. Overrides the default_config setting.

          - `permission_policy: optional BetaManagedAgentsAlwaysAllowPolicy or BetaManagedAgentsAlwaysAskPolicy or BetaManagedAgentsAutoPolicy or null`

            Permission policy for this tool. Controls whether tool calls are auto-approved or require confirmation.

            - `BetaManagedAgentsAlwaysAllowPolicy object`

              Tool calls are automatically approved without user confirmation.

            - `BetaManagedAgentsAlwaysAskPolicy object`

              Tool calls require user confirmation before execution.

            - `BetaManagedAgentsAutoPolicy object`

              The server decides each tool call individually: it judges, from the tool, its input, and the session content so far, whether the call is safe to execute or high-risk, and evaluates it to allow when judged safe and to deny when judged high-risk. A call the server cannot reach a judgement on evaluates to ask, or for some causes to deny, for example when the organization is out of credits or has reached a spend limit.

        - `BetaManagedAgentsReadToolConfigParams object`

          Configuration override for the read tool.

          - `type: optional "read"`

          - `name: "read"`

            Must be "read".

          - `enabled: optional boolean or null`

            Whether this tool is enabled and available to Claude. Overrides the default_config setting.

          - `permission_policy: optional BetaManagedAgentsAlwaysAllowPolicy or BetaManagedAgentsAlwaysAskPolicy or BetaManagedAgentsAutoPolicy or null`

            Permission policy for this tool. Controls whether tool calls are auto-approved or require confirmation.

            - `BetaManagedAgentsAlwaysAllowPolicy object`

              Tool calls are automatically approved without user confirmation.

            - `BetaManagedAgentsAlwaysAskPolicy object`

              Tool calls require user confirmation before execution.

            - `BetaManagedAgentsAutoPolicy object`

              The server decides each tool call individually: it judges, from the tool, its input, and the session content so far, whether the call is safe to execute or high-risk, and evaluates it to allow when judged safe and to deny when judged high-risk. A call the server cannot reach a judgement on evaluates to ask, or for some causes to deny, for example when the organization is out of credits or has reached a spend limit.

        - `BetaManagedAgentsWriteToolConfigParams object`

          Configuration override for the write tool.

          - `type: optional "write"`

          - `name: "write"`

            Must be "write".

          - `enabled: optional boolean or null`

            Whether this tool is enabled and available to Claude. Overrides the default_config setting.

          - `permission_policy: optional BetaManagedAgentsAlwaysAllowPolicy or BetaManagedAgentsAlwaysAskPolicy or BetaManagedAgentsAutoPolicy or null`

            Permission policy for this tool. Controls whether tool calls are auto-approved or require confirmation.

            - `BetaManagedAgentsAlwaysAllowPolicy object`

              Tool calls are automatically approved without user confirmation.

            - `BetaManagedAgentsAlwaysAskPolicy object`

              Tool calls require user confirmation before execution.

            - `BetaManagedAgentsAutoPolicy object`

              The server decides each tool call individually: it judges, from the tool, its input, and the session content so far, whether the call is safe to execute or high-risk, and evaluates it to allow when judged safe and to deny when judged high-risk. A call the server cannot reach a judgement on evaluates to ask, or for some causes to deny, for example when the organization is out of credits or has reached a spend limit.

        - `BetaManagedAgentsGlobToolConfigParams object`

          Configuration override for the glob tool.

          - `type: optional "glob"`

          - `name: "glob"`

            Must be "glob".

          - `enabled: optional boolean or null`

            Whether this tool is enabled and available to Claude. Overrides the default_config setting.

          - `permission_policy: optional BetaManagedAgentsAlwaysAllowPolicy or BetaManagedAgentsAlwaysAskPolicy or BetaManagedAgentsAutoPolicy or null`

            Permission policy for this tool. Controls whether tool calls are auto-approved or require confirmation.

            - `BetaManagedAgentsAlwaysAllowPolicy object`

              Tool calls are automatically approved without user confirmation.

            - `BetaManagedAgentsAlwaysAskPolicy object`

              Tool calls require user confirmation before execution.

            - `BetaManagedAgentsAutoPolicy object`

              The server decides each tool call individually: it judges, from the tool, its input, and the session content so far, whether the call is safe to execute or high-risk, and evaluates it to allow when judged safe and to deny when judged high-risk. A call the server cannot reach a judgement on evaluates to ask, or for some causes to deny, for example when the organization is out of credits or has reached a spend limit.

        - `BetaManagedAgentsGrepToolConfigParams object`

          Configuration override for the grep tool.

          - `type: optional "grep"`

          - `name: "grep"`

            Must be "grep".

          - `enabled: optional boolean or null`

            Whether this tool is enabled and available to Claude. Overrides the default_config setting.

          - `permission_policy: optional BetaManagedAgentsAlwaysAllowPolicy or BetaManagedAgentsAlwaysAskPolicy or BetaManagedAgentsAutoPolicy or null`

            Permission policy for this tool. Controls whether tool calls are auto-approved or require confirmation.

            - `BetaManagedAgentsAlwaysAllowPolicy object`

              Tool calls are automatically approved without user confirmation.

            - `BetaManagedAgentsAlwaysAskPolicy object`

              Tool calls require user confirmation before execution.

            - `BetaManagedAgentsAutoPolicy object`

              The server decides each tool call individually: it judges, from the tool, its input, and the session content so far, whether the call is safe to execute or high-risk, and evaluates it to allow when judged safe and to deny when judged high-risk. A call the server cannot reach a judgement on evaluates to ask, or for some causes to deny, for example when the organization is out of credits or has reached a spend limit.

        - `BetaManagedAgentsWebFetchToolConfigParams object`

          Configuration override for the web_fetch tool.

          - `type: optional "web_fetch"`

          - `name: "web_fetch"`

            Must be "web_fetch".

          - `allowed_domains: optional array of string`

            Only fetch URLs whose host is one of these domains or a subdomain of one. Each entry is a plain hostname like "docs.example.com" (no scheme, port, or path). At most 64 entries; an empty list is rejected (omit the field instead). Cannot be combined with blocked_domains.

          - `blocked_domains: optional array of string`

            Never fetch URLs whose host is one of these domains or a subdomain of one. Each entry is a plain hostname like "ads.example.com" (no scheme, port, or path). At most 64 entries; an empty list is rejected (omit the field instead). Cannot be combined with allowed_domains.

          - `enabled: optional boolean or null`

            Whether this tool is enabled and available to Claude. Overrides the default_config setting.

          - `max_content_tokens: optional number or null`

            Maximum number of tokens of fetched text content to include in context per call. Does not apply to binary content such as PDFs.

            format: int32

          - `permission_policy: optional BetaManagedAgentsAlwaysAllowPolicy or BetaManagedAgentsAlwaysAskPolicy or BetaManagedAgentsAutoPolicy or null`

            Permission policy for this tool. Controls whether tool calls are auto-approved or require confirmation.

            - `BetaManagedAgentsAlwaysAllowPolicy object`

              Tool calls are automatically approved without user confirmation.

            - `BetaManagedAgentsAlwaysAskPolicy object`

              Tool calls require user confirmation before execution.

            - `BetaManagedAgentsAutoPolicy object`

              The server decides each tool call individually: it judges, from the tool, its input, and the session content so far, whether the call is safe to execute or high-risk, and evaluates it to allow when judged safe and to deny when judged high-risk. A call the server cannot reach a judgement on evaluates to ask, or for some causes to deny, for example when the organization is out of credits or has reached a spend limit.

          - `url_sources: optional BetaManagedAgentsWebFetchURLSourcesParams or null`

            Which sources contribute URLs the tool may fetch. Omit to allow every source.

            - `client_tool_results: optional BetaManagedAgentsWebFetchURLSourceToolFilterParams or null`

              Which custom tools' results contribute URLs that may be fetched: "all" (the default), "none", or an only or except list. Each name in a list must be a custom tool in the same tools array.

              - `BetaManagedAgentsWebFetchURLSourceShorthand = "all" or "none"`

                String form of a url_sources value that has no field other than its type: "all" means {"type": "all"} and "none" means {"type": "none"}.

                - `"all"`

                - `"none"`

              - `BetaManagedAgentsWebFetchURLSourceToolFilter = BetaManagedAgentsWebFetchURLSourceAll or BetaManagedAgentsWebFetchURLSourceNone or BetaManagedAgentsWebFetchURLSourceOnly or BetaManagedAgentsWebFetchURLSourceExcept`

                Which tools' results contribute URLs that may be fetched.

                - `BetaManagedAgentsWebFetchURLSourceAll object`

                  Every URL from this source may be fetched. This is the default.

                  - `type: "all"`

                - `BetaManagedAgentsWebFetchURLSourceNone object`

                  This source contributes no URLs that may be fetched.

                  - `type: "none"`

                - `BetaManagedAgentsWebFetchURLSourceOnly object`

                  Only the named tools' results contribute URLs that may be fetched.

                  - `type: "only"`

                  - `tools: array of BetaManagedAgentsWebFetchURLSourceToolReference`

                    The tools whose results contribute. Between 1 and 128 entries, each with a different name. An empty list is rejected; use "none" to allow no tool's results.

                    - `type: "tool_reference"`

                      Must be "tool_reference".

                    - `name: string`

                      Name of the tool. Compared exactly, so upper and lower case letters are different.

                      minLength: 1, maxLength: 128

                - `BetaManagedAgentsWebFetchURLSourceExcept object`

                  Every tool's results contribute URLs that may be fetched, except the named tools' results.

                  - `type: "except"`

                  - `tools: array of BetaManagedAgentsWebFetchURLSourceToolReference`

                    The tools whose results do not contribute. Between 1 and 128 entries, each with a different name. An empty list is rejected; use "all" to leave out no tool's results.

                    - `type: "tool_reference"`

                      Must be "tool_reference".

                    - `name: string`

                      Name of the tool. Compared exactly, so upper and lower case letters are different.

                      minLength: 1, maxLength: 128

            - `server_tool_results: optional BetaManagedAgentsWebFetchURLSourceToolFilterParams or null`

              Which of the web_search and web_fetch tools' results contribute URLs that may be fetched: "all" (the default), "none", or an only or except list. Each name in a list must be "web_search" or "web_fetch".

            - `user_input: optional BetaManagedAgentsWebFetchURLSourceUserInputParams or null`

              Whether URLs in the text of user messages may be fetched: "all" (the default) or "none".

              - `BetaManagedAgentsWebFetchURLSourceShorthand = "all" or "none"`

                String form of a url_sources value that has no field other than its type: "all" means {"type": "all"} and "none" means {"type": "none"}.

              - `BetaManagedAgentsWebFetchURLSourceUserInput = BetaManagedAgentsWebFetchURLSourceAll or BetaManagedAgentsWebFetchURLSourceNone`

                Whether URLs in the text of user messages may be fetched.

                - `BetaManagedAgentsWebFetchURLSourceAll object`

                  Every URL from this source may be fetched. This is the default.

                - `BetaManagedAgentsWebFetchURLSourceNone object`

                  This source contributes no URLs that may be fetched.

        - `BetaManagedAgentsWebSearchToolConfigParams object`

          Configuration override for the web_search tool.

          - `type: optional "web_search"`

          - `name: "web_search"`

            Must be "web_search".

          - `allowed_domains: optional array of string`

            Only return search results whose host is one of these domains or a subdomain of one. Each entry is a plain hostname like "docs.example.com" (no scheme or port; an optional path suffix is accepted). At most 64 entries; an empty list is rejected (omit the field instead). Cannot be combined with blocked_domains.

          - `blocked_domains: optional array of string`

            Never return search results whose host is one of these domains or a subdomain of one. Each entry is a plain hostname like "ads.example.com" (no scheme or port; an optional path suffix is accepted). At most 64 entries; an empty list is rejected (omit the field instead). Cannot be combined with allowed_domains.

          - `enabled: optional boolean or null`

            Whether this tool is enabled and available to Claude. Overrides the default_config setting.

          - `permission_policy: optional BetaManagedAgentsAlwaysAllowPolicy or BetaManagedAgentsAlwaysAskPolicy or BetaManagedAgentsAutoPolicy or null`

            Permission policy for this tool. Controls whether tool calls are auto-approved or require confirmation.

            - `BetaManagedAgentsAlwaysAllowPolicy object`

              Tool calls are automatically approved without user confirmation.

            - `BetaManagedAgentsAlwaysAskPolicy object`

              Tool calls require user confirmation before execution.

            - `BetaManagedAgentsAutoPolicy object`

              The server decides each tool call individually: it judges, from the tool, its input, and the session content so far, whether the call is safe to execute or high-risk, and evaluates it to allow when judged safe and to deny when judged high-risk. A call the server cannot reach a judgement on evaluates to ask, or for some causes to deny, for example when the organization is out of credits or has reached a spend limit.

          - `user_location: optional BetaManagedAgentsUserLocation or null`

            Approximate user location for search result localization.

            - `type: "approximate"`

              Location precision. Only "approximate" is supported.

            - `city: optional string or null`

              City name.

              minLength: 1, maxLength: 255

            - `country: optional string or null`

              Two-letter ISO 3166-1 country code, uppercase.

              pattern: ^[A-Z]{2}$

            - `region: optional string or null`

              Region or state name.

              minLength: 1, maxLength: 255

            - `timezone: optional string or null`

              IANA timezone identifier, e.g. "America/Los_Angeles".

              minLength: 1, maxLength: 255

      - `default_config: optional BetaManagedAgentsAgentToolsetDefaultConfigParams or null`

        Default configuration applied to all tools in this set.

        - `enabled: optional boolean or null`

          Whether tools are enabled and available to Claude by default. Defaults to true if not specified.

        - `permission_policy: optional BetaManagedAgentsAlwaysAllowPolicy or BetaManagedAgentsAlwaysAskPolicy or BetaManagedAgentsAutoPolicy or null`

          Default permission policy for tools. Controls whether tool calls are auto-approved or require confirmation.

          - `BetaManagedAgentsAlwaysAllowPolicy object`

            Tool calls are automatically approved without user confirmation.

          - `BetaManagedAgentsAlwaysAskPolicy object`

            Tool calls require user confirmation before execution.

          - `BetaManagedAgentsAutoPolicy object`

            The server decides each tool call individually: it judges, from the tool, its input, and the session content so far, whether the call is safe to execute or high-risk, and evaluates it to allow when judged safe and to deny when judged high-risk. A call the server cannot reach a judgement on evaluates to ask, or for some causes to deny, for example when the organization is out of credits or has reached a spend limit.

    - `BetaManagedAgentsMCPToolsetParams object`

      Configuration for tools from an MCP server defined in `mcp_servers`.

      - `type: "mcp_toolset"`

      - `mcp_server_name: string`

        Name of the MCP server. Must match a server name from the mcp_servers array. 1-255 characters.

        minLength: 1, maxLength: 255

      - `configs: optional array of BetaManagedAgentsMCPToolConfigParams`

        Per-tool configuration overrides.

        - `name: string`

          Name of the MCP tool to configure. 1-128 characters.

          minLength: 1, maxLength: 128

        - `enabled: optional boolean or null`

          Whether this tool is enabled. Overrides the `default_config` setting.

        - `permission_policy: optional BetaManagedAgentsAlwaysAllowPolicy or BetaManagedAgentsAlwaysAskPolicy or BetaManagedAgentsAutoPolicy or null`

          Permission policy for this tool. Overrides the `default_config` setting.

          - `BetaManagedAgentsAlwaysAllowPolicy object`

            Tool calls are automatically approved without user confirmation.

          - `BetaManagedAgentsAlwaysAskPolicy object`

            Tool calls require user confirmation before execution.

          - `BetaManagedAgentsAutoPolicy object`

            The server decides each tool call individually: it judges, from the tool, its input, and the session content so far, whether the call is safe to execute or high-risk, and evaluates it to allow when judged safe and to deny when judged high-risk. A call the server cannot reach a judgement on evaluates to ask, or for some causes to deny, for example when the organization is out of credits or has reached a spend limit.

      - `default_config: optional BetaManagedAgentsMCPToolsetDefaultConfigParams or null`

        Default configuration for all tools from this server.

        - `enabled: optional boolean or null`

          Whether tools are enabled by default. Defaults to true if not specified.

        - `permission_policy: optional BetaManagedAgentsAlwaysAllowPolicy or BetaManagedAgentsAlwaysAskPolicy or BetaManagedAgentsAutoPolicy or null`

          Default permission policy for tools from this server.

          - `BetaManagedAgentsAlwaysAllowPolicy object`

            Tool calls are automatically approved without user confirmation.

          - `BetaManagedAgentsAlwaysAskPolicy object`

            Tool calls require user confirmation before execution.

          - `BetaManagedAgentsAutoPolicy object`

            The server decides each tool call individually: it judges, from the tool, its input, and the session content so far, whether the call is safe to execute or high-risk, and evaluates it to allow when judged safe and to deny when judged high-risk. A call the server cannot reach a judgement on evaluates to ask, or for some causes to deny, for example when the organization is out of credits or has reached a spend limit.

    - `BetaManagedAgentsCustomToolParams object`

      A custom tool that the API client runs rather than the agent. Calls reach the client as `agent.custom_tool_use` events, and each event says what the client does next. The tool's `permission_policy` sets how the server decides each call: it allows the call (`always_allow`), asks for a `user.tool_confirmation` first (`always_ask`), or judges each call and can allow it, ask or refuse it (`auto`).

      - `type: "custom"`

      - `description: string`

        Description of what the tool does, shown to the agent to help it decide when to use the tool.

        minLength: 1

      - `input_schema: BetaManagedAgentsCustomToolInputSchema`

        JSON Schema defining the expected input parameters for the tool.

        - `type: "object"`

        - `properties: optional map[unknown] or null`

        - `required: optional array of string or null`

      - `name: string`

        Unique name for the tool. 1-128 characters; letters, digits, underscores, and hyphens.

        minLength: 1, maxLength: 128, pattern: ^[a-zA-Z0-9_-]{1,128}$

      - `permission_policy: optional BetaManagedAgentsAlwaysAllowPolicy or BetaManagedAgentsAlwaysAskPolicy or BetaManagedAgentsAutoPolicy or null`

        Permission policy for this tool, evaluated by the server for each call. The decision is in `evaluated_permission` on the call's `agent.custom_tool_use` event. On allow the client runs the tool and sends `user.custom_tool_result`. On ask the client first answers with `user.tool_confirmation` naming the event id and, if it allowed the call, runs the tool and sends `user.custom_tool_result` for the same id. On deny the client does not run the tool: the server closes the call with an error result itself, any result the client sends for that id has no effect, and the agent continues. Defaults to always_allow.

        - `BetaManagedAgentsAlwaysAllowPolicy object`

          Tool calls are automatically approved without user confirmation.

        - `BetaManagedAgentsAlwaysAskPolicy object`

          Tool calls require user confirmation before execution.

        - `BetaManagedAgentsAutoPolicy object`

          The server decides each tool call individually: it judges, from the tool, its input, and the session content so far, whether the call is safe to execute or high-risk, and evaluates it to allow when judged safe and to deny when judged high-risk. A call the server cannot reach a judgement on evaluates to ask, or for some causes to deny, for example when the organization is out of credits or has reached a spend limit.

### Beta Managed Agents Session Async Tools

- `BetaManagedAgentsSessionAsyncTools = BetaManagedAgentsSessionAsyncToolsEnabled or BetaManagedAgentsSessionAsyncToolsDisabled`

  Whether the agent can keep working and respond to messages while its tool calls run. Open union: clients must tolerate unknown variants.

  - `BetaManagedAgentsSessionAsyncToolsEnabled object`

    The agent can keep working while its tool calls run.

    - `type: "enabled"`

  - `BetaManagedAgentsSessionAsyncToolsDisabled object`

    The agent waits for the results of its tool calls before resuming work.

    - `type: "disabled"`

### Beta Managed Agents Session Async Tools Disabled

- `BetaManagedAgentsSessionAsyncToolsDisabled object`

  The agent waits for the results of its tool calls before resuming work.

  - `type: "disabled"`

### Beta Managed Agents Session Async Tools Disabled Params

- `BetaManagedAgentsSessionAsyncToolsDisabledParams object`

  The agent waits for the results of its tool calls before resuming work.

  - `type: "disabled"`

### Beta Managed Agents Session Async Tools Enabled

- `BetaManagedAgentsSessionAsyncToolsEnabled object`

  The agent can keep working while its tool calls run.

  - `type: "enabled"`

### Beta Managed Agents Session Async Tools Enabled Params

- `BetaManagedAgentsSessionAsyncToolsEnabledParams object`

  The agent can keep working while its tool calls run.

  - `type: "enabled"`

### Beta Managed Agents Session Async Tools Params

- `BetaManagedAgentsSessionAsyncToolsParams = BetaManagedAgentsSessionAsyncToolsEnabledParams or BetaManagedAgentsSessionAsyncToolsDisabledParams`

  Whether the agent can keep working and respond to messages while its tool calls run.

  - `BetaManagedAgentsSessionAsyncToolsEnabledParams object`

    The agent can keep working while its tool calls run.

    - `type: "enabled"`

  - `BetaManagedAgentsSessionAsyncToolsDisabledParams object`

    The agent waits for the results of its tool calls before resuming work.

    - `type: "disabled"`

### Beta Managed Agents Session Multiagent

- `BetaManagedAgentsSessionMultiagent = BetaManagedAgentsSessionMultiagentCoordinator or BetaManagedAgentsSessionMultiagent20261001`

  Resolved multiagent orchestration configuration as returned on a `session`.

  - `BetaManagedAgentsSessionMultiagentCoordinator object`

    Resolved coordinator topology with full agent definitions for each roster member.

    - `type: "coordinator"`

    - `agents: array of BetaManagedAgentsSessionThreadAgent or BetaManagedAgentsAdvisor`

      Full `agent` definitions the coordinator may spawn as session threads.

      - `BetaManagedAgentsSessionThreadAgent object`

        Resolved `agent` definition for a single `session_thread`. Snapshot of the agent at thread creation time. The multiagent roster is not repeated here; read it from `Session.agent`.

        - `type: "agent"`

        - `id: string`

        - `description: string or null`

        - `execution_identity: BetaManagedAgentsExecutionIdentity`

          Execution principal snapshotted from the agent at session creation. Always present; `{"type": "service_account"}` when runs carry no customer-named principal.

          - `BetaManagedAgentsAWSRoleExecutionIdentity object`

            An AWS IAM role principal as returned in API responses.

            - `type: "aws_role"`

            - `role_arn: string`

              The IAM role's ARN.

          - `BetaManagedAgentsServiceAccountExecutionIdentity object`

            The Anthropic-managed service account as returned in API responses.

            - `type: "service_account"`

        - `mcp_servers: array of BetaManagedAgentsMCPServerURLDefinition`

          - `type: "url"`

          - `name: string`

          - `url: string`

        - `model: BetaManagedAgentsModelConfig`

          Model identifier and configuration.

          - `id: BetaManagedAgentsModel`

            The model that will power your agent.

            See [models](https://docs.anthropic.com/en/docs/models-overview) for additional details and options.

            - `"claude-opus-5-6"`

              Powerful intelligence for coding, knowledge work, and long-running agents

            - `"claude-sonnet-5-6"`

              Efficient model for coding and agents

            - `"claude-fable-5-2"`

              Built for the most ambitious work in coding, enterprise workflows, and the sciences

            - `"claude-haiku-5-5"`

              Fastest model for high-volume, real-time tasks

            - `"claude-sonnet-5-5"`

              Efficient model for coding and agents

            - `"claude-opus-5-5"`

              Powerful intelligence for coding, knowledge work, and long-running agents

            - `"claude-fable-5-1"`

              Frontier intelligence for ambitious tasks across coding, scientific discovery, and enterprise workflows

            - `"claude-sonnet-5"`

              Efficient model for coding and agents

            - `"claude-fable-5"`

              Next generation of intelligence for the hardest knowledge work and coding problems

            - `"claude-opus-5"`

              Powerful intelligence for long-running agents and coding

            - `"claude-opus-4-8"`

              Powerful intelligence for long-running agents and coding

            - `"claude-opus-4-7"`

              Powerful intelligence for long-running agents and coding

            - `"claude-opus-4-6"`

              Powerful intelligence for long-running agents and coding

            - `"claude-sonnet-4-6"`

              Best combination of speed and intelligence

            - `"claude-haiku-4-5"`

            - `"claude-haiku-4-5-20251001"`

            - `"claude-opus-4-5"`

              **Deprecated**: Will reach end-of-life on January 22, 2027. Please migrate to claude-opus-5-5. Visit https://docs.anthropic.com/en/docs/resources/model-deprecations for more information.

              Powerful intelligence for long-running agents and coding

            - `"claude-opus-4-5-20251101"`

              **Deprecated**: Will reach end-of-life on January 22, 2027. Please migrate to claude-opus-5-5. Visit https://docs.anthropic.com/en/docs/resources/model-deprecations for more information.

              Powerful intelligence for long-running agents and coding

            - `string`

          - `effort: optional BetaManagedAgentsEffortLow or BetaManagedAgentsEffortMedium or BetaManagedAgentsEffortHigh or 2 more`

            How hard Claude works on each inference call. One of `low`, `medium`, `high`, `xhigh`, `max`. Always present; resolved to the per-model default at save time when not supplied.

            - `BetaManagedAgentsEffortLow object`

              Low effort. Favors latency over reasoning depth.

              - `type: "low"`

            - `BetaManagedAgentsEffortMedium object`

              Medium effort. Balances latency and reasoning depth.

              - `type: "medium"`

            - `BetaManagedAgentsEffortHigh object`

              High effort. Favors reasoning depth.

              - `type: "high"`

            - `BetaManagedAgentsEffortXHigh object`

              Extra-high effort. Not all models accept this level.

              - `type: "xhigh"`

            - `BetaManagedAgentsEffortMax object`

              Maximum effort. Favors reasoning depth over latency.

              - `type: "max"`

          - `inference_geo: optional string`

            Geographic region for model inference. When unset, requests fall through to the workspace's default_inference_geo.

          - `speed: optional "standard" or "fast"`

            Inference speed mode. `fast` provides significantly faster output token generation at premium pricing. Defaults to `standard`. Not all models support `fast`; invalid combinations are rejected at create time.

            - `"standard"`

            - `"fast"`

        - `name: string`

        - `skills: array of BetaManagedAgentsAnthropicSkill or BetaManagedAgentsCustomSkill`

          - `BetaManagedAgentsAnthropicSkill object`

            A resolved Anthropic-managed skill.

            - `type: "anthropic"`

            - `skill_id: string`

            - `version: string`

          - `BetaManagedAgentsCustomSkill object`

            A resolved user-created custom skill.

            - `type: "custom"`

            - `skill_id: string`

            - `version: string`

        - `system: string or null`

        - `tools: array of BetaManagedAgentsAgentToolset20260401 or BetaManagedAgentsMCPToolset or BetaManagedAgentsCustomTool`

          - `BetaManagedAgentsAgentToolset20260401 object`

            - `type: "agent_toolset_20260401"`

            - `configs: array of BetaManagedAgentsAgentToolConfig`

              - `BetaManagedAgentsBashToolConfig object`

                Configuration for the bash tool.

                - `type: "bash"`

                - `enabled: boolean`

                - `name: "bash"`

                - `permission_policy: BetaManagedAgentsAlwaysAllowPolicy or BetaManagedAgentsAlwaysAskPolicy or BetaManagedAgentsAutoPolicy`

                  Permission policy for tool execution.

                  - `BetaManagedAgentsAlwaysAllowPolicy object`

                    Tool calls are automatically approved without user confirmation.

                    - `type: "always_allow"`

                  - `BetaManagedAgentsAlwaysAskPolicy object`

                    Tool calls require user confirmation before execution.

                    - `type: "always_ask"`

                  - `BetaManagedAgentsAutoPolicy object`

                    The server decides each tool call individually: it judges, from the tool, its input, and the session content so far, whether the call is safe to execute or high-risk, and evaluates it to allow when judged safe and to deny when judged high-risk. A call the server cannot reach a judgement on evaluates to ask, or for some causes to deny, for example when the organization is out of credits or has reached a spend limit.

                    - `type: "auto"`

              - `BetaManagedAgentsEditToolConfig object`

                Configuration for the edit tool.

                - `type: "edit"`

                - `enabled: boolean`

                - `name: "edit"`

                - `permission_policy: BetaManagedAgentsAlwaysAllowPolicy or BetaManagedAgentsAlwaysAskPolicy or BetaManagedAgentsAutoPolicy`

                  Permission policy for tool execution.

                  - `BetaManagedAgentsAlwaysAllowPolicy object`

                    Tool calls are automatically approved without user confirmation.

                  - `BetaManagedAgentsAlwaysAskPolicy object`

                    Tool calls require user confirmation before execution.

                  - `BetaManagedAgentsAutoPolicy object`

                    The server decides each tool call individually: it judges, from the tool, its input, and the session content so far, whether the call is safe to execute or high-risk, and evaluates it to allow when judged safe and to deny when judged high-risk. A call the server cannot reach a judgement on evaluates to ask, or for some causes to deny, for example when the organization is out of credits or has reached a spend limit.

              - `BetaManagedAgentsReadToolConfig object`

                Configuration for the read tool.

                - `type: "read"`

                - `enabled: boolean`

                - `name: "read"`

                - `permission_policy: BetaManagedAgentsAlwaysAllowPolicy or BetaManagedAgentsAlwaysAskPolicy or BetaManagedAgentsAutoPolicy`

                  Permission policy for tool execution.

                  - `BetaManagedAgentsAlwaysAllowPolicy object`

                    Tool calls are automatically approved without user confirmation.

                  - `BetaManagedAgentsAlwaysAskPolicy object`

                    Tool calls require user confirmation before execution.

                  - `BetaManagedAgentsAutoPolicy object`

                    The server decides each tool call individually: it judges, from the tool, its input, and the session content so far, whether the call is safe to execute or high-risk, and evaluates it to allow when judged safe and to deny when judged high-risk. A call the server cannot reach a judgement on evaluates to ask, or for some causes to deny, for example when the organization is out of credits or has reached a spend limit.

              - `BetaManagedAgentsWriteToolConfig object`

                Configuration for the write tool.

                - `type: "write"`

                - `enabled: boolean`

                - `name: "write"`

                - `permission_policy: BetaManagedAgentsAlwaysAllowPolicy or BetaManagedAgentsAlwaysAskPolicy or BetaManagedAgentsAutoPolicy`

                  Permission policy for tool execution.

                  - `BetaManagedAgentsAlwaysAllowPolicy object`

                    Tool calls are automatically approved without user confirmation.

                  - `BetaManagedAgentsAlwaysAskPolicy object`

                    Tool calls require user confirmation before execution.

                  - `BetaManagedAgentsAutoPolicy object`

                    The server decides each tool call individually: it judges, from the tool, its input, and the session content so far, whether the call is safe to execute or high-risk, and evaluates it to allow when judged safe and to deny when judged high-risk. A call the server cannot reach a judgement on evaluates to ask, or for some causes to deny, for example when the organization is out of credits or has reached a spend limit.

              - `BetaManagedAgentsGlobToolConfig object`

                Configuration for the glob tool.

                - `type: "glob"`

                - `enabled: boolean`

                - `name: "glob"`

                - `permission_policy: BetaManagedAgentsAlwaysAllowPolicy or BetaManagedAgentsAlwaysAskPolicy or BetaManagedAgentsAutoPolicy`

                  Permission policy for tool execution.

                  - `BetaManagedAgentsAlwaysAllowPolicy object`

                    Tool calls are automatically approved without user confirmation.

                  - `BetaManagedAgentsAlwaysAskPolicy object`

                    Tool calls require user confirmation before execution.

                  - `BetaManagedAgentsAutoPolicy object`

                    The server decides each tool call individually: it judges, from the tool, its input, and the session content so far, whether the call is safe to execute or high-risk, and evaluates it to allow when judged safe and to deny when judged high-risk. A call the server cannot reach a judgement on evaluates to ask, or for some causes to deny, for example when the organization is out of credits or has reached a spend limit.

              - `BetaManagedAgentsGrepToolConfig object`

                Configuration for the grep tool.

                - `type: "grep"`

                - `enabled: boolean`

                - `name: "grep"`

                - `permission_policy: BetaManagedAgentsAlwaysAllowPolicy or BetaManagedAgentsAlwaysAskPolicy or BetaManagedAgentsAutoPolicy`

                  Permission policy for tool execution.

                  - `BetaManagedAgentsAlwaysAllowPolicy object`

                    Tool calls are automatically approved without user confirmation.

                  - `BetaManagedAgentsAlwaysAskPolicy object`

                    Tool calls require user confirmation before execution.

                  - `BetaManagedAgentsAutoPolicy object`

                    The server decides each tool call individually: it judges, from the tool, its input, and the session content so far, whether the call is safe to execute or high-risk, and evaluates it to allow when judged safe and to deny when judged high-risk. A call the server cannot reach a judgement on evaluates to ask, or for some causes to deny, for example when the organization is out of credits or has reached a spend limit.

              - `BetaManagedAgentsWebFetchToolConfig object`

                Configuration for the web_fetch tool.

                - `type: "web_fetch"`

                - `enabled: boolean`

                - `name: "web_fetch"`

                - `permission_policy: BetaManagedAgentsAlwaysAllowPolicy or BetaManagedAgentsAlwaysAskPolicy or BetaManagedAgentsAutoPolicy`

                  Permission policy for tool execution.

                  - `BetaManagedAgentsAlwaysAllowPolicy object`

                    Tool calls are automatically approved without user confirmation.

                  - `BetaManagedAgentsAlwaysAskPolicy object`

                    Tool calls require user confirmation before execution.

                  - `BetaManagedAgentsAutoPolicy object`

                    The server decides each tool call individually: it judges, from the tool, its input, and the session content so far, whether the call is safe to execute or high-risk, and evaluates it to allow when judged safe and to deny when judged high-risk. A call the server cannot reach a judgement on evaluates to ask, or for some causes to deny, for example when the organization is out of credits or has reached a spend limit.

                - `url_sources: BetaManagedAgentsWebFetchURLSources or null`

                  Which sources contribute URLs the tool may fetch, always in the object form. Null when not set, which allows every source.

                  - `client_tool_results: BetaManagedAgentsWebFetchURLSourceToolFilter or null`

                    Which custom tools' results contribute URLs that may be fetched. Null when not set, which allows every custom tool's results.

                    - `BetaManagedAgentsWebFetchURLSourceAll object`

                      Every URL from this source may be fetched. This is the default.

                      - `type: "all"`

                    - `BetaManagedAgentsWebFetchURLSourceNone object`

                      This source contributes no URLs that may be fetched.

                      - `type: "none"`

                    - `BetaManagedAgentsWebFetchURLSourceOnly object`

                      Only the named tools' results contribute URLs that may be fetched.

                      - `type: "only"`

                      - `tools: array of BetaManagedAgentsWebFetchURLSourceToolReference`

                        The tools whose results contribute. Between 1 and 128 entries, each with a different name. An empty list is rejected; use "none" to allow no tool's results.

                        - `type: "tool_reference"`

                          Must be "tool_reference".

                        - `name: string`

                          Name of the tool. Compared exactly, so upper and lower case letters are different.

                          minLength: 1, maxLength: 128

                    - `BetaManagedAgentsWebFetchURLSourceExcept object`

                      Every tool's results contribute URLs that may be fetched, except the named tools' results.

                      - `type: "except"`

                      - `tools: array of BetaManagedAgentsWebFetchURLSourceToolReference`

                        The tools whose results do not contribute. Between 1 and 128 entries, each with a different name. An empty list is rejected; use "all" to leave out no tool's results.

                        - `type: "tool_reference"`

                          Must be "tool_reference".

                        - `name: string`

                          Name of the tool. Compared exactly, so upper and lower case letters are different.

                          minLength: 1, maxLength: 128

                  - `server_tool_results: BetaManagedAgentsWebFetchURLSourceToolFilter or null`

                    Which of the web_search and web_fetch tools' results contribute URLs that may be fetched. Null when not set, which allows both.

                  - `user_input: BetaManagedAgentsWebFetchURLSourceUserInput or null`

                    Whether URLs in the text of user messages may be fetched. Null when not set, which allows them.

                    - `BetaManagedAgentsWebFetchURLSourceAll object`

                      Every URL from this source may be fetched. This is the default.

                    - `BetaManagedAgentsWebFetchURLSourceNone object`

                      This source contributes no URLs that may be fetched.

                - `allowed_domains: optional array of string`

                - `blocked_domains: optional array of string`

                - `max_content_tokens: optional number or null`

                  format: int32

              - `BetaManagedAgentsWebSearchToolConfig object`

                Configuration for the web_search tool.

                - `type: "web_search"`

                - `enabled: boolean`

                - `name: "web_search"`

                - `permission_policy: BetaManagedAgentsAlwaysAllowPolicy or BetaManagedAgentsAlwaysAskPolicy or BetaManagedAgentsAutoPolicy`

                  Permission policy for tool execution.

                  - `BetaManagedAgentsAlwaysAllowPolicy object`

                    Tool calls are automatically approved without user confirmation.

                  - `BetaManagedAgentsAlwaysAskPolicy object`

                    Tool calls require user confirmation before execution.

                  - `BetaManagedAgentsAutoPolicy object`

                    The server decides each tool call individually: it judges, from the tool, its input, and the session content so far, whether the call is safe to execute or high-risk, and evaluates it to allow when judged safe and to deny when judged high-risk. A call the server cannot reach a judgement on evaluates to ask, or for some causes to deny, for example when the organization is out of credits or has reached a spend limit.

                - `allowed_domains: optional array of string`

                - `blocked_domains: optional array of string`

                - `user_location: optional BetaManagedAgentsUserLocation or null`

                  Approximate user location for search result localization.

                  - `type: "approximate"`

                    Location precision. Only "approximate" is supported.

                  - `city: optional string or null`

                    City name.

                    minLength: 1, maxLength: 255

                  - `country: optional string or null`

                    Two-letter ISO 3166-1 country code, uppercase.

                    pattern: ^[A-Z]{2}$

                  - `region: optional string or null`

                    Region or state name.

                    minLength: 1, maxLength: 255

                  - `timezone: optional string or null`

                    IANA timezone identifier, e.g. "America/Los_Angeles".

                    minLength: 1, maxLength: 255

            - `default_config: BetaManagedAgentsAgentToolsetDefaultConfig`

              Resolved default configuration for agent tools.

              - `enabled: boolean`

              - `permission_policy: BetaManagedAgentsAlwaysAllowPolicy or BetaManagedAgentsAlwaysAskPolicy or BetaManagedAgentsAutoPolicy`

                Permission policy for tool execution.

                - `BetaManagedAgentsAlwaysAllowPolicy object`

                  Tool calls are automatically approved without user confirmation.

                - `BetaManagedAgentsAlwaysAskPolicy object`

                  Tool calls require user confirmation before execution.

                - `BetaManagedAgentsAutoPolicy object`

                  The server decides each tool call individually: it judges, from the tool, its input, and the session content so far, whether the call is safe to execute or high-risk, and evaluates it to allow when judged safe and to deny when judged high-risk. A call the server cannot reach a judgement on evaluates to ask, or for some causes to deny, for example when the organization is out of credits or has reached a spend limit.

          - `BetaManagedAgentsMCPToolset object`

            - `type: "mcp_toolset"`

            - `configs: array of BetaManagedAgentsMCPToolConfig`

              - `enabled: boolean`

              - `name: string`

              - `permission_policy: BetaManagedAgentsAlwaysAllowPolicy or BetaManagedAgentsAlwaysAskPolicy or BetaManagedAgentsAutoPolicy`

                Permission policy for tool execution.

                - `BetaManagedAgentsAlwaysAllowPolicy object`

                  Tool calls are automatically approved without user confirmation.

                - `BetaManagedAgentsAlwaysAskPolicy object`

                  Tool calls require user confirmation before execution.

                - `BetaManagedAgentsAutoPolicy object`

                  The server decides each tool call individually: it judges, from the tool, its input, and the session content so far, whether the call is safe to execute or high-risk, and evaluates it to allow when judged safe and to deny when judged high-risk. A call the server cannot reach a judgement on evaluates to ask, or for some causes to deny, for example when the organization is out of credits or has reached a spend limit.

            - `default_config: BetaManagedAgentsMCPToolsetDefaultConfig`

              Resolved default configuration for all tools from an MCP server.

              - `enabled: boolean`

              - `permission_policy: BetaManagedAgentsAlwaysAllowPolicy or BetaManagedAgentsAlwaysAskPolicy or BetaManagedAgentsAutoPolicy`

                Permission policy for tool execution.

                - `BetaManagedAgentsAlwaysAllowPolicy object`

                  Tool calls are automatically approved without user confirmation.

                - `BetaManagedAgentsAlwaysAskPolicy object`

                  Tool calls require user confirmation before execution.

                - `BetaManagedAgentsAutoPolicy object`

                  The server decides each tool call individually: it judges, from the tool, its input, and the session content so far, whether the call is safe to execute or high-risk, and evaluates it to allow when judged safe and to deny when judged high-risk. A call the server cannot reach a judgement on evaluates to ask, or for some causes to deny, for example when the organization is out of credits or has reached a spend limit.

            - `mcp_server_name: string`

          - `BetaManagedAgentsCustomTool object`

            A custom tool as returned in API responses.

            - `type: "custom"`

            - `description: string`

            - `input_schema: BetaManagedAgentsCustomToolInputSchema`

              JSON Schema for custom tool input parameters.

              - `type: "object"`

              - `properties: optional map[unknown] or null`

              - `required: optional array of string or null`

            - `name: string`

            - `permission_policy: optional BetaManagedAgentsAlwaysAllowPolicy or BetaManagedAgentsAlwaysAskPolicy or BetaManagedAgentsAutoPolicy`

              Permission policy for this tool. Can be absent when none was set, which means always_allow.

              - `BetaManagedAgentsAlwaysAllowPolicy object`

                Tool calls are automatically approved without user confirmation.

              - `BetaManagedAgentsAlwaysAskPolicy object`

                Tool calls require user confirmation before execution.

              - `BetaManagedAgentsAutoPolicy object`

                The server decides each tool call individually: it judges, from the tool, its input, and the session content so far, whether the call is safe to execute or high-risk, and evaluates it to allow when judged safe and to deny when judged high-risk. A call the server cannot reach a judgement on evaluates to ask, or for some causes to deny, for example when the organization is out of credits or has reached a spend limit.

        - `version: number`

          format: int32

      - `BetaManagedAgentsAdvisor object`

        Platform advisor roster entry: a model the session's primary thread may consult mid-turn.

        - `type: "advisor"`

        - `model: string`

          The advisor model id.

  - `BetaManagedAgentsSessionMultiagent20261001 object`

    Resolved multiagent configuration with three members, as copied to the `session` at creation.

    - `type: "multiagent_20261001"`

    - `advisor: BetaManagedAgentsMultiagentAdvisor`

      Whether the session's primary thread can consult an advisor model.

      - `BetaManagedAgentsMultiagentAdvisorEnabled object`

        The session's primary thread can consult `model` mid-turn.

        - `type: "enabled"`

        - `model: string`

          The advisor model id.

      - `BetaManagedAgentsMultiagentAdvisorDisabled object`

        The agent has no advisor.

        - `type: "disabled"`

    - `subagents: BetaManagedAgentsSessionMultiagentSubagents`

      Whether the agent can spawn session threads.

      - `BetaManagedAgentsSessionMultiagentSubagentsEnabled object`

        The agent can spawn session threads.

        - `type: "enabled"`

        - `inline_agents: BetaManagedAgentsMultiagentInlineAgents`

          Whether the agent can define inline agents, which are not saved, when it spawns session threads.

          - `BetaManagedAgentsMultiagentInlineAgentsEnabled object`

            The agent can define inline agents.

            - `type: "enabled"`

          - `BetaManagedAgentsMultiagentInlineAgentsDisabled object`

            The agent cannot define inline agents.

            - `type: "disabled"`

        - `predefined_agents: array of BetaManagedAgentsSessionThreadAgent`

          Full `agent` definitions of the predefined agents, which are saved agents that this agent can spawn as session threads.

          - `type: "agent"`

          - `id: string`

          - `description: string or null`

          - `execution_identity: BetaManagedAgentsExecutionIdentity`

            Execution principal snapshotted from the agent at session creation. Always present; `{"type": "service_account"}` when runs carry no customer-named principal.

          - `mcp_servers: array of BetaManagedAgentsMCPServerURLDefinition`

          - `model: BetaManagedAgentsModelConfig`

            Model identifier and configuration.

          - `name: string`

          - `skills: array of BetaManagedAgentsAnthropicSkill or BetaManagedAgentsCustomSkill`

          - `system: string or null`

          - `tools: array of BetaManagedAgentsAgentToolset20260401 or BetaManagedAgentsMCPToolset or BetaManagedAgentsCustomTool`

          - `version: number`

            format: int32

      - `BetaManagedAgentsMultiagentSubagentsDisabled object`

        The agent cannot spawn session threads.

        - `type: "disabled"`

    - `workflows: BetaManagedAgentsSessionMultiagentWorkflows`

      Whether the agent can start workflow runs.

      - `BetaManagedAgentsSessionMultiagentWorkflowsEnabled object`

        The agent can start workflow runs.

        - `type: "enabled"`

        - `inline_agents: BetaManagedAgentsMultiagentInlineAgents`

          Whether a run's plan can define inline agents, which are not saved.

        - `predefined_agents: array of BetaManagedAgentsSessionThreadAgent`

          Full `agent` definitions of the predefined agents, which are saved agents that a run's plan can use.

          - `type: "agent"`

          - `id: string`

          - `description: string or null`

          - `execution_identity: BetaManagedAgentsExecutionIdentity`

            Execution principal snapshotted from the agent at session creation. Always present; `{"type": "service_account"}` when runs carry no customer-named principal.

          - `mcp_servers: array of BetaManagedAgentsMCPServerURLDefinition`

          - `model: BetaManagedAgentsModelConfig`

            Model identifier and configuration.

          - `name: string`

          - `skills: array of BetaManagedAgentsAnthropicSkill or BetaManagedAgentsCustomSkill`

          - `system: string or null`

          - `tools: array of BetaManagedAgentsAgentToolset20260401 or BetaManagedAgentsMCPToolset or BetaManagedAgentsCustomTool`

          - `version: number`

            format: int32

      - `BetaManagedAgentsMultiagentWorkflowsDisabled object`

        The agent cannot start workflow runs.

        - `type: "disabled"`

### Beta Managed Agents Session Multiagent Coordinator

- `BetaManagedAgentsSessionMultiagentCoordinator object`

  Resolved coordinator topology with full agent definitions for each roster member.

  - `type: "coordinator"`

  - `agents: array of BetaManagedAgentsSessionThreadAgent or BetaManagedAgentsAdvisor`

    Full `agent` definitions the coordinator may spawn as session threads.

    - `BetaManagedAgentsSessionThreadAgent object`

      Resolved `agent` definition for a single `session_thread`. Snapshot of the agent at thread creation time. The multiagent roster is not repeated here; read it from `Session.agent`.

      - `type: "agent"`

      - `id: string`

      - `description: string or null`

      - `execution_identity: BetaManagedAgentsExecutionIdentity`

        Execution principal snapshotted from the agent at session creation. Always present; `{"type": "service_account"}` when runs carry no customer-named principal.

        - `BetaManagedAgentsAWSRoleExecutionIdentity object`

          An AWS IAM role principal as returned in API responses.

          - `type: "aws_role"`

          - `role_arn: string`

            The IAM role's ARN.

        - `BetaManagedAgentsServiceAccountExecutionIdentity object`

          The Anthropic-managed service account as returned in API responses.

          - `type: "service_account"`

      - `mcp_servers: array of BetaManagedAgentsMCPServerURLDefinition`

        - `type: "url"`

        - `name: string`

        - `url: string`

      - `model: BetaManagedAgentsModelConfig`

        Model identifier and configuration.

        - `id: BetaManagedAgentsModel`

          The model that will power your agent.

          See [models](https://docs.anthropic.com/en/docs/models-overview) for additional details and options.

          - `"claude-opus-5-6"`

            Powerful intelligence for coding, knowledge work, and long-running agents

          - `"claude-sonnet-5-6"`

            Efficient model for coding and agents

          - `"claude-fable-5-2"`

            Built for the most ambitious work in coding, enterprise workflows, and the sciences

          - `"claude-haiku-5-5"`

            Fastest model for high-volume, real-time tasks

          - `"claude-sonnet-5-5"`

            Efficient model for coding and agents

          - `"claude-opus-5-5"`

            Powerful intelligence for coding, knowledge work, and long-running agents

          - `"claude-fable-5-1"`

            Frontier intelligence for ambitious tasks across coding, scientific discovery, and enterprise workflows

          - `"claude-sonnet-5"`

            Efficient model for coding and agents

          - `"claude-fable-5"`

            Next generation of intelligence for the hardest knowledge work and coding problems

          - `"claude-opus-5"`

            Powerful intelligence for long-running agents and coding

          - `"claude-opus-4-8"`

            Powerful intelligence for long-running agents and coding

          - `"claude-opus-4-7"`

            Powerful intelligence for long-running agents and coding

          - `"claude-opus-4-6"`

            Powerful intelligence for long-running agents and coding

          - `"claude-sonnet-4-6"`

            Best combination of speed and intelligence

          - `"claude-haiku-4-5"`

          - `"claude-haiku-4-5-20251001"`

          - `"claude-opus-4-5"`

            **Deprecated**: Will reach end-of-life on January 22, 2027. Please migrate to claude-opus-5-5. Visit https://docs.anthropic.com/en/docs/resources/model-deprecations for more information.

            Powerful intelligence for long-running agents and coding

          - `"claude-opus-4-5-20251101"`

            **Deprecated**: Will reach end-of-life on January 22, 2027. Please migrate to claude-opus-5-5. Visit https://docs.anthropic.com/en/docs/resources/model-deprecations for more information.

            Powerful intelligence for long-running agents and coding

          - `string`

        - `effort: optional BetaManagedAgentsEffortLow or BetaManagedAgentsEffortMedium or BetaManagedAgentsEffortHigh or 2 more`

          How hard Claude works on each inference call. One of `low`, `medium`, `high`, `xhigh`, `max`. Always present; resolved to the per-model default at save time when not supplied.

          - `BetaManagedAgentsEffortLow object`

            Low effort. Favors latency over reasoning depth.

            - `type: "low"`

          - `BetaManagedAgentsEffortMedium object`

            Medium effort. Balances latency and reasoning depth.

            - `type: "medium"`

          - `BetaManagedAgentsEffortHigh object`

            High effort. Favors reasoning depth.

            - `type: "high"`

          - `BetaManagedAgentsEffortXHigh object`

            Extra-high effort. Not all models accept this level.

            - `type: "xhigh"`

          - `BetaManagedAgentsEffortMax object`

            Maximum effort. Favors reasoning depth over latency.

            - `type: "max"`

        - `inference_geo: optional string`

          Geographic region for model inference. When unset, requests fall through to the workspace's default_inference_geo.

        - `speed: optional "standard" or "fast"`

          Inference speed mode. `fast` provides significantly faster output token generation at premium pricing. Defaults to `standard`. Not all models support `fast`; invalid combinations are rejected at create time.

          - `"standard"`

          - `"fast"`

      - `name: string`

      - `skills: array of BetaManagedAgentsAnthropicSkill or BetaManagedAgentsCustomSkill`

        - `BetaManagedAgentsAnthropicSkill object`

          A resolved Anthropic-managed skill.

          - `type: "anthropic"`

          - `skill_id: string`

          - `version: string`

        - `BetaManagedAgentsCustomSkill object`

          A resolved user-created custom skill.

          - `type: "custom"`

          - `skill_id: string`

          - `version: string`

      - `system: string or null`

      - `tools: array of BetaManagedAgentsAgentToolset20260401 or BetaManagedAgentsMCPToolset or BetaManagedAgentsCustomTool`

        - `BetaManagedAgentsAgentToolset20260401 object`

          - `type: "agent_toolset_20260401"`

          - `configs: array of BetaManagedAgentsAgentToolConfig`

            - `BetaManagedAgentsBashToolConfig object`

              Configuration for the bash tool.

              - `type: "bash"`

              - `enabled: boolean`

              - `name: "bash"`

              - `permission_policy: BetaManagedAgentsAlwaysAllowPolicy or BetaManagedAgentsAlwaysAskPolicy or BetaManagedAgentsAutoPolicy`

                Permission policy for tool execution.

                - `BetaManagedAgentsAlwaysAllowPolicy object`

                  Tool calls are automatically approved without user confirmation.

                  - `type: "always_allow"`

                - `BetaManagedAgentsAlwaysAskPolicy object`

                  Tool calls require user confirmation before execution.

                  - `type: "always_ask"`

                - `BetaManagedAgentsAutoPolicy object`

                  The server decides each tool call individually: it judges, from the tool, its input, and the session content so far, whether the call is safe to execute or high-risk, and evaluates it to allow when judged safe and to deny when judged high-risk. A call the server cannot reach a judgement on evaluates to ask, or for some causes to deny, for example when the organization is out of credits or has reached a spend limit.

                  - `type: "auto"`

            - `BetaManagedAgentsEditToolConfig object`

              Configuration for the edit tool.

              - `type: "edit"`

              - `enabled: boolean`

              - `name: "edit"`

              - `permission_policy: BetaManagedAgentsAlwaysAllowPolicy or BetaManagedAgentsAlwaysAskPolicy or BetaManagedAgentsAutoPolicy`

                Permission policy for tool execution.

                - `BetaManagedAgentsAlwaysAllowPolicy object`

                  Tool calls are automatically approved without user confirmation.

                - `BetaManagedAgentsAlwaysAskPolicy object`

                  Tool calls require user confirmation before execution.

                - `BetaManagedAgentsAutoPolicy object`

                  The server decides each tool call individually: it judges, from the tool, its input, and the session content so far, whether the call is safe to execute or high-risk, and evaluates it to allow when judged safe and to deny when judged high-risk. A call the server cannot reach a judgement on evaluates to ask, or for some causes to deny, for example when the organization is out of credits or has reached a spend limit.

            - `BetaManagedAgentsReadToolConfig object`

              Configuration for the read tool.

              - `type: "read"`

              - `enabled: boolean`

              - `name: "read"`

              - `permission_policy: BetaManagedAgentsAlwaysAllowPolicy or BetaManagedAgentsAlwaysAskPolicy or BetaManagedAgentsAutoPolicy`

                Permission policy for tool execution.

                - `BetaManagedAgentsAlwaysAllowPolicy object`

                  Tool calls are automatically approved without user confirmation.

                - `BetaManagedAgentsAlwaysAskPolicy object`

                  Tool calls require user confirmation before execution.

                - `BetaManagedAgentsAutoPolicy object`

                  The server decides each tool call individually: it judges, from the tool, its input, and the session content so far, whether the call is safe to execute or high-risk, and evaluates it to allow when judged safe and to deny when judged high-risk. A call the server cannot reach a judgement on evaluates to ask, or for some causes to deny, for example when the organization is out of credits or has reached a spend limit.

            - `BetaManagedAgentsWriteToolConfig object`

              Configuration for the write tool.

              - `type: "write"`

              - `enabled: boolean`

              - `name: "write"`

              - `permission_policy: BetaManagedAgentsAlwaysAllowPolicy or BetaManagedAgentsAlwaysAskPolicy or BetaManagedAgentsAutoPolicy`

                Permission policy for tool execution.

                - `BetaManagedAgentsAlwaysAllowPolicy object`

                  Tool calls are automatically approved without user confirmation.

                - `BetaManagedAgentsAlwaysAskPolicy object`

                  Tool calls require user confirmation before execution.

                - `BetaManagedAgentsAutoPolicy object`

                  The server decides each tool call individually: it judges, from the tool, its input, and the session content so far, whether the call is safe to execute or high-risk, and evaluates it to allow when judged safe and to deny when judged high-risk. A call the server cannot reach a judgement on evaluates to ask, or for some causes to deny, for example when the organization is out of credits or has reached a spend limit.

            - `BetaManagedAgentsGlobToolConfig object`

              Configuration for the glob tool.

              - `type: "glob"`

              - `enabled: boolean`

              - `name: "glob"`

              - `permission_policy: BetaManagedAgentsAlwaysAllowPolicy or BetaManagedAgentsAlwaysAskPolicy or BetaManagedAgentsAutoPolicy`

                Permission policy for tool execution.

                - `BetaManagedAgentsAlwaysAllowPolicy object`

                  Tool calls are automatically approved without user confirmation.

                - `BetaManagedAgentsAlwaysAskPolicy object`

                  Tool calls require user confirmation before execution.

                - `BetaManagedAgentsAutoPolicy object`

                  The server decides each tool call individually: it judges, from the tool, its input, and the session content so far, whether the call is safe to execute or high-risk, and evaluates it to allow when judged safe and to deny when judged high-risk. A call the server cannot reach a judgement on evaluates to ask, or for some causes to deny, for example when the organization is out of credits or has reached a spend limit.

            - `BetaManagedAgentsGrepToolConfig object`

              Configuration for the grep tool.

              - `type: "grep"`

              - `enabled: boolean`

              - `name: "grep"`

              - `permission_policy: BetaManagedAgentsAlwaysAllowPolicy or BetaManagedAgentsAlwaysAskPolicy or BetaManagedAgentsAutoPolicy`

                Permission policy for tool execution.

                - `BetaManagedAgentsAlwaysAllowPolicy object`

                  Tool calls are automatically approved without user confirmation.

                - `BetaManagedAgentsAlwaysAskPolicy object`

                  Tool calls require user confirmation before execution.

                - `BetaManagedAgentsAutoPolicy object`

                  The server decides each tool call individually: it judges, from the tool, its input, and the session content so far, whether the call is safe to execute or high-risk, and evaluates it to allow when judged safe and to deny when judged high-risk. A call the server cannot reach a judgement on evaluates to ask, or for some causes to deny, for example when the organization is out of credits or has reached a spend limit.

            - `BetaManagedAgentsWebFetchToolConfig object`

              Configuration for the web_fetch tool.

              - `type: "web_fetch"`

              - `enabled: boolean`

              - `name: "web_fetch"`

              - `permission_policy: BetaManagedAgentsAlwaysAllowPolicy or BetaManagedAgentsAlwaysAskPolicy or BetaManagedAgentsAutoPolicy`

                Permission policy for tool execution.

                - `BetaManagedAgentsAlwaysAllowPolicy object`

                  Tool calls are automatically approved without user confirmation.

                - `BetaManagedAgentsAlwaysAskPolicy object`

                  Tool calls require user confirmation before execution.

                - `BetaManagedAgentsAutoPolicy object`

                  The server decides each tool call individually: it judges, from the tool, its input, and the session content so far, whether the call is safe to execute or high-risk, and evaluates it to allow when judged safe and to deny when judged high-risk. A call the server cannot reach a judgement on evaluates to ask, or for some causes to deny, for example when the organization is out of credits or has reached a spend limit.

              - `url_sources: BetaManagedAgentsWebFetchURLSources or null`

                Which sources contribute URLs the tool may fetch, always in the object form. Null when not set, which allows every source.

                - `client_tool_results: BetaManagedAgentsWebFetchURLSourceToolFilter or null`

                  Which custom tools' results contribute URLs that may be fetched. Null when not set, which allows every custom tool's results.

                  - `BetaManagedAgentsWebFetchURLSourceAll object`

                    Every URL from this source may be fetched. This is the default.

                    - `type: "all"`

                  - `BetaManagedAgentsWebFetchURLSourceNone object`

                    This source contributes no URLs that may be fetched.

                    - `type: "none"`

                  - `BetaManagedAgentsWebFetchURLSourceOnly object`

                    Only the named tools' results contribute URLs that may be fetched.

                    - `type: "only"`

                    - `tools: array of BetaManagedAgentsWebFetchURLSourceToolReference`

                      The tools whose results contribute. Between 1 and 128 entries, each with a different name. An empty list is rejected; use "none" to allow no tool's results.

                      - `type: "tool_reference"`

                        Must be "tool_reference".

                      - `name: string`

                        Name of the tool. Compared exactly, so upper and lower case letters are different.

                        minLength: 1, maxLength: 128

                  - `BetaManagedAgentsWebFetchURLSourceExcept object`

                    Every tool's results contribute URLs that may be fetched, except the named tools' results.

                    - `type: "except"`

                    - `tools: array of BetaManagedAgentsWebFetchURLSourceToolReference`

                      The tools whose results do not contribute. Between 1 and 128 entries, each with a different name. An empty list is rejected; use "all" to leave out no tool's results.

                      - `type: "tool_reference"`

                        Must be "tool_reference".

                      - `name: string`

                        Name of the tool. Compared exactly, so upper and lower case letters are different.

                        minLength: 1, maxLength: 128

                - `server_tool_results: BetaManagedAgentsWebFetchURLSourceToolFilter or null`

                  Which of the web_search and web_fetch tools' results contribute URLs that may be fetched. Null when not set, which allows both.

                - `user_input: BetaManagedAgentsWebFetchURLSourceUserInput or null`

                  Whether URLs in the text of user messages may be fetched. Null when not set, which allows them.

                  - `BetaManagedAgentsWebFetchURLSourceAll object`

                    Every URL from this source may be fetched. This is the default.

                  - `BetaManagedAgentsWebFetchURLSourceNone object`

                    This source contributes no URLs that may be fetched.

              - `allowed_domains: optional array of string`

              - `blocked_domains: optional array of string`

              - `max_content_tokens: optional number or null`

                format: int32

            - `BetaManagedAgentsWebSearchToolConfig object`

              Configuration for the web_search tool.

              - `type: "web_search"`

              - `enabled: boolean`

              - `name: "web_search"`

              - `permission_policy: BetaManagedAgentsAlwaysAllowPolicy or BetaManagedAgentsAlwaysAskPolicy or BetaManagedAgentsAutoPolicy`

                Permission policy for tool execution.

                - `BetaManagedAgentsAlwaysAllowPolicy object`

                  Tool calls are automatically approved without user confirmation.

                - `BetaManagedAgentsAlwaysAskPolicy object`

                  Tool calls require user confirmation before execution.

                - `BetaManagedAgentsAutoPolicy object`

                  The server decides each tool call individually: it judges, from the tool, its input, and the session content so far, whether the call is safe to execute or high-risk, and evaluates it to allow when judged safe and to deny when judged high-risk. A call the server cannot reach a judgement on evaluates to ask, or for some causes to deny, for example when the organization is out of credits or has reached a spend limit.

              - `allowed_domains: optional array of string`

              - `blocked_domains: optional array of string`

              - `user_location: optional BetaManagedAgentsUserLocation or null`

                Approximate user location for search result localization.

                - `type: "approximate"`

                  Location precision. Only "approximate" is supported.

                - `city: optional string or null`

                  City name.

                  minLength: 1, maxLength: 255

                - `country: optional string or null`

                  Two-letter ISO 3166-1 country code, uppercase.

                  pattern: ^[A-Z]{2}$

                - `region: optional string or null`

                  Region or state name.

                  minLength: 1, maxLength: 255

                - `timezone: optional string or null`

                  IANA timezone identifier, e.g. "America/Los_Angeles".

                  minLength: 1, maxLength: 255

          - `default_config: BetaManagedAgentsAgentToolsetDefaultConfig`

            Resolved default configuration for agent tools.

            - `enabled: boolean`

            - `permission_policy: BetaManagedAgentsAlwaysAllowPolicy or BetaManagedAgentsAlwaysAskPolicy or BetaManagedAgentsAutoPolicy`

              Permission policy for tool execution.

              - `BetaManagedAgentsAlwaysAllowPolicy object`

                Tool calls are automatically approved without user confirmation.

              - `BetaManagedAgentsAlwaysAskPolicy object`

                Tool calls require user confirmation before execution.

              - `BetaManagedAgentsAutoPolicy object`

                The server decides each tool call individually: it judges, from the tool, its input, and the session content so far, whether the call is safe to execute or high-risk, and evaluates it to allow when judged safe and to deny when judged high-risk. A call the server cannot reach a judgement on evaluates to ask, or for some causes to deny, for example when the organization is out of credits or has reached a spend limit.

        - `BetaManagedAgentsMCPToolset object`

          - `type: "mcp_toolset"`

          - `configs: array of BetaManagedAgentsMCPToolConfig`

            - `enabled: boolean`

            - `name: string`

            - `permission_policy: BetaManagedAgentsAlwaysAllowPolicy or BetaManagedAgentsAlwaysAskPolicy or BetaManagedAgentsAutoPolicy`

              Permission policy for tool execution.

              - `BetaManagedAgentsAlwaysAllowPolicy object`

                Tool calls are automatically approved without user confirmation.

              - `BetaManagedAgentsAlwaysAskPolicy object`

                Tool calls require user confirmation before execution.

              - `BetaManagedAgentsAutoPolicy object`

                The server decides each tool call individually: it judges, from the tool, its input, and the session content so far, whether the call is safe to execute or high-risk, and evaluates it to allow when judged safe and to deny when judged high-risk. A call the server cannot reach a judgement on evaluates to ask, or for some causes to deny, for example when the organization is out of credits or has reached a spend limit.

          - `default_config: BetaManagedAgentsMCPToolsetDefaultConfig`

            Resolved default configuration for all tools from an MCP server.

            - `enabled: boolean`

            - `permission_policy: BetaManagedAgentsAlwaysAllowPolicy or BetaManagedAgentsAlwaysAskPolicy or BetaManagedAgentsAutoPolicy`

              Permission policy for tool execution.

              - `BetaManagedAgentsAlwaysAllowPolicy object`

                Tool calls are automatically approved without user confirmation.

              - `BetaManagedAgentsAlwaysAskPolicy object`

                Tool calls require user confirmation before execution.

              - `BetaManagedAgentsAutoPolicy object`

                The server decides each tool call individually: it judges, from the tool, its input, and the session content so far, whether the call is safe to execute or high-risk, and evaluates it to allow when judged safe and to deny when judged high-risk. A call the server cannot reach a judgement on evaluates to ask, or for some causes to deny, for example when the organization is out of credits or has reached a spend limit.

          - `mcp_server_name: string`

        - `BetaManagedAgentsCustomTool object`

          A custom tool as returned in API responses.

          - `type: "custom"`

          - `description: string`

          - `input_schema: BetaManagedAgentsCustomToolInputSchema`

            JSON Schema for custom tool input parameters.

            - `type: "object"`

            - `properties: optional map[unknown] or null`

            - `required: optional array of string or null`

          - `name: string`

          - `permission_policy: optional BetaManagedAgentsAlwaysAllowPolicy or BetaManagedAgentsAlwaysAskPolicy or BetaManagedAgentsAutoPolicy`

            Permission policy for this tool. Can be absent when none was set, which means always_allow.

            - `BetaManagedAgentsAlwaysAllowPolicy object`

              Tool calls are automatically approved without user confirmation.

            - `BetaManagedAgentsAlwaysAskPolicy object`

              Tool calls require user confirmation before execution.

            - `BetaManagedAgentsAutoPolicy object`

              The server decides each tool call individually: it judges, from the tool, its input, and the session content so far, whether the call is safe to execute or high-risk, and evaluates it to allow when judged safe and to deny when judged high-risk. A call the server cannot reach a judgement on evaluates to ask, or for some causes to deny, for example when the organization is out of credits or has reached a spend limit.

      - `version: number`

        format: int32

    - `BetaManagedAgentsAdvisor object`

      Platform advisor roster entry: a model the session's primary thread may consult mid-turn.

      - `type: "advisor"`

      - `model: string`

        The advisor model id.

### Beta Managed Agents Session Multiagent Subagents

- `BetaManagedAgentsSessionMultiagentSubagents = BetaManagedAgentsSessionMultiagentSubagentsEnabled or BetaManagedAgentsMultiagentSubagentsDisabled`

  Whether the agent can spawn session threads.

  - `BetaManagedAgentsSessionMultiagentSubagentsEnabled object`

    The agent can spawn session threads.

    - `type: "enabled"`

    - `inline_agents: BetaManagedAgentsMultiagentInlineAgents`

      Whether the agent can define inline agents, which are not saved, when it spawns session threads.

      - `BetaManagedAgentsMultiagentInlineAgentsEnabled object`

        The agent can define inline agents.

        - `type: "enabled"`

      - `BetaManagedAgentsMultiagentInlineAgentsDisabled object`

        The agent cannot define inline agents.

        - `type: "disabled"`

    - `predefined_agents: array of BetaManagedAgentsSessionThreadAgent`

      Full `agent` definitions of the predefined agents, which are saved agents that this agent can spawn as session threads.

      - `type: "agent"`

      - `id: string`

      - `description: string or null`

      - `execution_identity: BetaManagedAgentsExecutionIdentity`

        Execution principal snapshotted from the agent at session creation. Always present; `{"type": "service_account"}` when runs carry no customer-named principal.

        - `BetaManagedAgentsAWSRoleExecutionIdentity object`

          An AWS IAM role principal as returned in API responses.

          - `type: "aws_role"`

          - `role_arn: string`

            The IAM role's ARN.

        - `BetaManagedAgentsServiceAccountExecutionIdentity object`

          The Anthropic-managed service account as returned in API responses.

          - `type: "service_account"`

      - `mcp_servers: array of BetaManagedAgentsMCPServerURLDefinition`

        - `type: "url"`

        - `name: string`

        - `url: string`

      - `model: BetaManagedAgentsModelConfig`

        Model identifier and configuration.

        - `id: BetaManagedAgentsModel`

          The model that will power your agent.

          See [models](https://docs.anthropic.com/en/docs/models-overview) for additional details and options.

          - `"claude-opus-5-6"`

            Powerful intelligence for coding, knowledge work, and long-running agents

          - `"claude-sonnet-5-6"`

            Efficient model for coding and agents

          - `"claude-fable-5-2"`

            Built for the most ambitious work in coding, enterprise workflows, and the sciences

          - `"claude-haiku-5-5"`

            Fastest model for high-volume, real-time tasks

          - `"claude-sonnet-5-5"`

            Efficient model for coding and agents

          - `"claude-opus-5-5"`

            Powerful intelligence for coding, knowledge work, and long-running agents

          - `"claude-fable-5-1"`

            Frontier intelligence for ambitious tasks across coding, scientific discovery, and enterprise workflows

          - `"claude-sonnet-5"`

            Efficient model for coding and agents

          - `"claude-fable-5"`

            Next generation of intelligence for the hardest knowledge work and coding problems

          - `"claude-opus-5"`

            Powerful intelligence for long-running agents and coding

          - `"claude-opus-4-8"`

            Powerful intelligence for long-running agents and coding

          - `"claude-opus-4-7"`

            Powerful intelligence for long-running agents and coding

          - `"claude-opus-4-6"`

            Powerful intelligence for long-running agents and coding

          - `"claude-sonnet-4-6"`

            Best combination of speed and intelligence

          - `"claude-haiku-4-5"`

          - `"claude-haiku-4-5-20251001"`

          - `"claude-opus-4-5"`

            **Deprecated**: Will reach end-of-life on January 22, 2027. Please migrate to claude-opus-5-5. Visit https://docs.anthropic.com/en/docs/resources/model-deprecations for more information.

            Powerful intelligence for long-running agents and coding

          - `"claude-opus-4-5-20251101"`

            **Deprecated**: Will reach end-of-life on January 22, 2027. Please migrate to claude-opus-5-5. Visit https://docs.anthropic.com/en/docs/resources/model-deprecations for more information.

            Powerful intelligence for long-running agents and coding

          - `string`

        - `effort: optional BetaManagedAgentsEffortLow or BetaManagedAgentsEffortMedium or BetaManagedAgentsEffortHigh or 2 more`

          How hard Claude works on each inference call. One of `low`, `medium`, `high`, `xhigh`, `max`. Always present; resolved to the per-model default at save time when not supplied.

          - `BetaManagedAgentsEffortLow object`

            Low effort. Favors latency over reasoning depth.

            - `type: "low"`

          - `BetaManagedAgentsEffortMedium object`

            Medium effort. Balances latency and reasoning depth.

            - `type: "medium"`

          - `BetaManagedAgentsEffortHigh object`

            High effort. Favors reasoning depth.

            - `type: "high"`

          - `BetaManagedAgentsEffortXHigh object`

            Extra-high effort. Not all models accept this level.

            - `type: "xhigh"`

          - `BetaManagedAgentsEffortMax object`

            Maximum effort. Favors reasoning depth over latency.

            - `type: "max"`

        - `inference_geo: optional string`

          Geographic region for model inference. When unset, requests fall through to the workspace's default_inference_geo.

        - `speed: optional "standard" or "fast"`

          Inference speed mode. `fast` provides significantly faster output token generation at premium pricing. Defaults to `standard`. Not all models support `fast`; invalid combinations are rejected at create time.

          - `"standard"`

          - `"fast"`

      - `name: string`

      - `skills: array of BetaManagedAgentsAnthropicSkill or BetaManagedAgentsCustomSkill`

        - `BetaManagedAgentsAnthropicSkill object`

          A resolved Anthropic-managed skill.

          - `type: "anthropic"`

          - `skill_id: string`

          - `version: string`

        - `BetaManagedAgentsCustomSkill object`

          A resolved user-created custom skill.

          - `type: "custom"`

          - `skill_id: string`

          - `version: string`

      - `system: string or null`

      - `tools: array of BetaManagedAgentsAgentToolset20260401 or BetaManagedAgentsMCPToolset or BetaManagedAgentsCustomTool`

        - `BetaManagedAgentsAgentToolset20260401 object`

          - `type: "agent_toolset_20260401"`

          - `configs: array of BetaManagedAgentsAgentToolConfig`

            - `BetaManagedAgentsBashToolConfig object`

              Configuration for the bash tool.

              - `type: "bash"`

              - `enabled: boolean`

              - `name: "bash"`

              - `permission_policy: BetaManagedAgentsAlwaysAllowPolicy or BetaManagedAgentsAlwaysAskPolicy or BetaManagedAgentsAutoPolicy`

                Permission policy for tool execution.

                - `BetaManagedAgentsAlwaysAllowPolicy object`

                  Tool calls are automatically approved without user confirmation.

                  - `type: "always_allow"`

                - `BetaManagedAgentsAlwaysAskPolicy object`

                  Tool calls require user confirmation before execution.

                  - `type: "always_ask"`

                - `BetaManagedAgentsAutoPolicy object`

                  The server decides each tool call individually: it judges, from the tool, its input, and the session content so far, whether the call is safe to execute or high-risk, and evaluates it to allow when judged safe and to deny when judged high-risk. A call the server cannot reach a judgement on evaluates to ask, or for some causes to deny, for example when the organization is out of credits or has reached a spend limit.

                  - `type: "auto"`

            - `BetaManagedAgentsEditToolConfig object`

              Configuration for the edit tool.

              - `type: "edit"`

              - `enabled: boolean`

              - `name: "edit"`

              - `permission_policy: BetaManagedAgentsAlwaysAllowPolicy or BetaManagedAgentsAlwaysAskPolicy or BetaManagedAgentsAutoPolicy`

                Permission policy for tool execution.

                - `BetaManagedAgentsAlwaysAllowPolicy object`

                  Tool calls are automatically approved without user confirmation.

                - `BetaManagedAgentsAlwaysAskPolicy object`

                  Tool calls require user confirmation before execution.

                - `BetaManagedAgentsAutoPolicy object`

                  The server decides each tool call individually: it judges, from the tool, its input, and the session content so far, whether the call is safe to execute or high-risk, and evaluates it to allow when judged safe and to deny when judged high-risk. A call the server cannot reach a judgement on evaluates to ask, or for some causes to deny, for example when the organization is out of credits or has reached a spend limit.

            - `BetaManagedAgentsReadToolConfig object`

              Configuration for the read tool.

              - `type: "read"`

              - `enabled: boolean`

              - `name: "read"`

              - `permission_policy: BetaManagedAgentsAlwaysAllowPolicy or BetaManagedAgentsAlwaysAskPolicy or BetaManagedAgentsAutoPolicy`

                Permission policy for tool execution.

                - `BetaManagedAgentsAlwaysAllowPolicy object`

                  Tool calls are automatically approved without user confirmation.

                - `BetaManagedAgentsAlwaysAskPolicy object`

                  Tool calls require user confirmation before execution.

                - `BetaManagedAgentsAutoPolicy object`

                  The server decides each tool call individually: it judges, from the tool, its input, and the session content so far, whether the call is safe to execute or high-risk, and evaluates it to allow when judged safe and to deny when judged high-risk. A call the server cannot reach a judgement on evaluates to ask, or for some causes to deny, for example when the organization is out of credits or has reached a spend limit.

            - `BetaManagedAgentsWriteToolConfig object`

              Configuration for the write tool.

              - `type: "write"`

              - `enabled: boolean`

              - `name: "write"`

              - `permission_policy: BetaManagedAgentsAlwaysAllowPolicy or BetaManagedAgentsAlwaysAskPolicy or BetaManagedAgentsAutoPolicy`

                Permission policy for tool execution.

                - `BetaManagedAgentsAlwaysAllowPolicy object`

                  Tool calls are automatically approved without user confirmation.

                - `BetaManagedAgentsAlwaysAskPolicy object`

                  Tool calls require user confirmation before execution.

                - `BetaManagedAgentsAutoPolicy object`

                  The server decides each tool call individually: it judges, from the tool, its input, and the session content so far, whether the call is safe to execute or high-risk, and evaluates it to allow when judged safe and to deny when judged high-risk. A call the server cannot reach a judgement on evaluates to ask, or for some causes to deny, for example when the organization is out of credits or has reached a spend limit.

            - `BetaManagedAgentsGlobToolConfig object`

              Configuration for the glob tool.

              - `type: "glob"`

              - `enabled: boolean`

              - `name: "glob"`

              - `permission_policy: BetaManagedAgentsAlwaysAllowPolicy or BetaManagedAgentsAlwaysAskPolicy or BetaManagedAgentsAutoPolicy`

                Permission policy for tool execution.

                - `BetaManagedAgentsAlwaysAllowPolicy object`

                  Tool calls are automatically approved without user confirmation.

                - `BetaManagedAgentsAlwaysAskPolicy object`

                  Tool calls require user confirmation before execution.

                - `BetaManagedAgentsAutoPolicy object`

                  The server decides each tool call individually: it judges, from the tool, its input, and the session content so far, whether the call is safe to execute or high-risk, and evaluates it to allow when judged safe and to deny when judged high-risk. A call the server cannot reach a judgement on evaluates to ask, or for some causes to deny, for example when the organization is out of credits or has reached a spend limit.

            - `BetaManagedAgentsGrepToolConfig object`

              Configuration for the grep tool.

              - `type: "grep"`

              - `enabled: boolean`

              - `name: "grep"`

              - `permission_policy: BetaManagedAgentsAlwaysAllowPolicy or BetaManagedAgentsAlwaysAskPolicy or BetaManagedAgentsAutoPolicy`

                Permission policy for tool execution.

                - `BetaManagedAgentsAlwaysAllowPolicy object`

                  Tool calls are automatically approved without user confirmation.

                - `BetaManagedAgentsAlwaysAskPolicy object`

                  Tool calls require user confirmation before execution.

                - `BetaManagedAgentsAutoPolicy object`

                  The server decides each tool call individually: it judges, from the tool, its input, and the session content so far, whether the call is safe to execute or high-risk, and evaluates it to allow when judged safe and to deny when judged high-risk. A call the server cannot reach a judgement on evaluates to ask, or for some causes to deny, for example when the organization is out of credits or has reached a spend limit.

            - `BetaManagedAgentsWebFetchToolConfig object`

              Configuration for the web_fetch tool.

              - `type: "web_fetch"`

              - `enabled: boolean`

              - `name: "web_fetch"`

              - `permission_policy: BetaManagedAgentsAlwaysAllowPolicy or BetaManagedAgentsAlwaysAskPolicy or BetaManagedAgentsAutoPolicy`

                Permission policy for tool execution.

                - `BetaManagedAgentsAlwaysAllowPolicy object`

                  Tool calls are automatically approved without user confirmation.

                - `BetaManagedAgentsAlwaysAskPolicy object`

                  Tool calls require user confirmation before execution.

                - `BetaManagedAgentsAutoPolicy object`

                  The server decides each tool call individually: it judges, from the tool, its input, and the session content so far, whether the call is safe to execute or high-risk, and evaluates it to allow when judged safe and to deny when judged high-risk. A call the server cannot reach a judgement on evaluates to ask, or for some causes to deny, for example when the organization is out of credits or has reached a spend limit.

              - `url_sources: BetaManagedAgentsWebFetchURLSources or null`

                Which sources contribute URLs the tool may fetch, always in the object form. Null when not set, which allows every source.

                - `client_tool_results: BetaManagedAgentsWebFetchURLSourceToolFilter or null`

                  Which custom tools' results contribute URLs that may be fetched. Null when not set, which allows every custom tool's results.

                  - `BetaManagedAgentsWebFetchURLSourceAll object`

                    Every URL from this source may be fetched. This is the default.

                    - `type: "all"`

                  - `BetaManagedAgentsWebFetchURLSourceNone object`

                    This source contributes no URLs that may be fetched.

                    - `type: "none"`

                  - `BetaManagedAgentsWebFetchURLSourceOnly object`

                    Only the named tools' results contribute URLs that may be fetched.

                    - `type: "only"`

                    - `tools: array of BetaManagedAgentsWebFetchURLSourceToolReference`

                      The tools whose results contribute. Between 1 and 128 entries, each with a different name. An empty list is rejected; use "none" to allow no tool's results.

                      - `type: "tool_reference"`

                        Must be "tool_reference".

                      - `name: string`

                        Name of the tool. Compared exactly, so upper and lower case letters are different.

                        minLength: 1, maxLength: 128

                  - `BetaManagedAgentsWebFetchURLSourceExcept object`

                    Every tool's results contribute URLs that may be fetched, except the named tools' results.

                    - `type: "except"`

                    - `tools: array of BetaManagedAgentsWebFetchURLSourceToolReference`

                      The tools whose results do not contribute. Between 1 and 128 entries, each with a different name. An empty list is rejected; use "all" to leave out no tool's results.

                      - `type: "tool_reference"`

                        Must be "tool_reference".

                      - `name: string`

                        Name of the tool. Compared exactly, so upper and lower case letters are different.

                        minLength: 1, maxLength: 128

                - `server_tool_results: BetaManagedAgentsWebFetchURLSourceToolFilter or null`

                  Which of the web_search and web_fetch tools' results contribute URLs that may be fetched. Null when not set, which allows both.

                - `user_input: BetaManagedAgentsWebFetchURLSourceUserInput or null`

                  Whether URLs in the text of user messages may be fetched. Null when not set, which allows them.

                  - `BetaManagedAgentsWebFetchURLSourceAll object`

                    Every URL from this source may be fetched. This is the default.

                  - `BetaManagedAgentsWebFetchURLSourceNone object`

                    This source contributes no URLs that may be fetched.

              - `allowed_domains: optional array of string`

              - `blocked_domains: optional array of string`

              - `max_content_tokens: optional number or null`

                format: int32

            - `BetaManagedAgentsWebSearchToolConfig object`

              Configuration for the web_search tool.

              - `type: "web_search"`

              - `enabled: boolean`

              - `name: "web_search"`

              - `permission_policy: BetaManagedAgentsAlwaysAllowPolicy or BetaManagedAgentsAlwaysAskPolicy or BetaManagedAgentsAutoPolicy`

                Permission policy for tool execution.

                - `BetaManagedAgentsAlwaysAllowPolicy object`

                  Tool calls are automatically approved without user confirmation.

                - `BetaManagedAgentsAlwaysAskPolicy object`

                  Tool calls require user confirmation before execution.

                - `BetaManagedAgentsAutoPolicy object`

                  The server decides each tool call individually: it judges, from the tool, its input, and the session content so far, whether the call is safe to execute or high-risk, and evaluates it to allow when judged safe and to deny when judged high-risk. A call the server cannot reach a judgement on evaluates to ask, or for some causes to deny, for example when the organization is out of credits or has reached a spend limit.

              - `allowed_domains: optional array of string`

              - `blocked_domains: optional array of string`

              - `user_location: optional BetaManagedAgentsUserLocation or null`

                Approximate user location for search result localization.

                - `type: "approximate"`

                  Location precision. Only "approximate" is supported.

                - `city: optional string or null`

                  City name.

                  minLength: 1, maxLength: 255

                - `country: optional string or null`

                  Two-letter ISO 3166-1 country code, uppercase.

                  pattern: ^[A-Z]{2}$

                - `region: optional string or null`

                  Region or state name.

                  minLength: 1, maxLength: 255

                - `timezone: optional string or null`

                  IANA timezone identifier, e.g. "America/Los_Angeles".

                  minLength: 1, maxLength: 255

          - `default_config: BetaManagedAgentsAgentToolsetDefaultConfig`

            Resolved default configuration for agent tools.

            - `enabled: boolean`

            - `permission_policy: BetaManagedAgentsAlwaysAllowPolicy or BetaManagedAgentsAlwaysAskPolicy or BetaManagedAgentsAutoPolicy`

              Permission policy for tool execution.

              - `BetaManagedAgentsAlwaysAllowPolicy object`

                Tool calls are automatically approved without user confirmation.

              - `BetaManagedAgentsAlwaysAskPolicy object`

                Tool calls require user confirmation before execution.

              - `BetaManagedAgentsAutoPolicy object`

                The server decides each tool call individually: it judges, from the tool, its input, and the session content so far, whether the call is safe to execute or high-risk, and evaluates it to allow when judged safe and to deny when judged high-risk. A call the server cannot reach a judgement on evaluates to ask, or for some causes to deny, for example when the organization is out of credits or has reached a spend limit.

        - `BetaManagedAgentsMCPToolset object`

          - `type: "mcp_toolset"`

          - `configs: array of BetaManagedAgentsMCPToolConfig`

            - `enabled: boolean`

            - `name: string`

            - `permission_policy: BetaManagedAgentsAlwaysAllowPolicy or BetaManagedAgentsAlwaysAskPolicy or BetaManagedAgentsAutoPolicy`

              Permission policy for tool execution.

              - `BetaManagedAgentsAlwaysAllowPolicy object`

                Tool calls are automatically approved without user confirmation.

              - `BetaManagedAgentsAlwaysAskPolicy object`

                Tool calls require user confirmation before execution.

              - `BetaManagedAgentsAutoPolicy object`

                The server decides each tool call individually: it judges, from the tool, its input, and the session content so far, whether the call is safe to execute or high-risk, and evaluates it to allow when judged safe and to deny when judged high-risk. A call the server cannot reach a judgement on evaluates to ask, or for some causes to deny, for example when the organization is out of credits or has reached a spend limit.

          - `default_config: BetaManagedAgentsMCPToolsetDefaultConfig`

            Resolved default configuration for all tools from an MCP server.

            - `enabled: boolean`

            - `permission_policy: BetaManagedAgentsAlwaysAllowPolicy or BetaManagedAgentsAlwaysAskPolicy or BetaManagedAgentsAutoPolicy`

              Permission policy for tool execution.

              - `BetaManagedAgentsAlwaysAllowPolicy object`

                Tool calls are automatically approved without user confirmation.

              - `BetaManagedAgentsAlwaysAskPolicy object`

                Tool calls require user confirmation before execution.

              - `BetaManagedAgentsAutoPolicy object`

                The server decides each tool call individually: it judges, from the tool, its input, and the session content so far, whether the call is safe to execute or high-risk, and evaluates it to allow when judged safe and to deny when judged high-risk. A call the server cannot reach a judgement on evaluates to ask, or for some causes to deny, for example when the organization is out of credits or has reached a spend limit.

          - `mcp_server_name: string`

        - `BetaManagedAgentsCustomTool object`

          A custom tool as returned in API responses.

          - `type: "custom"`

          - `description: string`

          - `input_schema: BetaManagedAgentsCustomToolInputSchema`

            JSON Schema for custom tool input parameters.

            - `type: "object"`

            - `properties: optional map[unknown] or null`

            - `required: optional array of string or null`

          - `name: string`

          - `permission_policy: optional BetaManagedAgentsAlwaysAllowPolicy or BetaManagedAgentsAlwaysAskPolicy or BetaManagedAgentsAutoPolicy`

            Permission policy for this tool. Can be absent when none was set, which means always_allow.

            - `BetaManagedAgentsAlwaysAllowPolicy object`

              Tool calls are automatically approved without user confirmation.

            - `BetaManagedAgentsAlwaysAskPolicy object`

              Tool calls require user confirmation before execution.

            - `BetaManagedAgentsAutoPolicy object`

              The server decides each tool call individually: it judges, from the tool, its input, and the session content so far, whether the call is safe to execute or high-risk, and evaluates it to allow when judged safe and to deny when judged high-risk. A call the server cannot reach a judgement on evaluates to ask, or for some causes to deny, for example when the organization is out of credits or has reached a spend limit.

      - `version: number`

        format: int32

  - `BetaManagedAgentsMultiagentSubagentsDisabled object`

    The agent cannot spawn session threads.

    - `type: "disabled"`

### Beta Managed Agents Session Multiagent Subagents Enabled

- `BetaManagedAgentsSessionMultiagentSubagentsEnabled object`

  The agent can spawn session threads.

  - `type: "enabled"`

  - `inline_agents: BetaManagedAgentsMultiagentInlineAgents`

    Whether the agent can define inline agents, which are not saved, when it spawns session threads.

    - `BetaManagedAgentsMultiagentInlineAgentsEnabled object`

      The agent can define inline agents.

      - `type: "enabled"`

    - `BetaManagedAgentsMultiagentInlineAgentsDisabled object`

      The agent cannot define inline agents.

      - `type: "disabled"`

  - `predefined_agents: array of BetaManagedAgentsSessionThreadAgent`

    Full `agent` definitions of the predefined agents, which are saved agents that this agent can spawn as session threads.

    - `type: "agent"`

    - `id: string`

    - `description: string or null`

    - `execution_identity: BetaManagedAgentsExecutionIdentity`

      Execution principal snapshotted from the agent at session creation. Always present; `{"type": "service_account"}` when runs carry no customer-named principal.

      - `BetaManagedAgentsAWSRoleExecutionIdentity object`

        An AWS IAM role principal as returned in API responses.

        - `type: "aws_role"`

        - `role_arn: string`

          The IAM role's ARN.

      - `BetaManagedAgentsServiceAccountExecutionIdentity object`

        The Anthropic-managed service account as returned in API responses.

        - `type: "service_account"`

    - `mcp_servers: array of BetaManagedAgentsMCPServerURLDefinition`

      - `type: "url"`

      - `name: string`

      - `url: string`

    - `model: BetaManagedAgentsModelConfig`

      Model identifier and configuration.

      - `id: BetaManagedAgentsModel`

        The model that will power your agent.

        See [models](https://docs.anthropic.com/en/docs/models-overview) for additional details and options.

        - `"claude-opus-5-6"`

          Powerful intelligence for coding, knowledge work, and long-running agents

        - `"claude-sonnet-5-6"`

          Efficient model for coding and agents

        - `"claude-fable-5-2"`

          Built for the most ambitious work in coding, enterprise workflows, and the sciences

        - `"claude-haiku-5-5"`

          Fastest model for high-volume, real-time tasks

        - `"claude-sonnet-5-5"`

          Efficient model for coding and agents

        - `"claude-opus-5-5"`

          Powerful intelligence for coding, knowledge work, and long-running agents

        - `"claude-fable-5-1"`

          Frontier intelligence for ambitious tasks across coding, scientific discovery, and enterprise workflows

        - `"claude-sonnet-5"`

          Efficient model for coding and agents

        - `"claude-fable-5"`

          Next generation of intelligence for the hardest knowledge work and coding problems

        - `"claude-opus-5"`

          Powerful intelligence for long-running agents and coding

        - `"claude-opus-4-8"`

          Powerful intelligence for long-running agents and coding

        - `"claude-opus-4-7"`

          Powerful intelligence for long-running agents and coding

        - `"claude-opus-4-6"`

          Powerful intelligence for long-running agents and coding

        - `"claude-sonnet-4-6"`

          Best combination of speed and intelligence

        - `"claude-haiku-4-5"`

        - `"claude-haiku-4-5-20251001"`

        - `"claude-opus-4-5"`

          **Deprecated**: Will reach end-of-life on January 22, 2027. Please migrate to claude-opus-5-5. Visit https://docs.anthropic.com/en/docs/resources/model-deprecations for more information.

          Powerful intelligence for long-running agents and coding

        - `"claude-opus-4-5-20251101"`

          **Deprecated**: Will reach end-of-life on January 22, 2027. Please migrate to claude-opus-5-5. Visit https://docs.anthropic.com/en/docs/resources/model-deprecations for more information.

          Powerful intelligence for long-running agents and coding

        - `string`

      - `effort: optional BetaManagedAgentsEffortLow or BetaManagedAgentsEffortMedium or BetaManagedAgentsEffortHigh or 2 more`

        How hard Claude works on each inference call. One of `low`, `medium`, `high`, `xhigh`, `max`. Always present; resolved to the per-model default at save time when not supplied.

        - `BetaManagedAgentsEffortLow object`

          Low effort. Favors latency over reasoning depth.

          - `type: "low"`

        - `BetaManagedAgentsEffortMedium object`

          Medium effort. Balances latency and reasoning depth.

          - `type: "medium"`

        - `BetaManagedAgentsEffortHigh object`

          High effort. Favors reasoning depth.

          - `type: "high"`

        - `BetaManagedAgentsEffortXHigh object`

          Extra-high effort. Not all models accept this level.

          - `type: "xhigh"`

        - `BetaManagedAgentsEffortMax object`

          Maximum effort. Favors reasoning depth over latency.

          - `type: "max"`

      - `inference_geo: optional string`

        Geographic region for model inference. When unset, requests fall through to the workspace's default_inference_geo.

      - `speed: optional "standard" or "fast"`

        Inference speed mode. `fast` provides significantly faster output token generation at premium pricing. Defaults to `standard`. Not all models support `fast`; invalid combinations are rejected at create time.

        - `"standard"`

        - `"fast"`

    - `name: string`

    - `skills: array of BetaManagedAgentsAnthropicSkill or BetaManagedAgentsCustomSkill`

      - `BetaManagedAgentsAnthropicSkill object`

        A resolved Anthropic-managed skill.

        - `type: "anthropic"`

        - `skill_id: string`

        - `version: string`

      - `BetaManagedAgentsCustomSkill object`

        A resolved user-created custom skill.

        - `type: "custom"`

        - `skill_id: string`

        - `version: string`

    - `system: string or null`

    - `tools: array of BetaManagedAgentsAgentToolset20260401 or BetaManagedAgentsMCPToolset or BetaManagedAgentsCustomTool`

      - `BetaManagedAgentsAgentToolset20260401 object`

        - `type: "agent_toolset_20260401"`

        - `configs: array of BetaManagedAgentsAgentToolConfig`

          - `BetaManagedAgentsBashToolConfig object`

            Configuration for the bash tool.

            - `type: "bash"`

            - `enabled: boolean`

            - `name: "bash"`

            - `permission_policy: BetaManagedAgentsAlwaysAllowPolicy or BetaManagedAgentsAlwaysAskPolicy or BetaManagedAgentsAutoPolicy`

              Permission policy for tool execution.

              - `BetaManagedAgentsAlwaysAllowPolicy object`

                Tool calls are automatically approved without user confirmation.

                - `type: "always_allow"`

              - `BetaManagedAgentsAlwaysAskPolicy object`

                Tool calls require user confirmation before execution.

                - `type: "always_ask"`

              - `BetaManagedAgentsAutoPolicy object`

                The server decides each tool call individually: it judges, from the tool, its input, and the session content so far, whether the call is safe to execute or high-risk, and evaluates it to allow when judged safe and to deny when judged high-risk. A call the server cannot reach a judgement on evaluates to ask, or for some causes to deny, for example when the organization is out of credits or has reached a spend limit.

                - `type: "auto"`

          - `BetaManagedAgentsEditToolConfig object`

            Configuration for the edit tool.

            - `type: "edit"`

            - `enabled: boolean`

            - `name: "edit"`

            - `permission_policy: BetaManagedAgentsAlwaysAllowPolicy or BetaManagedAgentsAlwaysAskPolicy or BetaManagedAgentsAutoPolicy`

              Permission policy for tool execution.

              - `BetaManagedAgentsAlwaysAllowPolicy object`

                Tool calls are automatically approved without user confirmation.

              - `BetaManagedAgentsAlwaysAskPolicy object`

                Tool calls require user confirmation before execution.

              - `BetaManagedAgentsAutoPolicy object`

                The server decides each tool call individually: it judges, from the tool, its input, and the session content so far, whether the call is safe to execute or high-risk, and evaluates it to allow when judged safe and to deny when judged high-risk. A call the server cannot reach a judgement on evaluates to ask, or for some causes to deny, for example when the organization is out of credits or has reached a spend limit.

          - `BetaManagedAgentsReadToolConfig object`

            Configuration for the read tool.

            - `type: "read"`

            - `enabled: boolean`

            - `name: "read"`

            - `permission_policy: BetaManagedAgentsAlwaysAllowPolicy or BetaManagedAgentsAlwaysAskPolicy or BetaManagedAgentsAutoPolicy`

              Permission policy for tool execution.

              - `BetaManagedAgentsAlwaysAllowPolicy object`

                Tool calls are automatically approved without user confirmation.

              - `BetaManagedAgentsAlwaysAskPolicy object`

                Tool calls require user confirmation before execution.

              - `BetaManagedAgentsAutoPolicy object`

                The server decides each tool call individually: it judges, from the tool, its input, and the session content so far, whether the call is safe to execute or high-risk, and evaluates it to allow when judged safe and to deny when judged high-risk. A call the server cannot reach a judgement on evaluates to ask, or for some causes to deny, for example when the organization is out of credits or has reached a spend limit.

          - `BetaManagedAgentsWriteToolConfig object`

            Configuration for the write tool.

            - `type: "write"`

            - `enabled: boolean`

            - `name: "write"`

            - `permission_policy: BetaManagedAgentsAlwaysAllowPolicy or BetaManagedAgentsAlwaysAskPolicy or BetaManagedAgentsAutoPolicy`

              Permission policy for tool execution.

              - `BetaManagedAgentsAlwaysAllowPolicy object`

                Tool calls are automatically approved without user confirmation.

              - `BetaManagedAgentsAlwaysAskPolicy object`

                Tool calls require user confirmation before execution.

              - `BetaManagedAgentsAutoPolicy object`

                The server decides each tool call individually: it judges, from the tool, its input, and the session content so far, whether the call is safe to execute or high-risk, and evaluates it to allow when judged safe and to deny when judged high-risk. A call the server cannot reach a judgement on evaluates to ask, or for some causes to deny, for example when the organization is out of credits or has reached a spend limit.

          - `BetaManagedAgentsGlobToolConfig object`

            Configuration for the glob tool.

            - `type: "glob"`

            - `enabled: boolean`

            - `name: "glob"`

            - `permission_policy: BetaManagedAgentsAlwaysAllowPolicy or BetaManagedAgentsAlwaysAskPolicy or BetaManagedAgentsAutoPolicy`

              Permission policy for tool execution.

              - `BetaManagedAgentsAlwaysAllowPolicy object`

                Tool calls are automatically approved without user confirmation.

              - `BetaManagedAgentsAlwaysAskPolicy object`

                Tool calls require user confirmation before execution.

              - `BetaManagedAgentsAutoPolicy object`

                The server decides each tool call individually: it judges, from the tool, its input, and the session content so far, whether the call is safe to execute or high-risk, and evaluates it to allow when judged safe and to deny when judged high-risk. A call the server cannot reach a judgement on evaluates to ask, or for some causes to deny, for example when the organization is out of credits or has reached a spend limit.

          - `BetaManagedAgentsGrepToolConfig object`

            Configuration for the grep tool.

            - `type: "grep"`

            - `enabled: boolean`

            - `name: "grep"`

            - `permission_policy: BetaManagedAgentsAlwaysAllowPolicy or BetaManagedAgentsAlwaysAskPolicy or BetaManagedAgentsAutoPolicy`

              Permission policy for tool execution.

              - `BetaManagedAgentsAlwaysAllowPolicy object`

                Tool calls are automatically approved without user confirmation.

              - `BetaManagedAgentsAlwaysAskPolicy object`

                Tool calls require user confirmation before execution.

              - `BetaManagedAgentsAutoPolicy object`

                The server decides each tool call individually: it judges, from the tool, its input, and the session content so far, whether the call is safe to execute or high-risk, and evaluates it to allow when judged safe and to deny when judged high-risk. A call the server cannot reach a judgement on evaluates to ask, or for some causes to deny, for example when the organization is out of credits or has reached a spend limit.

          - `BetaManagedAgentsWebFetchToolConfig object`

            Configuration for the web_fetch tool.

            - `type: "web_fetch"`

            - `enabled: boolean`

            - `name: "web_fetch"`

            - `permission_policy: BetaManagedAgentsAlwaysAllowPolicy or BetaManagedAgentsAlwaysAskPolicy or BetaManagedAgentsAutoPolicy`

              Permission policy for tool execution.

              - `BetaManagedAgentsAlwaysAllowPolicy object`

                Tool calls are automatically approved without user confirmation.

              - `BetaManagedAgentsAlwaysAskPolicy object`

                Tool calls require user confirmation before execution.

              - `BetaManagedAgentsAutoPolicy object`

                The server decides each tool call individually: it judges, from the tool, its input, and the session content so far, whether the call is safe to execute or high-risk, and evaluates it to allow when judged safe and to deny when judged high-risk. A call the server cannot reach a judgement on evaluates to ask, or for some causes to deny, for example when the organization is out of credits or has reached a spend limit.

            - `url_sources: BetaManagedAgentsWebFetchURLSources or null`

              Which sources contribute URLs the tool may fetch, always in the object form. Null when not set, which allows every source.

              - `client_tool_results: BetaManagedAgentsWebFetchURLSourceToolFilter or null`

                Which custom tools' results contribute URLs that may be fetched. Null when not set, which allows every custom tool's results.

                - `BetaManagedAgentsWebFetchURLSourceAll object`

                  Every URL from this source may be fetched. This is the default.

                  - `type: "all"`

                - `BetaManagedAgentsWebFetchURLSourceNone object`

                  This source contributes no URLs that may be fetched.

                  - `type: "none"`

                - `BetaManagedAgentsWebFetchURLSourceOnly object`

                  Only the named tools' results contribute URLs that may be fetched.

                  - `type: "only"`

                  - `tools: array of BetaManagedAgentsWebFetchURLSourceToolReference`

                    The tools whose results contribute. Between 1 and 128 entries, each with a different name. An empty list is rejected; use "none" to allow no tool's results.

                    - `type: "tool_reference"`

                      Must be "tool_reference".

                    - `name: string`

                      Name of the tool. Compared exactly, so upper and lower case letters are different.

                      minLength: 1, maxLength: 128

                - `BetaManagedAgentsWebFetchURLSourceExcept object`

                  Every tool's results contribute URLs that may be fetched, except the named tools' results.

                  - `type: "except"`

                  - `tools: array of BetaManagedAgentsWebFetchURLSourceToolReference`

                    The tools whose results do not contribute. Between 1 and 128 entries, each with a different name. An empty list is rejected; use "all" to leave out no tool's results.

                    - `type: "tool_reference"`

                      Must be "tool_reference".

                    - `name: string`

                      Name of the tool. Compared exactly, so upper and lower case letters are different.

                      minLength: 1, maxLength: 128

              - `server_tool_results: BetaManagedAgentsWebFetchURLSourceToolFilter or null`

                Which of the web_search and web_fetch tools' results contribute URLs that may be fetched. Null when not set, which allows both.

              - `user_input: BetaManagedAgentsWebFetchURLSourceUserInput or null`

                Whether URLs in the text of user messages may be fetched. Null when not set, which allows them.

                - `BetaManagedAgentsWebFetchURLSourceAll object`

                  Every URL from this source may be fetched. This is the default.

                - `BetaManagedAgentsWebFetchURLSourceNone object`

                  This source contributes no URLs that may be fetched.

            - `allowed_domains: optional array of string`

            - `blocked_domains: optional array of string`

            - `max_content_tokens: optional number or null`

              format: int32

          - `BetaManagedAgentsWebSearchToolConfig object`

            Configuration for the web_search tool.

            - `type: "web_search"`

            - `enabled: boolean`

            - `name: "web_search"`

            - `permission_policy: BetaManagedAgentsAlwaysAllowPolicy or BetaManagedAgentsAlwaysAskPolicy or BetaManagedAgentsAutoPolicy`

              Permission policy for tool execution.

              - `BetaManagedAgentsAlwaysAllowPolicy object`

                Tool calls are automatically approved without user confirmation.

              - `BetaManagedAgentsAlwaysAskPolicy object`

                Tool calls require user confirmation before execution.

              - `BetaManagedAgentsAutoPolicy object`

                The server decides each tool call individually: it judges, from the tool, its input, and the session content so far, whether the call is safe to execute or high-risk, and evaluates it to allow when judged safe and to deny when judged high-risk. A call the server cannot reach a judgement on evaluates to ask, or for some causes to deny, for example when the organization is out of credits or has reached a spend limit.

            - `allowed_domains: optional array of string`

            - `blocked_domains: optional array of string`

            - `user_location: optional BetaManagedAgentsUserLocation or null`

              Approximate user location for search result localization.

              - `type: "approximate"`

                Location precision. Only "approximate" is supported.

              - `city: optional string or null`

                City name.

                minLength: 1, maxLength: 255

              - `country: optional string or null`

                Two-letter ISO 3166-1 country code, uppercase.

                pattern: ^[A-Z]{2}$

              - `region: optional string or null`

                Region or state name.

                minLength: 1, maxLength: 255

              - `timezone: optional string or null`

                IANA timezone identifier, e.g. "America/Los_Angeles".

                minLength: 1, maxLength: 255

        - `default_config: BetaManagedAgentsAgentToolsetDefaultConfig`

          Resolved default configuration for agent tools.

          - `enabled: boolean`

          - `permission_policy: BetaManagedAgentsAlwaysAllowPolicy or BetaManagedAgentsAlwaysAskPolicy or BetaManagedAgentsAutoPolicy`

            Permission policy for tool execution.

            - `BetaManagedAgentsAlwaysAllowPolicy object`

              Tool calls are automatically approved without user confirmation.

            - `BetaManagedAgentsAlwaysAskPolicy object`

              Tool calls require user confirmation before execution.

            - `BetaManagedAgentsAutoPolicy object`

              The server decides each tool call individually: it judges, from the tool, its input, and the session content so far, whether the call is safe to execute or high-risk, and evaluates it to allow when judged safe and to deny when judged high-risk. A call the server cannot reach a judgement on evaluates to ask, or for some causes to deny, for example when the organization is out of credits or has reached a spend limit.

      - `BetaManagedAgentsMCPToolset object`

        - `type: "mcp_toolset"`

        - `configs: array of BetaManagedAgentsMCPToolConfig`

          - `enabled: boolean`

          - `name: string`

          - `permission_policy: BetaManagedAgentsAlwaysAllowPolicy or BetaManagedAgentsAlwaysAskPolicy or BetaManagedAgentsAutoPolicy`

            Permission policy for tool execution.

            - `BetaManagedAgentsAlwaysAllowPolicy object`

              Tool calls are automatically approved without user confirmation.

            - `BetaManagedAgentsAlwaysAskPolicy object`

              Tool calls require user confirmation before execution.

            - `BetaManagedAgentsAutoPolicy object`

              The server decides each tool call individually: it judges, from the tool, its input, and the session content so far, whether the call is safe to execute or high-risk, and evaluates it to allow when judged safe and to deny when judged high-risk. A call the server cannot reach a judgement on evaluates to ask, or for some causes to deny, for example when the organization is out of credits or has reached a spend limit.

        - `default_config: BetaManagedAgentsMCPToolsetDefaultConfig`

          Resolved default configuration for all tools from an MCP server.

          - `enabled: boolean`

          - `permission_policy: BetaManagedAgentsAlwaysAllowPolicy or BetaManagedAgentsAlwaysAskPolicy or BetaManagedAgentsAutoPolicy`

            Permission policy for tool execution.

            - `BetaManagedAgentsAlwaysAllowPolicy object`

              Tool calls are automatically approved without user confirmation.

            - `BetaManagedAgentsAlwaysAskPolicy object`

              Tool calls require user confirmation before execution.

            - `BetaManagedAgentsAutoPolicy object`

              The server decides each tool call individually: it judges, from the tool, its input, and the session content so far, whether the call is safe to execute or high-risk, and evaluates it to allow when judged safe and to deny when judged high-risk. A call the server cannot reach a judgement on evaluates to ask, or for some causes to deny, for example when the organization is out of credits or has reached a spend limit.

        - `mcp_server_name: string`

      - `BetaManagedAgentsCustomTool object`

        A custom tool as returned in API responses.

        - `type: "custom"`

        - `description: string`

        - `input_schema: BetaManagedAgentsCustomToolInputSchema`

          JSON Schema for custom tool input parameters.

          - `type: "object"`

          - `properties: optional map[unknown] or null`

          - `required: optional array of string or null`

        - `name: string`

        - `permission_policy: optional BetaManagedAgentsAlwaysAllowPolicy or BetaManagedAgentsAlwaysAskPolicy or BetaManagedAgentsAutoPolicy`

          Permission policy for this tool. Can be absent when none was set, which means always_allow.

          - `BetaManagedAgentsAlwaysAllowPolicy object`

            Tool calls are automatically approved without user confirmation.

          - `BetaManagedAgentsAlwaysAskPolicy object`

            Tool calls require user confirmation before execution.

          - `BetaManagedAgentsAutoPolicy object`

            The server decides each tool call individually: it judges, from the tool, its input, and the session content so far, whether the call is safe to execute or high-risk, and evaluates it to allow when judged safe and to deny when judged high-risk. A call the server cannot reach a judgement on evaluates to ask, or for some causes to deny, for example when the organization is out of credits or has reached a spend limit.

    - `version: number`

      format: int32

### Beta Managed Agents Session Multiagent Workflows

- `BetaManagedAgentsSessionMultiagentWorkflows = BetaManagedAgentsSessionMultiagentWorkflowsEnabled or BetaManagedAgentsMultiagentWorkflowsDisabled`

  Whether the agent can start workflow runs.

  - `BetaManagedAgentsSessionMultiagentWorkflowsEnabled object`

    The agent can start workflow runs.

    - `type: "enabled"`

    - `inline_agents: BetaManagedAgentsMultiagentInlineAgents`

      Whether a run's plan can define inline agents, which are not saved.

      - `BetaManagedAgentsMultiagentInlineAgentsEnabled object`

        The agent can define inline agents.

        - `type: "enabled"`

      - `BetaManagedAgentsMultiagentInlineAgentsDisabled object`

        The agent cannot define inline agents.

        - `type: "disabled"`

    - `predefined_agents: array of BetaManagedAgentsSessionThreadAgent`

      Full `agent` definitions of the predefined agents, which are saved agents that a run's plan can use.

      - `type: "agent"`

      - `id: string`

      - `description: string or null`

      - `execution_identity: BetaManagedAgentsExecutionIdentity`

        Execution principal snapshotted from the agent at session creation. Always present; `{"type": "service_account"}` when runs carry no customer-named principal.

        - `BetaManagedAgentsAWSRoleExecutionIdentity object`

          An AWS IAM role principal as returned in API responses.

          - `type: "aws_role"`

          - `role_arn: string`

            The IAM role's ARN.

        - `BetaManagedAgentsServiceAccountExecutionIdentity object`

          The Anthropic-managed service account as returned in API responses.

          - `type: "service_account"`

      - `mcp_servers: array of BetaManagedAgentsMCPServerURLDefinition`

        - `type: "url"`

        - `name: string`

        - `url: string`

      - `model: BetaManagedAgentsModelConfig`

        Model identifier and configuration.

        - `id: BetaManagedAgentsModel`

          The model that will power your agent.

          See [models](https://docs.anthropic.com/en/docs/models-overview) for additional details and options.

          - `"claude-opus-5-6"`

            Powerful intelligence for coding, knowledge work, and long-running agents

          - `"claude-sonnet-5-6"`

            Efficient model for coding and agents

          - `"claude-fable-5-2"`

            Built for the most ambitious work in coding, enterprise workflows, and the sciences

          - `"claude-haiku-5-5"`

            Fastest model for high-volume, real-time tasks

          - `"claude-sonnet-5-5"`

            Efficient model for coding and agents

          - `"claude-opus-5-5"`

            Powerful intelligence for coding, knowledge work, and long-running agents

          - `"claude-fable-5-1"`

            Frontier intelligence for ambitious tasks across coding, scientific discovery, and enterprise workflows

          - `"claude-sonnet-5"`

            Efficient model for coding and agents

          - `"claude-fable-5"`

            Next generation of intelligence for the hardest knowledge work and coding problems

          - `"claude-opus-5"`

            Powerful intelligence for long-running agents and coding

          - `"claude-opus-4-8"`

            Powerful intelligence for long-running agents and coding

          - `"claude-opus-4-7"`

            Powerful intelligence for long-running agents and coding

          - `"claude-opus-4-6"`

            Powerful intelligence for long-running agents and coding

          - `"claude-sonnet-4-6"`

            Best combination of speed and intelligence

          - `"claude-haiku-4-5"`

          - `"claude-haiku-4-5-20251001"`

          - `"claude-opus-4-5"`

            **Deprecated**: Will reach end-of-life on January 22, 2027. Please migrate to claude-opus-5-5. Visit https://docs.anthropic.com/en/docs/resources/model-deprecations for more information.

            Powerful intelligence for long-running agents and coding

          - `"claude-opus-4-5-20251101"`

            **Deprecated**: Will reach end-of-life on January 22, 2027. Please migrate to claude-opus-5-5. Visit https://docs.anthropic.com/en/docs/resources/model-deprecations for more information.

            Powerful intelligence for long-running agents and coding

          - `string`

        - `effort: optional BetaManagedAgentsEffortLow or BetaManagedAgentsEffortMedium or BetaManagedAgentsEffortHigh or 2 more`

          How hard Claude works on each inference call. One of `low`, `medium`, `high`, `xhigh`, `max`. Always present; resolved to the per-model default at save time when not supplied.

          - `BetaManagedAgentsEffortLow object`

            Low effort. Favors latency over reasoning depth.

            - `type: "low"`

          - `BetaManagedAgentsEffortMedium object`

            Medium effort. Balances latency and reasoning depth.

            - `type: "medium"`

          - `BetaManagedAgentsEffortHigh object`

            High effort. Favors reasoning depth.

            - `type: "high"`

          - `BetaManagedAgentsEffortXHigh object`

            Extra-high effort. Not all models accept this level.

            - `type: "xhigh"`

          - `BetaManagedAgentsEffortMax object`

            Maximum effort. Favors reasoning depth over latency.

            - `type: "max"`

        - `inference_geo: optional string`

          Geographic region for model inference. When unset, requests fall through to the workspace's default_inference_geo.

        - `speed: optional "standard" or "fast"`

          Inference speed mode. `fast` provides significantly faster output token generation at premium pricing. Defaults to `standard`. Not all models support `fast`; invalid combinations are rejected at create time.

          - `"standard"`

          - `"fast"`

      - `name: string`

      - `skills: array of BetaManagedAgentsAnthropicSkill or BetaManagedAgentsCustomSkill`

        - `BetaManagedAgentsAnthropicSkill object`

          A resolved Anthropic-managed skill.

          - `type: "anthropic"`

          - `skill_id: string`

          - `version: string`

        - `BetaManagedAgentsCustomSkill object`

          A resolved user-created custom skill.

          - `type: "custom"`

          - `skill_id: string`

          - `version: string`

      - `system: string or null`

      - `tools: array of BetaManagedAgentsAgentToolset20260401 or BetaManagedAgentsMCPToolset or BetaManagedAgentsCustomTool`

        - `BetaManagedAgentsAgentToolset20260401 object`

          - `type: "agent_toolset_20260401"`

          - `configs: array of BetaManagedAgentsAgentToolConfig`

            - `BetaManagedAgentsBashToolConfig object`

              Configuration for the bash tool.

              - `type: "bash"`

              - `enabled: boolean`

              - `name: "bash"`

              - `permission_policy: BetaManagedAgentsAlwaysAllowPolicy or BetaManagedAgentsAlwaysAskPolicy or BetaManagedAgentsAutoPolicy`

                Permission policy for tool execution.

                - `BetaManagedAgentsAlwaysAllowPolicy object`

                  Tool calls are automatically approved without user confirmation.

                  - `type: "always_allow"`

                - `BetaManagedAgentsAlwaysAskPolicy object`

                  Tool calls require user confirmation before execution.

                  - `type: "always_ask"`

                - `BetaManagedAgentsAutoPolicy object`

                  The server decides each tool call individually: it judges, from the tool, its input, and the session content so far, whether the call is safe to execute or high-risk, and evaluates it to allow when judged safe and to deny when judged high-risk. A call the server cannot reach a judgement on evaluates to ask, or for some causes to deny, for example when the organization is out of credits or has reached a spend limit.

                  - `type: "auto"`

            - `BetaManagedAgentsEditToolConfig object`

              Configuration for the edit tool.

              - `type: "edit"`

              - `enabled: boolean`

              - `name: "edit"`

              - `permission_policy: BetaManagedAgentsAlwaysAllowPolicy or BetaManagedAgentsAlwaysAskPolicy or BetaManagedAgentsAutoPolicy`

                Permission policy for tool execution.

                - `BetaManagedAgentsAlwaysAllowPolicy object`

                  Tool calls are automatically approved without user confirmation.

                - `BetaManagedAgentsAlwaysAskPolicy object`

                  Tool calls require user confirmation before execution.

                - `BetaManagedAgentsAutoPolicy object`

                  The server decides each tool call individually: it judges, from the tool, its input, and the session content so far, whether the call is safe to execute or high-risk, and evaluates it to allow when judged safe and to deny when judged high-risk. A call the server cannot reach a judgement on evaluates to ask, or for some causes to deny, for example when the organization is out of credits or has reached a spend limit.

            - `BetaManagedAgentsReadToolConfig object`

              Configuration for the read tool.

              - `type: "read"`

              - `enabled: boolean`

              - `name: "read"`

              - `permission_policy: BetaManagedAgentsAlwaysAllowPolicy or BetaManagedAgentsAlwaysAskPolicy or BetaManagedAgentsAutoPolicy`

                Permission policy for tool execution.

                - `BetaManagedAgentsAlwaysAllowPolicy object`

                  Tool calls are automatically approved without user confirmation.

                - `BetaManagedAgentsAlwaysAskPolicy object`

                  Tool calls require user confirmation before execution.

                - `BetaManagedAgentsAutoPolicy object`

                  The server decides each tool call individually: it judges, from the tool, its input, and the session content so far, whether the call is safe to execute or high-risk, and evaluates it to allow when judged safe and to deny when judged high-risk. A call the server cannot reach a judgement on evaluates to ask, or for some causes to deny, for example when the organization is out of credits or has reached a spend limit.

            - `BetaManagedAgentsWriteToolConfig object`

              Configuration for the write tool.

              - `type: "write"`

              - `enabled: boolean`

              - `name: "write"`

              - `permission_policy: BetaManagedAgentsAlwaysAllowPolicy or BetaManagedAgentsAlwaysAskPolicy or BetaManagedAgentsAutoPolicy`

                Permission policy for tool execution.

                - `BetaManagedAgentsAlwaysAllowPolicy object`

                  Tool calls are automatically approved without user confirmation.

                - `BetaManagedAgentsAlwaysAskPolicy object`

                  Tool calls require user confirmation before execution.

                - `BetaManagedAgentsAutoPolicy object`

                  The server decides each tool call individually: it judges, from the tool, its input, and the session content so far, whether the call is safe to execute or high-risk, and evaluates it to allow when judged safe and to deny when judged high-risk. A call the server cannot reach a judgement on evaluates to ask, or for some causes to deny, for example when the organization is out of credits or has reached a spend limit.

            - `BetaManagedAgentsGlobToolConfig object`

              Configuration for the glob tool.

              - `type: "glob"`

              - `enabled: boolean`

              - `name: "glob"`

              - `permission_policy: BetaManagedAgentsAlwaysAllowPolicy or BetaManagedAgentsAlwaysAskPolicy or BetaManagedAgentsAutoPolicy`

                Permission policy for tool execution.

                - `BetaManagedAgentsAlwaysAllowPolicy object`

                  Tool calls are automatically approved without user confirmation.

                - `BetaManagedAgentsAlwaysAskPolicy object`

                  Tool calls require user confirmation before execution.

                - `BetaManagedAgentsAutoPolicy object`

                  The server decides each tool call individually: it judges, from the tool, its input, and the session content so far, whether the call is safe to execute or high-risk, and evaluates it to allow when judged safe and to deny when judged high-risk. A call the server cannot reach a judgement on evaluates to ask, or for some causes to deny, for example when the organization is out of credits or has reached a spend limit.

            - `BetaManagedAgentsGrepToolConfig object`

              Configuration for the grep tool.

              - `type: "grep"`

              - `enabled: boolean`

              - `name: "grep"`

              - `permission_policy: BetaManagedAgentsAlwaysAllowPolicy or BetaManagedAgentsAlwaysAskPolicy or BetaManagedAgentsAutoPolicy`

                Permission policy for tool execution.

                - `BetaManagedAgentsAlwaysAllowPolicy object`

                  Tool calls are automatically approved without user confirmation.

                - `BetaManagedAgentsAlwaysAskPolicy object`

                  Tool calls require user confirmation before execution.

                - `BetaManagedAgentsAutoPolicy object`

                  The server decides each tool call individually: it judges, from the tool, its input, and the session content so far, whether the call is safe to execute or high-risk, and evaluates it to allow when judged safe and to deny when judged high-risk. A call the server cannot reach a judgement on evaluates to ask, or for some causes to deny, for example when the organization is out of credits or has reached a spend limit.

            - `BetaManagedAgentsWebFetchToolConfig object`

              Configuration for the web_fetch tool.

              - `type: "web_fetch"`

              - `enabled: boolean`

              - `name: "web_fetch"`

              - `permission_policy: BetaManagedAgentsAlwaysAllowPolicy or BetaManagedAgentsAlwaysAskPolicy or BetaManagedAgentsAutoPolicy`

                Permission policy for tool execution.

                - `BetaManagedAgentsAlwaysAllowPolicy object`

                  Tool calls are automatically approved without user confirmation.

                - `BetaManagedAgentsAlwaysAskPolicy object`

                  Tool calls require user confirmation before execution.

                - `BetaManagedAgentsAutoPolicy object`

                  The server decides each tool call individually: it judges, from the tool, its input, and the session content so far, whether the call is safe to execute or high-risk, and evaluates it to allow when judged safe and to deny when judged high-risk. A call the server cannot reach a judgement on evaluates to ask, or for some causes to deny, for example when the organization is out of credits or has reached a spend limit.

              - `url_sources: BetaManagedAgentsWebFetchURLSources or null`

                Which sources contribute URLs the tool may fetch, always in the object form. Null when not set, which allows every source.

                - `client_tool_results: BetaManagedAgentsWebFetchURLSourceToolFilter or null`

                  Which custom tools' results contribute URLs that may be fetched. Null when not set, which allows every custom tool's results.

                  - `BetaManagedAgentsWebFetchURLSourceAll object`

                    Every URL from this source may be fetched. This is the default.

                    - `type: "all"`

                  - `BetaManagedAgentsWebFetchURLSourceNone object`

                    This source contributes no URLs that may be fetched.

                    - `type: "none"`

                  - `BetaManagedAgentsWebFetchURLSourceOnly object`

                    Only the named tools' results contribute URLs that may be fetched.

                    - `type: "only"`

                    - `tools: array of BetaManagedAgentsWebFetchURLSourceToolReference`

                      The tools whose results contribute. Between 1 and 128 entries, each with a different name. An empty list is rejected; use "none" to allow no tool's results.

                      - `type: "tool_reference"`

                        Must be "tool_reference".

                      - `name: string`

                        Name of the tool. Compared exactly, so upper and lower case letters are different.

                        minLength: 1, maxLength: 128

                  - `BetaManagedAgentsWebFetchURLSourceExcept object`

                    Every tool's results contribute URLs that may be fetched, except the named tools' results.

                    - `type: "except"`

                    - `tools: array of BetaManagedAgentsWebFetchURLSourceToolReference`

                      The tools whose results do not contribute. Between 1 and 128 entries, each with a different name. An empty list is rejected; use "all" to leave out no tool's results.

                      - `type: "tool_reference"`

                        Must be "tool_reference".

                      - `name: string`

                        Name of the tool. Compared exactly, so upper and lower case letters are different.

                        minLength: 1, maxLength: 128

                - `server_tool_results: BetaManagedAgentsWebFetchURLSourceToolFilter or null`

                  Which of the web_search and web_fetch tools' results contribute URLs that may be fetched. Null when not set, which allows both.

                - `user_input: BetaManagedAgentsWebFetchURLSourceUserInput or null`

                  Whether URLs in the text of user messages may be fetched. Null when not set, which allows them.

                  - `BetaManagedAgentsWebFetchURLSourceAll object`

                    Every URL from this source may be fetched. This is the default.

                  - `BetaManagedAgentsWebFetchURLSourceNone object`

                    This source contributes no URLs that may be fetched.

              - `allowed_domains: optional array of string`

              - `blocked_domains: optional array of string`

              - `max_content_tokens: optional number or null`

                format: int32

            - `BetaManagedAgentsWebSearchToolConfig object`

              Configuration for the web_search tool.

              - `type: "web_search"`

              - `enabled: boolean`

              - `name: "web_search"`

              - `permission_policy: BetaManagedAgentsAlwaysAllowPolicy or BetaManagedAgentsAlwaysAskPolicy or BetaManagedAgentsAutoPolicy`

                Permission policy for tool execution.

                - `BetaManagedAgentsAlwaysAllowPolicy object`

                  Tool calls are automatically approved without user confirmation.

                - `BetaManagedAgentsAlwaysAskPolicy object`

                  Tool calls require user confirmation before execution.

                - `BetaManagedAgentsAutoPolicy object`

                  The server decides each tool call individually: it judges, from the tool, its input, and the session content so far, whether the call is safe to execute or high-risk, and evaluates it to allow when judged safe and to deny when judged high-risk. A call the server cannot reach a judgement on evaluates to ask, or for some causes to deny, for example when the organization is out of credits or has reached a spend limit.

              - `allowed_domains: optional array of string`

              - `blocked_domains: optional array of string`

              - `user_location: optional BetaManagedAgentsUserLocation or null`

                Approximate user location for search result localization.

                - `type: "approximate"`

                  Location precision. Only "approximate" is supported.

                - `city: optional string or null`

                  City name.

                  minLength: 1, maxLength: 255

                - `country: optional string or null`

                  Two-letter ISO 3166-1 country code, uppercase.

                  pattern: ^[A-Z]{2}$

                - `region: optional string or null`

                  Region or state name.

                  minLength: 1, maxLength: 255

                - `timezone: optional string or null`

                  IANA timezone identifier, e.g. "America/Los_Angeles".

                  minLength: 1, maxLength: 255

          - `default_config: BetaManagedAgentsAgentToolsetDefaultConfig`

            Resolved default configuration for agent tools.

            - `enabled: boolean`

            - `permission_policy: BetaManagedAgentsAlwaysAllowPolicy or BetaManagedAgentsAlwaysAskPolicy or BetaManagedAgentsAutoPolicy`

              Permission policy for tool execution.

              - `BetaManagedAgentsAlwaysAllowPolicy object`

                Tool calls are automatically approved without user confirmation.

              - `BetaManagedAgentsAlwaysAskPolicy object`

                Tool calls require user confirmation before execution.

              - `BetaManagedAgentsAutoPolicy object`

                The server decides each tool call individually: it judges, from the tool, its input, and the session content so far, whether the call is safe to execute or high-risk, and evaluates it to allow when judged safe and to deny when judged high-risk. A call the server cannot reach a judgement on evaluates to ask, or for some causes to deny, for example when the organization is out of credits or has reached a spend limit.

        - `BetaManagedAgentsMCPToolset object`

          - `type: "mcp_toolset"`

          - `configs: array of BetaManagedAgentsMCPToolConfig`

            - `enabled: boolean`

            - `name: string`

            - `permission_policy: BetaManagedAgentsAlwaysAllowPolicy or BetaManagedAgentsAlwaysAskPolicy or BetaManagedAgentsAutoPolicy`

              Permission policy for tool execution.

              - `BetaManagedAgentsAlwaysAllowPolicy object`

                Tool calls are automatically approved without user confirmation.

              - `BetaManagedAgentsAlwaysAskPolicy object`

                Tool calls require user confirmation before execution.

              - `BetaManagedAgentsAutoPolicy object`

                The server decides each tool call individually: it judges, from the tool, its input, and the session content so far, whether the call is safe to execute or high-risk, and evaluates it to allow when judged safe and to deny when judged high-risk. A call the server cannot reach a judgement on evaluates to ask, or for some causes to deny, for example when the organization is out of credits or has reached a spend limit.

          - `default_config: BetaManagedAgentsMCPToolsetDefaultConfig`

            Resolved default configuration for all tools from an MCP server.

            - `enabled: boolean`

            - `permission_policy: BetaManagedAgentsAlwaysAllowPolicy or BetaManagedAgentsAlwaysAskPolicy or BetaManagedAgentsAutoPolicy`

              Permission policy for tool execution.

              - `BetaManagedAgentsAlwaysAllowPolicy object`

                Tool calls are automatically approved without user confirmation.

              - `BetaManagedAgentsAlwaysAskPolicy object`

                Tool calls require user confirmation before execution.

              - `BetaManagedAgentsAutoPolicy object`

                The server decides each tool call individually: it judges, from the tool, its input, and the session content so far, whether the call is safe to execute or high-risk, and evaluates it to allow when judged safe and to deny when judged high-risk. A call the server cannot reach a judgement on evaluates to ask, or for some causes to deny, for example when the organization is out of credits or has reached a spend limit.

          - `mcp_server_name: string`

        - `BetaManagedAgentsCustomTool object`

          A custom tool as returned in API responses.

          - `type: "custom"`

          - `description: string`

          - `input_schema: BetaManagedAgentsCustomToolInputSchema`

            JSON Schema for custom tool input parameters.

            - `type: "object"`

            - `properties: optional map[unknown] or null`

            - `required: optional array of string or null`

          - `name: string`

          - `permission_policy: optional BetaManagedAgentsAlwaysAllowPolicy or BetaManagedAgentsAlwaysAskPolicy or BetaManagedAgentsAutoPolicy`

            Permission policy for this tool. Can be absent when none was set, which means always_allow.

            - `BetaManagedAgentsAlwaysAllowPolicy object`

              Tool calls are automatically approved without user confirmation.

            - `BetaManagedAgentsAlwaysAskPolicy object`

              Tool calls require user confirmation before execution.

            - `BetaManagedAgentsAutoPolicy object`

              The server decides each tool call individually: it judges, from the tool, its input, and the session content so far, whether the call is safe to execute or high-risk, and evaluates it to allow when judged safe and to deny when judged high-risk. A call the server cannot reach a judgement on evaluates to ask, or for some causes to deny, for example when the organization is out of credits or has reached a spend limit.

      - `version: number`

        format: int32

  - `BetaManagedAgentsMultiagentWorkflowsDisabled object`

    The agent cannot start workflow runs.

    - `type: "disabled"`

### Beta Managed Agents Session Multiagent Workflows Enabled

- `BetaManagedAgentsSessionMultiagentWorkflowsEnabled object`

  The agent can start workflow runs.

  - `type: "enabled"`

  - `inline_agents: BetaManagedAgentsMultiagentInlineAgents`

    Whether a run's plan can define inline agents, which are not saved.

    - `BetaManagedAgentsMultiagentInlineAgentsEnabled object`

      The agent can define inline agents.

      - `type: "enabled"`

    - `BetaManagedAgentsMultiagentInlineAgentsDisabled object`

      The agent cannot define inline agents.

      - `type: "disabled"`

  - `predefined_agents: array of BetaManagedAgentsSessionThreadAgent`

    Full `agent` definitions of the predefined agents, which are saved agents that a run's plan can use.

    - `type: "agent"`

    - `id: string`

    - `description: string or null`

    - `execution_identity: BetaManagedAgentsExecutionIdentity`

      Execution principal snapshotted from the agent at session creation. Always present; `{"type": "service_account"}` when runs carry no customer-named principal.

      - `BetaManagedAgentsAWSRoleExecutionIdentity object`

        An AWS IAM role principal as returned in API responses.

        - `type: "aws_role"`

        - `role_arn: string`

          The IAM role's ARN.

      - `BetaManagedAgentsServiceAccountExecutionIdentity object`

        The Anthropic-managed service account as returned in API responses.

        - `type: "service_account"`

    - `mcp_servers: array of BetaManagedAgentsMCPServerURLDefinition`

      - `type: "url"`

      - `name: string`

      - `url: string`

    - `model: BetaManagedAgentsModelConfig`

      Model identifier and configuration.

      - `id: BetaManagedAgentsModel`

        The model that will power your agent.

        See [models](https://docs.anthropic.com/en/docs/models-overview) for additional details and options.

        - `"claude-opus-5-6"`

          Powerful intelligence for coding, knowledge work, and long-running agents

        - `"claude-sonnet-5-6"`

          Efficient model for coding and agents

        - `"claude-fable-5-2"`

          Built for the most ambitious work in coding, enterprise workflows, and the sciences

        - `"claude-haiku-5-5"`

          Fastest model for high-volume, real-time tasks

        - `"claude-sonnet-5-5"`

          Efficient model for coding and agents

        - `"claude-opus-5-5"`

          Powerful intelligence for coding, knowledge work, and long-running agents

        - `"claude-fable-5-1"`

          Frontier intelligence for ambitious tasks across coding, scientific discovery, and enterprise workflows

        - `"claude-sonnet-5"`

          Efficient model for coding and agents

        - `"claude-fable-5"`

          Next generation of intelligence for the hardest knowledge work and coding problems

        - `"claude-opus-5"`

          Powerful intelligence for long-running agents and coding

        - `"claude-opus-4-8"`

          Powerful intelligence for long-running agents and coding

        - `"claude-opus-4-7"`

          Powerful intelligence for long-running agents and coding

        - `"claude-opus-4-6"`

          Powerful intelligence for long-running agents and coding

        - `"claude-sonnet-4-6"`

          Best combination of speed and intelligence

        - `"claude-haiku-4-5"`

        - `"claude-haiku-4-5-20251001"`

        - `"claude-opus-4-5"`

          **Deprecated**: Will reach end-of-life on January 22, 2027. Please migrate to claude-opus-5-5. Visit https://docs.anthropic.com/en/docs/resources/model-deprecations for more information.

          Powerful intelligence for long-running agents and coding

        - `"claude-opus-4-5-20251101"`

          **Deprecated**: Will reach end-of-life on January 22, 2027. Please migrate to claude-opus-5-5. Visit https://docs.anthropic.com/en/docs/resources/model-deprecations for more information.

          Powerful intelligence for long-running agents and coding

        - `string`

      - `effort: optional BetaManagedAgentsEffortLow or BetaManagedAgentsEffortMedium or BetaManagedAgentsEffortHigh or 2 more`

        How hard Claude works on each inference call. One of `low`, `medium`, `high`, `xhigh`, `max`. Always present; resolved to the per-model default at save time when not supplied.

        - `BetaManagedAgentsEffortLow object`

          Low effort. Favors latency over reasoning depth.

          - `type: "low"`

        - `BetaManagedAgentsEffortMedium object`

          Medium effort. Balances latency and reasoning depth.

          - `type: "medium"`

        - `BetaManagedAgentsEffortHigh object`

          High effort. Favors reasoning depth.

          - `type: "high"`

        - `BetaManagedAgentsEffortXHigh object`

          Extra-high effort. Not all models accept this level.

          - `type: "xhigh"`

        - `BetaManagedAgentsEffortMax object`

          Maximum effort. Favors reasoning depth over latency.

          - `type: "max"`

      - `inference_geo: optional string`

        Geographic region for model inference. When unset, requests fall through to the workspace's default_inference_geo.

      - `speed: optional "standard" or "fast"`

        Inference speed mode. `fast` provides significantly faster output token generation at premium pricing. Defaults to `standard`. Not all models support `fast`; invalid combinations are rejected at create time.

        - `"standard"`

        - `"fast"`

    - `name: string`

    - `skills: array of BetaManagedAgentsAnthropicSkill or BetaManagedAgentsCustomSkill`

      - `BetaManagedAgentsAnthropicSkill object`

        A resolved Anthropic-managed skill.

        - `type: "anthropic"`

        - `skill_id: string`

        - `version: string`

      - `BetaManagedAgentsCustomSkill object`

        A resolved user-created custom skill.

        - `type: "custom"`

        - `skill_id: string`

        - `version: string`

    - `system: string or null`

    - `tools: array of BetaManagedAgentsAgentToolset20260401 or BetaManagedAgentsMCPToolset or BetaManagedAgentsCustomTool`

      - `BetaManagedAgentsAgentToolset20260401 object`

        - `type: "agent_toolset_20260401"`

        - `configs: array of BetaManagedAgentsAgentToolConfig`

          - `BetaManagedAgentsBashToolConfig object`

            Configuration for the bash tool.

            - `type: "bash"`

            - `enabled: boolean`

            - `name: "bash"`

            - `permission_policy: BetaManagedAgentsAlwaysAllowPolicy or BetaManagedAgentsAlwaysAskPolicy or BetaManagedAgentsAutoPolicy`

              Permission policy for tool execution.

              - `BetaManagedAgentsAlwaysAllowPolicy object`

                Tool calls are automatically approved without user confirmation.

                - `type: "always_allow"`

              - `BetaManagedAgentsAlwaysAskPolicy object`

                Tool calls require user confirmation before execution.

                - `type: "always_ask"`

              - `BetaManagedAgentsAutoPolicy object`

                The server decides each tool call individually: it judges, from the tool, its input, and the session content so far, whether the call is safe to execute or high-risk, and evaluates it to allow when judged safe and to deny when judged high-risk. A call the server cannot reach a judgement on evaluates to ask, or for some causes to deny, for example when the organization is out of credits or has reached a spend limit.

                - `type: "auto"`

          - `BetaManagedAgentsEditToolConfig object`

            Configuration for the edit tool.

            - `type: "edit"`

            - `enabled: boolean`

            - `name: "edit"`

            - `permission_policy: BetaManagedAgentsAlwaysAllowPolicy or BetaManagedAgentsAlwaysAskPolicy or BetaManagedAgentsAutoPolicy`

              Permission policy for tool execution.

              - `BetaManagedAgentsAlwaysAllowPolicy object`

                Tool calls are automatically approved without user confirmation.

              - `BetaManagedAgentsAlwaysAskPolicy object`

                Tool calls require user confirmation before execution.

              - `BetaManagedAgentsAutoPolicy object`

                The server decides each tool call individually: it judges, from the tool, its input, and the session content so far, whether the call is safe to execute or high-risk, and evaluates it to allow when judged safe and to deny when judged high-risk. A call the server cannot reach a judgement on evaluates to ask, or for some causes to deny, for example when the organization is out of credits or has reached a spend limit.

          - `BetaManagedAgentsReadToolConfig object`

            Configuration for the read tool.

            - `type: "read"`

            - `enabled: boolean`

            - `name: "read"`

            - `permission_policy: BetaManagedAgentsAlwaysAllowPolicy or BetaManagedAgentsAlwaysAskPolicy or BetaManagedAgentsAutoPolicy`

              Permission policy for tool execution.

              - `BetaManagedAgentsAlwaysAllowPolicy object`

                Tool calls are automatically approved without user confirmation.

              - `BetaManagedAgentsAlwaysAskPolicy object`

                Tool calls require user confirmation before execution.

              - `BetaManagedAgentsAutoPolicy object`

                The server decides each tool call individually: it judges, from the tool, its input, and the session content so far, whether the call is safe to execute or high-risk, and evaluates it to allow when judged safe and to deny when judged high-risk. A call the server cannot reach a judgement on evaluates to ask, or for some causes to deny, for example when the organization is out of credits or has reached a spend limit.

          - `BetaManagedAgentsWriteToolConfig object`

            Configuration for the write tool.

            - `type: "write"`

            - `enabled: boolean`

            - `name: "write"`

            - `permission_policy: BetaManagedAgentsAlwaysAllowPolicy or BetaManagedAgentsAlwaysAskPolicy or BetaManagedAgentsAutoPolicy`

              Permission policy for tool execution.

              - `BetaManagedAgentsAlwaysAllowPolicy object`

                Tool calls are automatically approved without user confirmation.

              - `BetaManagedAgentsAlwaysAskPolicy object`

                Tool calls require user confirmation before execution.

              - `BetaManagedAgentsAutoPolicy object`

                The server decides each tool call individually: it judges, from the tool, its input, and the session content so far, whether the call is safe to execute or high-risk, and evaluates it to allow when judged safe and to deny when judged high-risk. A call the server cannot reach a judgement on evaluates to ask, or for some causes to deny, for example when the organization is out of credits or has reached a spend limit.

          - `BetaManagedAgentsGlobToolConfig object`

            Configuration for the glob tool.

            - `type: "glob"`

            - `enabled: boolean`

            - `name: "glob"`

            - `permission_policy: BetaManagedAgentsAlwaysAllowPolicy or BetaManagedAgentsAlwaysAskPolicy or BetaManagedAgentsAutoPolicy`

              Permission policy for tool execution.

              - `BetaManagedAgentsAlwaysAllowPolicy object`

                Tool calls are automatically approved without user confirmation.

              - `BetaManagedAgentsAlwaysAskPolicy object`

                Tool calls require user confirmation before execution.

              - `BetaManagedAgentsAutoPolicy object`

                The server decides each tool call individually: it judges, from the tool, its input, and the session content so far, whether the call is safe to execute or high-risk, and evaluates it to allow when judged safe and to deny when judged high-risk. A call the server cannot reach a judgement on evaluates to ask, or for some causes to deny, for example when the organization is out of credits or has reached a spend limit.

          - `BetaManagedAgentsGrepToolConfig object`

            Configuration for the grep tool.

            - `type: "grep"`

            - `enabled: boolean`

            - `name: "grep"`

            - `permission_policy: BetaManagedAgentsAlwaysAllowPolicy or BetaManagedAgentsAlwaysAskPolicy or BetaManagedAgentsAutoPolicy`

              Permission policy for tool execution.

              - `BetaManagedAgentsAlwaysAllowPolicy object`

                Tool calls are automatically approved without user confirmation.

              - `BetaManagedAgentsAlwaysAskPolicy object`

                Tool calls require user confirmation before execution.

              - `BetaManagedAgentsAutoPolicy object`

                The server decides each tool call individually: it judges, from the tool, its input, and the session content so far, whether the call is safe to execute or high-risk, and evaluates it to allow when judged safe and to deny when judged high-risk. A call the server cannot reach a judgement on evaluates to ask, or for some causes to deny, for example when the organization is out of credits or has reached a spend limit.

          - `BetaManagedAgentsWebFetchToolConfig object`

            Configuration for the web_fetch tool.

            - `type: "web_fetch"`

            - `enabled: boolean`

            - `name: "web_fetch"`

            - `permission_policy: BetaManagedAgentsAlwaysAllowPolicy or BetaManagedAgentsAlwaysAskPolicy or BetaManagedAgentsAutoPolicy`

              Permission policy for tool execution.

              - `BetaManagedAgentsAlwaysAllowPolicy object`

                Tool calls are automatically approved without user confirmation.

              - `BetaManagedAgentsAlwaysAskPolicy object`

                Tool calls require user confirmation before execution.

              - `BetaManagedAgentsAutoPolicy object`

                The server decides each tool call individually: it judges, from the tool, its input, and the session content so far, whether the call is safe to execute or high-risk, and evaluates it to allow when judged safe and to deny when judged high-risk. A call the server cannot reach a judgement on evaluates to ask, or for some causes to deny, for example when the organization is out of credits or has reached a spend limit.

            - `url_sources: BetaManagedAgentsWebFetchURLSources or null`

              Which sources contribute URLs the tool may fetch, always in the object form. Null when not set, which allows every source.

              - `client_tool_results: BetaManagedAgentsWebFetchURLSourceToolFilter or null`

                Which custom tools' results contribute URLs that may be fetched. Null when not set, which allows every custom tool's results.

                - `BetaManagedAgentsWebFetchURLSourceAll object`

                  Every URL from this source may be fetched. This is the default.

                  - `type: "all"`

                - `BetaManagedAgentsWebFetchURLSourceNone object`

                  This source contributes no URLs that may be fetched.

                  - `type: "none"`

                - `BetaManagedAgentsWebFetchURLSourceOnly object`

                  Only the named tools' results contribute URLs that may be fetched.

                  - `type: "only"`

                  - `tools: array of BetaManagedAgentsWebFetchURLSourceToolReference`

                    The tools whose results contribute. Between 1 and 128 entries, each with a different name. An empty list is rejected; use "none" to allow no tool's results.

                    - `type: "tool_reference"`

                      Must be "tool_reference".

                    - `name: string`

                      Name of the tool. Compared exactly, so upper and lower case letters are different.

                      minLength: 1, maxLength: 128

                - `BetaManagedAgentsWebFetchURLSourceExcept object`

                  Every tool's results contribute URLs that may be fetched, except the named tools' results.

                  - `type: "except"`

                  - `tools: array of BetaManagedAgentsWebFetchURLSourceToolReference`

                    The tools whose results do not contribute. Between 1 and 128 entries, each with a different name. An empty list is rejected; use "all" to leave out no tool's results.

                    - `type: "tool_reference"`

                      Must be "tool_reference".

                    - `name: string`

                      Name of the tool. Compared exactly, so upper and lower case letters are different.

                      minLength: 1, maxLength: 128

              - `server_tool_results: BetaManagedAgentsWebFetchURLSourceToolFilter or null`

                Which of the web_search and web_fetch tools' results contribute URLs that may be fetched. Null when not set, which allows both.

              - `user_input: BetaManagedAgentsWebFetchURLSourceUserInput or null`

                Whether URLs in the text of user messages may be fetched. Null when not set, which allows them.

                - `BetaManagedAgentsWebFetchURLSourceAll object`

                  Every URL from this source may be fetched. This is the default.

                - `BetaManagedAgentsWebFetchURLSourceNone object`

                  This source contributes no URLs that may be fetched.

            - `allowed_domains: optional array of string`

            - `blocked_domains: optional array of string`

            - `max_content_tokens: optional number or null`

              format: int32

          - `BetaManagedAgentsWebSearchToolConfig object`

            Configuration for the web_search tool.

            - `type: "web_search"`

            - `enabled: boolean`

            - `name: "web_search"`

            - `permission_policy: BetaManagedAgentsAlwaysAllowPolicy or BetaManagedAgentsAlwaysAskPolicy or BetaManagedAgentsAutoPolicy`

              Permission policy for tool execution.

              - `BetaManagedAgentsAlwaysAllowPolicy object`

                Tool calls are automatically approved without user confirmation.

              - `BetaManagedAgentsAlwaysAskPolicy object`

                Tool calls require user confirmation before execution.

              - `BetaManagedAgentsAutoPolicy object`

                The server decides each tool call individually: it judges, from the tool, its input, and the session content so far, whether the call is safe to execute or high-risk, and evaluates it to allow when judged safe and to deny when judged high-risk. A call the server cannot reach a judgement on evaluates to ask, or for some causes to deny, for example when the organization is out of credits or has reached a spend limit.

            - `allowed_domains: optional array of string`

            - `blocked_domains: optional array of string`

            - `user_location: optional BetaManagedAgentsUserLocation or null`

              Approximate user location for search result localization.

              - `type: "approximate"`

                Location precision. Only "approximate" is supported.

              - `city: optional string or null`

                City name.

                minLength: 1, maxLength: 255

              - `country: optional string or null`

                Two-letter ISO 3166-1 country code, uppercase.

                pattern: ^[A-Z]{2}$

              - `region: optional string or null`

                Region or state name.

                minLength: 1, maxLength: 255

              - `timezone: optional string or null`

                IANA timezone identifier, e.g. "America/Los_Angeles".

                minLength: 1, maxLength: 255

        - `default_config: BetaManagedAgentsAgentToolsetDefaultConfig`

          Resolved default configuration for agent tools.

          - `enabled: boolean`

          - `permission_policy: BetaManagedAgentsAlwaysAllowPolicy or BetaManagedAgentsAlwaysAskPolicy or BetaManagedAgentsAutoPolicy`

            Permission policy for tool execution.

            - `BetaManagedAgentsAlwaysAllowPolicy object`

              Tool calls are automatically approved without user confirmation.

            - `BetaManagedAgentsAlwaysAskPolicy object`

              Tool calls require user confirmation before execution.

            - `BetaManagedAgentsAutoPolicy object`

              The server decides each tool call individually: it judges, from the tool, its input, and the session content so far, whether the call is safe to execute or high-risk, and evaluates it to allow when judged safe and to deny when judged high-risk. A call the server cannot reach a judgement on evaluates to ask, or for some causes to deny, for example when the organization is out of credits or has reached a spend limit.

      - `BetaManagedAgentsMCPToolset object`

        - `type: "mcp_toolset"`

        - `configs: array of BetaManagedAgentsMCPToolConfig`

          - `enabled: boolean`

          - `name: string`

          - `permission_policy: BetaManagedAgentsAlwaysAllowPolicy or BetaManagedAgentsAlwaysAskPolicy or BetaManagedAgentsAutoPolicy`

            Permission policy for tool execution.

            - `BetaManagedAgentsAlwaysAllowPolicy object`

              Tool calls are automatically approved without user confirmation.

            - `BetaManagedAgentsAlwaysAskPolicy object`

              Tool calls require user confirmation before execution.

            - `BetaManagedAgentsAutoPolicy object`

              The server decides each tool call individually: it judges, from the tool, its input, and the session content so far, whether the call is safe to execute or high-risk, and evaluates it to allow when judged safe and to deny when judged high-risk. A call the server cannot reach a judgement on evaluates to ask, or for some causes to deny, for example when the organization is out of credits or has reached a spend limit.

        - `default_config: BetaManagedAgentsMCPToolsetDefaultConfig`

          Resolved default configuration for all tools from an MCP server.

          - `enabled: boolean`

          - `permission_policy: BetaManagedAgentsAlwaysAllowPolicy or BetaManagedAgentsAlwaysAskPolicy or BetaManagedAgentsAutoPolicy`

            Permission policy for tool execution.

            - `BetaManagedAgentsAlwaysAllowPolicy object`

              Tool calls are automatically approved without user confirmation.

            - `BetaManagedAgentsAlwaysAskPolicy object`

              Tool calls require user confirmation before execution.

            - `BetaManagedAgentsAutoPolicy object`

              The server decides each tool call individually: it judges, from the tool, its input, and the session content so far, whether the call is safe to execute or high-risk, and evaluates it to allow when judged safe and to deny when judged high-risk. A call the server cannot reach a judgement on evaluates to ask, or for some causes to deny, for example when the organization is out of credits or has reached a spend limit.

        - `mcp_server_name: string`

      - `BetaManagedAgentsCustomTool object`

        A custom tool as returned in API responses.

        - `type: "custom"`

        - `description: string`

        - `input_schema: BetaManagedAgentsCustomToolInputSchema`

          JSON Schema for custom tool input parameters.

          - `type: "object"`

          - `properties: optional map[unknown] or null`

          - `required: optional array of string or null`

        - `name: string`

        - `permission_policy: optional BetaManagedAgentsAlwaysAllowPolicy or BetaManagedAgentsAlwaysAskPolicy or BetaManagedAgentsAutoPolicy`

          Permission policy for this tool. Can be absent when none was set, which means always_allow.

          - `BetaManagedAgentsAlwaysAllowPolicy object`

            Tool calls are automatically approved without user confirmation.

          - `BetaManagedAgentsAlwaysAskPolicy object`

            Tool calls require user confirmation before execution.

          - `BetaManagedAgentsAutoPolicy object`

            The server decides each tool call individually: it judges, from the tool, its input, and the session content so far, whether the call is safe to execute or high-risk, and evaluates it to allow when judged safe and to deny when judged high-risk. A call the server cannot reach a judgement on evaluates to ask, or for some causes to deny, for example when the organization is out of credits or has reached a spend limit.

    - `version: number`

      format: int32

### Beta Managed Agents Session Multiagent20261001

- `BetaManagedAgentsSessionMultiagent20261001 object`

  Resolved multiagent configuration with three members, as copied to the `session` at creation.

  - `type: "multiagent_20261001"`

  - `advisor: BetaManagedAgentsMultiagentAdvisor`

    Whether the session's primary thread can consult an advisor model.

    - `BetaManagedAgentsMultiagentAdvisorEnabled object`

      The session's primary thread can consult `model` mid-turn.

      - `type: "enabled"`

      - `model: string`

        The advisor model id.

    - `BetaManagedAgentsMultiagentAdvisorDisabled object`

      The agent has no advisor.

      - `type: "disabled"`

  - `subagents: BetaManagedAgentsSessionMultiagentSubagents`

    Whether the agent can spawn session threads.

    - `BetaManagedAgentsSessionMultiagentSubagentsEnabled object`

      The agent can spawn session threads.

      - `type: "enabled"`

      - `inline_agents: BetaManagedAgentsMultiagentInlineAgents`

        Whether the agent can define inline agents, which are not saved, when it spawns session threads.

        - `BetaManagedAgentsMultiagentInlineAgentsEnabled object`

          The agent can define inline agents.

          - `type: "enabled"`

        - `BetaManagedAgentsMultiagentInlineAgentsDisabled object`

          The agent cannot define inline agents.

          - `type: "disabled"`

      - `predefined_agents: array of BetaManagedAgentsSessionThreadAgent`

        Full `agent` definitions of the predefined agents, which are saved agents that this agent can spawn as session threads.

        - `type: "agent"`

        - `id: string`

        - `description: string or null`

        - `execution_identity: BetaManagedAgentsExecutionIdentity`

          Execution principal snapshotted from the agent at session creation. Always present; `{"type": "service_account"}` when runs carry no customer-named principal.

          - `BetaManagedAgentsAWSRoleExecutionIdentity object`

            An AWS IAM role principal as returned in API responses.

            - `type: "aws_role"`

            - `role_arn: string`

              The IAM role's ARN.

          - `BetaManagedAgentsServiceAccountExecutionIdentity object`

            The Anthropic-managed service account as returned in API responses.

            - `type: "service_account"`

        - `mcp_servers: array of BetaManagedAgentsMCPServerURLDefinition`

          - `type: "url"`

          - `name: string`

          - `url: string`

        - `model: BetaManagedAgentsModelConfig`

          Model identifier and configuration.

          - `id: BetaManagedAgentsModel`

            The model that will power your agent.

            See [models](https://docs.anthropic.com/en/docs/models-overview) for additional details and options.

            - `"claude-opus-5-6"`

              Powerful intelligence for coding, knowledge work, and long-running agents

            - `"claude-sonnet-5-6"`

              Efficient model for coding and agents

            - `"claude-fable-5-2"`

              Built for the most ambitious work in coding, enterprise workflows, and the sciences

            - `"claude-haiku-5-5"`

              Fastest model for high-volume, real-time tasks

            - `"claude-sonnet-5-5"`

              Efficient model for coding and agents

            - `"claude-opus-5-5"`

              Powerful intelligence for coding, knowledge work, and long-running agents

            - `"claude-fable-5-1"`

              Frontier intelligence for ambitious tasks across coding, scientific discovery, and enterprise workflows

            - `"claude-sonnet-5"`

              Efficient model for coding and agents

            - `"claude-fable-5"`

              Next generation of intelligence for the hardest knowledge work and coding problems

            - `"claude-opus-5"`

              Powerful intelligence for long-running agents and coding

            - `"claude-opus-4-8"`

              Powerful intelligence for long-running agents and coding

            - `"claude-opus-4-7"`

              Powerful intelligence for long-running agents and coding

            - `"claude-opus-4-6"`

              Powerful intelligence for long-running agents and coding

            - `"claude-sonnet-4-6"`

              Best combination of speed and intelligence

            - `"claude-haiku-4-5"`

            - `"claude-haiku-4-5-20251001"`

            - `"claude-opus-4-5"`

              **Deprecated**: Will reach end-of-life on January 22, 2027. Please migrate to claude-opus-5-5. Visit https://docs.anthropic.com/en/docs/resources/model-deprecations for more information.

              Powerful intelligence for long-running agents and coding

            - `"claude-opus-4-5-20251101"`

              **Deprecated**: Will reach end-of-life on January 22, 2027. Please migrate to claude-opus-5-5. Visit https://docs.anthropic.com/en/docs/resources/model-deprecations for more information.

              Powerful intelligence for long-running agents and coding

            - `string`

          - `effort: optional BetaManagedAgentsEffortLow or BetaManagedAgentsEffortMedium or BetaManagedAgentsEffortHigh or 2 more`

            How hard Claude works on each inference call. One of `low`, `medium`, `high`, `xhigh`, `max`. Always present; resolved to the per-model default at save time when not supplied.

            - `BetaManagedAgentsEffortLow object`

              Low effort. Favors latency over reasoning depth.

              - `type: "low"`

            - `BetaManagedAgentsEffortMedium object`

              Medium effort. Balances latency and reasoning depth.

              - `type: "medium"`

            - `BetaManagedAgentsEffortHigh object`

              High effort. Favors reasoning depth.

              - `type: "high"`

            - `BetaManagedAgentsEffortXHigh object`

              Extra-high effort. Not all models accept this level.

              - `type: "xhigh"`

            - `BetaManagedAgentsEffortMax object`

              Maximum effort. Favors reasoning depth over latency.

              - `type: "max"`

          - `inference_geo: optional string`

            Geographic region for model inference. When unset, requests fall through to the workspace's default_inference_geo.

          - `speed: optional "standard" or "fast"`

            Inference speed mode. `fast` provides significantly faster output token generation at premium pricing. Defaults to `standard`. Not all models support `fast`; invalid combinations are rejected at create time.

            - `"standard"`

            - `"fast"`

        - `name: string`

        - `skills: array of BetaManagedAgentsAnthropicSkill or BetaManagedAgentsCustomSkill`

          - `BetaManagedAgentsAnthropicSkill object`

            A resolved Anthropic-managed skill.

            - `type: "anthropic"`

            - `skill_id: string`

            - `version: string`

          - `BetaManagedAgentsCustomSkill object`

            A resolved user-created custom skill.

            - `type: "custom"`

            - `skill_id: string`

            - `version: string`

        - `system: string or null`

        - `tools: array of BetaManagedAgentsAgentToolset20260401 or BetaManagedAgentsMCPToolset or BetaManagedAgentsCustomTool`

          - `BetaManagedAgentsAgentToolset20260401 object`

            - `type: "agent_toolset_20260401"`

            - `configs: array of BetaManagedAgentsAgentToolConfig`

              - `BetaManagedAgentsBashToolConfig object`

                Configuration for the bash tool.

                - `type: "bash"`

                - `enabled: boolean`

                - `name: "bash"`

                - `permission_policy: BetaManagedAgentsAlwaysAllowPolicy or BetaManagedAgentsAlwaysAskPolicy or BetaManagedAgentsAutoPolicy`

                  Permission policy for tool execution.

                  - `BetaManagedAgentsAlwaysAllowPolicy object`

                    Tool calls are automatically approved without user confirmation.

                    - `type: "always_allow"`

                  - `BetaManagedAgentsAlwaysAskPolicy object`

                    Tool calls require user confirmation before execution.

                    - `type: "always_ask"`

                  - `BetaManagedAgentsAutoPolicy object`

                    The server decides each tool call individually: it judges, from the tool, its input, and the session content so far, whether the call is safe to execute or high-risk, and evaluates it to allow when judged safe and to deny when judged high-risk. A call the server cannot reach a judgement on evaluates to ask, or for some causes to deny, for example when the organization is out of credits or has reached a spend limit.

                    - `type: "auto"`

              - `BetaManagedAgentsEditToolConfig object`

                Configuration for the edit tool.

                - `type: "edit"`

                - `enabled: boolean`

                - `name: "edit"`

                - `permission_policy: BetaManagedAgentsAlwaysAllowPolicy or BetaManagedAgentsAlwaysAskPolicy or BetaManagedAgentsAutoPolicy`

                  Permission policy for tool execution.

                  - `BetaManagedAgentsAlwaysAllowPolicy object`

                    Tool calls are automatically approved without user confirmation.

                  - `BetaManagedAgentsAlwaysAskPolicy object`

                    Tool calls require user confirmation before execution.

                  - `BetaManagedAgentsAutoPolicy object`

                    The server decides each tool call individually: it judges, from the tool, its input, and the session content so far, whether the call is safe to execute or high-risk, and evaluates it to allow when judged safe and to deny when judged high-risk. A call the server cannot reach a judgement on evaluates to ask, or for some causes to deny, for example when the organization is out of credits or has reached a spend limit.

              - `BetaManagedAgentsReadToolConfig object`

                Configuration for the read tool.

                - `type: "read"`

                - `enabled: boolean`

                - `name: "read"`

                - `permission_policy: BetaManagedAgentsAlwaysAllowPolicy or BetaManagedAgentsAlwaysAskPolicy or BetaManagedAgentsAutoPolicy`

                  Permission policy for tool execution.

                  - `BetaManagedAgentsAlwaysAllowPolicy object`

                    Tool calls are automatically approved without user confirmation.

                  - `BetaManagedAgentsAlwaysAskPolicy object`

                    Tool calls require user confirmation before execution.

                  - `BetaManagedAgentsAutoPolicy object`

                    The server decides each tool call individually: it judges, from the tool, its input, and the session content so far, whether the call is safe to execute or high-risk, and evaluates it to allow when judged safe and to deny when judged high-risk. A call the server cannot reach a judgement on evaluates to ask, or for some causes to deny, for example when the organization is out of credits or has reached a spend limit.

              - `BetaManagedAgentsWriteToolConfig object`

                Configuration for the write tool.

                - `type: "write"`

                - `enabled: boolean`

                - `name: "write"`

                - `permission_policy: BetaManagedAgentsAlwaysAllowPolicy or BetaManagedAgentsAlwaysAskPolicy or BetaManagedAgentsAutoPolicy`

                  Permission policy for tool execution.

                  - `BetaManagedAgentsAlwaysAllowPolicy object`

                    Tool calls are automatically approved without user confirmation.

                  - `BetaManagedAgentsAlwaysAskPolicy object`

                    Tool calls require user confirmation before execution.

                  - `BetaManagedAgentsAutoPolicy object`

                    The server decides each tool call individually: it judges, from the tool, its input, and the session content so far, whether the call is safe to execute or high-risk, and evaluates it to allow when judged safe and to deny when judged high-risk. A call the server cannot reach a judgement on evaluates to ask, or for some causes to deny, for example when the organization is out of credits or has reached a spend limit.

              - `BetaManagedAgentsGlobToolConfig object`

                Configuration for the glob tool.

                - `type: "glob"`

                - `enabled: boolean`

                - `name: "glob"`

                - `permission_policy: BetaManagedAgentsAlwaysAllowPolicy or BetaManagedAgentsAlwaysAskPolicy or BetaManagedAgentsAutoPolicy`

                  Permission policy for tool execution.

                  - `BetaManagedAgentsAlwaysAllowPolicy object`

                    Tool calls are automatically approved without user confirmation.

                  - `BetaManagedAgentsAlwaysAskPolicy object`

                    Tool calls require user confirmation before execution.

                  - `BetaManagedAgentsAutoPolicy object`

                    The server decides each tool call individually: it judges, from the tool, its input, and the session content so far, whether the call is safe to execute or high-risk, and evaluates it to allow when judged safe and to deny when judged high-risk. A call the server cannot reach a judgement on evaluates to ask, or for some causes to deny, for example when the organization is out of credits or has reached a spend limit.

              - `BetaManagedAgentsGrepToolConfig object`

                Configuration for the grep tool.

                - `type: "grep"`

                - `enabled: boolean`

                - `name: "grep"`

                - `permission_policy: BetaManagedAgentsAlwaysAllowPolicy or BetaManagedAgentsAlwaysAskPolicy or BetaManagedAgentsAutoPolicy`

                  Permission policy for tool execution.

                  - `BetaManagedAgentsAlwaysAllowPolicy object`

                    Tool calls are automatically approved without user confirmation.

                  - `BetaManagedAgentsAlwaysAskPolicy object`

                    Tool calls require user confirmation before execution.

                  - `BetaManagedAgentsAutoPolicy object`

                    The server decides each tool call individually: it judges, from the tool, its input, and the session content so far, whether the call is safe to execute or high-risk, and evaluates it to allow when judged safe and to deny when judged high-risk. A call the server cannot reach a judgement on evaluates to ask, or for some causes to deny, for example when the organization is out of credits or has reached a spend limit.

              - `BetaManagedAgentsWebFetchToolConfig object`

                Configuration for the web_fetch tool.

                - `type: "web_fetch"`

                - `enabled: boolean`

                - `name: "web_fetch"`

                - `permission_policy: BetaManagedAgentsAlwaysAllowPolicy or BetaManagedAgentsAlwaysAskPolicy or BetaManagedAgentsAutoPolicy`

                  Permission policy for tool execution.

                  - `BetaManagedAgentsAlwaysAllowPolicy object`

                    Tool calls are automatically approved without user confirmation.

                  - `BetaManagedAgentsAlwaysAskPolicy object`

                    Tool calls require user confirmation before execution.

                  - `BetaManagedAgentsAutoPolicy object`

                    The server decides each tool call individually: it judges, from the tool, its input, and the session content so far, whether the call is safe to execute or high-risk, and evaluates it to allow when judged safe and to deny when judged high-risk. A call the server cannot reach a judgement on evaluates to ask, or for some causes to deny, for example when the organization is out of credits or has reached a spend limit.

                - `url_sources: BetaManagedAgentsWebFetchURLSources or null`

                  Which sources contribute URLs the tool may fetch, always in the object form. Null when not set, which allows every source.

                  - `client_tool_results: BetaManagedAgentsWebFetchURLSourceToolFilter or null`

                    Which custom tools' results contribute URLs that may be fetched. Null when not set, which allows every custom tool's results.

                    - `BetaManagedAgentsWebFetchURLSourceAll object`

                      Every URL from this source may be fetched. This is the default.

                      - `type: "all"`

                    - `BetaManagedAgentsWebFetchURLSourceNone object`

                      This source contributes no URLs that may be fetched.

                      - `type: "none"`

                    - `BetaManagedAgentsWebFetchURLSourceOnly object`

                      Only the named tools' results contribute URLs that may be fetched.

                      - `type: "only"`

                      - `tools: array of BetaManagedAgentsWebFetchURLSourceToolReference`

                        The tools whose results contribute. Between 1 and 128 entries, each with a different name. An empty list is rejected; use "none" to allow no tool's results.

                        - `type: "tool_reference"`

                          Must be "tool_reference".

                        - `name: string`

                          Name of the tool. Compared exactly, so upper and lower case letters are different.

                          minLength: 1, maxLength: 128

                    - `BetaManagedAgentsWebFetchURLSourceExcept object`

                      Every tool's results contribute URLs that may be fetched, except the named tools' results.

                      - `type: "except"`

                      - `tools: array of BetaManagedAgentsWebFetchURLSourceToolReference`

                        The tools whose results do not contribute. Between 1 and 128 entries, each with a different name. An empty list is rejected; use "all" to leave out no tool's results.

                        - `type: "tool_reference"`

                          Must be "tool_reference".

                        - `name: string`

                          Name of the tool. Compared exactly, so upper and lower case letters are different.

                          minLength: 1, maxLength: 128

                  - `server_tool_results: BetaManagedAgentsWebFetchURLSourceToolFilter or null`

                    Which of the web_search and web_fetch tools' results contribute URLs that may be fetched. Null when not set, which allows both.

                  - `user_input: BetaManagedAgentsWebFetchURLSourceUserInput or null`

                    Whether URLs in the text of user messages may be fetched. Null when not set, which allows them.

                    - `BetaManagedAgentsWebFetchURLSourceAll object`

                      Every URL from this source may be fetched. This is the default.

                    - `BetaManagedAgentsWebFetchURLSourceNone object`

                      This source contributes no URLs that may be fetched.

                - `allowed_domains: optional array of string`

                - `blocked_domains: optional array of string`

                - `max_content_tokens: optional number or null`

                  format: int32

              - `BetaManagedAgentsWebSearchToolConfig object`

                Configuration for the web_search tool.

                - `type: "web_search"`

                - `enabled: boolean`

                - `name: "web_search"`

                - `permission_policy: BetaManagedAgentsAlwaysAllowPolicy or BetaManagedAgentsAlwaysAskPolicy or BetaManagedAgentsAutoPolicy`

                  Permission policy for tool execution.

                  - `BetaManagedAgentsAlwaysAllowPolicy object`

                    Tool calls are automatically approved without user confirmation.

                  - `BetaManagedAgentsAlwaysAskPolicy object`

                    Tool calls require user confirmation before execution.

                  - `BetaManagedAgentsAutoPolicy object`

                    The server decides each tool call individually: it judges, from the tool, its input, and the session content so far, whether the call is safe to execute or high-risk, and evaluates it to allow when judged safe and to deny when judged high-risk. A call the server cannot reach a judgement on evaluates to ask, or for some causes to deny, for example when the organization is out of credits or has reached a spend limit.

                - `allowed_domains: optional array of string`

                - `blocked_domains: optional array of string`

                - `user_location: optional BetaManagedAgentsUserLocation or null`

                  Approximate user location for search result localization.

                  - `type: "approximate"`

                    Location precision. Only "approximate" is supported.

                  - `city: optional string or null`

                    City name.

                    minLength: 1, maxLength: 255

                  - `country: optional string or null`

                    Two-letter ISO 3166-1 country code, uppercase.

                    pattern: ^[A-Z]{2}$

                  - `region: optional string or null`

                    Region or state name.

                    minLength: 1, maxLength: 255

                  - `timezone: optional string or null`

                    IANA timezone identifier, e.g. "America/Los_Angeles".

                    minLength: 1, maxLength: 255

            - `default_config: BetaManagedAgentsAgentToolsetDefaultConfig`

              Resolved default configuration for agent tools.

              - `enabled: boolean`

              - `permission_policy: BetaManagedAgentsAlwaysAllowPolicy or BetaManagedAgentsAlwaysAskPolicy or BetaManagedAgentsAutoPolicy`

                Permission policy for tool execution.

                - `BetaManagedAgentsAlwaysAllowPolicy object`

                  Tool calls are automatically approved without user confirmation.

                - `BetaManagedAgentsAlwaysAskPolicy object`

                  Tool calls require user confirmation before execution.

                - `BetaManagedAgentsAutoPolicy object`

                  The server decides each tool call individually: it judges, from the tool, its input, and the session content so far, whether the call is safe to execute or high-risk, and evaluates it to allow when judged safe and to deny when judged high-risk. A call the server cannot reach a judgement on evaluates to ask, or for some causes to deny, for example when the organization is out of credits or has reached a spend limit.

          - `BetaManagedAgentsMCPToolset object`

            - `type: "mcp_toolset"`

            - `configs: array of BetaManagedAgentsMCPToolConfig`

              - `enabled: boolean`

              - `name: string`

              - `permission_policy: BetaManagedAgentsAlwaysAllowPolicy or BetaManagedAgentsAlwaysAskPolicy or BetaManagedAgentsAutoPolicy`

                Permission policy for tool execution.

                - `BetaManagedAgentsAlwaysAllowPolicy object`

                  Tool calls are automatically approved without user confirmation.

                - `BetaManagedAgentsAlwaysAskPolicy object`

                  Tool calls require user confirmation before execution.

                - `BetaManagedAgentsAutoPolicy object`

                  The server decides each tool call individually: it judges, from the tool, its input, and the session content so far, whether the call is safe to execute or high-risk, and evaluates it to allow when judged safe and to deny when judged high-risk. A call the server cannot reach a judgement on evaluates to ask, or for some causes to deny, for example when the organization is out of credits or has reached a spend limit.

            - `default_config: BetaManagedAgentsMCPToolsetDefaultConfig`

              Resolved default configuration for all tools from an MCP server.

              - `enabled: boolean`

              - `permission_policy: BetaManagedAgentsAlwaysAllowPolicy or BetaManagedAgentsAlwaysAskPolicy or BetaManagedAgentsAutoPolicy`

                Permission policy for tool execution.

                - `BetaManagedAgentsAlwaysAllowPolicy object`

                  Tool calls are automatically approved without user confirmation.

                - `BetaManagedAgentsAlwaysAskPolicy object`

                  Tool calls require user confirmation before execution.

                - `BetaManagedAgentsAutoPolicy object`

                  The server decides each tool call individually: it judges, from the tool, its input, and the session content so far, whether the call is safe to execute or high-risk, and evaluates it to allow when judged safe and to deny when judged high-risk. A call the server cannot reach a judgement on evaluates to ask, or for some causes to deny, for example when the organization is out of credits or has reached a spend limit.

            - `mcp_server_name: string`

          - `BetaManagedAgentsCustomTool object`

            A custom tool as returned in API responses.

            - `type: "custom"`

            - `description: string`

            - `input_schema: BetaManagedAgentsCustomToolInputSchema`

              JSON Schema for custom tool input parameters.

              - `type: "object"`

              - `properties: optional map[unknown] or null`

              - `required: optional array of string or null`

            - `name: string`

            - `permission_policy: optional BetaManagedAgentsAlwaysAllowPolicy or BetaManagedAgentsAlwaysAskPolicy or BetaManagedAgentsAutoPolicy`

              Permission policy for this tool. Can be absent when none was set, which means always_allow.

              - `BetaManagedAgentsAlwaysAllowPolicy object`

                Tool calls are automatically approved without user confirmation.

              - `BetaManagedAgentsAlwaysAskPolicy object`

                Tool calls require user confirmation before execution.

              - `BetaManagedAgentsAutoPolicy object`

                The server decides each tool call individually: it judges, from the tool, its input, and the session content so far, whether the call is safe to execute or high-risk, and evaluates it to allow when judged safe and to deny when judged high-risk. A call the server cannot reach a judgement on evaluates to ask, or for some causes to deny, for example when the organization is out of credits or has reached a spend limit.

        - `version: number`

          format: int32

    - `BetaManagedAgentsMultiagentSubagentsDisabled object`

      The agent cannot spawn session threads.

      - `type: "disabled"`

  - `workflows: BetaManagedAgentsSessionMultiagentWorkflows`

    Whether the agent can start workflow runs.

    - `BetaManagedAgentsSessionMultiagentWorkflowsEnabled object`

      The agent can start workflow runs.

      - `type: "enabled"`

      - `inline_agents: BetaManagedAgentsMultiagentInlineAgents`

        Whether a run's plan can define inline agents, which are not saved.

      - `predefined_agents: array of BetaManagedAgentsSessionThreadAgent`

        Full `agent` definitions of the predefined agents, which are saved agents that a run's plan can use.

        - `type: "agent"`

        - `id: string`

        - `description: string or null`

        - `execution_identity: BetaManagedAgentsExecutionIdentity`

          Execution principal snapshotted from the agent at session creation. Always present; `{"type": "service_account"}` when runs carry no customer-named principal.

        - `mcp_servers: array of BetaManagedAgentsMCPServerURLDefinition`

        - `model: BetaManagedAgentsModelConfig`

          Model identifier and configuration.

        - `name: string`

        - `skills: array of BetaManagedAgentsAnthropicSkill or BetaManagedAgentsCustomSkill`

        - `system: string or null`

        - `tools: array of BetaManagedAgentsAgentToolset20260401 or BetaManagedAgentsMCPToolset or BetaManagedAgentsCustomTool`

        - `version: number`

          format: int32

    - `BetaManagedAgentsMultiagentWorkflowsDisabled object`

      The agent cannot start workflow runs.

      - `type: "disabled"`

### Beta Managed Agents Session Stats

- `BetaManagedAgentsSessionStats object`

  Timing statistics for a session.

  - `active_seconds: optional number`

    Cumulative time in seconds the session spent in `running` status. Excludes idle time.

    format: double

  - `duration_seconds: optional number`

    Elapsed time since session creation in seconds. For terminated sessions, frozen at the final update.

    format: double

### Beta Managed Agents Session Updated Event

- `BetaManagedAgentsSessionUpdatedEvent object`

  Emitted when an UpdateSession request changed at least one field. Carries only the fields that changed; absent fields were not part of the update. The new configuration applies from the next turn.

  - `type: "session.updated"`

  - `id: string`

    Unique identifier for this event.

  - `processed_at: string`

    Timestamp when the update was applied.

    format: date-time

  - `agent: optional BetaManagedAgentsSessionAgent or null`

    The session's effective agent configuration after the update. Present only when the update changed `agent` (tools or mcp_servers); when present it is the full materialised snapshot, not a diff.

    - `type: "agent"`

    - `id: string`

    - `description: string or null`

    - `execution_identity: BetaManagedAgentsExecutionIdentity`

      Execution principal snapshotted from the agent at session creation. Always present; `{"type": "service_account"}` when runs carry no customer-named principal.

      - `BetaManagedAgentsAWSRoleExecutionIdentity object`

        An AWS IAM role principal as returned in API responses.

        - `type: "aws_role"`

        - `role_arn: string`

          The IAM role's ARN.

      - `BetaManagedAgentsServiceAccountExecutionIdentity object`

        The Anthropic-managed service account as returned in API responses.

        - `type: "service_account"`

    - `mcp_servers: array of BetaManagedAgentsMCPServerURLDefinition`

      - `type: "url"`

      - `name: string`

      - `url: string`

    - `model: BetaManagedAgentsModelConfig`

      Model identifier and configuration.

      - `id: BetaManagedAgentsModel`

        The model that will power your agent.

        See [models](https://docs.anthropic.com/en/docs/models-overview) for additional details and options.

        - `"claude-opus-5-6"`

          Powerful intelligence for coding, knowledge work, and long-running agents

        - `"claude-sonnet-5-6"`

          Efficient model for coding and agents

        - `"claude-fable-5-2"`

          Built for the most ambitious work in coding, enterprise workflows, and the sciences

        - `"claude-haiku-5-5"`

          Fastest model for high-volume, real-time tasks

        - `"claude-sonnet-5-5"`

          Efficient model for coding and agents

        - `"claude-opus-5-5"`

          Powerful intelligence for coding, knowledge work, and long-running agents

        - `"claude-fable-5-1"`

          Frontier intelligence for ambitious tasks across coding, scientific discovery, and enterprise workflows

        - `"claude-sonnet-5"`

          Efficient model for coding and agents

        - `"claude-fable-5"`

          Next generation of intelligence for the hardest knowledge work and coding problems

        - `"claude-opus-5"`

          Powerful intelligence for long-running agents and coding

        - `"claude-opus-4-8"`

          Powerful intelligence for long-running agents and coding

        - `"claude-opus-4-7"`

          Powerful intelligence for long-running agents and coding

        - `"claude-opus-4-6"`

          Powerful intelligence for long-running agents and coding

        - `"claude-sonnet-4-6"`

          Best combination of speed and intelligence

        - `"claude-haiku-4-5"`

        - `"claude-haiku-4-5-20251001"`

        - `"claude-opus-4-5"`

          **Deprecated**: Will reach end-of-life on January 22, 2027. Please migrate to claude-opus-5-5. Visit https://docs.anthropic.com/en/docs/resources/model-deprecations for more information.

          Powerful intelligence for long-running agents and coding

        - `"claude-opus-4-5-20251101"`

          **Deprecated**: Will reach end-of-life on January 22, 2027. Please migrate to claude-opus-5-5. Visit https://docs.anthropic.com/en/docs/resources/model-deprecations for more information.

          Powerful intelligence for long-running agents and coding

        - `string`

      - `effort: optional BetaManagedAgentsEffortLow or BetaManagedAgentsEffortMedium or BetaManagedAgentsEffortHigh or 2 more`

        How hard Claude works on each inference call. One of `low`, `medium`, `high`, `xhigh`, `max`. Always present; resolved to the per-model default at save time when not supplied.

        - `BetaManagedAgentsEffortLow object`

          Low effort. Favors latency over reasoning depth.

          - `type: "low"`

        - `BetaManagedAgentsEffortMedium object`

          Medium effort. Balances latency and reasoning depth.

          - `type: "medium"`

        - `BetaManagedAgentsEffortHigh object`

          High effort. Favors reasoning depth.

          - `type: "high"`

        - `BetaManagedAgentsEffortXHigh object`

          Extra-high effort. Not all models accept this level.

          - `type: "xhigh"`

        - `BetaManagedAgentsEffortMax object`

          Maximum effort. Favors reasoning depth over latency.

          - `type: "max"`

      - `inference_geo: optional string`

        Geographic region for model inference. When unset, requests fall through to the workspace's default_inference_geo.

      - `speed: optional "standard" or "fast"`

        Inference speed mode. `fast` provides significantly faster output token generation at premium pricing. Defaults to `standard`. Not all models support `fast`; invalid combinations are rejected at create time.

        - `"standard"`

        - `"fast"`

    - `multiagent: BetaManagedAgentsSessionMultiagent or null`

      Resolved multiagent orchestration configuration. Null when the agent is single-threaded.

      - `BetaManagedAgentsSessionMultiagentCoordinator object`

        Resolved coordinator topology with full agent definitions for each roster member.

        - `type: "coordinator"`

        - `agents: array of BetaManagedAgentsSessionThreadAgent or BetaManagedAgentsAdvisor`

          Full `agent` definitions the coordinator may spawn as session threads.

          - `BetaManagedAgentsSessionThreadAgent object`

            Resolved `agent` definition for a single `session_thread`. Snapshot of the agent at thread creation time. The multiagent roster is not repeated here; read it from `Session.agent`.

            - `type: "agent"`

            - `id: string`

            - `description: string or null`

            - `execution_identity: BetaManagedAgentsExecutionIdentity`

              Execution principal snapshotted from the agent at session creation. Always present; `{"type": "service_account"}` when runs carry no customer-named principal.

            - `mcp_servers: array of BetaManagedAgentsMCPServerURLDefinition`

              - `type: "url"`

              - `name: string`

              - `url: string`

            - `model: BetaManagedAgentsModelConfig`

              Model identifier and configuration.

            - `name: string`

            - `skills: array of BetaManagedAgentsAnthropicSkill or BetaManagedAgentsCustomSkill`

              - `BetaManagedAgentsAnthropicSkill object`

                A resolved Anthropic-managed skill.

                - `type: "anthropic"`

                - `skill_id: string`

                - `version: string`

              - `BetaManagedAgentsCustomSkill object`

                A resolved user-created custom skill.

                - `type: "custom"`

                - `skill_id: string`

                - `version: string`

            - `system: string or null`

            - `tools: array of BetaManagedAgentsAgentToolset20260401 or BetaManagedAgentsMCPToolset or BetaManagedAgentsCustomTool`

              - `BetaManagedAgentsAgentToolset20260401 object`

                - `type: "agent_toolset_20260401"`

                - `configs: array of BetaManagedAgentsAgentToolConfig`

                  - `BetaManagedAgentsBashToolConfig object`

                    Configuration for the bash tool.

                    - `type: "bash"`

                    - `enabled: boolean`

                    - `name: "bash"`

                    - `permission_policy: BetaManagedAgentsAlwaysAllowPolicy or BetaManagedAgentsAlwaysAskPolicy or BetaManagedAgentsAutoPolicy`

                      Permission policy for tool execution.

                      - `BetaManagedAgentsAlwaysAllowPolicy object`

                        Tool calls are automatically approved without user confirmation.

                        - `type: "always_allow"`

                      - `BetaManagedAgentsAlwaysAskPolicy object`

                        Tool calls require user confirmation before execution.

                        - `type: "always_ask"`

                      - `BetaManagedAgentsAutoPolicy object`

                        The server decides each tool call individually: it judges, from the tool, its input, and the session content so far, whether the call is safe to execute or high-risk, and evaluates it to allow when judged safe and to deny when judged high-risk. A call the server cannot reach a judgement on evaluates to ask, or for some causes to deny, for example when the organization is out of credits or has reached a spend limit.

                        - `type: "auto"`

                  - `BetaManagedAgentsEditToolConfig object`

                    Configuration for the edit tool.

                    - `type: "edit"`

                    - `enabled: boolean`

                    - `name: "edit"`

                    - `permission_policy: BetaManagedAgentsAlwaysAllowPolicy or BetaManagedAgentsAlwaysAskPolicy or BetaManagedAgentsAutoPolicy`

                      Permission policy for tool execution.

                      - `BetaManagedAgentsAlwaysAllowPolicy object`

                        Tool calls are automatically approved without user confirmation.

                      - `BetaManagedAgentsAlwaysAskPolicy object`

                        Tool calls require user confirmation before execution.

                      - `BetaManagedAgentsAutoPolicy object`

                        The server decides each tool call individually: it judges, from the tool, its input, and the session content so far, whether the call is safe to execute or high-risk, and evaluates it to allow when judged safe and to deny when judged high-risk. A call the server cannot reach a judgement on evaluates to ask, or for some causes to deny, for example when the organization is out of credits or has reached a spend limit.

                  - `BetaManagedAgentsReadToolConfig object`

                    Configuration for the read tool.

                    - `type: "read"`

                    - `enabled: boolean`

                    - `name: "read"`

                    - `permission_policy: BetaManagedAgentsAlwaysAllowPolicy or BetaManagedAgentsAlwaysAskPolicy or BetaManagedAgentsAutoPolicy`

                      Permission policy for tool execution.

                      - `BetaManagedAgentsAlwaysAllowPolicy object`

                        Tool calls are automatically approved without user confirmation.

                      - `BetaManagedAgentsAlwaysAskPolicy object`

                        Tool calls require user confirmation before execution.

                      - `BetaManagedAgentsAutoPolicy object`

                        The server decides each tool call individually: it judges, from the tool, its input, and the session content so far, whether the call is safe to execute or high-risk, and evaluates it to allow when judged safe and to deny when judged high-risk. A call the server cannot reach a judgement on evaluates to ask, or for some causes to deny, for example when the organization is out of credits or has reached a spend limit.

                  - `BetaManagedAgentsWriteToolConfig object`

                    Configuration for the write tool.

                    - `type: "write"`

                    - `enabled: boolean`

                    - `name: "write"`

                    - `permission_policy: BetaManagedAgentsAlwaysAllowPolicy or BetaManagedAgentsAlwaysAskPolicy or BetaManagedAgentsAutoPolicy`

                      Permission policy for tool execution.

                      - `BetaManagedAgentsAlwaysAllowPolicy object`

                        Tool calls are automatically approved without user confirmation.

                      - `BetaManagedAgentsAlwaysAskPolicy object`

                        Tool calls require user confirmation before execution.

                      - `BetaManagedAgentsAutoPolicy object`

                        The server decides each tool call individually: it judges, from the tool, its input, and the session content so far, whether the call is safe to execute or high-risk, and evaluates it to allow when judged safe and to deny when judged high-risk. A call the server cannot reach a judgement on evaluates to ask, or for some causes to deny, for example when the organization is out of credits or has reached a spend limit.

                  - `BetaManagedAgentsGlobToolConfig object`

                    Configuration for the glob tool.

                    - `type: "glob"`

                    - `enabled: boolean`

                    - `name: "glob"`

                    - `permission_policy: BetaManagedAgentsAlwaysAllowPolicy or BetaManagedAgentsAlwaysAskPolicy or BetaManagedAgentsAutoPolicy`

                      Permission policy for tool execution.

                      - `BetaManagedAgentsAlwaysAllowPolicy object`

                        Tool calls are automatically approved without user confirmation.

                      - `BetaManagedAgentsAlwaysAskPolicy object`

                        Tool calls require user confirmation before execution.

                      - `BetaManagedAgentsAutoPolicy object`

                        The server decides each tool call individually: it judges, from the tool, its input, and the session content so far, whether the call is safe to execute or high-risk, and evaluates it to allow when judged safe and to deny when judged high-risk. A call the server cannot reach a judgement on evaluates to ask, or for some causes to deny, for example when the organization is out of credits or has reached a spend limit.

                  - `BetaManagedAgentsGrepToolConfig object`

                    Configuration for the grep tool.

                    - `type: "grep"`

                    - `enabled: boolean`

                    - `name: "grep"`

                    - `permission_policy: BetaManagedAgentsAlwaysAllowPolicy or BetaManagedAgentsAlwaysAskPolicy or BetaManagedAgentsAutoPolicy`

                      Permission policy for tool execution.

                      - `BetaManagedAgentsAlwaysAllowPolicy object`

                        Tool calls are automatically approved without user confirmation.

                      - `BetaManagedAgentsAlwaysAskPolicy object`

                        Tool calls require user confirmation before execution.

                      - `BetaManagedAgentsAutoPolicy object`

                        The server decides each tool call individually: it judges, from the tool, its input, and the session content so far, whether the call is safe to execute or high-risk, and evaluates it to allow when judged safe and to deny when judged high-risk. A call the server cannot reach a judgement on evaluates to ask, or for some causes to deny, for example when the organization is out of credits or has reached a spend limit.

                  - `BetaManagedAgentsWebFetchToolConfig object`

                    Configuration for the web_fetch tool.

                    - `type: "web_fetch"`

                    - `enabled: boolean`

                    - `name: "web_fetch"`

                    - `permission_policy: BetaManagedAgentsAlwaysAllowPolicy or BetaManagedAgentsAlwaysAskPolicy or BetaManagedAgentsAutoPolicy`

                      Permission policy for tool execution.

                      - `BetaManagedAgentsAlwaysAllowPolicy object`

                        Tool calls are automatically approved without user confirmation.

                      - `BetaManagedAgentsAlwaysAskPolicy object`

                        Tool calls require user confirmation before execution.

                      - `BetaManagedAgentsAutoPolicy object`

                        The server decides each tool call individually: it judges, from the tool, its input, and the session content so far, whether the call is safe to execute or high-risk, and evaluates it to allow when judged safe and to deny when judged high-risk. A call the server cannot reach a judgement on evaluates to ask, or for some causes to deny, for example when the organization is out of credits or has reached a spend limit.

                    - `url_sources: BetaManagedAgentsWebFetchURLSources or null`

                      Which sources contribute URLs the tool may fetch, always in the object form. Null when not set, which allows every source.

                      - `client_tool_results: BetaManagedAgentsWebFetchURLSourceToolFilter or null`

                        Which custom tools' results contribute URLs that may be fetched. Null when not set, which allows every custom tool's results.

                        - `BetaManagedAgentsWebFetchURLSourceAll object`

                          Every URL from this source may be fetched. This is the default.

                          - `type: "all"`

                        - `BetaManagedAgentsWebFetchURLSourceNone object`

                          This source contributes no URLs that may be fetched.

                          - `type: "none"`

                        - `BetaManagedAgentsWebFetchURLSourceOnly object`

                          Only the named tools' results contribute URLs that may be fetched.

                          - `type: "only"`

                          - `tools: array of BetaManagedAgentsWebFetchURLSourceToolReference`

                            The tools whose results contribute. Between 1 and 128 entries, each with a different name. An empty list is rejected; use "none" to allow no tool's results.

                            - `type: "tool_reference"`

                              Must be "tool_reference".

                            - `name: string`

                              Name of the tool. Compared exactly, so upper and lower case letters are different.

                              minLength: 1, maxLength: 128

                        - `BetaManagedAgentsWebFetchURLSourceExcept object`

                          Every tool's results contribute URLs that may be fetched, except the named tools' results.

                          - `type: "except"`

                          - `tools: array of BetaManagedAgentsWebFetchURLSourceToolReference`

                            The tools whose results do not contribute. Between 1 and 128 entries, each with a different name. An empty list is rejected; use "all" to leave out no tool's results.

                            - `type: "tool_reference"`

                              Must be "tool_reference".

                            - `name: string`

                              Name of the tool. Compared exactly, so upper and lower case letters are different.

                              minLength: 1, maxLength: 128

                      - `server_tool_results: BetaManagedAgentsWebFetchURLSourceToolFilter or null`

                        Which of the web_search and web_fetch tools' results contribute URLs that may be fetched. Null when not set, which allows both.

                      - `user_input: BetaManagedAgentsWebFetchURLSourceUserInput or null`

                        Whether URLs in the text of user messages may be fetched. Null when not set, which allows them.

                        - `BetaManagedAgentsWebFetchURLSourceAll object`

                          Every URL from this source may be fetched. This is the default.

                        - `BetaManagedAgentsWebFetchURLSourceNone object`

                          This source contributes no URLs that may be fetched.

                    - `allowed_domains: optional array of string`

                    - `blocked_domains: optional array of string`

                    - `max_content_tokens: optional number or null`

                      format: int32

                  - `BetaManagedAgentsWebSearchToolConfig object`

                    Configuration for the web_search tool.

                    - `type: "web_search"`

                    - `enabled: boolean`

                    - `name: "web_search"`

                    - `permission_policy: BetaManagedAgentsAlwaysAllowPolicy or BetaManagedAgentsAlwaysAskPolicy or BetaManagedAgentsAutoPolicy`

                      Permission policy for tool execution.

                      - `BetaManagedAgentsAlwaysAllowPolicy object`

                        Tool calls are automatically approved without user confirmation.

                      - `BetaManagedAgentsAlwaysAskPolicy object`

                        Tool calls require user confirmation before execution.

                      - `BetaManagedAgentsAutoPolicy object`

                        The server decides each tool call individually: it judges, from the tool, its input, and the session content so far, whether the call is safe to execute or high-risk, and evaluates it to allow when judged safe and to deny when judged high-risk. A call the server cannot reach a judgement on evaluates to ask, or for some causes to deny, for example when the organization is out of credits or has reached a spend limit.

                    - `allowed_domains: optional array of string`

                    - `blocked_domains: optional array of string`

                    - `user_location: optional BetaManagedAgentsUserLocation or null`

                      Approximate user location for search result localization.

                      - `type: "approximate"`

                        Location precision. Only "approximate" is supported.

                      - `city: optional string or null`

                        City name.

                        minLength: 1, maxLength: 255

                      - `country: optional string or null`

                        Two-letter ISO 3166-1 country code, uppercase.

                        pattern: ^[A-Z]{2}$

                      - `region: optional string or null`

                        Region or state name.

                        minLength: 1, maxLength: 255

                      - `timezone: optional string or null`

                        IANA timezone identifier, e.g. "America/Los_Angeles".

                        minLength: 1, maxLength: 255

                - `default_config: BetaManagedAgentsAgentToolsetDefaultConfig`

                  Resolved default configuration for agent tools.

                  - `enabled: boolean`

                  - `permission_policy: BetaManagedAgentsAlwaysAllowPolicy or BetaManagedAgentsAlwaysAskPolicy or BetaManagedAgentsAutoPolicy`

                    Permission policy for tool execution.

                    - `BetaManagedAgentsAlwaysAllowPolicy object`

                      Tool calls are automatically approved without user confirmation.

                    - `BetaManagedAgentsAlwaysAskPolicy object`

                      Tool calls require user confirmation before execution.

                    - `BetaManagedAgentsAutoPolicy object`

                      The server decides each tool call individually: it judges, from the tool, its input, and the session content so far, whether the call is safe to execute or high-risk, and evaluates it to allow when judged safe and to deny when judged high-risk. A call the server cannot reach a judgement on evaluates to ask, or for some causes to deny, for example when the organization is out of credits or has reached a spend limit.

              - `BetaManagedAgentsMCPToolset object`

                - `type: "mcp_toolset"`

                - `configs: array of BetaManagedAgentsMCPToolConfig`

                  - `enabled: boolean`

                  - `name: string`

                  - `permission_policy: BetaManagedAgentsAlwaysAllowPolicy or BetaManagedAgentsAlwaysAskPolicy or BetaManagedAgentsAutoPolicy`

                    Permission policy for tool execution.

                    - `BetaManagedAgentsAlwaysAllowPolicy object`

                      Tool calls are automatically approved without user confirmation.

                    - `BetaManagedAgentsAlwaysAskPolicy object`

                      Tool calls require user confirmation before execution.

                    - `BetaManagedAgentsAutoPolicy object`

                      The server decides each tool call individually: it judges, from the tool, its input, and the session content so far, whether the call is safe to execute or high-risk, and evaluates it to allow when judged safe and to deny when judged high-risk. A call the server cannot reach a judgement on evaluates to ask, or for some causes to deny, for example when the organization is out of credits or has reached a spend limit.

                - `default_config: BetaManagedAgentsMCPToolsetDefaultConfig`

                  Resolved default configuration for all tools from an MCP server.

                  - `enabled: boolean`

                  - `permission_policy: BetaManagedAgentsAlwaysAllowPolicy or BetaManagedAgentsAlwaysAskPolicy or BetaManagedAgentsAutoPolicy`

                    Permission policy for tool execution.

                    - `BetaManagedAgentsAlwaysAllowPolicy object`

                      Tool calls are automatically approved without user confirmation.

                    - `BetaManagedAgentsAlwaysAskPolicy object`

                      Tool calls require user confirmation before execution.

                    - `BetaManagedAgentsAutoPolicy object`

                      The server decides each tool call individually: it judges, from the tool, its input, and the session content so far, whether the call is safe to execute or high-risk, and evaluates it to allow when judged safe and to deny when judged high-risk. A call the server cannot reach a judgement on evaluates to ask, or for some causes to deny, for example when the organization is out of credits or has reached a spend limit.

                - `mcp_server_name: string`

              - `BetaManagedAgentsCustomTool object`

                A custom tool as returned in API responses.

                - `type: "custom"`

                - `description: string`

                - `input_schema: BetaManagedAgentsCustomToolInputSchema`

                  JSON Schema for custom tool input parameters.

                  - `type: "object"`

                  - `properties: optional map[unknown] or null`

                  - `required: optional array of string or null`

                - `name: string`

                - `permission_policy: optional BetaManagedAgentsAlwaysAllowPolicy or BetaManagedAgentsAlwaysAskPolicy or BetaManagedAgentsAutoPolicy`

                  Permission policy for this tool. Can be absent when none was set, which means always_allow.

                  - `BetaManagedAgentsAlwaysAllowPolicy object`

                    Tool calls are automatically approved without user confirmation.

                  - `BetaManagedAgentsAlwaysAskPolicy object`

                    Tool calls require user confirmation before execution.

                  - `BetaManagedAgentsAutoPolicy object`

                    The server decides each tool call individually: it judges, from the tool, its input, and the session content so far, whether the call is safe to execute or high-risk, and evaluates it to allow when judged safe and to deny when judged high-risk. A call the server cannot reach a judgement on evaluates to ask, or for some causes to deny, for example when the organization is out of credits or has reached a spend limit.

            - `version: number`

              format: int32

          - `BetaManagedAgentsAdvisor object`

            Platform advisor roster entry: a model the session's primary thread may consult mid-turn.

            - `type: "advisor"`

            - `model: string`

              The advisor model id.

      - `BetaManagedAgentsSessionMultiagent20261001 object`

        Resolved multiagent configuration with three members, as copied to the `session` at creation.

        - `type: "multiagent_20261001"`

        - `advisor: BetaManagedAgentsMultiagentAdvisor`

          Whether the session's primary thread can consult an advisor model.

          - `BetaManagedAgentsMultiagentAdvisorEnabled object`

            The session's primary thread can consult `model` mid-turn.

            - `type: "enabled"`

            - `model: string`

              The advisor model id.

          - `BetaManagedAgentsMultiagentAdvisorDisabled object`

            The agent has no advisor.

            - `type: "disabled"`

        - `subagents: BetaManagedAgentsSessionMultiagentSubagents`

          Whether the agent can spawn session threads.

          - `BetaManagedAgentsSessionMultiagentSubagentsEnabled object`

            The agent can spawn session threads.

            - `type: "enabled"`

            - `inline_agents: BetaManagedAgentsMultiagentInlineAgents`

              Whether the agent can define inline agents, which are not saved, when it spawns session threads.

              - `BetaManagedAgentsMultiagentInlineAgentsEnabled object`

                The agent can define inline agents.

                - `type: "enabled"`

              - `BetaManagedAgentsMultiagentInlineAgentsDisabled object`

                The agent cannot define inline agents.

                - `type: "disabled"`

            - `predefined_agents: array of BetaManagedAgentsSessionThreadAgent`

              Full `agent` definitions of the predefined agents, which are saved agents that this agent can spawn as session threads.

              - `type: "agent"`

              - `id: string`

              - `description: string or null`

              - `execution_identity: BetaManagedAgentsExecutionIdentity`

                Execution principal snapshotted from the agent at session creation. Always present; `{"type": "service_account"}` when runs carry no customer-named principal.

              - `mcp_servers: array of BetaManagedAgentsMCPServerURLDefinition`

              - `model: BetaManagedAgentsModelConfig`

                Model identifier and configuration.

              - `name: string`

              - `skills: array of BetaManagedAgentsAnthropicSkill or BetaManagedAgentsCustomSkill`

              - `system: string or null`

              - `tools: array of BetaManagedAgentsAgentToolset20260401 or BetaManagedAgentsMCPToolset or BetaManagedAgentsCustomTool`

              - `version: number`

                format: int32

          - `BetaManagedAgentsMultiagentSubagentsDisabled object`

            The agent cannot spawn session threads.

            - `type: "disabled"`

        - `workflows: BetaManagedAgentsSessionMultiagentWorkflows`

          Whether the agent can start workflow runs.

          - `BetaManagedAgentsSessionMultiagentWorkflowsEnabled object`

            The agent can start workflow runs.

            - `type: "enabled"`

            - `inline_agents: BetaManagedAgentsMultiagentInlineAgents`

              Whether a run's plan can define inline agents, which are not saved.

            - `predefined_agents: array of BetaManagedAgentsSessionThreadAgent`

              Full `agent` definitions of the predefined agents, which are saved agents that a run's plan can use.

              - `type: "agent"`

              - `id: string`

              - `description: string or null`

              - `execution_identity: BetaManagedAgentsExecutionIdentity`

                Execution principal snapshotted from the agent at session creation. Always present; `{"type": "service_account"}` when runs carry no customer-named principal.

              - `mcp_servers: array of BetaManagedAgentsMCPServerURLDefinition`

              - `model: BetaManagedAgentsModelConfig`

                Model identifier and configuration.

              - `name: string`

              - `skills: array of BetaManagedAgentsAnthropicSkill or BetaManagedAgentsCustomSkill`

              - `system: string or null`

              - `tools: array of BetaManagedAgentsAgentToolset20260401 or BetaManagedAgentsMCPToolset or BetaManagedAgentsCustomTool`

              - `version: number`

                format: int32

          - `BetaManagedAgentsMultiagentWorkflowsDisabled object`

            The agent cannot start workflow runs.

            - `type: "disabled"`

    - `name: string`

    - `skills: array of BetaManagedAgentsAnthropicSkill or BetaManagedAgentsCustomSkill`

      - `BetaManagedAgentsAnthropicSkill object`

        A resolved Anthropic-managed skill.

      - `BetaManagedAgentsCustomSkill object`

        A resolved user-created custom skill.

    - `system: string or null`

    - `tools: array of BetaManagedAgentsAgentToolset20260401 or BetaManagedAgentsMCPToolset or BetaManagedAgentsCustomTool`

      - `BetaManagedAgentsAgentToolset20260401 object`

      - `BetaManagedAgentsMCPToolset object`

      - `BetaManagedAgentsCustomTool object`

        A custom tool as returned in API responses.

    - `version: number`

      format: int32

  - `budget: optional BetaManagedAgentsBudgetLimit or null`

    The session's budget after the update: the new budget when set or replaced, or null when the update removed it. Present only when the update changed the budget.

    - `type: "limit"`

    - `max_list_cost: BetaMonetaryAmount`

      Maximum list cost the session may accrue. List price is used regardless of any negotiated discount, so the cap fires at or before the actual charge.

      - `amount: string`

        Amount in minor units of the currency, as an integer decimal string with no leading zeros: "2500" is $25.00 and "50" is fifty cents. A string rather than a number so no float rounding is ever applied.

        maxLength: 19, pattern: ^(0|[1-9]\d*)$

      - `currency: BetaCurrency`

        Uppercase ISO-4217 currency code. `USD` is the only currency currently supported; the accepted set is closed and grows only when a new currency is priced.

  - `metadata: optional map[string]`

    The session's full metadata bag after the update. Present when the update set non-empty metadata; absent when metadata was unchanged or cleared to empty.

  - `title: optional string or null`

    The session's new title. Present only when the update changed it.

### Beta Managed Agents Session Usage

- `BetaManagedAgentsSessionUsage object`

  Cumulative token usage for a session across all turns.

  - `active_seconds: optional number`

    Cumulative time in seconds during which the session had at least one thread in running status. Overlapping activity from concurrent threads is counted once, unlike `stats.active_seconds`, which sums each thread's own active time. This is the duration the session's runtime cost is priced on.

    format: double

  - `cache_creation: optional BetaManagedAgentsCacheCreationUsage`

    Tokens used to create prompt cache entries, broken down by cache TTL.

    - `ephemeral_1h_input_tokens: optional number`

      Tokens used to create 1-hour ephemeral cache entries.

      format: int64

    - `ephemeral_5m_input_tokens: optional number`

      Tokens used to create 5-minute ephemeral cache entries.

      format: int64

  - `cache_read_input_tokens: optional number`

    Total tokens read from prompt cache.

    format: int64

  - `input_tokens: optional number`

    Total input tokens consumed across all turns.

    format: int64

  - `list_cost: optional BetaMonetaryAmount or null`

    Cumulative list cost of the session across all turns, priced at public list rates. Absent until cost tracking is available for the session.

    - `amount: string`

      Amount in minor units of the currency, as an integer decimal string with no leading zeros: "2500" is $25.00 and "50" is fifty cents. A string rather than a number so no float rounding is ever applied.

      maxLength: 19, pattern: ^(0|[1-9]\d*)$

    - `currency: BetaCurrency`

      Uppercase ISO-4217 currency code. `USD` is the only currency currently supported; the accepted set is closed and grows only when a new currency is priced.

  - `output_tokens: optional number`

    Total output tokens generated across all turns.

    format: int64

  - `server_tool_use: optional BetaManagedAgentsServerToolUsage or null`

    Cumulative server-executed tool usage across all turns. Absent until server-tool tracking is available for the session.

    - `web_fetch_requests: optional number`

      Number of server-executed web fetch requests.

      format: int32

    - `web_search_requests: optional number`

      Number of server-executed web search requests.

      format: int32

### Beta Managed Agents Session Usage Event

- `BetaManagedAgentsSessionUsageEvent object`

  Periodic snapshot of the session's cumulative usage and tracked list cost.

  - `type: "session.usage"`

  - `id: string`

    Unique identifier for this event.

  - `processed_at: string`

    Timestamp when the snapshot was taken.

    format: date-time

  - `usage: BetaManagedAgentsSessionUsageSnapshot`

    The session's cumulative usage at the snapshot time.

    - `active_seconds: optional number`

      Cumulative time in seconds during which the session had at least one thread in running status. Overlapping activity from concurrent threads is counted once. This is the duration the session's runtime cost is priced on.

      format: double

    - `cache_creation: optional BetaManagedAgentsCacheCreationUsage`

      Tokens used to create prompt cache entries, broken down by cache TTL.

      - `ephemeral_1h_input_tokens: optional number`

        Tokens used to create 1-hour ephemeral cache entries.

        format: int64

      - `ephemeral_5m_input_tokens: optional number`

        Tokens used to create 5-minute ephemeral cache entries.

        format: int64

    - `cache_read_input_tokens: optional number`

      Total tokens read from prompt cache.

      format: int64

    - `input_tokens: optional number`

      Total input tokens consumed across all turns.

      format: int64

    - `list_cost: optional BetaMonetaryAmount`

      Cumulative list cost of the session across all turns, priced at public list rates.

      - `amount: string`

        Amount in minor units of the currency, as an integer decimal string with no leading zeros: "2500" is $25.00 and "50" is fifty cents. A string rather than a number so no float rounding is ever applied.

        maxLength: 19, pattern: ^(0|[1-9]\d*)$

      - `currency: BetaCurrency`

        Uppercase ISO-4217 currency code. `USD` is the only currency currently supported; the accepted set is closed and grows only when a new currency is priced.

    - `output_tokens: optional number`

      Total output tokens generated across all turns.

      format: int64

    - `server_tool_use: optional BetaManagedAgentsServerToolUsage`

      Cumulative server-executed tool usage across all turns.

      - `web_fetch_requests: optional number`

        Number of server-executed web fetch requests.

        format: int32

      - `web_search_requests: optional number`

        Number of server-executed web search requests.

        format: int32

  - `budget: optional BetaManagedAgentsBudgetLimit or null`

    The session's configured budget at the snapshot time, or null when the session has no budget.

    - `type: "limit"`

    - `max_list_cost: BetaMonetaryAmount`

      Maximum list cost the session may accrue. List price is used regardless of any negotiated discount, so the cap fires at or before the actual charge.

### Beta Managed Agents Start Event

- `BetaManagedAgentsStartEvent object`

  Opens a preview of a buffered event. Carries the previewed event's type and id only. Followed by zero or more event_delta events with the same event id, normally concluded by the buffered event carrying that id. If the producing model request ends without that event (an error or interrupt mid-stream), its terminal span.model_request_end closes the preview. Only sent on stream connections that opt in via event_deltas; never appears in event history.

  - `type: "event_start"`

  - `event: BetaManagedAgentsStartEventPreview`

    The previewed event's type and id. The event type determines which delta types the preview's event_delta events carry: agent.message events stream content_delta fragments; agent.thinking previews are start-only — no deltas follow, and the buffered agent.thinking with the same id concludes them.

    - `BetaManagedAgentsAgentMessagePreview object`

      - `type: "agent.message"`

      - `id: string`

        The id the buffered agent.message will carry if it is emitted. Matches the event_id on this preview's event_delta events.

    - `BetaManagedAgentsAgentThinkingPreview object`

      - `type: "agent.thinking"`

      - `id: string`

        The id the buffered agent.thinking will carry if it is emitted. Start-only — no event_delta events follow.

### Beta Managed Agents Start Event Preview

- `BetaManagedAgentsStartEventPreview = BetaManagedAgentsAgentMessagePreview or BetaManagedAgentsAgentThinkingPreview`

  - `BetaManagedAgentsAgentMessagePreview object`

    - `type: "agent.message"`

    - `id: string`

      The id the buffered agent.message will carry if it is emitted. Matches the event_id on this preview's event_delta events.

  - `BetaManagedAgentsAgentThinkingPreview object`

    - `type: "agent.thinking"`

    - `id: string`

      The id the buffered agent.thinking will carry if it is emitted. Start-only — no event_delta events follow.

### Beta Managed Agents System Content Block

- `BetaManagedAgentsSystemContentBlock object`

  Content block in a mid-conversation system message. Text-only.

  - `type: "text"`

  - `text: string`

    The text content.

    minLength: 1

### Beta Managed Agents System Message Event

- `BetaManagedAgentsSystemMessageEvent object`

  A mid-conversation system message event. Carries system-role content that is appended to the session as a `role: "system"` turn.

  - `type: "system.message"`

  - `id: string`

    Unique identifier for this event.

  - `content: array of BetaManagedAgentsSystemContentBlock`

    System content blocks. Text-only.

    - `type: "text"`

    - `text: string`

      The text content.

      minLength: 1

  - `processed_at: optional string or null`

    Timestamp when this system message was processed.

    format: date-time

### Beta Managed Agents User Tool Result Event

- `BetaManagedAgentsUserToolResultEvent object`

  Event sent by the client providing the result of an agent-toolset tool execution. Only valid on `self_hosted` environments, where sandbox-routed tools are executed by the client rather than the server.

  - `type: "user.tool_result"`

  - `id: string`

    Unique identifier for this event.

  - `tool_use_id: string`

    The id of the `agent.tool_use` event this result corresponds to, which can be found in the last `session.status_idle` [event's](https://platform.claude.com/docs/en/api/beta/sessions/events/list?sdk=http#beta_managed_agents_session_requires_action.event_ids) `stop_reason.event_ids` field. If the session has `async_tools` enabled, the session may never enter the idle state, so watch for `agent.tool_use` events and not session status. Run a call only if its `evaluated_permission` is `allow`, or after a `user.tool_confirmation` allows it.

  - `content: optional array of BetaManagedAgentsTextBlock or BetaManagedAgentsImageBlock or BetaManagedAgentsDocumentBlock or BetaManagedAgentsSearchResultBlock`

    The result content returned by the tool.

    - `BetaManagedAgentsTextBlock object`

      Regular text content.

      - `type: "text"`

      - `text: string`

        The text content.

        minLength: 1

    - `BetaManagedAgentsImageBlock object`

      Image content specified directly as base64 data or as a reference via a URL.

      - `type: "image"`

      - `source: BetaManagedAgentsBase64ImageSource or BetaManagedAgentsURLImageSource or BetaManagedAgentsFileImageSource`

        The source of the image data.

        - `BetaManagedAgentsBase64ImageSource object`

          Base64-encoded image data.

          - `type: "base64"`

          - `data: string`

            Base64-encoded image data.

            minLength: 1

          - `media_type: string`

            MIME type of the image (e.g., "image/png", "image/jpeg", "image/gif", "image/webp").

            minLength: 1

        - `BetaManagedAgentsURLImageSource object`

          Image referenced by URL.

          - `type: "url"`

          - `url: string`

            URL of the image to fetch.

            minLength: 1

        - `BetaManagedAgentsFileImageSource object`

          Image referenced by file ID.

          - `type: "file"`

          - `file_id: string`

            ID of a previously uploaded file.

            minLength: 1

    - `BetaManagedAgentsDocumentBlock object`

      Document content, either specified directly as base64 data, as text, or as a reference via a URL.

      - `type: "document"`

      - `source: BetaManagedAgentsBase64DocumentSource or BetaManagedAgentsPlainTextDocumentSource or BetaManagedAgentsURLDocumentSource or BetaManagedAgentsFileDocumentSource`

        The source of the document data.

        - `BetaManagedAgentsBase64DocumentSource object`

          Base64-encoded document data.

          - `type: "base64"`

          - `data: string`

            Base64-encoded document data.

            minLength: 1

          - `media_type: string`

            MIME type of the document (e.g., "application/pdf").

            minLength: 1

        - `BetaManagedAgentsPlainTextDocumentSource object`

          Plain text document content.

          - `type: "text"`

          - `data: string`

            The plain text content.

            minLength: 1

          - `media_type: "text/plain"`

            MIME type of the text content. Must be "text/plain".

        - `BetaManagedAgentsURLDocumentSource object`

          Document referenced by URL.

          - `type: "url"`

          - `url: string`

            URL of the document to fetch.

            minLength: 1

        - `BetaManagedAgentsFileDocumentSource object`

          Document referenced by file ID.

          - `type: "file"`

          - `file_id: string`

            ID of a previously uploaded file.

            minLength: 1

      - `context: optional string or null`

        Additional context about the document for the model.

      - `title: optional string or null`

        The title of the document.

    - `BetaManagedAgentsSearchResultBlock object`

      A block containing a web search result.

      - `type: "search_result"`

      - `citations: BetaManagedAgentsSearchResultCitations`

        Citation settings for this search result.

        - `enabled: boolean`

          Whether citations are enabled for this search result.

      - `content: array of BetaManagedAgentsSearchResultContent`

        Array of text content blocks from the search result.

        - `type: "text"`

        - `text: string`

          The text content.

          minLength: 1

      - `source: string`

        The URL source of the search result.

        minLength: 1

      - `title: string`

        The title of the search result.

        minLength: 1

  - `is_error: optional boolean or null`

    Whether the tool execution resulted in an error.

  - `processed_at: optional string or null`

    Timestamp when this result was processed.

    format: date-time

  - `session_thread_id: optional string or null`

    Set by the server to the subagent thread this result was routed to. Omitted when it was routed to the primary thread.

## Sessions › Events

### List Events

**GET** `/v1/sessions/{session_id}/events`

List Events

#### Path parameters

- `session_id: string`

#### Query parameters

- `"created_at[gt]": optional string`

  Return events created after this time (exclusive). Compared against the event's `processed_at` value.

  format: date-time

- `"created_at[gte]": optional string`

  Return events created at or after this time (inclusive). Compared against the event's `processed_at` value.

  format: date-time

- `"created_at[lt]": optional string`

  Return events created before this time (exclusive). Compared against the event's `processed_at` value.

  format: date-time

- `"created_at[lte]": optional string`

  Return events created at or before this time (inclusive). Compared against the event's `processed_at` value.

  format: date-time

- `limit: optional number`

  format: int32, maximum: 1000

- `order: optional "asc" or "desc"`

  Sort direction for results, ordered by the event's `processed_at`. Defaults to `asc` (chronological).

  - `"asc"`

  - `"desc"`

- `page: optional string`

  Opaque pagination cursor from a previous response's `next_page`.

- `"types[]": optional array of BetaManagedAgentsSessionEventType`

  Filter by event type. Values match the `type` field on returned events (for example, `user.message` or `agent.tool_use`). Omit to return all event types.

  - `"user.message"`

  - `"user.interrupt"`

  - `"user.tool_confirmation"`

  - `"user.custom_tool_result"`

  - `"agent.custom_tool_use"`

  - `"agent.message"`

  - `"agent.thinking"`

  - `"agent.mcp_tool_use"`

  - `"agent.mcp_tool_result"`

  - `"agent.tool_use"`

  - `"agent.tool_result"`

  - `"agent.thread_message_received"`

  - `"agent.thread_message_sent"`

  - `"agent.thread_context_compacted"`

  - `"session.error"`

  - `"session.status_rescheduled"`

  - `"session.status_running"`

  - `"session.status_idle"`

  - `"session.status_terminated"`

  - `"session.thread_created"`

  - `"span.outcome_evaluation_start"`

  - `"span.outcome_evaluation_end"`

  - `"span.model_request_start"`

  - `"span.model_request_end"`

  - `"span.outcome_evaluation_ongoing"`

  - `"user.define_outcome"`

  - `"session.thread_status_running"`

  - `"session.thread_status_idle"`

  - `"session.thread_status_terminated"`

  - `"user.tool_result"`

  - `"session.thread_status_rescheduled"`

  - `"session.updated"`

  - `"system.message"`

  - `"session.usage"`

  - `"workflow_run.created"`

  - `"workflow_run.status_running"`

  - `"workflow_run.status_idle"`

  - `"workflow_run.status_ended"`

  - `"workflow_run.error"`

  - `"workflow_run.phase_started"`

  - `"workflow_run.phase_ended"`

#### Headers

- `"anthropic-version": optional string`

  The version of the Claude API you want to use.

  Read more about versioning and our version history [here](https://platform.claude.com/docs/en/api/versioning?sdk=http).

- `"anthropic-beta": optional array of AnthropicBeta`

  This endpoint is in beta: requests must send `managed-agents-2026-04-01` in this header.

  - `string`

  - `"computer-use-2024-10-22"`

  - `"computer-use-2025-01-24"`

  - `"output-128k-2025-02-19"`

  - `"mcp-client-2025-04-04"`

  - `"mcp-client-2025-11-20"`

  - `"dev-full-thinking-2025-05-14"`

  - `"interleaved-thinking-2025-05-14"`

  - `"code-execution-2025-05-22"`

  - `"context-1m-2025-08-07"`

  - `"context-management-2025-06-27"`

  - `"model-context-window-exceeded-2025-08-26"`

  - `"fast-mode-2026-02-01"`

  - `"output-300k-2026-03-24"`

  - `"user-profiles-2026-03-24"`

  - `"user-profiles-2026-08-18"`

  - `"user-profiles-2026-09-04"`

  - `"advisor-tool-2026-03-01"`

  - `"managed-agents-2026-04-01"`

  - `"dreaming-2026-04-21"`

  - `"thinking-token-count-2026-05-13"`

  - `"server-side-fallback-2026-06-01"`

  - `"server-side-fallback-2026-07-01"`

  - `"fallback-credit-2026-06-01"`

  - `"fallback-credit-2026-07-01"`

  - `"agent-memory-2026-07-22"`

  - `"mid-conversation-tool-changes-2026-07-01"`

  - `"compact-2026-01-12"`

  - `"computer-use-2025-11-24"`

  - `"mcp-tunnels-2026-06-22"`

  - `"structured-outputs-2025-11-13"`

  - `"task-budgets-2026-03-13"`

  - `"thinking-display-updates-2026-08-18"`

  - `"mid-conversation-output-config-2026-07-01"`

  - `"thinking-binding-controls-2026-08-01"`

  - `"mid-conversation-system-clear-at-2026-08-21"`

  - `"compact-2026-09-04"`

  - `"inline-tools-2026-09-15"`

  - `"mcp-client-2026-09-15"`

  - `"ce-plugins-2026-09-01"`

  - `"spend-limit-reads-2026-09-26"`

  - `"telemetry-destinations-2026-08-11"`

  - `"webhooks-2026-10-07"`

  - `"admin-user-sign-out-2026-10-08"`

  - `"message-threads-2026-08-12"`

  - `"analytics-usage-cost-2026-08-24"`

  - `"experimental-claude-tag-2026-10-21"`

  - `"admin-ip-allowlist-2026-10-22"`

  - `"ce-claude-code-managed-settings-2026-10-06"`

  - `"ce-connectors-2026-09-16"`

  - `"ce-project-tags-2026-10-09"`

  - `"efs-2026-10-01"`

  - `"google-managed-data-controls-2026-09-01"`

  - `"mcp-client-2026-11-21"`

  - `"platform-efs-attestation-2026-11-05"`

  - `"resumption-2026-10-08"`

  - `"thinking-display-titles-2026-12-01"`

  - `"user-profiles-billing-2026-10-01"`

- `"anthropic-workspace-id": optional string`

  Optional header to select the Workspace for this request. The value is a Workspace ID (for example, `wrkspc_011CZkZaBF1tNoB5wlCeusgy`).

  Only needed for credentials that can act on more than one Workspace. A credential that belongs to a specific Workspace may omit it; if sent, it must match that Workspace.

#### Returns

- `data: optional array of BetaManagedAgentsSessionEvent`

  Events for the session, ordered by `processed_at`.

  - `BetaManagedAgentsUserMessageEvent object`

    A user message event in the session conversation.

    - `type: "user.message"`

    - `id: string`

      Unique identifier for this event.

    - `content: array of BetaManagedAgentsTextBlock or BetaManagedAgentsImageBlock or BetaManagedAgentsDocumentBlock or BetaManagedAgentsRedactedBlock`

      Array of content blocks comprising the user message.

      - `BetaManagedAgentsTextBlock object`

        Regular text content.

        - `type: "text"`

        - `text: string`

          The text content.

          minLength: 1

      - `BetaManagedAgentsImageBlock object`

        Image content specified directly as base64 data or as a reference via a URL.

        - `type: "image"`

        - `source: BetaManagedAgentsBase64ImageSource or BetaManagedAgentsURLImageSource or BetaManagedAgentsFileImageSource`

          The source of the image data.

          - `BetaManagedAgentsBase64ImageSource object`

            Base64-encoded image data.

            - `type: "base64"`

            - `data: string`

              Base64-encoded image data.

              minLength: 1

            - `media_type: string`

              MIME type of the image (e.g., "image/png", "image/jpeg", "image/gif", "image/webp").

              minLength: 1

          - `BetaManagedAgentsURLImageSource object`

            Image referenced by URL.

            - `type: "url"`

            - `url: string`

              URL of the image to fetch.

              minLength: 1

          - `BetaManagedAgentsFileImageSource object`

            Image referenced by file ID.

            - `type: "file"`

            - `file_id: string`

              ID of a previously uploaded file.

              minLength: 1

      - `BetaManagedAgentsDocumentBlock object`

        Document content, either specified directly as base64 data, as text, or as a reference via a URL.

        - `type: "document"`

        - `source: BetaManagedAgentsBase64DocumentSource or BetaManagedAgentsPlainTextDocumentSource or BetaManagedAgentsURLDocumentSource or BetaManagedAgentsFileDocumentSource`

          The source of the document data.

          - `BetaManagedAgentsBase64DocumentSource object`

            Base64-encoded document data.

            - `type: "base64"`

            - `data: string`

              Base64-encoded document data.

              minLength: 1

            - `media_type: string`

              MIME type of the document (e.g., "application/pdf").

              minLength: 1

          - `BetaManagedAgentsPlainTextDocumentSource object`

            Plain text document content.

            - `type: "text"`

            - `data: string`

              The plain text content.

              minLength: 1

            - `media_type: "text/plain"`

              MIME type of the text content. Must be "text/plain".

          - `BetaManagedAgentsURLDocumentSource object`

            Document referenced by URL.

            - `type: "url"`

            - `url: string`

              URL of the document to fetch.

              minLength: 1

          - `BetaManagedAgentsFileDocumentSource object`

            Document referenced by file ID.

            - `type: "file"`

            - `file_id: string`

              ID of a previously uploaded file.

              minLength: 1

        - `context: optional string or null`

          Additional context about the document for the model.

        - `title: optional string or null`

          The title of the document.

      - `BetaManagedAgentsRedactedBlock object`

        Placeholder for content withheld by Anthropic model policy.

        - `type: "redacted"`

    - `processed_at: optional string or null`

      Timestamp when the agent finished processing this message.

      format: date-time

  - `BetaManagedAgentsUserInterruptEvent object`

    An interrupt event that pauses agent execution and returns control to the user.

    - `type: "user.interrupt"`

    - `id: string`

      Unique identifier for this event.

    - `processed_at: optional string or null`

      Timestamp when the interrupt was processed.

      format: date-time

    - `session_thread_id: optional string or null`

      If absent, interrupts every non-archived thread in a multiagent session (or the primary alone in a single-agent session). If present, interrupts only the named thread.

  - `BetaManagedAgentsUserToolConfirmationEvent object`

    A tool confirmation event that approves or denies a pending tool execution.

    - `type: "user.tool_confirmation"`

    - `id: string`

      Unique identifier for this event.

    - `result: "allow" or "deny"`

      The confirmation result: 'allow' or 'deny'.

      - `"allow"`

      - `"deny"`

    - `tool_use_id: string`

      The id of the `agent.tool_use`, `agent.mcp_tool_use` or `agent.custom_tool_use` event this confirmation answers. That event has `evaluated_permission` `ask`. A `session.status_idle` [event's](https://platform.claude.com/docs/en/api/beta/sessions/events/list?sdk=http#beta_managed_agents_session_requires_action.event_ids) `stop_reason.event_ids` field can also list the id, but that event can come much later, or never.

    - `deny_message: optional string or null`

      Optional message providing context for a 'deny' decision. Only allowed when result is 'deny'.

      maxLength: 10000

    - `processed_at: optional string or null`

      Timestamp when the confirmation was processed.

      format: date-time

    - `session_thread_id: optional string or null`

      Set by the server to the subagent thread this confirmation was routed to. Omitted when it was routed to the primary thread.

  - `BetaManagedAgentsUserCustomToolResultEvent object`

    Event sent by the client providing the result of a custom tool execution.

    - `type: "user.custom_tool_result"`

    - `id: string`

      Unique identifier for this event.

    - `custom_tool_use_id: string`

      The id of the `agent.custom_tool_use` event this result corresponds to. A `session.status_idle` [event's](https://platform.claude.com/docs/en/api/beta/sessions/events/list?sdk=http#beta_managed_agents_session_requires_action.event_ids) `stop_reason.event_ids` field can also list the id, but that event can come much later, or never.

    - `content: optional array of BetaManagedAgentsTextBlock or BetaManagedAgentsImageBlock or BetaManagedAgentsDocumentBlock or BetaManagedAgentsSearchResultBlock`

      The result content returned by the tool.

      - `BetaManagedAgentsTextBlock object`

        Regular text content.

      - `BetaManagedAgentsImageBlock object`

        Image content specified directly as base64 data or as a reference via a URL.

      - `BetaManagedAgentsDocumentBlock object`

        Document content, either specified directly as base64 data, as text, or as a reference via a URL.

      - `BetaManagedAgentsSearchResultBlock object`

        A block containing a web search result.

        - `type: "search_result"`

        - `citations: BetaManagedAgentsSearchResultCitations`

          Citation settings for this search result.

          - `enabled: boolean`

            Whether citations are enabled for this search result.

        - `content: array of BetaManagedAgentsSearchResultContent`

          Array of text content blocks from the search result.

          - `type: "text"`

          - `text: string`

            The text content.

            minLength: 1

        - `source: string`

          The URL source of the search result.

          minLength: 1

        - `title: string`

          The title of the search result.

          minLength: 1

    - `is_error: optional boolean or null`

      Whether the tool execution resulted in an error.

    - `processed_at: optional string or null`

      Timestamp when this result was processed.

      format: date-time

    - `session_thread_id: optional string or null`

      Set by the server to the subagent thread this result was routed to. Omitted when it was routed to the primary thread.

  - `BetaManagedAgentsAgentCustomToolUseEvent object`

    Event emitted when the agent calls a custom tool. When `evaluated_permission` is present, act on it as soon as this event arrives, without waiting for `session.status_idle`: on `allow`, run the tool and send `user.custom_tool_result`; on `ask`, send `user.tool_confirmation`; on `deny`, do not run the tool. The session stays `running` while it has other work to do, so an idle event for this call can come much later, or never. When `evaluated_permission` is absent, no decision is shown and the server may have refused the call: run it only once a `session.status_idle` lists its id in `stop_reason.event_ids`, even if that takes a long time or never happens. In either case, the server can close a call before the client answers it, for example at an interrupt: a result for this event's id that the client did not send then appears on the thread that made the call. The call is then over: do not start the tool, stop it if it is running, and send nothing more for this id.

    - `type: "agent.custom_tool_use"`

    - `id: string`

      Unique identifier for this event.

    - `input: map[unknown]`

      Input parameters for the tool call.

    - `name: string`

      Name of the custom tool being called.

    - `processed_at: string`

      Timestamp when this tool use was processed.

      format: date-time

    - `evaluated_permission: optional BetaManagedAgentsAgentEvaluatedPermission`

      The server's permission decision for this call. allow: the call waits for the client to run the tool and send `user.custom_tool_result`. ask: the call waits for a `user.tool_confirmation` naming this event's id; if the client allows the call, it then runs the tool and sends `user.custom_tool_result` for the same id, and no new `agent.custom_tool_use` event comes for it. deny: the call is not for the client to run; the server closes it with an error result itself, and any result the client sends for this id has no effect. Can be absent, for example on events recorded before custom tools carried a permission policy. An absent value is not a decision, and the server may have refused the call: run such a call only once a `session.status_idle` lists its id in `stop_reason.event_ids`. If `evaluated_permission` is present, do not wait for an idle event.

      - `"allow"`

      - `"ask"`

      - `"deny"`

    - `evaluation: optional BetaManagedAgentsAgentToolEvaluation`

      Which resolved permission_policy produced evaluated_permission: always_allow, always_ask, or auto (with the server's per-invocation judgement). Absent when evaluated_permission is absent, and when the server refused the call before any policy applied (for example, the tool was removed from the session); such a refusal has evaluated_permission deny.

      - `BetaManagedAgentsAgentToolEvaluationAlwaysAllow object`

        The resolved permission_policy was always_allow; accompanies evaluated_permission "allow".

        - `type: "always_allow"`

      - `BetaManagedAgentsAgentToolEvaluationAlwaysAsk object`

        The resolved permission_policy was always_ask; accompanies evaluated_permission "ask".

        - `type: "always_ask"`

      - `BetaManagedAgentsAgentToolEvaluationAuto object`

        The resolved permission_policy was auto: the server judged this invocation individually.

        - `type: "auto"`

        - `evaluated_permission: BetaManagedAgentsAgentAutoEvaluatedPermission`

          The server's judgement for this invocation.

          - `BetaManagedAgentsAgentAutoEvaluatedPermissionAllow object`

            The server judged the invocation safe to execute without client approval.

            - `type: "allow"`

          - `BetaManagedAgentsAgentAutoEvaluatedPermissionAsk object`

            The server reached no judgement; the invocation is held for client approval.

            - `type: "ask"`

            - `reason_code: string`

              The judgement's grounds in registry-bound terms, for client branching and audit rather than end-user display. Open registry; currently "indeterminate" (no judgement was reached). Clients must tolerate values outside this set.

              maxLength: 64

          - `BetaManagedAgentsAgentAutoEvaluatedPermissionDeny object`

            The server judged the invocation high-risk, or reached no judgement and did not hold it for client approval (for example, because the organization is out of credits or has reached a spend limit): it is not executed, and an error tool result is appended in its place.

            - `type: "deny"`

            - `reason_code: string`

              The judgement's grounds in registry-bound terms. Open registry; currently "high_risk" (judged high-risk; the call does not run) and "indeterminate" (no judgement was reached; the call does not run). Clients must tolerate values outside this set.

              maxLength: 64

    - `session_thread_id: optional string or null`

      When set, this event was cross-posted from a subagent's thread to surface its custom tool use on the primary thread's stream. Empty on the thread's own events. Informational only: the server routes the matching `user.custom_tool_result` by `custom_tool_use_id`, so clients do not send it back.

  - `BetaManagedAgentsAgentMessageEvent object`

    An agent response event in the session conversation.

    - `type: "agent.message"`

    - `id: string`

      Unique identifier for this event.

    - `content: array of BetaManagedAgentsTextBlock or BetaManagedAgentsRedactedBlock`

      Array of text blocks comprising the agent response.

      - `BetaManagedAgentsTextBlock object`

        Regular text content.

      - `BetaManagedAgentsRedactedBlock object`

        Placeholder for content withheld by Anthropic model policy.

    - `processed_at: string`

      Timestamp when this response was generated.

      format: date-time

  - `BetaManagedAgentsAgentThinkingEvent object`

    Indicates the agent is making forward progress via extended thinking. A progress signal, not a content carrier.

    - `type: "agent.thinking"`

    - `id: string`

      Unique identifier for this event.

    - `processed_at: string`

      Timestamp when this thinking was produced.

      format: date-time

  - `BetaManagedAgentsAgentMCPToolUseEvent object`

    Event emitted when the agent invokes a tool provided by an MCP server.

    - `type: "agent.mcp_tool_use"`

    - `id: string`

      Unique identifier for this event.

    - `input: map[unknown]`

      Input parameters for the tool call.

    - `mcp_server_name: string`

      Name of the MCP server providing the tool.

    - `name: string`

      Name of the MCP tool being used.

    - `processed_at: string`

      Timestamp when this event was processed.

      format: date-time

    - `evaluated_permission: optional BetaManagedAgentsAgentEvaluatedPermission`

      The evaluated permission policy for this tool invocation.

    - `evaluation: optional BetaManagedAgentsAgentToolEvaluation`

      Which resolved permission_policy produced evaluated_permission: always_allow, always_ask, or auto (with the server's per-invocation judgement). Absent only when the server refused the call before any policy applied (for example, the named tool is not enabled in the session); such a refusal has evaluated_permission deny. An event recorded before this field existed reads as the arm its evaluated_permission implies (always_allow for allow, always_ask for ask).

    - `session_thread_id: optional string or null`

      When set, this event was cross-posted from a subagent's thread to surface its permission request on the primary thread's stream. Empty on the thread's own events. Informational only: the server routes the matching `user.tool_confirmation` by `tool_use_id`, so clients do not send it back.

  - `BetaManagedAgentsAgentMCPToolResultEvent object`

    Event representing the result of an MCP tool execution.

    - `type: "agent.mcp_tool_result"`

    - `id: string`

      Unique identifier for this event.

    - `mcp_tool_use_id: string`

      The id of the `agent.mcp_tool_use` event this result corresponds to.

    - `processed_at: string`

      Timestamp when this event was processed.

      format: date-time

    - `content: optional array of BetaManagedAgentsTextBlock or BetaManagedAgentsImageBlock or BetaManagedAgentsDocumentBlock or BetaManagedAgentsSearchResultBlock`

      The result content returned by the tool.

      - `BetaManagedAgentsTextBlock object`

        Regular text content.

      - `BetaManagedAgentsImageBlock object`

        Image content specified directly as base64 data or as a reference via a URL.

      - `BetaManagedAgentsDocumentBlock object`

        Document content, either specified directly as base64 data, as text, or as a reference via a URL.

      - `BetaManagedAgentsSearchResultBlock object`

        A block containing a web search result.

    - `is_error: optional boolean or null`

      Whether the tool execution resulted in an error.

  - `BetaManagedAgentsAgentToolUseEvent object`

    Event emitted when the agent invokes a built-in agent tool.

    - `type: "agent.tool_use"`

    - `id: string`

      Unique identifier for this event.

    - `input: map[unknown]`

      Input parameters for the tool call.

    - `name: string`

      Name of the agent tool being used.

    - `processed_at: string`

      Timestamp when this event was processed.

      format: date-time

    - `evaluated_permission: optional BetaManagedAgentsAgentEvaluatedPermission`

      The evaluated permission policy for this tool invocation.

    - `evaluation: optional BetaManagedAgentsAgentToolEvaluation`

      Which resolved permission_policy produced evaluated_permission: always_allow, always_ask, or auto (with the server's per-invocation judgement). Absent only when the server refused the call before any policy applied (for example, the named tool is not enabled in the session); such a refusal has evaluated_permission deny. An event recorded before this field existed reads as the arm its evaluated_permission implies (always_allow for allow, always_ask for ask).

    - `session_thread_id: optional string or null`

      When set, this event was cross-posted from a subagent's thread to surface its permission request on the primary thread's stream. Empty on the thread's own events. Informational only: the server routes the matching `user.tool_confirmation` or `user.tool_result` by `tool_use_id`, so clients do not send it back.

  - `BetaManagedAgentsAgentToolResultEvent object`

    Event representing the result of an agent tool execution.

    - `type: "agent.tool_result"`

    - `id: string`

      Unique identifier for this event.

    - `processed_at: string`

      Timestamp when this event was processed.

      format: date-time

    - `tool_use_id: string`

      The id of the `agent.tool_use` event this result corresponds to.

    - `content: optional array of BetaManagedAgentsTextBlock or BetaManagedAgentsImageBlock or BetaManagedAgentsDocumentBlock or BetaManagedAgentsSearchResultBlock`

      The result content returned by the tool.

      - `BetaManagedAgentsTextBlock object`

        Regular text content.

      - `BetaManagedAgentsImageBlock object`

        Image content specified directly as base64 data or as a reference via a URL.

      - `BetaManagedAgentsDocumentBlock object`

        Document content, either specified directly as base64 data, as text, or as a reference via a URL.

      - `BetaManagedAgentsSearchResultBlock object`

        A block containing a web search result.

    - `is_error: optional boolean or null`

      Whether the tool execution resulted in an error.

  - `BetaManagedAgentsAgentThreadMessageReceivedEvent object`

    Delivery event written to the target thread's input stream when an agent-to-agent message arrives.

    - `type: "agent.thread_message_received"`

    - `id: string`

      Unique identifier for this event.

    - `content: array of BetaManagedAgentsTextBlock or BetaManagedAgentsImageBlock or BetaManagedAgentsDocumentBlock or BetaManagedAgentsRedactedBlock`

      Message content blocks.

      - `BetaManagedAgentsTextBlock object`

        Regular text content.

      - `BetaManagedAgentsImageBlock object`

        Image content specified directly as base64 data or as a reference via a URL.

      - `BetaManagedAgentsDocumentBlock object`

        Document content, either specified directly as base64 data, as text, or as a reference via a URL.

      - `BetaManagedAgentsRedactedBlock object`

        Placeholder for content withheld by Anthropic model policy.

    - `from_session_thread_id: string`

      Public `sthr_` ID of the thread that sent the message.

    - `processed_at: string`

      Timestamp when the message was received.

      format: date-time

    - `from_agent_name: optional string or null`

      Name of the callable agent this message came from. Absent when received from the primary agent.

  - `BetaManagedAgentsAgentThreadMessageSentEvent object`

    Observability event emitted to the sender's output stream when an agent-to-agent message is sent.

    - `type: "agent.thread_message_sent"`

    - `id: string`

      Unique identifier for this event.

    - `content: array of BetaManagedAgentsTextBlock or BetaManagedAgentsImageBlock or BetaManagedAgentsDocumentBlock or BetaManagedAgentsRedactedBlock`

      Message content blocks.

      - `BetaManagedAgentsTextBlock object`

        Regular text content.

      - `BetaManagedAgentsImageBlock object`

        Image content specified directly as base64 data or as a reference via a URL.

      - `BetaManagedAgentsDocumentBlock object`

        Document content, either specified directly as base64 data, as text, or as a reference via a URL.

      - `BetaManagedAgentsRedactedBlock object`

        Placeholder for content withheld by Anthropic model policy.

    - `processed_at: string`

      Timestamp when the message was sent.

      format: date-time

    - `to_session_thread_id: string`

      Public `sthr_` ID of the thread the message was sent to.

    - `to_agent_name: optional string or null`

      Name of the callable agent this message was sent to. Absent when sent to the primary agent.

  - `BetaManagedAgentsAgentThreadContextCompactedEvent object`

    Indicates that context compaction (summarization) occurred during the session.

    - `type: "agent.thread_context_compacted"`

    - `id: string`

      Unique identifier for this event.

    - `processed_at: string`

      Timestamp when compaction was processed.

      format: date-time

  - `BetaManagedAgentsSessionErrorEvent object`

    An error event indicating a problem occurred during session execution.

    - `type: "session.error"`

    - `id: string`

      Unique identifier for this event.

    - `error: BetaManagedAgentsUnknownErrorObject or BetaManagedAgentsModelOverloadedErrorObject or BetaManagedAgentsModelRateLimitedErrorObject or 17 more`

      - `BetaManagedAgentsUnknownErrorObject object`

        An unknown or unexpected error occurred during session execution. A fallback variant; clients that don't recognize a new error code can match on `retry_status` and `message` alone.

        - `type: "unknown_error"`

        - `message: string`

          Human-readable error description.

        - `retry_status: BetaManagedAgentsRetryStatusRetrying or BetaManagedAgentsRetryStatusExhausted or BetaManagedAgentsRetryStatusTerminal`

          What the client should do next.

          - `BetaManagedAgentsRetryStatusRetrying object`

            The server is retrying automatically. Client should wait; the same error type may fire again as retrying, then once as exhausted when the retry budget runs out.

            - `type: "retrying"`

          - `BetaManagedAgentsRetryStatusExhausted object`

            This turn is dead and the session returns to idle. Client may send a new prompt. User messages that the agent has not yet read stay queued for a later turn. If the session has `async_tools` enabled, it can stay `running` with no time limit. The client can send a new prompt before it goes idle, which can end open tool calls. It can also go idle with `requires_action` if a tool call still waits on the client.

            - `type: "exhausted"`

          - `BetaManagedAgentsRetryStatusTerminal object`

            The session encountered a terminal error and will transition to `terminated` state.

            - `type: "terminal"`

      - `BetaManagedAgentsModelOverloadedErrorObject object`

        The model is currently overloaded. Emitted after automatic retries are exhausted.

        - `type: "model_overloaded_error"`

        - `message: string`

          Human-readable error description.

        - `retry_status: BetaManagedAgentsRetryStatusRetrying or BetaManagedAgentsRetryStatusExhausted or BetaManagedAgentsRetryStatusTerminal`

          What the client should do next.

          - `BetaManagedAgentsRetryStatusRetrying object`

            The server is retrying automatically. Client should wait; the same error type may fire again as retrying, then once as exhausted when the retry budget runs out.

          - `BetaManagedAgentsRetryStatusExhausted object`

            This turn is dead and the session returns to idle. Client may send a new prompt. User messages that the agent has not yet read stay queued for a later turn. If the session has `async_tools` enabled, it can stay `running` with no time limit. The client can send a new prompt before it goes idle, which can end open tool calls. It can also go idle with `requires_action` if a tool call still waits on the client.

          - `BetaManagedAgentsRetryStatusTerminal object`

            The session encountered a terminal error and will transition to `terminated` state.

      - `BetaManagedAgentsModelRateLimitedErrorObject object`

        The model request was rate-limited.

        - `type: "model_rate_limited_error"`

        - `message: string`

          Human-readable error description.

        - `retry_status: BetaManagedAgentsRetryStatusRetrying or BetaManagedAgentsRetryStatusExhausted or BetaManagedAgentsRetryStatusTerminal`

          What the client should do next.

          - `BetaManagedAgentsRetryStatusRetrying object`

            The server is retrying automatically. Client should wait; the same error type may fire again as retrying, then once as exhausted when the retry budget runs out.

          - `BetaManagedAgentsRetryStatusExhausted object`

            This turn is dead and the session returns to idle. Client may send a new prompt. User messages that the agent has not yet read stay queued for a later turn. If the session has `async_tools` enabled, it can stay `running` with no time limit. The client can send a new prompt before it goes idle, which can end open tool calls. It can also go idle with `requires_action` if a tool call still waits on the client.

          - `BetaManagedAgentsRetryStatusTerminal object`

            The session encountered a terminal error and will transition to `terminated` state.

      - `BetaManagedAgentsModelRequestFailedErrorObject object`

        A model request failed for a reason other than overload or rate-limiting.

        - `type: "model_request_failed_error"`

        - `message: string`

          Human-readable error description.

        - `retry_status: BetaManagedAgentsRetryStatusRetrying or BetaManagedAgentsRetryStatusExhausted or BetaManagedAgentsRetryStatusTerminal`

          What the client should do next.

          - `BetaManagedAgentsRetryStatusRetrying object`

            The server is retrying automatically. Client should wait; the same error type may fire again as retrying, then once as exhausted when the retry budget runs out.

          - `BetaManagedAgentsRetryStatusExhausted object`

            This turn is dead and the session returns to idle. Client may send a new prompt. User messages that the agent has not yet read stay queued for a later turn. If the session has `async_tools` enabled, it can stay `running` with no time limit. The client can send a new prompt before it goes idle, which can end open tool calls. It can also go idle with `requires_action` if a tool call still waits on the client.

          - `BetaManagedAgentsRetryStatusTerminal object`

            The session encountered a terminal error and will transition to `terminated` state.

      - `BetaManagedAgentsMCPConnectionFailedErrorObject object`

        Failed to connect to an MCP server.

        - `type: "mcp_connection_failed_error"`

        - `mcp_server_name: string`

          Name of the MCP server that failed to connect.

        - `message: string`

          Human-readable error description.

        - `retry_status: BetaManagedAgentsRetryStatusRetrying or BetaManagedAgentsRetryStatusExhausted or BetaManagedAgentsRetryStatusTerminal`

          What the client should do next.

          - `BetaManagedAgentsRetryStatusRetrying object`

            The server is retrying automatically. Client should wait; the same error type may fire again as retrying, then once as exhausted when the retry budget runs out.

          - `BetaManagedAgentsRetryStatusExhausted object`

            This turn is dead and the session returns to idle. Client may send a new prompt. User messages that the agent has not yet read stay queued for a later turn. If the session has `async_tools` enabled, it can stay `running` with no time limit. The client can send a new prompt before it goes idle, which can end open tool calls. It can also go idle with `requires_action` if a tool call still waits on the client.

          - `BetaManagedAgentsRetryStatusTerminal object`

            The session encountered a terminal error and will transition to `terminated` state.

      - `BetaManagedAgentsMCPAuthenticationFailedErrorObject object`

        Authentication to an MCP server failed.

        - `type: "mcp_authentication_failed_error"`

        - `mcp_server_name: string`

          Name of the MCP server that failed authentication.

        - `message: string`

          Human-readable error description.

        - `retry_status: BetaManagedAgentsRetryStatusRetrying or BetaManagedAgentsRetryStatusExhausted or BetaManagedAgentsRetryStatusTerminal`

          What the client should do next.

          - `BetaManagedAgentsRetryStatusRetrying object`

            The server is retrying automatically. Client should wait; the same error type may fire again as retrying, then once as exhausted when the retry budget runs out.

          - `BetaManagedAgentsRetryStatusExhausted object`

            This turn is dead and the session returns to idle. Client may send a new prompt. User messages that the agent has not yet read stay queued for a later turn. If the session has `async_tools` enabled, it can stay `running` with no time limit. The client can send a new prompt before it goes idle, which can end open tool calls. It can also go idle with `requires_action` if a tool call still waits on the client.

          - `BetaManagedAgentsRetryStatusTerminal object`

            The session encountered a terminal error and will transition to `terminated` state.

      - `BetaManagedAgentsBillingErrorObject object`

        The caller's organization or workspace cannot make model requests — out of credits or spend limit reached. Retrying with the same credentials will not succeed; the caller must resolve the billing state.

        - `type: "billing_error"`

        - `message: string`

          Human-readable error description.

        - `retry_status: BetaManagedAgentsRetryStatusRetrying or BetaManagedAgentsRetryStatusExhausted or BetaManagedAgentsRetryStatusTerminal`

          What the client should do next.

          - `BetaManagedAgentsRetryStatusRetrying object`

            The server is retrying automatically. Client should wait; the same error type may fire again as retrying, then once as exhausted when the retry budget runs out.

          - `BetaManagedAgentsRetryStatusExhausted object`

            This turn is dead and the session returns to idle. Client may send a new prompt. User messages that the agent has not yet read stay queued for a later turn. If the session has `async_tools` enabled, it can stay `running` with no time limit. The client can send a new prompt before it goes idle, which can end open tool calls. It can also go idle with `requires_action` if a tool call still waits on the client.

          - `BetaManagedAgentsRetryStatusTerminal object`

            The session encountered a terminal error and will transition to `terminated` state.

      - `BetaManagedAgentsCredentialHostUnreachableErrorObject object`

        An `environment_variable` credential's `auth.networking.allowed_hosts` includes a host the environment's network policy does not permit.

        - `type: "credential_host_unreachable_error"`

        - `credential_id: string`

          ID of the affected credential.

        - `message: string`

          Human-readable error description.

        - `retry_status: BetaManagedAgentsRetryStatusRetrying or BetaManagedAgentsRetryStatusExhausted or BetaManagedAgentsRetryStatusTerminal`

          What the client should do next.

          - `BetaManagedAgentsRetryStatusRetrying object`

            The server is retrying automatically. Client should wait; the same error type may fire again as retrying, then once as exhausted when the retry budget runs out.

          - `BetaManagedAgentsRetryStatusExhausted object`

            This turn is dead and the session returns to idle. Client may send a new prompt. User messages that the agent has not yet read stay queued for a later turn. If the session has `async_tools` enabled, it can stay `running` with no time limit. The client can send a new prompt before it goes idle, which can end open tool calls. It can also go idle with `requires_action` if a tool call still waits on the client.

          - `BetaManagedAgentsRetryStatusTerminal object`

            The session encountered a terminal error and will transition to `terminated` state.

        - `vault_id: string`

          ID of the vault containing the affected credential.

      - `BetaManagedAgentsToolUseLimitReachedErrorObject object`

        The turn stopped at one of two limits on tool use, not because a request failed. One limit is on tool-use rounds (one model response that calls tools, plus running those tools, is one round). The other is on model responses in a row that each request a single tool call and are cut off by the model's output or context limit before the call is complete. None of those calls runs. `message` states the limit that applied. The thread goes idle with `stop_reason: retries_exhausted` (a child thread then terminates); the next `user.message` starts a new turn. If the session has `async_tools` enabled, the thread can stay `running` first. It can also go idle with `requires_action`, without terminating, if a tool call still waits on the client.

        - `type: "tool_use_limit_reached_error"`

        - `message: string`

          Human-readable error description.

        - `retry_status: BetaManagedAgentsRetryStatusRetrying or BetaManagedAgentsRetryStatusExhausted or BetaManagedAgentsRetryStatusTerminal`

          What the client should do next.

          - `BetaManagedAgentsRetryStatusRetrying object`

            The server is retrying automatically. Client should wait; the same error type may fire again as retrying, then once as exhausted when the retry budget runs out.

          - `BetaManagedAgentsRetryStatusExhausted object`

            This turn is dead and the session returns to idle. Client may send a new prompt. User messages that the agent has not yet read stay queued for a later turn. If the session has `async_tools` enabled, it can stay `running` with no time limit. The client can send a new prompt before it goes idle, which can end open tool calls. It can also go idle with `requires_action` if a tool call still waits on the client.

          - `BetaManagedAgentsRetryStatusTerminal object`

            The session encountered a terminal error and will transition to `terminated` state.

      - `BetaManagedAgentsCompactionLimitReachedErrorObject object`

        The turn stopped because the context was compacted the maximum number of times in a row without the model producing a message or a tool call, not because a request failed. The thread goes idle with `stop_reason: retries_exhausted` (a child thread then terminates); the next `user.message` starts a new turn. If the session has `async_tools` enabled, the thread can stay `running` first. It can also go idle with `requires_action`, without terminating, if a tool call still waits on the client.

        - `type: "compaction_limit_reached_error"`

        - `message: string`

          Human-readable error description.

        - `retry_status: BetaManagedAgentsRetryStatusRetrying or BetaManagedAgentsRetryStatusExhausted or BetaManagedAgentsRetryStatusTerminal`

          What the client should do next.

          - `BetaManagedAgentsRetryStatusRetrying object`

            The server is retrying automatically. Client should wait; the same error type may fire again as retrying, then once as exhausted when the retry budget runs out.

          - `BetaManagedAgentsRetryStatusExhausted object`

            This turn is dead and the session returns to idle. Client may send a new prompt. User messages that the agent has not yet read stay queued for a later turn. If the session has `async_tools` enabled, it can stay `running` with no time limit. The client can send a new prompt before it goes idle, which can end open tool calls. It can also go idle with `requires_action` if a tool call still waits on the client.

          - `BetaManagedAgentsRetryStatusTerminal object`

            The session encountered a terminal error and will transition to `terminated` state.

      - `BetaManagedAgentsRepositoryAuthenticationErrorObject object`

        The repository host rejected the credentials, or required credentials and received none.

        - `type: "repository_authentication_error"`

        - `message: string`

          Human-readable error description.

        - `repository_url: string or null`

          URL of the repository that could not be cloned. Null when it could not be identified.

        - `retry_status: BetaManagedAgentsRetryStatusRetrying or BetaManagedAgentsRetryStatusExhausted or BetaManagedAgentsRetryStatusTerminal`

          What the client should do next. Always `retrying`: the session keeps running without the repository.

          - `BetaManagedAgentsRetryStatusRetrying object`

            The server is retrying automatically. Client should wait; the same error type may fire again as retrying, then once as exhausted when the retry budget runs out.

          - `BetaManagedAgentsRetryStatusExhausted object`

            This turn is dead and the session returns to idle. Client may send a new prompt. User messages that the agent has not yet read stay queued for a later turn. If the session has `async_tools` enabled, it can stay `running` with no time limit. The client can send a new prompt before it goes idle, which can end open tool calls. It can also go idle with `requires_action` if a tool call still waits on the client.

          - `BetaManagedAgentsRetryStatusTerminal object`

            The session encountered a terminal error and will transition to `terminated` state.

      - `BetaManagedAgentsRepositoryForbiddenErrorObject object`

        The repository host refused access to the repository.

        - `type: "repository_forbidden_error"`

        - `message: string`

          Human-readable error description.

        - `repository_url: string or null`

          URL of the repository that could not be cloned. Null when it could not be identified.

        - `retry_status: BetaManagedAgentsRetryStatusRetrying or BetaManagedAgentsRetryStatusExhausted or BetaManagedAgentsRetryStatusTerminal`

          What the client should do next. Always `retrying`: the session keeps running without the repository.

          - `BetaManagedAgentsRetryStatusRetrying object`

            The server is retrying automatically. Client should wait; the same error type may fire again as retrying, then once as exhausted when the retry budget runs out.

          - `BetaManagedAgentsRetryStatusExhausted object`

            This turn is dead and the session returns to idle. Client may send a new prompt. User messages that the agent has not yet read stay queued for a later turn. If the session has `async_tools` enabled, it can stay `running` with no time limit. The client can send a new prompt before it goes idle, which can end open tool calls. It can also go idle with `requires_action` if a tool call still waits on the client.

          - `BetaManagedAgentsRetryStatusTerminal object`

            The session encountered a terminal error and will transition to `terminated` state.

      - `BetaManagedAgentsRepositoryNotFoundErrorObject object`

        The repository host reported the repository as not found.

        - `type: "repository_not_found_error"`

        - `message: string`

          Human-readable error description.

        - `repository_url: string or null`

          URL of the repository that could not be cloned. Null when it could not be identified.

        - `retry_status: BetaManagedAgentsRetryStatusRetrying or BetaManagedAgentsRetryStatusExhausted or BetaManagedAgentsRetryStatusTerminal`

          What the client should do next. Always `retrying`: the session keeps running without the repository.

          - `BetaManagedAgentsRetryStatusRetrying object`

            The server is retrying automatically. Client should wait; the same error type may fire again as retrying, then once as exhausted when the retry budget runs out.

          - `BetaManagedAgentsRetryStatusExhausted object`

            This turn is dead and the session returns to idle. Client may send a new prompt. User messages that the agent has not yet read stay queued for a later turn. If the session has `async_tools` enabled, it can stay `running` with no time limit. The client can send a new prompt before it goes idle, which can end open tool calls. It can also go idle with `requires_action` if a tool call still waits on the client.

          - `BetaManagedAgentsRetryStatusTerminal object`

            The session encountered a terminal error and will transition to `terminated` state.

      - `BetaManagedAgentsRepositoryCheckoutErrorObject object`

        The requested branch or commit does not exist in the repository.

        - `type: "repository_checkout_error"`

        - `message: string`

          Human-readable error description.

        - `repository_url: string or null`

          URL of the repository that could not be cloned. Null when it could not be identified.

        - `retry_status: BetaManagedAgentsRetryStatusRetrying or BetaManagedAgentsRetryStatusExhausted or BetaManagedAgentsRetryStatusTerminal`

          What the client should do next. Always `retrying`: the session keeps running without the repository.

          - `BetaManagedAgentsRetryStatusRetrying object`

            The server is retrying automatically. Client should wait; the same error type may fire again as retrying, then once as exhausted when the retry budget runs out.

          - `BetaManagedAgentsRetryStatusExhausted object`

            This turn is dead and the session returns to idle. Client may send a new prompt. User messages that the agent has not yet read stay queued for a later turn. If the session has `async_tools` enabled, it can stay `running` with no time limit. The client can send a new prompt before it goes idle, which can end open tool calls. It can also go idle with `requires_action` if a tool call still waits on the client.

          - `BetaManagedAgentsRetryStatusTerminal object`

            The session encountered a terminal error and will transition to `terminated` state.

      - `BetaManagedAgentsRepositoryCloneErrorObject object`

        The repository could not be cloned.

        - `type: "repository_clone_error"`

        - `message: string`

          Human-readable error description.

        - `repository_url: string or null`

          URL of the repository that could not be cloned. Null when it could not be identified.

        - `retry_status: BetaManagedAgentsRetryStatusRetrying or BetaManagedAgentsRetryStatusExhausted or BetaManagedAgentsRetryStatusTerminal`

          What the client should do next. Always `retrying`: the session keeps running without the repository.

          - `BetaManagedAgentsRetryStatusRetrying object`

            The server is retrying automatically. Client should wait; the same error type may fire again as retrying, then once as exhausted when the retry budget runs out.

          - `BetaManagedAgentsRetryStatusExhausted object`

            This turn is dead and the session returns to idle. Client may send a new prompt. User messages that the agent has not yet read stay queued for a later turn. If the session has `async_tools` enabled, it can stay `running` with no time limit. The client can send a new prompt before it goes idle, which can end open tool calls. It can also go idle with `requires_action` if a tool call still waits on the client.

          - `BetaManagedAgentsRetryStatusTerminal object`

            The session encountered a terminal error and will transition to `terminated` state.

      - `BetaManagedAgentsMediaDownloadFailedErrorObject object`

        The agent went on without an image or document, because its URL could not be downloaded.

        - `type: "media_download_failed_error"`

        - `content_index: number or null`

          The block's zero-based position in that event's `content`. Null when the position is not known.

          format: int32

        - `event_id: string or null`

          The `id` of the event whose `content` holds the block. Null when the event is not known.

        - `message: string`

          Human-readable error description.

        - `retry_status: BetaManagedAgentsRetryStatusRetrying or BetaManagedAgentsRetryStatusExhausted or BetaManagedAgentsRetryStatusTerminal`

          What the client should do next. Always `retrying`: the session keeps running without the content block.

          - `BetaManagedAgentsRetryStatusRetrying object`

            The server is retrying automatically. Client should wait; the same error type may fire again as retrying, then once as exhausted when the retry budget runs out.

          - `BetaManagedAgentsRetryStatusExhausted object`

            This turn is dead and the session returns to idle. Client may send a new prompt. User messages that the agent has not yet read stay queued for a later turn. If the session has `async_tools` enabled, it can stay `running` with no time limit. The client can send a new prompt before it goes idle, which can end open tool calls. It can also go idle with `requires_action` if a tool call still waits on the client.

          - `BetaManagedAgentsRetryStatusTerminal object`

            The session encountered a terminal error and will transition to `terminated` state.

      - `BetaManagedAgentsMediaProcessingFailedErrorObject object`

        The agent went on without an image or document, because its content could not be read.

        - `type: "media_processing_failed_error"`

        - `content_index: number or null`

          The block's zero-based position in that event's `content`. Null when the position is not known.

          format: int32

        - `event_id: string or null`

          The `id` of the event whose `content` holds the block. Null when the event is not known.

        - `message: string`

          Human-readable error description.

        - `retry_status: BetaManagedAgentsRetryStatusRetrying or BetaManagedAgentsRetryStatusExhausted or BetaManagedAgentsRetryStatusTerminal`

          What the client should do next. Always `retrying`: the session keeps running without the content block.

          - `BetaManagedAgentsRetryStatusRetrying object`

            The server is retrying automatically. Client should wait; the same error type may fire again as retrying, then once as exhausted when the retry budget runs out.

          - `BetaManagedAgentsRetryStatusExhausted object`

            This turn is dead and the session returns to idle. Client may send a new prompt. User messages that the agent has not yet read stay queued for a later turn. If the session has `async_tools` enabled, it can stay `running` with no time limit. The client can send a new prompt before it goes idle, which can end open tool calls. It can also go idle with `requires_action` if a tool call still waits on the client.

          - `BetaManagedAgentsRetryStatusTerminal object`

            The session encountered a terminal error and will transition to `terminated` state.

      - `BetaManagedAgentsImageDimensionsTooLargeErrorObject object`

        The agent went on without an image, because its width or height is over the limit. The limit is lower on a model request with many images.

        - `type: "image_dimensions_too_large_error"`

        - `content_index: number or null`

          The block's zero-based position in that event's `content`. Null when the position is not known.

          format: int32

        - `event_id: string or null`

          The `id` of the event whose `content` holds the block. Null when the event is not known.

        - `message: string`

          Human-readable error description.

        - `retry_status: BetaManagedAgentsRetryStatusRetrying or BetaManagedAgentsRetryStatusExhausted or BetaManagedAgentsRetryStatusTerminal`

          What the client should do next. Always `retrying`: the session keeps running without the content block.

          - `BetaManagedAgentsRetryStatusRetrying object`

            The server is retrying automatically. Client should wait; the same error type may fire again as retrying, then once as exhausted when the retry budget runs out.

          - `BetaManagedAgentsRetryStatusExhausted object`

            This turn is dead and the session returns to idle. Client may send a new prompt. User messages that the agent has not yet read stay queued for a later turn. If the session has `async_tools` enabled, it can stay `running` with no time limit. The client can send a new prompt before it goes idle, which can end open tool calls. It can also go idle with `requires_action` if a tool call still waits on the client.

          - `BetaManagedAgentsRetryStatusTerminal object`

            The session encountered a terminal error and will transition to `terminated` state.

      - `BetaManagedAgentsFileNotFoundErrorObject object`

        The agent went on without an image or document, because its File no longer exists or the session cannot access it.

        - `type: "file_not_found_error"`

        - `content_index: number or null`

          The block's zero-based position in that event's `content`. Null when the position is not known.

          format: int32

        - `event_id: string or null`

          The `id` of the event whose `content` holds the block. Null when the event is not known.

        - `message: string`

          Human-readable error description.

        - `retry_status: BetaManagedAgentsRetryStatusRetrying or BetaManagedAgentsRetryStatusExhausted or BetaManagedAgentsRetryStatusTerminal`

          What the client should do next. Always `retrying`: the session keeps running without the content block.

          - `BetaManagedAgentsRetryStatusRetrying object`

            The server is retrying automatically. Client should wait; the same error type may fire again as retrying, then once as exhausted when the retry budget runs out.

          - `BetaManagedAgentsRetryStatusExhausted object`

            This turn is dead and the session returns to idle. Client may send a new prompt. User messages that the agent has not yet read stay queued for a later turn. If the session has `async_tools` enabled, it can stay `running` with no time limit. The client can send a new prompt before it goes idle, which can end open tool calls. It can also go idle with `requires_action` if a tool call still waits on the client.

          - `BetaManagedAgentsRetryStatusTerminal object`

            The session encountered a terminal error and will transition to `terminated` state.

      - `BetaManagedAgentsMediaRejectedErrorObject object`

        The agent went on without an image or document, because a model request was rejected for a cause that has no type of its own. The image or document may be fine.

        - `type: "media_rejected_error"`

        - `content_index: number or null`

          The block's zero-based position in that event's `content`. Null when the position is not known.

          format: int32

        - `event_id: string or null`

          The `id` of the event whose `content` holds the block. Null when the event is not known.

        - `message: string`

          Human-readable error description.

        - `retry_status: BetaManagedAgentsRetryStatusRetrying or BetaManagedAgentsRetryStatusExhausted or BetaManagedAgentsRetryStatusTerminal`

          What the client should do next. Always `retrying`: the session keeps running without the content block.

          - `BetaManagedAgentsRetryStatusRetrying object`

            The server is retrying automatically. Client should wait; the same error type may fire again as retrying, then once as exhausted when the retry budget runs out.

          - `BetaManagedAgentsRetryStatusExhausted object`

            This turn is dead and the session returns to idle. Client may send a new prompt. User messages that the agent has not yet read stay queued for a later turn. If the session has `async_tools` enabled, it can stay `running` with no time limit. The client can send a new prompt before it goes idle, which can end open tool calls. It can also go idle with `requires_action` if a tool call still waits on the client.

          - `BetaManagedAgentsRetryStatusTerminal object`

            The session encountered a terminal error and will transition to `terminated` state.

    - `processed_at: string`

      Timestamp when the error occurred.

      format: date-time

  - `BetaManagedAgentsSessionStatusRescheduledEvent object`

    Indicates the session is recovering from an error state and is rescheduled for execution.

    - `type: "session.status_rescheduled"`

    - `id: string`

      Unique identifier for this event.

    - `processed_at: string`

      Timestamp of status change.

      format: date-time

  - `BetaManagedAgentsSessionStatusRunningEvent object`

    Indicates the session is actively running and the agent is working.

    - `type: "session.status_running"`

    - `id: string`

      Unique identifier for this event.

    - `processed_at: string`

      Timestamp of status change.

      format: date-time

  - `BetaManagedAgentsSessionStatusIdleEvent object`

    Indicates the agent has paused and is awaiting user input.

    - `type: "session.status_idle"`

    - `id: string`

      Unique identifier for this event.

    - `processed_at: string`

      Timestamp of status change.

      format: date-time

    - `stop_details: BetaManagedAgentsSessionRefusalStopDetails or null`

      Structured information about why the session stopped. `null` when there is nothing more to report.

      - `type: "refusal"`

      - `category: "cyber" or "bio" or "frontier_llm" or 3 more or null`

        The policy category that triggered the refusal, or `null` when there is no named category. New values can be added over time.

        - `"cyber"`

        - `"bio"`

        - `"frontier_llm"`

        - `"reasoning_extraction"`

        - `"general_harms"`

        - `"cryptanalysis"`

      - `explanation: string or null`

        Human-readable explanation of the refusal, or `null` when none is available. The wording can change, so do not parse it.

    - `stop_reason: BetaManagedAgentsSessionEndTurn or BetaManagedAgentsSessionRequiresAction or BetaManagedAgentsSessionRetriesExhausted or 2 more`

      - `BetaManagedAgentsSessionEndTurn object`

        The agent completed its turn naturally and is ready for the next user message.

        - `type: "end_turn"`

      - `BetaManagedAgentsSessionRequiresAction object`

        The agent is idle waiting on one or more blocking user-input events (tool confirmation, custom tool result, etc.). Resolving all of them transitions the session back to running. If the session has `async_tools` enabled, it can also go back to running after some of them are resolved, after an accepted `user.message`, or with no input from the client.

        - `type: "requires_action"`

        - `event_ids: array of string`

          The ids of events the agent is blocked on. Resolving fewer than all re-emits `session.status_idle` with the remainder. If the session has `async_tools` enabled, it can go to `running` first, and the next idle event can list other ids. Several idle events can list the same id, so execute each call only once.

      - `BetaManagedAgentsSessionRetriesExhausted object`

        The turn ended because repeated errors exhausted the retry budget or an error escalated to `retry_status: 'exhausted'`.

        - `type: "retries_exhausted"`

      - `BetaManagedAgentsSessionBudgetReached object`

        The agent stopped because the session's tracked list cost reached its budget, or because its usage includes a model with no list price (which the budget cannot measure). Raise the budget to continue — or, if raising is rejected because a model has no list price, remove the budget.

        - `type: "budget_reached"`

      - `BetaManagedAgentsSessionRefusal object`

        The turn ended because the model's response was refused, for example by a safety classifier.

        - `type: "refusal"`

  - `BetaManagedAgentsSessionStatusTerminatedEvent object`

    Indicates the session has terminated, either due to an error or completion.

    - `type: "session.status_terminated"`

    - `id: string`

      Unique identifier for this event.

    - `processed_at: string`

      Timestamp of status change.

      format: date-time

  - `BetaManagedAgentsSessionThreadCreatedEvent object`

    Emitted when a child thread is created. Written to the parent thread's output stream so clients observing the session see child creation.

    - `type: "session.thread_created"`

    - `id: string`

      Unique identifier for this event.

    - `agent_name: string`

      Name of the callable agent the thread runs.

    - `processed_at: string`

      Timestamp when the thread was created.

      format: date-time

    - `session_thread_id: string`

      Public `sthr_` ID of the newly created thread.

    - `workflow_run_id: string or null`

      Identifier of the workflow run that created the thread, or `null` for any other thread.

  - `BetaManagedAgentsSpanOutcomeEvaluationStartEvent object`

    Emitted when an outcome evaluation cycle begins.

    - `type: "span.outcome_evaluation_start"`

    - `id: string`

      Unique identifier for this event.

    - `iteration: number`

      0-indexed revision cycle. 0 is the first evaluation; 1 is the re-evaluation after the first revision; etc.

      format: int32

    - `outcome_id: string`

      The `outc_` ID of the outcome being evaluated.

    - `processed_at: string`

      Timestamp when outcome evaluation started.

      format: date-time

  - `BetaManagedAgentsSpanOutcomeEvaluationEndEvent object`

    Emitted when an outcome evaluation cycle completes. Carries the verdict and aggregate token usage. A verdict of `needs_revision` means another evaluation cycle follows; `satisfied`, `max_iterations_reached`, `failed`, or `interrupted` are terminal — no further evaluation cycles follow.

    - `type: "span.outcome_evaluation_end"`

    - `id: string`

      Unique identifier for this event.

    - `explanation: string`

      Human-readable explanation of the verdict. For `needs_revision`, describes which criteria failed and why.

    - `iteration: number`

      0-indexed revision cycle, matching the corresponding `span.outcome_evaluation_start`.

      format: int32

    - `outcome_evaluation_start_id: string`

      The id of the corresponding `span.outcome_evaluation_start` event.

    - `outcome_id: string`

      The `outc_` ID of the outcome being evaluated.

    - `processed_at: string`

      Timestamp when outcome evaluation ended.

      format: date-time

    - `result: string`

      Evaluation verdict. 'satisfied': criteria met, session goes idle. 'needs_revision': criteria not met, another revision cycle follows. 'max_iterations_reached': evaluation budget exhausted with criteria still unmet — one final acknowledgment turn follows before the session goes idle, but no further evaluation runs. 'failed': grader determined the rubric does not apply to the deliverables. 'interrupted': user sent an interrupt while evaluation was in progress.

    - `usage: BetaManagedAgentsSpanModelUsage`

      Aggregate token usage for this evaluation cycle. Sums across all grader model requests within the cycle.

      - `cache_creation_input_tokens: number`

        Tokens used to create prompt cache in this request.

        format: int32

      - `cache_read_input_tokens: number`

        Tokens read from prompt cache in this request.

        format: int32

      - `input_tokens: number`

        Input tokens consumed by this request.

        format: int32

      - `output_tokens: number`

        Output tokens generated by this request.

        format: int32

      - `speed: optional "standard" or "fast" or null`

        Inference speed tier this request actually ran at. Mirrors `usage.speed` on /v1/messages. Only present when the fast-mode beta is active.

        - `"standard"`

        - `"fast"`

  - `BetaManagedAgentsSpanModelRequestStartEvent object`

    Emitted when a model request is initiated by the agent.

    - `type: "span.model_request_start"`

    - `id: string`

      Unique identifier for this event.

    - `processed_at: string`

      Timestamp when the model request started.

      format: date-time

  - `BetaManagedAgentsSpanModelRequestEndEvent object`

    Emitted when a model request completes.

    - `type: "span.model_request_end"`

    - `id: string`

      Unique identifier for this event.

    - `is_error: boolean or null`

      Whether the model request resulted in an error.

    - `model_request_start_id: string`

      The id of the corresponding `span.model_request_start` event.

    - `model_usage: BetaManagedAgentsSpanModelUsage`

      Token usage for this model request.

    - `processed_at: string`

      Timestamp when the model request completed.

      format: date-time

  - `BetaManagedAgentsSpanOutcomeEvaluationOngoingEvent object`

    Periodic heartbeat emitted while an outcome evaluation cycle is in progress. Distinguishes 'evaluation is actively running' from 'evaluation is stuck' between the corresponding `span.outcome_evaluation_start` and `span.outcome_evaluation_end` events.

    - `type: "span.outcome_evaluation_ongoing"`

    - `id: string`

      Unique identifier for this event.

    - `iteration: number`

      0-indexed revision cycle, matching the corresponding `span.outcome_evaluation_start`.

      format: int32

    - `outcome_id: string`

      The `outc_` ID of the outcome being evaluated.

    - `processed_at: string`

      Timestamp when this heartbeat was emitted.

      format: date-time

  - `BetaManagedAgentsUserDefineOutcomeEvent object`

    Echo of a `user.define_outcome` input event. Carries the server-generated `outcome_id` that subsequent `span.outcome_evaluation_*` events reference.

    - `type: "user.define_outcome"`

    - `id: string`

      Unique identifier for this event.

    - `description: string`

      What the agent should produce. Copied from the input event.

    - `max_iterations: number or null`

      Evaluate-then-revise cycles before giving up. Default 3, max 20.

      format: int32

    - `outcome_id: string`

      Server-generated `outc_` ID for this outcome. Referenced by `span.outcome_evaluation_*` events and the session's `outcome_evaluations` list.

    - `processed_at: string`

      Timestamp when the outcome was accepted.

      format: date-time

    - `rubric: BetaManagedAgentsFileRubric or BetaManagedAgentsTextRubric`

      How to grade the outcome. File rubrics are currently resolved to their text content; clients should handle both variants.

      - `BetaManagedAgentsFileRubric object`

        Rubric referenced by a file uploaded via the Files API.

        - `type: "file"`

        - `file_id: string`

          ID of the rubric file.

      - `BetaManagedAgentsTextRubric object`

        Rubric content provided inline as text.

        - `type: "text"`

        - `content: string`

          Rubric content. Plain text or markdown — the grader treats it as freeform text.

  - `BetaManagedAgentsSessionDeletedEvent object`

    Emitted when a session has been deleted. Terminates any active event stream — no further events will be emitted for this session.

    - `type: "session.deleted"`

    - `id: string`

      Unique identifier for this event.

    - `processed_at: string`

      Timestamp when the session was deleted.

      format: date-time

  - `BetaManagedAgentsSessionThreadStatusRunningEvent object`

    A session thread has begun executing. Emitted on the thread's own stream and cross-posted to the primary stream for child threads.

    - `type: "session.thread_status_running"`

    - `id: string`

      Unique identifier for this event.

    - `agent_name: string`

      Name of the agent the thread runs.

    - `processed_at: string`

      Timestamp of the status transition.

      format: date-time

    - `session_thread_id: string`

      Public sthr_ ID of the thread that started running.

  - `BetaManagedAgentsSessionThreadStatusIdleEvent object`

    A session thread has yielded and is awaiting input. Emitted on the thread's own stream and cross-posted to the primary stream for child threads.

    - `type: "session.thread_status_idle"`

    - `id: string`

      Unique identifier for this event.

    - `agent_name: string`

      Name of the agent the thread runs.

    - `processed_at: string`

      Timestamp of the status transition.

      format: date-time

    - `session_thread_id: string`

      Public sthr_ ID of the thread that went idle.

    - `stop_details: BetaManagedAgentsSessionRefusalStopDetails or null`

      Structured information about why the thread stopped. `null` when there is nothing more to report.

    - `stop_reason: BetaManagedAgentsSessionEndTurn or BetaManagedAgentsSessionRequiresAction or BetaManagedAgentsSessionRetriesExhausted or 2 more`

      - `BetaManagedAgentsSessionEndTurn object`

        The agent completed its turn naturally and is ready for the next user message.

      - `BetaManagedAgentsSessionRequiresAction object`

        The agent is idle waiting on one or more blocking user-input events (tool confirmation, custom tool result, etc.). Resolving all of them transitions the session back to running. If the session has `async_tools` enabled, it can also go back to running after some of them are resolved, after an accepted `user.message`, or with no input from the client.

      - `BetaManagedAgentsSessionRetriesExhausted object`

        The turn ended because repeated errors exhausted the retry budget or an error escalated to `retry_status: 'exhausted'`.

      - `BetaManagedAgentsSessionBudgetReached object`

        The agent stopped because the session's tracked list cost reached its budget, or because its usage includes a model with no list price (which the budget cannot measure). Raise the budget to continue — or, if raising is rejected because a model has no list price, remove the budget.

      - `BetaManagedAgentsSessionRefusal object`

        The turn ended because the model's response was refused, for example by a safety classifier.

  - `BetaManagedAgentsSessionThreadStatusTerminatedEvent object`

    A session thread has terminated and will accept no further input. Emitted on the thread's own stream and cross-posted to the primary stream for child threads.

    - `type: "session.thread_status_terminated"`

    - `id: string`

      Unique identifier for this event.

    - `agent_name: string`

      Name of the agent the thread runs.

    - `processed_at: string`

      Timestamp of the status transition.

      format: date-time

    - `session_thread_id: string`

      Public sthr_ ID of the thread that terminated.

  - `BetaManagedAgentsUserToolResultEvent object`

    Event sent by the client providing the result of an agent-toolset tool execution. Only valid on `self_hosted` environments, where sandbox-routed tools are executed by the client rather than the server.

    - `type: "user.tool_result"`

    - `id: string`

      Unique identifier for this event.

    - `tool_use_id: string`

      The id of the `agent.tool_use` event this result corresponds to, which can be found in the last `session.status_idle` [event's](https://platform.claude.com/docs/en/api/beta/sessions/events/list?sdk=http#beta_managed_agents_session_requires_action.event_ids) `stop_reason.event_ids` field. If the session has `async_tools` enabled, the session may never enter the idle state, so watch for `agent.tool_use` events and not session status. Run a call only if its `evaluated_permission` is `allow`, or after a `user.tool_confirmation` allows it.

    - `content: optional array of BetaManagedAgentsTextBlock or BetaManagedAgentsImageBlock or BetaManagedAgentsDocumentBlock or BetaManagedAgentsSearchResultBlock`

      The result content returned by the tool.

      - `BetaManagedAgentsTextBlock object`

        Regular text content.

      - `BetaManagedAgentsImageBlock object`

        Image content specified directly as base64 data or as a reference via a URL.

      - `BetaManagedAgentsDocumentBlock object`

        Document content, either specified directly as base64 data, as text, or as a reference via a URL.

      - `BetaManagedAgentsSearchResultBlock object`

        A block containing a web search result.

    - `is_error: optional boolean or null`

      Whether the tool execution resulted in an error.

    - `processed_at: optional string or null`

      Timestamp when this result was processed.

      format: date-time

    - `session_thread_id: optional string or null`

      Set by the server to the subagent thread this result was routed to. Omitted when it was routed to the primary thread.

  - `BetaManagedAgentsSessionThreadStatusRescheduledEvent object`

    A session thread hit a transient error and is retrying automatically. Emitted on the thread's own stream and cross-posted to the primary stream for child threads.

    - `type: "session.thread_status_rescheduled"`

    - `id: string`

      Unique identifier for this event.

    - `agent_name: string`

      Name of the agent the thread runs.

    - `processed_at: string`

      Timestamp of the status transition.

      format: date-time

    - `session_thread_id: string`

      Public sthr_ ID of the thread that is retrying.

  - `BetaManagedAgentsSessionUpdatedEvent object`

    Emitted when an UpdateSession request changed at least one field. Carries only the fields that changed; absent fields were not part of the update. The new configuration applies from the next turn.

    - `type: "session.updated"`

    - `id: string`

      Unique identifier for this event.

    - `processed_at: string`

      Timestamp when the update was applied.

      format: date-time

    - `agent: optional BetaManagedAgentsSessionAgent or null`

      The session's effective agent configuration after the update. Present only when the update changed `agent` (tools or mcp_servers); when present it is the full materialised snapshot, not a diff.

      - `type: "agent"`

      - `id: string`

      - `description: string or null`

      - `execution_identity: BetaManagedAgentsExecutionIdentity`

        Execution principal snapshotted from the agent at session creation. Always present; `{"type": "service_account"}` when runs carry no customer-named principal.

        - `BetaManagedAgentsAWSRoleExecutionIdentity object`

          An AWS IAM role principal as returned in API responses.

          - `type: "aws_role"`

          - `role_arn: string`

            The IAM role's ARN.

        - `BetaManagedAgentsServiceAccountExecutionIdentity object`

          The Anthropic-managed service account as returned in API responses.

          - `type: "service_account"`

      - `mcp_servers: array of BetaManagedAgentsMCPServerURLDefinition`

        - `type: "url"`

        - `name: string`

        - `url: string`

      - `model: BetaManagedAgentsModelConfig`

        Model identifier and configuration.

        - `id: BetaManagedAgentsModel`

          The model that will power your agent.

          See [models](https://docs.anthropic.com/en/docs/models-overview) for additional details and options.

          - `"claude-opus-5-6"`

            Powerful intelligence for coding, knowledge work, and long-running agents

          - `"claude-sonnet-5-6"`

            Efficient model for coding and agents

          - `"claude-fable-5-2"`

            Built for the most ambitious work in coding, enterprise workflows, and the sciences

          - `"claude-haiku-5-5"`

            Fastest model for high-volume, real-time tasks

          - `"claude-sonnet-5-5"`

            Efficient model for coding and agents

          - `"claude-opus-5-5"`

            Powerful intelligence for coding, knowledge work, and long-running agents

          - `"claude-fable-5-1"`

            Frontier intelligence for ambitious tasks across coding, scientific discovery, and enterprise workflows

          - `"claude-sonnet-5"`

            Efficient model for coding and agents

          - `"claude-fable-5"`

            Next generation of intelligence for the hardest knowledge work and coding problems

          - `"claude-opus-5"`

            Powerful intelligence for long-running agents and coding

          - `"claude-opus-4-8"`

            Powerful intelligence for long-running agents and coding

          - `"claude-opus-4-7"`

            Powerful intelligence for long-running agents and coding

          - `"claude-opus-4-6"`

            Powerful intelligence for long-running agents and coding

          - `"claude-sonnet-4-6"`

            Best combination of speed and intelligence

          - `"claude-haiku-4-5"`

          - `"claude-haiku-4-5-20251001"`

          - `"claude-opus-4-5"`

            **Deprecated**: Will reach end-of-life on January 22, 2027. Please migrate to claude-opus-5-5. Visit https://docs.anthropic.com/en/docs/resources/model-deprecations for more information.

            Powerful intelligence for long-running agents and coding

          - `"claude-opus-4-5-20251101"`

            **Deprecated**: Will reach end-of-life on January 22, 2027. Please migrate to claude-opus-5-5. Visit https://docs.anthropic.com/en/docs/resources/model-deprecations for more information.

            Powerful intelligence for long-running agents and coding

          - `string`

        - `effort: optional BetaManagedAgentsEffortLow or BetaManagedAgentsEffortMedium or BetaManagedAgentsEffortHigh or 2 more`

          How hard Claude works on each inference call. One of `low`, `medium`, `high`, `xhigh`, `max`. Always present; resolved to the per-model default at save time when not supplied.

          - `BetaManagedAgentsEffortLow object`

            Low effort. Favors latency over reasoning depth.

            - `type: "low"`

          - `BetaManagedAgentsEffortMedium object`

            Medium effort. Balances latency and reasoning depth.

            - `type: "medium"`

          - `BetaManagedAgentsEffortHigh object`

            High effort. Favors reasoning depth.

            - `type: "high"`

          - `BetaManagedAgentsEffortXHigh object`

            Extra-high effort. Not all models accept this level.

            - `type: "xhigh"`

          - `BetaManagedAgentsEffortMax object`

            Maximum effort. Favors reasoning depth over latency.

            - `type: "max"`

        - `inference_geo: optional string`

          Geographic region for model inference. When unset, requests fall through to the workspace's default_inference_geo.

        - `speed: optional "standard" or "fast"`

          Inference speed mode. `fast` provides significantly faster output token generation at premium pricing. Defaults to `standard`. Not all models support `fast`; invalid combinations are rejected at create time.

          - `"standard"`

          - `"fast"`

      - `multiagent: BetaManagedAgentsSessionMultiagent or null`

        Resolved multiagent orchestration configuration. Null when the agent is single-threaded.

        - `BetaManagedAgentsSessionMultiagentCoordinator object`

          Resolved coordinator topology with full agent definitions for each roster member.

          - `type: "coordinator"`

          - `agents: array of BetaManagedAgentsSessionThreadAgent or BetaManagedAgentsAdvisor`

            Full `agent` definitions the coordinator may spawn as session threads.

            - `BetaManagedAgentsSessionThreadAgent object`

              Resolved `agent` definition for a single `session_thread`. Snapshot of the agent at thread creation time. The multiagent roster is not repeated here; read it from `Session.agent`.

              - `type: "agent"`

              - `id: string`

              - `description: string or null`

              - `execution_identity: BetaManagedAgentsExecutionIdentity`

                Execution principal snapshotted from the agent at session creation. Always present; `{"type": "service_account"}` when runs carry no customer-named principal.

              - `mcp_servers: array of BetaManagedAgentsMCPServerURLDefinition`

                - `type: "url"`

                - `name: string`

                - `url: string`

              - `model: BetaManagedAgentsModelConfig`

                Model identifier and configuration.

              - `name: string`

              - `skills: array of BetaManagedAgentsAnthropicSkill or BetaManagedAgentsCustomSkill`

                - `BetaManagedAgentsAnthropicSkill object`

                  A resolved Anthropic-managed skill.

                  - `type: "anthropic"`

                  - `skill_id: string`

                  - `version: string`

                - `BetaManagedAgentsCustomSkill object`

                  A resolved user-created custom skill.

                  - `type: "custom"`

                  - `skill_id: string`

                  - `version: string`

              - `system: string or null`

              - `tools: array of BetaManagedAgentsAgentToolset20260401 or BetaManagedAgentsMCPToolset or BetaManagedAgentsCustomTool`

                - `BetaManagedAgentsAgentToolset20260401 object`

                  - `type: "agent_toolset_20260401"`

                  - `configs: array of BetaManagedAgentsAgentToolConfig`

                    - `BetaManagedAgentsBashToolConfig object`

                      Configuration for the bash tool.

                      - `type: "bash"`

                      - `enabled: boolean`

                      - `name: "bash"`

                      - `permission_policy: BetaManagedAgentsAlwaysAllowPolicy or BetaManagedAgentsAlwaysAskPolicy or BetaManagedAgentsAutoPolicy`

                        Permission policy for tool execution.

                        - `BetaManagedAgentsAlwaysAllowPolicy object`

                          Tool calls are automatically approved without user confirmation.

                          - `type: "always_allow"`

                        - `BetaManagedAgentsAlwaysAskPolicy object`

                          Tool calls require user confirmation before execution.

                          - `type: "always_ask"`

                        - `BetaManagedAgentsAutoPolicy object`

                          The server decides each tool call individually: it judges, from the tool, its input, and the session content so far, whether the call is safe to execute or high-risk, and evaluates it to allow when judged safe and to deny when judged high-risk. A call the server cannot reach a judgement on evaluates to ask, or for some causes to deny, for example when the organization is out of credits or has reached a spend limit.

                          - `type: "auto"`

                    - `BetaManagedAgentsEditToolConfig object`

                      Configuration for the edit tool.

                      - `type: "edit"`

                      - `enabled: boolean`

                      - `name: "edit"`

                      - `permission_policy: BetaManagedAgentsAlwaysAllowPolicy or BetaManagedAgentsAlwaysAskPolicy or BetaManagedAgentsAutoPolicy`

                        Permission policy for tool execution.

                        - `BetaManagedAgentsAlwaysAllowPolicy object`

                          Tool calls are automatically approved without user confirmation.

                        - `BetaManagedAgentsAlwaysAskPolicy object`

                          Tool calls require user confirmation before execution.

                        - `BetaManagedAgentsAutoPolicy object`

                          The server decides each tool call individually: it judges, from the tool, its input, and the session content so far, whether the call is safe to execute or high-risk, and evaluates it to allow when judged safe and to deny when judged high-risk. A call the server cannot reach a judgement on evaluates to ask, or for some causes to deny, for example when the organization is out of credits or has reached a spend limit.

                    - `BetaManagedAgentsReadToolConfig object`

                      Configuration for the read tool.

                      - `type: "read"`

                      - `enabled: boolean`

                      - `name: "read"`

                      - `permission_policy: BetaManagedAgentsAlwaysAllowPolicy or BetaManagedAgentsAlwaysAskPolicy or BetaManagedAgentsAutoPolicy`

                        Permission policy for tool execution.

                        - `BetaManagedAgentsAlwaysAllowPolicy object`

                          Tool calls are automatically approved without user confirmation.

                        - `BetaManagedAgentsAlwaysAskPolicy object`

                          Tool calls require user confirmation before execution.

                        - `BetaManagedAgentsAutoPolicy object`

                          The server decides each tool call individually: it judges, from the tool, its input, and the session content so far, whether the call is safe to execute or high-risk, and evaluates it to allow when judged safe and to deny when judged high-risk. A call the server cannot reach a judgement on evaluates to ask, or for some causes to deny, for example when the organization is out of credits or has reached a spend limit.

                    - `BetaManagedAgentsWriteToolConfig object`

                      Configuration for the write tool.

                      - `type: "write"`

                      - `enabled: boolean`

                      - `name: "write"`

                      - `permission_policy: BetaManagedAgentsAlwaysAllowPolicy or BetaManagedAgentsAlwaysAskPolicy or BetaManagedAgentsAutoPolicy`

                        Permission policy for tool execution.

                        - `BetaManagedAgentsAlwaysAllowPolicy object`

                          Tool calls are automatically approved without user confirmation.

                        - `BetaManagedAgentsAlwaysAskPolicy object`

                          Tool calls require user confirmation before execution.

                        - `BetaManagedAgentsAutoPolicy object`

                          The server decides each tool call individually: it judges, from the tool, its input, and the session content so far, whether the call is safe to execute or high-risk, and evaluates it to allow when judged safe and to deny when judged high-risk. A call the server cannot reach a judgement on evaluates to ask, or for some causes to deny, for example when the organization is out of credits or has reached a spend limit.

                    - `BetaManagedAgentsGlobToolConfig object`

                      Configuration for the glob tool.

                      - `type: "glob"`

                      - `enabled: boolean`

                      - `name: "glob"`

                      - `permission_policy: BetaManagedAgentsAlwaysAllowPolicy or BetaManagedAgentsAlwaysAskPolicy or BetaManagedAgentsAutoPolicy`

                        Permission policy for tool execution.

                        - `BetaManagedAgentsAlwaysAllowPolicy object`

                          Tool calls are automatically approved without user confirmation.

                        - `BetaManagedAgentsAlwaysAskPolicy object`

                          Tool calls require user confirmation before execution.

                        - `BetaManagedAgentsAutoPolicy object`

                          The server decides each tool call individually: it judges, from the tool, its input, and the session content so far, whether the call is safe to execute or high-risk, and evaluates it to allow when judged safe and to deny when judged high-risk. A call the server cannot reach a judgement on evaluates to ask, or for some causes to deny, for example when the organization is out of credits or has reached a spend limit.

                    - `BetaManagedAgentsGrepToolConfig object`

                      Configuration for the grep tool.

                      - `type: "grep"`

                      - `enabled: boolean`

                      - `name: "grep"`

                      - `permission_policy: BetaManagedAgentsAlwaysAllowPolicy or BetaManagedAgentsAlwaysAskPolicy or BetaManagedAgentsAutoPolicy`

                        Permission policy for tool execution.

                        - `BetaManagedAgentsAlwaysAllowPolicy object`

                          Tool calls are automatically approved without user confirmation.

                        - `BetaManagedAgentsAlwaysAskPolicy object`

                          Tool calls require user confirmation before execution.

                        - `BetaManagedAgentsAutoPolicy object`

                          The server decides each tool call individually: it judges, from the tool, its input, and the session content so far, whether the call is safe to execute or high-risk, and evaluates it to allow when judged safe and to deny when judged high-risk. A call the server cannot reach a judgement on evaluates to ask, or for some causes to deny, for example when the organization is out of credits or has reached a spend limit.

                    - `BetaManagedAgentsWebFetchToolConfig object`

                      Configuration for the web_fetch tool.

                      - `type: "web_fetch"`

                      - `enabled: boolean`

                      - `name: "web_fetch"`

                      - `permission_policy: BetaManagedAgentsAlwaysAllowPolicy or BetaManagedAgentsAlwaysAskPolicy or BetaManagedAgentsAutoPolicy`

                        Permission policy for tool execution.

                        - `BetaManagedAgentsAlwaysAllowPolicy object`

                          Tool calls are automatically approved without user confirmation.

                        - `BetaManagedAgentsAlwaysAskPolicy object`

                          Tool calls require user confirmation before execution.

                        - `BetaManagedAgentsAutoPolicy object`

                          The server decides each tool call individually: it judges, from the tool, its input, and the session content so far, whether the call is safe to execute or high-risk, and evaluates it to allow when judged safe and to deny when judged high-risk. A call the server cannot reach a judgement on evaluates to ask, or for some causes to deny, for example when the organization is out of credits or has reached a spend limit.

                      - `url_sources: BetaManagedAgentsWebFetchURLSources or null`

                        Which sources contribute URLs the tool may fetch, always in the object form. Null when not set, which allows every source.

                        - `client_tool_results: BetaManagedAgentsWebFetchURLSourceToolFilter or null`

                          Which custom tools' results contribute URLs that may be fetched. Null when not set, which allows every custom tool's results.

                          - `BetaManagedAgentsWebFetchURLSourceAll object`

                            Every URL from this source may be fetched. This is the default.

                            - `type: "all"`

                          - `BetaManagedAgentsWebFetchURLSourceNone object`

                            This source contributes no URLs that may be fetched.

                            - `type: "none"`

                          - `BetaManagedAgentsWebFetchURLSourceOnly object`

                            Only the named tools' results contribute URLs that may be fetched.

                            - `type: "only"`

                            - `tools: array of BetaManagedAgentsWebFetchURLSourceToolReference`

                              The tools whose results contribute. Between 1 and 128 entries, each with a different name. An empty list is rejected; use "none" to allow no tool's results.

                              - `type: "tool_reference"`

                                Must be "tool_reference".

                              - `name: string`

                                Name of the tool. Compared exactly, so upper and lower case letters are different.

                                minLength: 1, maxLength: 128

                          - `BetaManagedAgentsWebFetchURLSourceExcept object`

                            Every tool's results contribute URLs that may be fetched, except the named tools' results.

                            - `type: "except"`

                            - `tools: array of BetaManagedAgentsWebFetchURLSourceToolReference`

                              The tools whose results do not contribute. Between 1 and 128 entries, each with a different name. An empty list is rejected; use "all" to leave out no tool's results.

                              - `type: "tool_reference"`

                                Must be "tool_reference".

                              - `name: string`

                                Name of the tool. Compared exactly, so upper and lower case letters are different.

                                minLength: 1, maxLength: 128

                        - `server_tool_results: BetaManagedAgentsWebFetchURLSourceToolFilter or null`

                          Which of the web_search and web_fetch tools' results contribute URLs that may be fetched. Null when not set, which allows both.

                        - `user_input: BetaManagedAgentsWebFetchURLSourceUserInput or null`

                          Whether URLs in the text of user messages may be fetched. Null when not set, which allows them.

                          - `BetaManagedAgentsWebFetchURLSourceAll object`

                            Every URL from this source may be fetched. This is the default.

                          - `BetaManagedAgentsWebFetchURLSourceNone object`

                            This source contributes no URLs that may be fetched.

                      - `allowed_domains: optional array of string`

                      - `blocked_domains: optional array of string`

                      - `max_content_tokens: optional number or null`

                        format: int32

                    - `BetaManagedAgentsWebSearchToolConfig object`

                      Configuration for the web_search tool.

                      - `type: "web_search"`

                      - `enabled: boolean`

                      - `name: "web_search"`

                      - `permission_policy: BetaManagedAgentsAlwaysAllowPolicy or BetaManagedAgentsAlwaysAskPolicy or BetaManagedAgentsAutoPolicy`

                        Permission policy for tool execution.

                        - `BetaManagedAgentsAlwaysAllowPolicy object`

                          Tool calls are automatically approved without user confirmation.

                        - `BetaManagedAgentsAlwaysAskPolicy object`

                          Tool calls require user confirmation before execution.

                        - `BetaManagedAgentsAutoPolicy object`

                          The server decides each tool call individually: it judges, from the tool, its input, and the session content so far, whether the call is safe to execute or high-risk, and evaluates it to allow when judged safe and to deny when judged high-risk. A call the server cannot reach a judgement on evaluates to ask, or for some causes to deny, for example when the organization is out of credits or has reached a spend limit.

                      - `allowed_domains: optional array of string`

                      - `blocked_domains: optional array of string`

                      - `user_location: optional BetaManagedAgentsUserLocation or null`

                        Approximate user location for search result localization.

                        - `type: "approximate"`

                          Location precision. Only "approximate" is supported.

                        - `city: optional string or null`

                          City name.

                          minLength: 1, maxLength: 255

                        - `country: optional string or null`

                          Two-letter ISO 3166-1 country code, uppercase.

                          pattern: ^[A-Z]{2}$

                        - `region: optional string or null`

                          Region or state name.

                          minLength: 1, maxLength: 255

                        - `timezone: optional string or null`

                          IANA timezone identifier, e.g. "America/Los_Angeles".

                          minLength: 1, maxLength: 255

                  - `default_config: BetaManagedAgentsAgentToolsetDefaultConfig`

                    Resolved default configuration for agent tools.

                    - `enabled: boolean`

                    - `permission_policy: BetaManagedAgentsAlwaysAllowPolicy or BetaManagedAgentsAlwaysAskPolicy or BetaManagedAgentsAutoPolicy`

                      Permission policy for tool execution.

                      - `BetaManagedAgentsAlwaysAllowPolicy object`

                        Tool calls are automatically approved without user confirmation.

                      - `BetaManagedAgentsAlwaysAskPolicy object`

                        Tool calls require user confirmation before execution.

                      - `BetaManagedAgentsAutoPolicy object`

                        The server decides each tool call individually: it judges, from the tool, its input, and the session content so far, whether the call is safe to execute or high-risk, and evaluates it to allow when judged safe and to deny when judged high-risk. A call the server cannot reach a judgement on evaluates to ask, or for some causes to deny, for example when the organization is out of credits or has reached a spend limit.

                - `BetaManagedAgentsMCPToolset object`

                  - `type: "mcp_toolset"`

                  - `configs: array of BetaManagedAgentsMCPToolConfig`

                    - `enabled: boolean`

                    - `name: string`

                    - `permission_policy: BetaManagedAgentsAlwaysAllowPolicy or BetaManagedAgentsAlwaysAskPolicy or BetaManagedAgentsAutoPolicy`

                      Permission policy for tool execution.

                      - `BetaManagedAgentsAlwaysAllowPolicy object`

                        Tool calls are automatically approved without user confirmation.

                      - `BetaManagedAgentsAlwaysAskPolicy object`

                        Tool calls require user confirmation before execution.

                      - `BetaManagedAgentsAutoPolicy object`

                        The server decides each tool call individually: it judges, from the tool, its input, and the session content so far, whether the call is safe to execute or high-risk, and evaluates it to allow when judged safe and to deny when judged high-risk. A call the server cannot reach a judgement on evaluates to ask, or for some causes to deny, for example when the organization is out of credits or has reached a spend limit.

                  - `default_config: BetaManagedAgentsMCPToolsetDefaultConfig`

                    Resolved default configuration for all tools from an MCP server.

                    - `enabled: boolean`

                    - `permission_policy: BetaManagedAgentsAlwaysAllowPolicy or BetaManagedAgentsAlwaysAskPolicy or BetaManagedAgentsAutoPolicy`

                      Permission policy for tool execution.

                      - `BetaManagedAgentsAlwaysAllowPolicy object`

                        Tool calls are automatically approved without user confirmation.

                      - `BetaManagedAgentsAlwaysAskPolicy object`

                        Tool calls require user confirmation before execution.

                      - `BetaManagedAgentsAutoPolicy object`

                        The server decides each tool call individually: it judges, from the tool, its input, and the session content so far, whether the call is safe to execute or high-risk, and evaluates it to allow when judged safe and to deny when judged high-risk. A call the server cannot reach a judgement on evaluates to ask, or for some causes to deny, for example when the organization is out of credits or has reached a spend limit.

                  - `mcp_server_name: string`

                - `BetaManagedAgentsCustomTool object`

                  A custom tool as returned in API responses.

                  - `type: "custom"`

                  - `description: string`

                  - `input_schema: BetaManagedAgentsCustomToolInputSchema`

                    JSON Schema for custom tool input parameters.

                    - `type: "object"`

                    - `properties: optional map[unknown] or null`

                    - `required: optional array of string or null`

                  - `name: string`

                  - `permission_policy: optional BetaManagedAgentsAlwaysAllowPolicy or BetaManagedAgentsAlwaysAskPolicy or BetaManagedAgentsAutoPolicy`

                    Permission policy for this tool. Can be absent when none was set, which means always_allow.

                    - `BetaManagedAgentsAlwaysAllowPolicy object`

                      Tool calls are automatically approved without user confirmation.

                    - `BetaManagedAgentsAlwaysAskPolicy object`

                      Tool calls require user confirmation before execution.

                    - `BetaManagedAgentsAutoPolicy object`

                      The server decides each tool call individually: it judges, from the tool, its input, and the session content so far, whether the call is safe to execute or high-risk, and evaluates it to allow when judged safe and to deny when judged high-risk. A call the server cannot reach a judgement on evaluates to ask, or for some causes to deny, for example when the organization is out of credits or has reached a spend limit.

              - `version: number`

                format: int32

            - `BetaManagedAgentsAdvisor object`

              Platform advisor roster entry: a model the session's primary thread may consult mid-turn.

              - `type: "advisor"`

              - `model: string`

                The advisor model id.

        - `BetaManagedAgentsSessionMultiagent20261001 object`

          Resolved multiagent configuration with three members, as copied to the `session` at creation.

          - `type: "multiagent_20261001"`

          - `advisor: BetaManagedAgentsMultiagentAdvisor`

            Whether the session's primary thread can consult an advisor model.

            - `BetaManagedAgentsMultiagentAdvisorEnabled object`

              The session's primary thread can consult `model` mid-turn.

              - `type: "enabled"`

              - `model: string`

                The advisor model id.

            - `BetaManagedAgentsMultiagentAdvisorDisabled object`

              The agent has no advisor.

              - `type: "disabled"`

          - `subagents: BetaManagedAgentsSessionMultiagentSubagents`

            Whether the agent can spawn session threads.

            - `BetaManagedAgentsSessionMultiagentSubagentsEnabled object`

              The agent can spawn session threads.

              - `type: "enabled"`

              - `inline_agents: BetaManagedAgentsMultiagentInlineAgents`

                Whether the agent can define inline agents, which are not saved, when it spawns session threads.

                - `BetaManagedAgentsMultiagentInlineAgentsEnabled object`

                  The agent can define inline agents.

                  - `type: "enabled"`

                - `BetaManagedAgentsMultiagentInlineAgentsDisabled object`

                  The agent cannot define inline agents.

                  - `type: "disabled"`

              - `predefined_agents: array of BetaManagedAgentsSessionThreadAgent`

                Full `agent` definitions of the predefined agents, which are saved agents that this agent can spawn as session threads.

                - `type: "agent"`

                - `id: string`

                - `description: string or null`

                - `execution_identity: BetaManagedAgentsExecutionIdentity`

                  Execution principal snapshotted from the agent at session creation. Always present; `{"type": "service_account"}` when runs carry no customer-named principal.

                - `mcp_servers: array of BetaManagedAgentsMCPServerURLDefinition`

                - `model: BetaManagedAgentsModelConfig`

                  Model identifier and configuration.

                - `name: string`

                - `skills: array of BetaManagedAgentsAnthropicSkill or BetaManagedAgentsCustomSkill`

                - `system: string or null`

                - `tools: array of BetaManagedAgentsAgentToolset20260401 or BetaManagedAgentsMCPToolset or BetaManagedAgentsCustomTool`

                - `version: number`

                  format: int32

            - `BetaManagedAgentsMultiagentSubagentsDisabled object`

              The agent cannot spawn session threads.

              - `type: "disabled"`

          - `workflows: BetaManagedAgentsSessionMultiagentWorkflows`

            Whether the agent can start workflow runs.

            - `BetaManagedAgentsSessionMultiagentWorkflowsEnabled object`

              The agent can start workflow runs.

              - `type: "enabled"`

              - `inline_agents: BetaManagedAgentsMultiagentInlineAgents`

                Whether a run's plan can define inline agents, which are not saved.

              - `predefined_agents: array of BetaManagedAgentsSessionThreadAgent`

                Full `agent` definitions of the predefined agents, which are saved agents that a run's plan can use.

                - `type: "agent"`

                - `id: string`

                - `description: string or null`

                - `execution_identity: BetaManagedAgentsExecutionIdentity`

                  Execution principal snapshotted from the agent at session creation. Always present; `{"type": "service_account"}` when runs carry no customer-named principal.

                - `mcp_servers: array of BetaManagedAgentsMCPServerURLDefinition`

                - `model: BetaManagedAgentsModelConfig`

                  Model identifier and configuration.

                - `name: string`

                - `skills: array of BetaManagedAgentsAnthropicSkill or BetaManagedAgentsCustomSkill`

                - `system: string or null`

                - `tools: array of BetaManagedAgentsAgentToolset20260401 or BetaManagedAgentsMCPToolset or BetaManagedAgentsCustomTool`

                - `version: number`

                  format: int32

            - `BetaManagedAgentsMultiagentWorkflowsDisabled object`

              The agent cannot start workflow runs.

              - `type: "disabled"`

      - `name: string`

      - `skills: array of BetaManagedAgentsAnthropicSkill or BetaManagedAgentsCustomSkill`

        - `BetaManagedAgentsAnthropicSkill object`

          A resolved Anthropic-managed skill.

        - `BetaManagedAgentsCustomSkill object`

          A resolved user-created custom skill.

      - `system: string or null`

      - `tools: array of BetaManagedAgentsAgentToolset20260401 or BetaManagedAgentsMCPToolset or BetaManagedAgentsCustomTool`

        - `BetaManagedAgentsAgentToolset20260401 object`

        - `BetaManagedAgentsMCPToolset object`

        - `BetaManagedAgentsCustomTool object`

          A custom tool as returned in API responses.

      - `version: number`

        format: int32

    - `budget: optional BetaManagedAgentsBudgetLimit or null`

      The session's budget after the update: the new budget when set or replaced, or null when the update removed it. Present only when the update changed the budget.

      - `type: "limit"`

      - `max_list_cost: BetaMonetaryAmount`

        Maximum list cost the session may accrue. List price is used regardless of any negotiated discount, so the cap fires at or before the actual charge.

        - `amount: string`

          Amount in minor units of the currency, as an integer decimal string with no leading zeros: "2500" is $25.00 and "50" is fifty cents. A string rather than a number so no float rounding is ever applied.

          maxLength: 19, pattern: ^(0|[1-9]\d*)$

        - `currency: BetaCurrency`

          Uppercase ISO-4217 currency code. `USD` is the only currency currently supported; the accepted set is closed and grows only when a new currency is priced.

    - `metadata: optional map[string]`

      The session's full metadata bag after the update. Present when the update set non-empty metadata; absent when metadata was unchanged or cleared to empty.

    - `title: optional string or null`

      The session's new title. Present only when the update changed it.

  - `BetaManagedAgentsSystemMessageEvent object`

    A mid-conversation system message event. Carries system-role content that is appended to the session as a `role: "system"` turn.

    - `type: "system.message"`

    - `id: string`

      Unique identifier for this event.

    - `content: array of BetaManagedAgentsSystemContentBlock`

      System content blocks. Text-only.

      - `type: "text"`

      - `text: string`

        The text content.

        minLength: 1

    - `processed_at: optional string or null`

      Timestamp when this system message was processed.

      format: date-time

  - `BetaManagedAgentsSessionUsageEvent object`

    Periodic snapshot of the session's cumulative usage and tracked list cost.

    - `type: "session.usage"`

    - `id: string`

      Unique identifier for this event.

    - `processed_at: string`

      Timestamp when the snapshot was taken.

      format: date-time

    - `usage: BetaManagedAgentsSessionUsageSnapshot`

      The session's cumulative usage at the snapshot time.

      - `active_seconds: optional number`

        Cumulative time in seconds during which the session had at least one thread in running status. Overlapping activity from concurrent threads is counted once. This is the duration the session's runtime cost is priced on.

        format: double

      - `cache_creation: optional BetaManagedAgentsCacheCreationUsage`

        Tokens used to create prompt cache entries, broken down by cache TTL.

        - `ephemeral_1h_input_tokens: optional number`

          Tokens used to create 1-hour ephemeral cache entries.

          format: int64

        - `ephemeral_5m_input_tokens: optional number`

          Tokens used to create 5-minute ephemeral cache entries.

          format: int64

      - `cache_read_input_tokens: optional number`

        Total tokens read from prompt cache.

        format: int64

      - `input_tokens: optional number`

        Total input tokens consumed across all turns.

        format: int64

      - `list_cost: optional BetaMonetaryAmount`

        Cumulative list cost of the session across all turns, priced at public list rates.

      - `output_tokens: optional number`

        Total output tokens generated across all turns.

        format: int64

      - `server_tool_use: optional BetaManagedAgentsServerToolUsage`

        Cumulative server-executed tool usage across all turns.

        - `web_fetch_requests: optional number`

          Number of server-executed web fetch requests.

          format: int32

        - `web_search_requests: optional number`

          Number of server-executed web search requests.

          format: int32

    - `budget: optional BetaManagedAgentsBudgetLimit or null`

      The session's configured budget at the snapshot time, or null when the session has no budget.

  - `BetaManagedAgentsWorkflowRunCreatedEvent object`

    A workflow run was created. A workflow run is background work that the session's agent starts. Emitted once per run, before the run's other `workflow_run.*` events.

    - `type: "workflow_run.created"`

    - `id: string`

      Unique identifier for this event.

    - `description: string or null`

      Description that the agent gave the run, passed on as written, or `null` if it gave none.

    - `name: string`

      Name that the agent gave the run, passed on as written, or a name that the server assigned.

    - `phases: array of BetaManagedAgentsWorkflowRunPhase`

      The phases that the run's plan declares, in the plan's order. Can be empty.

      - `id: string`

        Unique identifier for the phase.

      - `description: string or null`

        Description that the agent gave the phase, passed on as written, or `null` if it gave none.

      - `name: string`

        Name that the agent gave the phase, passed on as written.

    - `processed_at: string`

      Timestamp when this event was processed.

      format: date-time

    - `workflow_run_id: string`

      Identifier of the run. The same value is on all of the run's `workflow_run.*` events.

  - `BetaManagedAgentsWorkflowRunStatusEndedEvent object`

    A workflow run ended. Emitted once per run, as the last of the run's `workflow_run.*` events.

    - `type: "workflow_run.status_ended"`

    - `id: string`

      Unique identifier for this event.

    - `processed_at: string`

      Timestamp when this event was processed.

      format: date-time

    - `result: BetaManagedAgentsWorkflowRunResult`

      How the run ended.

      - `BetaManagedAgentsWorkflowRunResultCompleted object`

        The run's plan, a program that the agent wrote, finished. This does not say whether the work succeeded.

        - `type: "completed"`

      - `BetaManagedAgentsWorkflowRunResultErrorObject object`

        The run failed or reached its time limit.

        - `type: "error"`

        - `error: BetaManagedAgentsWorkflowRunErrorObject`

          Why the run did not finish.

          - `BetaManagedAgentsTimeoutWorkflowRunErrorObject object`

            The run reached its time limit.

            - `type: "timeout_error"`

            - `message: string`

              Short explanation written by the server. It never contains content from the run or its agents.

          - `BetaManagedAgentsProgramWorkflowRunErrorObject object`

            The plan, a program that the agent wrote, failed, or the server refused it.

            - `type: "program_error"`

            - `message: string`

              Short explanation written by the server. It never contains content from the run or its agents.

          - `BetaManagedAgentsUnknownWorkflowRunErrorObject object`

            A failure that has no type of its own.

            - `type: "unknown_error"`

            - `message: string`

              Short explanation written by the server. It never contains content from the run or its agents.

          - `BetaManagedAgentsThreadLimitWorkflowRunErrorObject object`

            The run exceeded the limit on the number of threads that a run can create.

            - `type: "thread_limit_error"`

            - `message: string`

              Short explanation written by the server. It never contains content from the run or its agents.

          - `BetaManagedAgentsMaxWorkflowRunsWorkflowRunErrorObject object`

            No run was created, because the session was at its limit of open workflow runs, which are runs that have not ended. Only `workflow_run.error` carries this type.

            - `type: "max_workflow_runs_error"`

            - `message: string`

              Short explanation written by the server. It never contains content from the run or its agents.

      - `BetaManagedAgentsWorkflowRunResultStopped object`

        The agent stopped the run.

        - `type: "stopped"`

    - `workflow_run_id: string`

      Identifier of the run. The same value is on all of the run's `workflow_run.*` events.

  - `BetaManagedAgentsWorkflowRunPhaseStartedEvent object`

    A workflow run's plan entered a phase.

    - `type: "workflow_run.phase_started"`

    - `id: string`

      Unique identifier for this event.

    - `processed_at: string`

      Timestamp when this event was processed.

      format: date-time

    - `workflow_run_id: string`

      Identifier of the run. The same value is on all of the run's `workflow_run.*` events.

    - `workflow_run_phase_id: string`

      Identifier of the phase, as in `phases` on the run's `workflow_run.created` event.

  - `BetaManagedAgentsWorkflowRunPhaseEndedEvent object`

    A workflow run's plan left a phase, or the run's end closed it. Emitted once for every `workflow_run.phase_started` event, before the run's `workflow_run.status_ended` event. The event does not say whether the plan finished the phase's work, or why it left.

    - `type: "workflow_run.phase_ended"`

    - `id: string`

      Unique identifier for this event.

    - `phase_started_id: string`

      Identifier of the `workflow_run.phase_started` event that opened the phase.

    - `processed_at: string`

      Timestamp when this event was processed.

      format: date-time

    - `workflow_run_id: string`

      Identifier of the run. The same value is on all of the run's `workflow_run.*` events.

    - `workflow_run_phase_id: string`

      Identifier of the phase, as in `phases` on the run's `workflow_run.created` event.

  - `BetaManagedAgentsWorkflowRunStatusRunningEvent object`

    A workflow run is running. Emitted when the run starts to execute, and each time it resumes after being idle. A run that starts idle emits `workflow_run.status_idle` first.

    - `type: "workflow_run.status_running"`

    - `id: string`

      Unique identifier for this event.

    - `processed_at: string`

      Timestamp when this event was processed.

      format: date-time

    - `workflow_run_id: string`

      Identifier of the run. The same value is on all of the run's `workflow_run.*` events.

  - `BetaManagedAgentsWorkflowRunStatusIdleEvent object`

    A workflow run is idle. Emitted each time the run goes idle, whatever the cause. If the run ends while idle, no `workflow_run.status_running` comes between this event and its `workflow_run.status_ended`.

    - `type: "workflow_run.status_idle"`

    - `id: string`

      Unique identifier for this event.

    - `processed_at: string`

      Timestamp when this event was processed.

      format: date-time

    - `workflow_run_id: string`

      Identifier of the run. The same value is on all of the run's `workflow_run.*` events.

  - `BetaManagedAgentsWorkflowRunErrorEvent object`

    A workflow run met an error, or an error kept a run from being created. A run that ends with a `result.type` of `error` emits this event before its `workflow_run.status_ended`, with the same `error`.

    - `type: "workflow_run.error"`

    - `id: string`

      Unique identifier for this event.

    - `error: BetaManagedAgentsWorkflowRunErrorObject`

      Why the run did not finish, or was not created.

    - `processed_at: string`

      Timestamp when this event was processed.

      format: date-time

    - `workflow_run_id: string or null`

      Identifier of the run that met the error, or `null` when the error kept a run from being created.

- `next_page: optional string or null`

  Opaque cursor for the next page. Null when no more results.

#### Example

```bash
curl https://api.anthropic.com/v1/sessions/$SESSION_ID/events \
    -H 'anthropic-version: 2026-10-21' \
    -H 'anthropic-beta: managed-agents-2026-04-01' \
    -H "Authorization: Bearer $ANTHROPIC_API_KEY"
```

##### Response (200)

```json
{
  "data": [
    {
      "id": "sevt_011CZkZGPp1iBcp4kaQSihUm",
      "content": [
        {
          "text": "Where is my order #1234?",
          "type": "text"
        }
      ],
      "type": "user.message",
      "processed_at": "2026-03-15T10:00:00Z"
    },
    {
      "id": "sevt_011CZkZHPq1jCdq5mbRTjiVn",
      "content": [
        {
          "text": "Let me look up order #1234 for you.",
          "type": "text"
        }
      ],
      "processed_at": "2026-03-15T10:00:00Z",
      "type": "agent.message"
    }
  ],
  "next_page": "page_MjAyNS0wNS0xNFQwMDowMDowMFo="
}
```

#### Example (Claude Platform on AWS)

```bash
curl https://aws-external-anthropic.$AWS_REGION.api.aws/v1/sessions/$SESSION_ID/events \
    -H 'anthropic-version: 2026-10-21' \
    -H 'anthropic-beta: managed-agents-2026-04-01' \
    --aws-sigv4 "aws:amz:$AWS_REGION:aws-external-anthropic" \
    --user "$AWS_ACCESS_KEY_ID:$AWS_SECRET_ACCESS_KEY" \
    -H "x-amz-security-token: $AWS_SESSION_TOKEN" \
    -H "anthropic-workspace-id: $ANTHROPIC_AWS_WORKSPACE_ID"
```

#### Example (Google Cloud, Anthropic managed)

```bash
curl https://claude.googleapis.com/v1/projects/$ANTHROPIC_GOOGLE_CLOUD_PROJECT/locations/global/workspaces/$ANTHROPIC_GOOGLE_CLOUD_WORKSPACE_ID/invoke/v1/sessions/$SESSION_ID/events \
    -H 'anthropic-version: 2026-10-21' \
    -H 'anthropic-beta: managed-agents-2026-04-01' \
    -H "Authorization: Bearer $(gcloud auth application-default print-access-token)"
```

### Send Events

**POST** `/v1/sessions/{session_id}/events`

Send Events

#### Path parameters

- `session_id: string`

#### Headers

- `"anthropic-version": optional string`

  The version of the Claude API you want to use.

  Read more about versioning and our version history [here](https://platform.claude.com/docs/en/api/versioning?sdk=http).

- `"anthropic-beta": optional array of AnthropicBeta`

  This endpoint is in beta: requests must send `managed-agents-2026-04-01` in this header.

  - `string`

  - `"computer-use-2024-10-22"`

  - `"computer-use-2025-01-24"`

  - `"output-128k-2025-02-19"`

  - `"mcp-client-2025-04-04"`

  - `"mcp-client-2025-11-20"`

  - `"dev-full-thinking-2025-05-14"`

  - `"interleaved-thinking-2025-05-14"`

  - `"code-execution-2025-05-22"`

  - `"context-1m-2025-08-07"`

  - `"context-management-2025-06-27"`

  - `"model-context-window-exceeded-2025-08-26"`

  - `"fast-mode-2026-02-01"`

  - `"output-300k-2026-03-24"`

  - `"user-profiles-2026-03-24"`

  - `"user-profiles-2026-08-18"`

  - `"user-profiles-2026-09-04"`

  - `"advisor-tool-2026-03-01"`

  - `"managed-agents-2026-04-01"`

  - `"dreaming-2026-04-21"`

  - `"thinking-token-count-2026-05-13"`

  - `"server-side-fallback-2026-06-01"`

  - `"server-side-fallback-2026-07-01"`

  - `"fallback-credit-2026-06-01"`

  - `"fallback-credit-2026-07-01"`

  - `"agent-memory-2026-07-22"`

  - `"mid-conversation-tool-changes-2026-07-01"`

  - `"compact-2026-01-12"`

  - `"computer-use-2025-11-24"`

  - `"mcp-tunnels-2026-06-22"`

  - `"structured-outputs-2025-11-13"`

  - `"task-budgets-2026-03-13"`

  - `"thinking-display-updates-2026-08-18"`

  - `"mid-conversation-output-config-2026-07-01"`

  - `"thinking-binding-controls-2026-08-01"`

  - `"mid-conversation-system-clear-at-2026-08-21"`

  - `"compact-2026-09-04"`

  - `"inline-tools-2026-09-15"`

  - `"mcp-client-2026-09-15"`

  - `"ce-plugins-2026-09-01"`

  - `"spend-limit-reads-2026-09-26"`

  - `"telemetry-destinations-2026-08-11"`

  - `"webhooks-2026-10-07"`

  - `"admin-user-sign-out-2026-10-08"`

  - `"message-threads-2026-08-12"`

  - `"analytics-usage-cost-2026-08-24"`

  - `"experimental-claude-tag-2026-10-21"`

  - `"admin-ip-allowlist-2026-10-22"`

  - `"ce-claude-code-managed-settings-2026-10-06"`

  - `"ce-connectors-2026-09-16"`

  - `"ce-project-tags-2026-10-09"`

  - `"efs-2026-10-01"`

  - `"google-managed-data-controls-2026-09-01"`

  - `"mcp-client-2026-11-21"`

  - `"platform-efs-attestation-2026-11-05"`

  - `"resumption-2026-10-08"`

  - `"thinking-display-titles-2026-12-01"`

  - `"user-profiles-billing-2026-10-01"`

- `"anthropic-workspace-id": optional string`

  Optional header to select the Workspace for this request. The value is a Workspace ID (for example, `wrkspc_011CZkZaBF1tNoB5wlCeusgy`).

  Only needed for credentials that can act on more than one Workspace. A credential that belongs to a specific Workspace may omit it; if sent, it must match that Workspace.

#### Body parameters

- `events: array of BetaManagedAgentsEventParams`

  Events to send to the `session`.

  - `BetaManagedAgentsUserMessageEventParams object`

    Parameters for sending a user message to the session.

    - `type: "user.message"`

    - `content: array of BetaManagedAgentsTextBlock or BetaManagedAgentsImageBlock or BetaManagedAgentsDocumentBlock or BetaManagedAgentsRedactedBlock`

      Array of content blocks for the user message.

      - `BetaManagedAgentsTextBlock object`

        Regular text content.

        - `type: "text"`

        - `text: string`

          The text content.

          minLength: 1

      - `BetaManagedAgentsImageBlock object`

        Image content specified directly as base64 data or as a reference via a URL.

        - `type: "image"`

        - `source: BetaManagedAgentsBase64ImageSource or BetaManagedAgentsURLImageSource or BetaManagedAgentsFileImageSource`

          The source of the image data.

          - `BetaManagedAgentsBase64ImageSource object`

            Base64-encoded image data.

            - `type: "base64"`

            - `data: string`

              Base64-encoded image data.

              minLength: 1

            - `media_type: string`

              MIME type of the image (e.g., "image/png", "image/jpeg", "image/gif", "image/webp").

              minLength: 1

          - `BetaManagedAgentsURLImageSource object`

            Image referenced by URL.

            - `type: "url"`

            - `url: string`

              URL of the image to fetch.

              minLength: 1

          - `BetaManagedAgentsFileImageSource object`

            Image referenced by file ID.

            - `type: "file"`

            - `file_id: string`

              ID of a previously uploaded file.

              minLength: 1

      - `BetaManagedAgentsDocumentBlock object`

        Document content, either specified directly as base64 data, as text, or as a reference via a URL.

        - `type: "document"`

        - `source: BetaManagedAgentsBase64DocumentSource or BetaManagedAgentsPlainTextDocumentSource or BetaManagedAgentsURLDocumentSource or BetaManagedAgentsFileDocumentSource`

          The source of the document data.

          - `BetaManagedAgentsBase64DocumentSource object`

            Base64-encoded document data.

            - `type: "base64"`

            - `data: string`

              Base64-encoded document data.

              minLength: 1

            - `media_type: string`

              MIME type of the document (e.g., "application/pdf").

              minLength: 1

          - `BetaManagedAgentsPlainTextDocumentSource object`

            Plain text document content.

            - `type: "text"`

            - `data: string`

              The plain text content.

              minLength: 1

            - `media_type: "text/plain"`

              MIME type of the text content. Must be "text/plain".

          - `BetaManagedAgentsURLDocumentSource object`

            Document referenced by URL.

            - `type: "url"`

            - `url: string`

              URL of the document to fetch.

              minLength: 1

          - `BetaManagedAgentsFileDocumentSource object`

            Document referenced by file ID.

            - `type: "file"`

            - `file_id: string`

              ID of a previously uploaded file.

              minLength: 1

        - `context: optional string or null`

          Additional context about the document for the model.

        - `title: optional string or null`

          The title of the document.

      - `BetaManagedAgentsRedactedBlock object`

        Placeholder for content withheld by Anthropic model policy.

        - `type: "redacted"`

  - `BetaManagedAgentsUserInterruptEventParams object`

    Parameters for sending an interrupt to pause the agent.

    - `type: "user.interrupt"`

    - `session_thread_id: optional string or null`

      If absent, interrupts every non-archived thread in a multiagent session (or the primary alone in a single-agent session). If present, interrupts only the named thread.

  - `BetaManagedAgentsUserToolConfirmationEventParams object`

    Parameters for confirming or denying a tool execution request.

    - `type: "user.tool_confirmation"`

    - `result: "allow" or "deny"`

      The confirmation result: 'allow' or 'deny'.

      - `"allow"`

      - `"deny"`

    - `tool_use_id: string`

      The id of the `agent.tool_use`, `agent.mcp_tool_use` or `agent.custom_tool_use` event this confirmation answers. That event has `evaluated_permission` `ask`. Answer as soon as it arrives. A `session.status_idle` [event's](https://platform.claude.com/docs/en/api/beta/sessions/events/list?sdk=http#beta_managed_agents_session_requires_action.event_ids) `stop_reason.event_ids` field can also list the id, but that event can come much later, or never.

      minLength: 1, maxLength: 128

    - `deny_message: optional string or null`

      Optional message providing context for a 'deny' decision. Only allowed when result is 'deny'.

      maxLength: 10000

  - `BetaManagedAgentsUserCustomToolResultEventParams object`

    Parameters for providing the result of a custom tool execution.

    - `type: "user.custom_tool_result"`

    - `custom_tool_use_id: string`

      The id of the `agent.custom_tool_use` event this result corresponds to. A `session.status_idle` [event's](https://platform.claude.com/docs/en/api/beta/sessions/events/list?sdk=http#beta_managed_agents_session_requires_action.event_ids) `stop_reason.event_ids` field can also list the id, but that event can come much later, or never.

      minLength: 1, maxLength: 128

    - `content: optional array of BetaManagedAgentsTextBlock or BetaManagedAgentsImageBlock or BetaManagedAgentsDocumentBlock or BetaManagedAgentsSearchResultBlock`

      The result content returned by the tool.

      - `BetaManagedAgentsTextBlock object`

        Regular text content.

      - `BetaManagedAgentsImageBlock object`

        Image content specified directly as base64 data or as a reference via a URL.

      - `BetaManagedAgentsDocumentBlock object`

        Document content, either specified directly as base64 data, as text, or as a reference via a URL.

      - `BetaManagedAgentsSearchResultBlock object`

        A block containing a web search result.

        - `type: "search_result"`

        - `citations: BetaManagedAgentsSearchResultCitations`

          Citation settings for this search result.

          - `enabled: boolean`

            Whether citations are enabled for this search result.

        - `content: array of BetaManagedAgentsSearchResultContent`

          Array of text content blocks from the search result.

          - `type: "text"`

          - `text: string`

            The text content.

            minLength: 1

        - `source: string`

          The URL source of the search result.

          minLength: 1

        - `title: string`

          The title of the search result.

          minLength: 1

    - `is_error: optional boolean or null`

      Whether the tool execution resulted in an error.

  - `BetaManagedAgentsUserDefineOutcomeEventParams object`

    Parameters for defining an outcome the agent should work toward. The agent begins work on receipt.

    - `type: "user.define_outcome"`

    - `description: string`

      What the agent should produce. This is the task specification.

    - `rubric: BetaManagedAgentsFileRubricParams or BetaManagedAgentsTextRubricParams`

      How to grade the outcome. Text or file reference.

      - `BetaManagedAgentsFileRubricParams object`

        Rubric referenced by a file uploaded via the Files API.

        - `type: "file"`

        - `file_id: string`

          ID of the rubric file.

      - `BetaManagedAgentsTextRubricParams object`

        Rubric content provided inline as text.

        - `type: "text"`

        - `content: string`

          Rubric content. Plain text or markdown — the grader treats it as freeform text. Maximum 262144 characters.

          maxLength: 262144

    - `max_iterations: optional number or null`

      Eval→revision cycles before giving up. Default 3, max 20.

      format: int32

  - `BetaManagedAgentsUserToolResultEventParams object`

    Parameters for providing the result of an agent-toolset tool execution. Only valid on `self_hosted` environments, where sandbox-routed tools are executed by the client rather than the server.

    - `type: "user.tool_result"`

    - `tool_use_id: string`

      The id of the `agent.tool_use` event this result corresponds to, which can be found in the last `session.status_idle` [event's](https://platform.claude.com/docs/en/api/beta/sessions/events/list?sdk=http#beta_managed_agents_session_requires_action.event_ids) `stop_reason.event_ids` field. If the session has `async_tools` enabled, the session may never enter the idle state, so watch for `agent.tool_use` events and not session status. Run a call only if its `evaluated_permission` is `allow`, or after a `user.tool_confirmation` allows it.

      minLength: 1, maxLength: 128

    - `content: optional array of BetaManagedAgentsTextBlock or BetaManagedAgentsImageBlock or BetaManagedAgentsDocumentBlock or BetaManagedAgentsSearchResultBlock`

      The result content returned by the tool.

      - `BetaManagedAgentsTextBlock object`

        Regular text content.

      - `BetaManagedAgentsImageBlock object`

        Image content specified directly as base64 data or as a reference via a URL.

      - `BetaManagedAgentsDocumentBlock object`

        Document content, either specified directly as base64 data, as text, or as a reference via a URL.

      - `BetaManagedAgentsSearchResultBlock object`

        A block containing a web search result.

    - `is_error: optional boolean or null`

      Whether the tool execution resulted in an error.

  - `BetaManagedAgentsSystemMessageEventParams object`

    Privileged context for the accompanying turn and all subsequent turns, appended to the session's system context as a `role: "system"` turn rather than replacing the top-level system prompt. At most one per request: it must be the final event and immediately follow the `user.message`, `user.tool_result`, or `user.custom_tool_result` it accompanies. Only supported on models that accept mid-conversation system messages.

    - `type: "system.message"`

    - `content: array of BetaManagedAgentsSystemContentBlock`

      System content blocks to append. Text-only.

      - `type: "text"`

      - `text: string`

        The text content.

        minLength: 1

#### Returns

- `BetaManagedAgentsSendSessionEvents object`

  Events that were successfully sent to the session.

  - `data: optional array of BetaManagedAgentsUserMessageEvent or BetaManagedAgentsUserInterruptEvent or BetaManagedAgentsUserToolConfirmationEvent or 4 more`

    Sent events

    - `BetaManagedAgentsUserMessageEvent object`

      A user message event in the session conversation.

      - `type: "user.message"`

      - `id: string`

        Unique identifier for this event.

      - `content: array of BetaManagedAgentsTextBlock or BetaManagedAgentsImageBlock or BetaManagedAgentsDocumentBlock or BetaManagedAgentsRedactedBlock`

        Array of content blocks comprising the user message.

        - `BetaManagedAgentsTextBlock object`

          Regular text content.

          - `type: "text"`

          - `text: string`

            The text content.

            minLength: 1

        - `BetaManagedAgentsImageBlock object`

          Image content specified directly as base64 data or as a reference via a URL.

          - `type: "image"`

          - `source: BetaManagedAgentsBase64ImageSource or BetaManagedAgentsURLImageSource or BetaManagedAgentsFileImageSource`

            The source of the image data.

            - `BetaManagedAgentsBase64ImageSource object`

              Base64-encoded image data.

              - `type: "base64"`

              - `data: string`

                Base64-encoded image data.

                minLength: 1

              - `media_type: string`

                MIME type of the image (e.g., "image/png", "image/jpeg", "image/gif", "image/webp").

                minLength: 1

            - `BetaManagedAgentsURLImageSource object`

              Image referenced by URL.

              - `type: "url"`

              - `url: string`

                URL of the image to fetch.

                minLength: 1

            - `BetaManagedAgentsFileImageSource object`

              Image referenced by file ID.

              - `type: "file"`

              - `file_id: string`

                ID of a previously uploaded file.

                minLength: 1

        - `BetaManagedAgentsDocumentBlock object`

          Document content, either specified directly as base64 data, as text, or as a reference via a URL.

          - `type: "document"`

          - `source: BetaManagedAgentsBase64DocumentSource or BetaManagedAgentsPlainTextDocumentSource or BetaManagedAgentsURLDocumentSource or BetaManagedAgentsFileDocumentSource`

            The source of the document data.

            - `BetaManagedAgentsBase64DocumentSource object`

              Base64-encoded document data.

              - `type: "base64"`

              - `data: string`

                Base64-encoded document data.

                minLength: 1

              - `media_type: string`

                MIME type of the document (e.g., "application/pdf").

                minLength: 1

            - `BetaManagedAgentsPlainTextDocumentSource object`

              Plain text document content.

              - `type: "text"`

              - `data: string`

                The plain text content.

                minLength: 1

              - `media_type: "text/plain"`

                MIME type of the text content. Must be "text/plain".

            - `BetaManagedAgentsURLDocumentSource object`

              Document referenced by URL.

              - `type: "url"`

              - `url: string`

                URL of the document to fetch.

                minLength: 1

            - `BetaManagedAgentsFileDocumentSource object`

              Document referenced by file ID.

              - `type: "file"`

              - `file_id: string`

                ID of a previously uploaded file.

                minLength: 1

          - `context: optional string or null`

            Additional context about the document for the model.

          - `title: optional string or null`

            The title of the document.

        - `BetaManagedAgentsRedactedBlock object`

          Placeholder for content withheld by Anthropic model policy.

          - `type: "redacted"`

      - `processed_at: optional string or null`

        Timestamp when the agent finished processing this message.

        format: date-time

    - `BetaManagedAgentsUserInterruptEvent object`

      An interrupt event that pauses agent execution and returns control to the user.

      - `type: "user.interrupt"`

      - `id: string`

        Unique identifier for this event.

      - `processed_at: optional string or null`

        Timestamp when the interrupt was processed.

        format: date-time

      - `session_thread_id: optional string or null`

        If absent, interrupts every non-archived thread in a multiagent session (or the primary alone in a single-agent session). If present, interrupts only the named thread.

    - `BetaManagedAgentsUserToolConfirmationEvent object`

      A tool confirmation event that approves or denies a pending tool execution.

      - `type: "user.tool_confirmation"`

      - `id: string`

        Unique identifier for this event.

      - `result: "allow" or "deny"`

        The confirmation result: 'allow' or 'deny'.

        - `"allow"`

        - `"deny"`

      - `tool_use_id: string`

        The id of the `agent.tool_use`, `agent.mcp_tool_use` or `agent.custom_tool_use` event this confirmation answers. That event has `evaluated_permission` `ask`. A `session.status_idle` [event's](https://platform.claude.com/docs/en/api/beta/sessions/events/list?sdk=http#beta_managed_agents_session_requires_action.event_ids) `stop_reason.event_ids` field can also list the id, but that event can come much later, or never.

      - `deny_message: optional string or null`

        Optional message providing context for a 'deny' decision. Only allowed when result is 'deny'.

        maxLength: 10000

      - `processed_at: optional string or null`

        Timestamp when the confirmation was processed.

        format: date-time

      - `session_thread_id: optional string or null`

        Set by the server to the subagent thread this confirmation was routed to. Omitted when it was routed to the primary thread.

    - `BetaManagedAgentsUserCustomToolResultEvent object`

      Event sent by the client providing the result of a custom tool execution.

      - `type: "user.custom_tool_result"`

      - `id: string`

        Unique identifier for this event.

      - `custom_tool_use_id: string`

        The id of the `agent.custom_tool_use` event this result corresponds to. A `session.status_idle` [event's](https://platform.claude.com/docs/en/api/beta/sessions/events/list?sdk=http#beta_managed_agents_session_requires_action.event_ids) `stop_reason.event_ids` field can also list the id, but that event can come much later, or never.

      - `content: optional array of BetaManagedAgentsTextBlock or BetaManagedAgentsImageBlock or BetaManagedAgentsDocumentBlock or BetaManagedAgentsSearchResultBlock`

        The result content returned by the tool.

        - `BetaManagedAgentsTextBlock object`

          Regular text content.

        - `BetaManagedAgentsImageBlock object`

          Image content specified directly as base64 data or as a reference via a URL.

        - `BetaManagedAgentsDocumentBlock object`

          Document content, either specified directly as base64 data, as text, or as a reference via a URL.

        - `BetaManagedAgentsSearchResultBlock object`

          A block containing a web search result.

          - `type: "search_result"`

          - `citations: BetaManagedAgentsSearchResultCitations`

            Citation settings for this search result.

            - `enabled: boolean`

              Whether citations are enabled for this search result.

          - `content: array of BetaManagedAgentsSearchResultContent`

            Array of text content blocks from the search result.

            - `type: "text"`

            - `text: string`

              The text content.

              minLength: 1

          - `source: string`

            The URL source of the search result.

            minLength: 1

          - `title: string`

            The title of the search result.

            minLength: 1

      - `is_error: optional boolean or null`

        Whether the tool execution resulted in an error.

      - `processed_at: optional string or null`

        Timestamp when this result was processed.

        format: date-time

      - `session_thread_id: optional string or null`

        Set by the server to the subagent thread this result was routed to. Omitted when it was routed to the primary thread.

    - `BetaManagedAgentsUserDefineOutcomeEvent object`

      Echo of a `user.define_outcome` input event. Carries the server-generated `outcome_id` that subsequent `span.outcome_evaluation_*` events reference.

      - `type: "user.define_outcome"`

      - `id: string`

        Unique identifier for this event.

      - `description: string`

        What the agent should produce. Copied from the input event.

      - `max_iterations: number or null`

        Evaluate-then-revise cycles before giving up. Default 3, max 20.

        format: int32

      - `outcome_id: string`

        Server-generated `outc_` ID for this outcome. Referenced by `span.outcome_evaluation_*` events and the session's `outcome_evaluations` list.

      - `processed_at: string`

        Timestamp when the outcome was accepted.

        format: date-time

      - `rubric: BetaManagedAgentsFileRubric or BetaManagedAgentsTextRubric`

        How to grade the outcome. File rubrics are currently resolved to their text content; clients should handle both variants.

        - `BetaManagedAgentsFileRubric object`

          Rubric referenced by a file uploaded via the Files API.

          - `type: "file"`

          - `file_id: string`

            ID of the rubric file.

        - `BetaManagedAgentsTextRubric object`

          Rubric content provided inline as text.

          - `type: "text"`

          - `content: string`

            Rubric content. Plain text or markdown — the grader treats it as freeform text.

    - `BetaManagedAgentsUserToolResultEvent object`

      Event sent by the client providing the result of an agent-toolset tool execution. Only valid on `self_hosted` environments, where sandbox-routed tools are executed by the client rather than the server.

      - `type: "user.tool_result"`

      - `id: string`

        Unique identifier for this event.

      - `tool_use_id: string`

        The id of the `agent.tool_use` event this result corresponds to, which can be found in the last `session.status_idle` [event's](https://platform.claude.com/docs/en/api/beta/sessions/events/list?sdk=http#beta_managed_agents_session_requires_action.event_ids) `stop_reason.event_ids` field. If the session has `async_tools` enabled, the session may never enter the idle state, so watch for `agent.tool_use` events and not session status. Run a call only if its `evaluated_permission` is `allow`, or after a `user.tool_confirmation` allows it.

      - `content: optional array of BetaManagedAgentsTextBlock or BetaManagedAgentsImageBlock or BetaManagedAgentsDocumentBlock or BetaManagedAgentsSearchResultBlock`

        The result content returned by the tool.

        - `BetaManagedAgentsTextBlock object`

          Regular text content.

        - `BetaManagedAgentsImageBlock object`

          Image content specified directly as base64 data or as a reference via a URL.

        - `BetaManagedAgentsDocumentBlock object`

          Document content, either specified directly as base64 data, as text, or as a reference via a URL.

        - `BetaManagedAgentsSearchResultBlock object`

          A block containing a web search result.

      - `is_error: optional boolean or null`

        Whether the tool execution resulted in an error.

      - `processed_at: optional string or null`

        Timestamp when this result was processed.

        format: date-time

      - `session_thread_id: optional string or null`

        Set by the server to the subagent thread this result was routed to. Omitted when it was routed to the primary thread.

    - `BetaManagedAgentsSystemMessageEvent object`

      A mid-conversation system message event. Carries system-role content that is appended to the session as a `role: "system"` turn.

      - `type: "system.message"`

      - `id: string`

        Unique identifier for this event.

      - `content: array of BetaManagedAgentsSystemContentBlock`

        System content blocks. Text-only.

        - `type: "text"`

        - `text: string`

          The text content.

          minLength: 1

      - `processed_at: optional string or null`

        Timestamp when this system message was processed.

        format: date-time

#### Example

```bash
curl https://api.anthropic.com/v1/sessions/$SESSION_ID/events \
    -H 'Content-Type: application/json' \
    -H 'anthropic-version: 2026-10-21' \
    -H 'anthropic-beta: managed-agents-2026-04-01' \
    -H "Authorization: Bearer $ANTHROPIC_API_KEY" \
    -d '{
          "events": [
            {
              "content": [
                {
                  "text": "Where is my order #1234?",
                  "type": "text"
                }
              ],
              "type": "user.message"
            }
          ]
        }'
```

##### Response (200)

```json
{
  "data": [
    {
      "id": "sevt_011CZkZGPp1iBcp4kaQSihUm",
      "content": [
        {
          "text": "Where is my order #1234?",
          "type": "text"
        }
      ],
      "type": "user.message",
      "processed_at": "2026-03-15T10:00:00Z"
    }
  ]
}
```

#### Example (Claude Platform on AWS)

```bash
curl https://aws-external-anthropic.$AWS_REGION.api.aws/v1/sessions/$SESSION_ID/events \
    -H 'Content-Type: application/json' \
    -H 'anthropic-version: 2026-10-21' \
    -H 'anthropic-beta: managed-agents-2026-04-01' \
    --aws-sigv4 "aws:amz:$AWS_REGION:aws-external-anthropic" \
    --user "$AWS_ACCESS_KEY_ID:$AWS_SECRET_ACCESS_KEY" \
    -H "x-amz-security-token: $AWS_SESSION_TOKEN" \
    -H "anthropic-workspace-id: $ANTHROPIC_AWS_WORKSPACE_ID" \
    -d '{
          "events": [
            {
              "content": [
                {
                  "text": "Where is my order #1234?",
                  "type": "text"
                }
              ],
              "type": "user.message"
            }
          ]
        }'
```

#### Example (Google Cloud, Anthropic managed)

```bash
curl https://claude.googleapis.com/v1/projects/$ANTHROPIC_GOOGLE_CLOUD_PROJECT/locations/global/workspaces/$ANTHROPIC_GOOGLE_CLOUD_WORKSPACE_ID/invoke/v1/sessions/$SESSION_ID/events \
    -H 'Content-Type: application/json' \
    -H 'anthropic-version: 2026-10-21' \
    -H 'anthropic-beta: managed-agents-2026-04-01' \
    -H "Authorization: Bearer $(gcloud auth application-default print-access-token)" \
    -d '{
          "events": [
            {
              "content": [
                {
                  "text": "Where is my order #1234?",
                  "type": "text"
                }
              ],
              "type": "user.message"
            }
          ]
        }'
```

### Stream Events

**GET** `/v1/sessions/{session_id}/events/stream`

Stream Events

#### Path parameters

- `session_id: string`

#### Query parameters

- `"event_deltas[]": optional array of BetaManagedAgentsDeltaType`

  When set, this connection also receives streaming deltas (`event_start`, `event_delta`) while an event is being produced, before the event itself arrives. Deltas are best-effort; when the final event is produced it carries the complete content. A model request that ends early (an error or interrupt) produces no final event — its terminal `span.model_request_end` closes the preview. Accepts one or more event types to preview and may be repeated: `agent.message` streams `content_delta` fragments; `agent.thinking` is start-only — a signal that the agent has begun extended thinking, concluded by the `agent.thinking` event itself. Only previews of the requested event types are sent.

  - `"agent.message"`

  - `"agent.thinking"`

#### Headers

- `"anthropic-version": optional string`

  The version of the Claude API you want to use.

  Read more about versioning and our version history [here](https://platform.claude.com/docs/en/api/versioning?sdk=http).

- `"anthropic-beta": optional array of AnthropicBeta`

  This endpoint is in beta: requests must send `managed-agents-2026-04-01` in this header.

  - `string`

  - `"computer-use-2024-10-22"`

  - `"computer-use-2025-01-24"`

  - `"output-128k-2025-02-19"`

  - `"mcp-client-2025-04-04"`

  - `"mcp-client-2025-11-20"`

  - `"dev-full-thinking-2025-05-14"`

  - `"interleaved-thinking-2025-05-14"`

  - `"code-execution-2025-05-22"`

  - `"context-1m-2025-08-07"`

  - `"context-management-2025-06-27"`

  - `"model-context-window-exceeded-2025-08-26"`

  - `"fast-mode-2026-02-01"`

  - `"output-300k-2026-03-24"`

  - `"user-profiles-2026-03-24"`

  - `"user-profiles-2026-08-18"`

  - `"user-profiles-2026-09-04"`

  - `"advisor-tool-2026-03-01"`

  - `"managed-agents-2026-04-01"`

  - `"dreaming-2026-04-21"`

  - `"thinking-token-count-2026-05-13"`

  - `"server-side-fallback-2026-06-01"`

  - `"server-side-fallback-2026-07-01"`

  - `"fallback-credit-2026-06-01"`

  - `"fallback-credit-2026-07-01"`

  - `"agent-memory-2026-07-22"`

  - `"mid-conversation-tool-changes-2026-07-01"`

  - `"compact-2026-01-12"`

  - `"computer-use-2025-11-24"`

  - `"mcp-tunnels-2026-06-22"`

  - `"structured-outputs-2025-11-13"`

  - `"task-budgets-2026-03-13"`

  - `"thinking-display-updates-2026-08-18"`

  - `"mid-conversation-output-config-2026-07-01"`

  - `"thinking-binding-controls-2026-08-01"`

  - `"mid-conversation-system-clear-at-2026-08-21"`

  - `"compact-2026-09-04"`

  - `"inline-tools-2026-09-15"`

  - `"mcp-client-2026-09-15"`

  - `"ce-plugins-2026-09-01"`

  - `"spend-limit-reads-2026-09-26"`

  - `"telemetry-destinations-2026-08-11"`

  - `"webhooks-2026-10-07"`

  - `"admin-user-sign-out-2026-10-08"`

  - `"message-threads-2026-08-12"`

  - `"analytics-usage-cost-2026-08-24"`

  - `"experimental-claude-tag-2026-10-21"`

  - `"admin-ip-allowlist-2026-10-22"`

  - `"ce-claude-code-managed-settings-2026-10-06"`

  - `"ce-connectors-2026-09-16"`

  - `"ce-project-tags-2026-10-09"`

  - `"efs-2026-10-01"`

  - `"google-managed-data-controls-2026-09-01"`

  - `"mcp-client-2026-11-21"`

  - `"platform-efs-attestation-2026-11-05"`

  - `"resumption-2026-10-08"`

  - `"thinking-display-titles-2026-12-01"`

  - `"user-profiles-billing-2026-10-01"`

- `"anthropic-workspace-id": optional string`

  Optional header to select the Workspace for this request. The value is a Workspace ID (for example, `wrkspc_011CZkZaBF1tNoB5wlCeusgy`).

  Only needed for credentials that can act on more than one Workspace. A credential that belongs to a specific Workspace may omit it; if sent, it must match that Workspace.

#### Returns

- `BetaManagedAgentsStreamSessionEvents = BetaManagedAgentsUserMessageEvent or BetaManagedAgentsUserInterruptEvent or BetaManagedAgentsUserToolConfirmationEvent or 41 more`

  Server-sent event in the session stream.

  - `BetaManagedAgentsUserMessageEvent object`

    A user message event in the session conversation.

    - `type: "user.message"`

    - `id: string`

      Unique identifier for this event.

    - `content: array of BetaManagedAgentsTextBlock or BetaManagedAgentsImageBlock or BetaManagedAgentsDocumentBlock or BetaManagedAgentsRedactedBlock`

      Array of content blocks comprising the user message.

      - `BetaManagedAgentsTextBlock object`

        Regular text content.

        - `type: "text"`

        - `text: string`

          The text content.

          minLength: 1

      - `BetaManagedAgentsImageBlock object`

        Image content specified directly as base64 data or as a reference via a URL.

        - `type: "image"`

        - `source: BetaManagedAgentsBase64ImageSource or BetaManagedAgentsURLImageSource or BetaManagedAgentsFileImageSource`

          The source of the image data.

          - `BetaManagedAgentsBase64ImageSource object`

            Base64-encoded image data.

            - `type: "base64"`

            - `data: string`

              Base64-encoded image data.

              minLength: 1

            - `media_type: string`

              MIME type of the image (e.g., "image/png", "image/jpeg", "image/gif", "image/webp").

              minLength: 1

          - `BetaManagedAgentsURLImageSource object`

            Image referenced by URL.

            - `type: "url"`

            - `url: string`

              URL of the image to fetch.

              minLength: 1

          - `BetaManagedAgentsFileImageSource object`

            Image referenced by file ID.

            - `type: "file"`

            - `file_id: string`

              ID of a previously uploaded file.

              minLength: 1

      - `BetaManagedAgentsDocumentBlock object`

        Document content, either specified directly as base64 data, as text, or as a reference via a URL.

        - `type: "document"`

        - `source: BetaManagedAgentsBase64DocumentSource or BetaManagedAgentsPlainTextDocumentSource or BetaManagedAgentsURLDocumentSource or BetaManagedAgentsFileDocumentSource`

          The source of the document data.

          - `BetaManagedAgentsBase64DocumentSource object`

            Base64-encoded document data.

            - `type: "base64"`

            - `data: string`

              Base64-encoded document data.

              minLength: 1

            - `media_type: string`

              MIME type of the document (e.g., "application/pdf").

              minLength: 1

          - `BetaManagedAgentsPlainTextDocumentSource object`

            Plain text document content.

            - `type: "text"`

            - `data: string`

              The plain text content.

              minLength: 1

            - `media_type: "text/plain"`

              MIME type of the text content. Must be "text/plain".

          - `BetaManagedAgentsURLDocumentSource object`

            Document referenced by URL.

            - `type: "url"`

            - `url: string`

              URL of the document to fetch.

              minLength: 1

          - `BetaManagedAgentsFileDocumentSource object`

            Document referenced by file ID.

            - `type: "file"`

            - `file_id: string`

              ID of a previously uploaded file.

              minLength: 1

        - `context: optional string or null`

          Additional context about the document for the model.

        - `title: optional string or null`

          The title of the document.

      - `BetaManagedAgentsRedactedBlock object`

        Placeholder for content withheld by Anthropic model policy.

        - `type: "redacted"`

    - `processed_at: optional string or null`

      Timestamp when the agent finished processing this message.

      format: date-time

  - `BetaManagedAgentsUserInterruptEvent object`

    An interrupt event that pauses agent execution and returns control to the user.

    - `type: "user.interrupt"`

    - `id: string`

      Unique identifier for this event.

    - `processed_at: optional string or null`

      Timestamp when the interrupt was processed.

      format: date-time

    - `session_thread_id: optional string or null`

      If absent, interrupts every non-archived thread in a multiagent session (or the primary alone in a single-agent session). If present, interrupts only the named thread.

  - `BetaManagedAgentsUserToolConfirmationEvent object`

    A tool confirmation event that approves or denies a pending tool execution.

    - `type: "user.tool_confirmation"`

    - `id: string`

      Unique identifier for this event.

    - `result: "allow" or "deny"`

      The confirmation result: 'allow' or 'deny'.

      - `"allow"`

      - `"deny"`

    - `tool_use_id: string`

      The id of the `agent.tool_use`, `agent.mcp_tool_use` or `agent.custom_tool_use` event this confirmation answers. That event has `evaluated_permission` `ask`. A `session.status_idle` [event's](https://platform.claude.com/docs/en/api/beta/sessions/events/list?sdk=http#beta_managed_agents_session_requires_action.event_ids) `stop_reason.event_ids` field can also list the id, but that event can come much later, or never.

    - `deny_message: optional string or null`

      Optional message providing context for a 'deny' decision. Only allowed when result is 'deny'.

      maxLength: 10000

    - `processed_at: optional string or null`

      Timestamp when the confirmation was processed.

      format: date-time

    - `session_thread_id: optional string or null`

      Set by the server to the subagent thread this confirmation was routed to. Omitted when it was routed to the primary thread.

  - `BetaManagedAgentsUserCustomToolResultEvent object`

    Event sent by the client providing the result of a custom tool execution.

    - `type: "user.custom_tool_result"`

    - `id: string`

      Unique identifier for this event.

    - `custom_tool_use_id: string`

      The id of the `agent.custom_tool_use` event this result corresponds to. A `session.status_idle` [event's](https://platform.claude.com/docs/en/api/beta/sessions/events/list?sdk=http#beta_managed_agents_session_requires_action.event_ids) `stop_reason.event_ids` field can also list the id, but that event can come much later, or never.

    - `content: optional array of BetaManagedAgentsTextBlock or BetaManagedAgentsImageBlock or BetaManagedAgentsDocumentBlock or BetaManagedAgentsSearchResultBlock`

      The result content returned by the tool.

      - `BetaManagedAgentsTextBlock object`

        Regular text content.

      - `BetaManagedAgentsImageBlock object`

        Image content specified directly as base64 data or as a reference via a URL.

      - `BetaManagedAgentsDocumentBlock object`

        Document content, either specified directly as base64 data, as text, or as a reference via a URL.

      - `BetaManagedAgentsSearchResultBlock object`

        A block containing a web search result.

        - `type: "search_result"`

        - `citations: BetaManagedAgentsSearchResultCitations`

          Citation settings for this search result.

          - `enabled: boolean`

            Whether citations are enabled for this search result.

        - `content: array of BetaManagedAgentsSearchResultContent`

          Array of text content blocks from the search result.

          - `type: "text"`

          - `text: string`

            The text content.

            minLength: 1

        - `source: string`

          The URL source of the search result.

          minLength: 1

        - `title: string`

          The title of the search result.

          minLength: 1

    - `is_error: optional boolean or null`

      Whether the tool execution resulted in an error.

    - `processed_at: optional string or null`

      Timestamp when this result was processed.

      format: date-time

    - `session_thread_id: optional string or null`

      Set by the server to the subagent thread this result was routed to. Omitted when it was routed to the primary thread.

  - `BetaManagedAgentsAgentCustomToolUseEvent object`

    Event emitted when the agent calls a custom tool. When `evaluated_permission` is present, act on it as soon as this event arrives, without waiting for `session.status_idle`: on `allow`, run the tool and send `user.custom_tool_result`; on `ask`, send `user.tool_confirmation`; on `deny`, do not run the tool. The session stays `running` while it has other work to do, so an idle event for this call can come much later, or never. When `evaluated_permission` is absent, no decision is shown and the server may have refused the call: run it only once a `session.status_idle` lists its id in `stop_reason.event_ids`, even if that takes a long time or never happens. In either case, the server can close a call before the client answers it, for example at an interrupt: a result for this event's id that the client did not send then appears on the thread that made the call. The call is then over: do not start the tool, stop it if it is running, and send nothing more for this id.

    - `type: "agent.custom_tool_use"`

    - `id: string`

      Unique identifier for this event.

    - `input: map[unknown]`

      Input parameters for the tool call.

    - `name: string`

      Name of the custom tool being called.

    - `processed_at: string`

      Timestamp when this tool use was processed.

      format: date-time

    - `evaluated_permission: optional BetaManagedAgentsAgentEvaluatedPermission`

      The server's permission decision for this call. allow: the call waits for the client to run the tool and send `user.custom_tool_result`. ask: the call waits for a `user.tool_confirmation` naming this event's id; if the client allows the call, it then runs the tool and sends `user.custom_tool_result` for the same id, and no new `agent.custom_tool_use` event comes for it. deny: the call is not for the client to run; the server closes it with an error result itself, and any result the client sends for this id has no effect. Can be absent, for example on events recorded before custom tools carried a permission policy. An absent value is not a decision, and the server may have refused the call: run such a call only once a `session.status_idle` lists its id in `stop_reason.event_ids`. If `evaluated_permission` is present, do not wait for an idle event.

      - `"allow"`

      - `"ask"`

      - `"deny"`

    - `evaluation: optional BetaManagedAgentsAgentToolEvaluation`

      Which resolved permission_policy produced evaluated_permission: always_allow, always_ask, or auto (with the server's per-invocation judgement). Absent when evaluated_permission is absent, and when the server refused the call before any policy applied (for example, the tool was removed from the session); such a refusal has evaluated_permission deny.

      - `BetaManagedAgentsAgentToolEvaluationAlwaysAllow object`

        The resolved permission_policy was always_allow; accompanies evaluated_permission "allow".

        - `type: "always_allow"`

      - `BetaManagedAgentsAgentToolEvaluationAlwaysAsk object`

        The resolved permission_policy was always_ask; accompanies evaluated_permission "ask".

        - `type: "always_ask"`

      - `BetaManagedAgentsAgentToolEvaluationAuto object`

        The resolved permission_policy was auto: the server judged this invocation individually.

        - `type: "auto"`

        - `evaluated_permission: BetaManagedAgentsAgentAutoEvaluatedPermission`

          The server's judgement for this invocation.

          - `BetaManagedAgentsAgentAutoEvaluatedPermissionAllow object`

            The server judged the invocation safe to execute without client approval.

            - `type: "allow"`

          - `BetaManagedAgentsAgentAutoEvaluatedPermissionAsk object`

            The server reached no judgement; the invocation is held for client approval.

            - `type: "ask"`

            - `reason_code: string`

              The judgement's grounds in registry-bound terms, for client branching and audit rather than end-user display. Open registry; currently "indeterminate" (no judgement was reached). Clients must tolerate values outside this set.

              maxLength: 64

          - `BetaManagedAgentsAgentAutoEvaluatedPermissionDeny object`

            The server judged the invocation high-risk, or reached no judgement and did not hold it for client approval (for example, because the organization is out of credits or has reached a spend limit): it is not executed, and an error tool result is appended in its place.

            - `type: "deny"`

            - `reason_code: string`

              The judgement's grounds in registry-bound terms. Open registry; currently "high_risk" (judged high-risk; the call does not run) and "indeterminate" (no judgement was reached; the call does not run). Clients must tolerate values outside this set.

              maxLength: 64

    - `session_thread_id: optional string or null`

      When set, this event was cross-posted from a subagent's thread to surface its custom tool use on the primary thread's stream. Empty on the thread's own events. Informational only: the server routes the matching `user.custom_tool_result` by `custom_tool_use_id`, so clients do not send it back.

  - `BetaManagedAgentsAgentMessageEvent object`

    An agent response event in the session conversation.

    - `type: "agent.message"`

    - `id: string`

      Unique identifier for this event.

    - `content: array of BetaManagedAgentsTextBlock or BetaManagedAgentsRedactedBlock`

      Array of text blocks comprising the agent response.

      - `BetaManagedAgentsTextBlock object`

        Regular text content.

      - `BetaManagedAgentsRedactedBlock object`

        Placeholder for content withheld by Anthropic model policy.

    - `processed_at: string`

      Timestamp when this response was generated.

      format: date-time

  - `BetaManagedAgentsAgentThinkingEvent object`

    Indicates the agent is making forward progress via extended thinking. A progress signal, not a content carrier.

    - `type: "agent.thinking"`

    - `id: string`

      Unique identifier for this event.

    - `processed_at: string`

      Timestamp when this thinking was produced.

      format: date-time

  - `BetaManagedAgentsAgentMCPToolUseEvent object`

    Event emitted when the agent invokes a tool provided by an MCP server.

    - `type: "agent.mcp_tool_use"`

    - `id: string`

      Unique identifier for this event.

    - `input: map[unknown]`

      Input parameters for the tool call.

    - `mcp_server_name: string`

      Name of the MCP server providing the tool.

    - `name: string`

      Name of the MCP tool being used.

    - `processed_at: string`

      Timestamp when this event was processed.

      format: date-time

    - `evaluated_permission: optional BetaManagedAgentsAgentEvaluatedPermission`

      The evaluated permission policy for this tool invocation.

    - `evaluation: optional BetaManagedAgentsAgentToolEvaluation`

      Which resolved permission_policy produced evaluated_permission: always_allow, always_ask, or auto (with the server's per-invocation judgement). Absent only when the server refused the call before any policy applied (for example, the named tool is not enabled in the session); such a refusal has evaluated_permission deny. An event recorded before this field existed reads as the arm its evaluated_permission implies (always_allow for allow, always_ask for ask).

    - `session_thread_id: optional string or null`

      When set, this event was cross-posted from a subagent's thread to surface its permission request on the primary thread's stream. Empty on the thread's own events. Informational only: the server routes the matching `user.tool_confirmation` by `tool_use_id`, so clients do not send it back.

  - `BetaManagedAgentsAgentMCPToolResultEvent object`

    Event representing the result of an MCP tool execution.

    - `type: "agent.mcp_tool_result"`

    - `id: string`

      Unique identifier for this event.

    - `mcp_tool_use_id: string`

      The id of the `agent.mcp_tool_use` event this result corresponds to.

    - `processed_at: string`

      Timestamp when this event was processed.

      format: date-time

    - `content: optional array of BetaManagedAgentsTextBlock or BetaManagedAgentsImageBlock or BetaManagedAgentsDocumentBlock or BetaManagedAgentsSearchResultBlock`

      The result content returned by the tool.

      - `BetaManagedAgentsTextBlock object`

        Regular text content.

      - `BetaManagedAgentsImageBlock object`

        Image content specified directly as base64 data or as a reference via a URL.

      - `BetaManagedAgentsDocumentBlock object`

        Document content, either specified directly as base64 data, as text, or as a reference via a URL.

      - `BetaManagedAgentsSearchResultBlock object`

        A block containing a web search result.

    - `is_error: optional boolean or null`

      Whether the tool execution resulted in an error.

  - `BetaManagedAgentsAgentToolUseEvent object`

    Event emitted when the agent invokes a built-in agent tool.

    - `type: "agent.tool_use"`

    - `id: string`

      Unique identifier for this event.

    - `input: map[unknown]`

      Input parameters for the tool call.

    - `name: string`

      Name of the agent tool being used.

    - `processed_at: string`

      Timestamp when this event was processed.

      format: date-time

    - `evaluated_permission: optional BetaManagedAgentsAgentEvaluatedPermission`

      The evaluated permission policy for this tool invocation.

    - `evaluation: optional BetaManagedAgentsAgentToolEvaluation`

      Which resolved permission_policy produced evaluated_permission: always_allow, always_ask, or auto (with the server's per-invocation judgement). Absent only when the server refused the call before any policy applied (for example, the named tool is not enabled in the session); such a refusal has evaluated_permission deny. An event recorded before this field existed reads as the arm its evaluated_permission implies (always_allow for allow, always_ask for ask).

    - `session_thread_id: optional string or null`

      When set, this event was cross-posted from a subagent's thread to surface its permission request on the primary thread's stream. Empty on the thread's own events. Informational only: the server routes the matching `user.tool_confirmation` or `user.tool_result` by `tool_use_id`, so clients do not send it back.

  - `BetaManagedAgentsAgentToolResultEvent object`

    Event representing the result of an agent tool execution.

    - `type: "agent.tool_result"`

    - `id: string`

      Unique identifier for this event.

    - `processed_at: string`

      Timestamp when this event was processed.

      format: date-time

    - `tool_use_id: string`

      The id of the `agent.tool_use` event this result corresponds to.

    - `content: optional array of BetaManagedAgentsTextBlock or BetaManagedAgentsImageBlock or BetaManagedAgentsDocumentBlock or BetaManagedAgentsSearchResultBlock`

      The result content returned by the tool.

      - `BetaManagedAgentsTextBlock object`

        Regular text content.

      - `BetaManagedAgentsImageBlock object`

        Image content specified directly as base64 data or as a reference via a URL.

      - `BetaManagedAgentsDocumentBlock object`

        Document content, either specified directly as base64 data, as text, or as a reference via a URL.

      - `BetaManagedAgentsSearchResultBlock object`

        A block containing a web search result.

    - `is_error: optional boolean or null`

      Whether the tool execution resulted in an error.

  - `BetaManagedAgentsAgentThreadMessageReceivedEvent object`

    Delivery event written to the target thread's input stream when an agent-to-agent message arrives.

    - `type: "agent.thread_message_received"`

    - `id: string`

      Unique identifier for this event.

    - `content: array of BetaManagedAgentsTextBlock or BetaManagedAgentsImageBlock or BetaManagedAgentsDocumentBlock or BetaManagedAgentsRedactedBlock`

      Message content blocks.

      - `BetaManagedAgentsTextBlock object`

        Regular text content.

      - `BetaManagedAgentsImageBlock object`

        Image content specified directly as base64 data or as a reference via a URL.

      - `BetaManagedAgentsDocumentBlock object`

        Document content, either specified directly as base64 data, as text, or as a reference via a URL.

      - `BetaManagedAgentsRedactedBlock object`

        Placeholder for content withheld by Anthropic model policy.

    - `from_session_thread_id: string`

      Public `sthr_` ID of the thread that sent the message.

    - `processed_at: string`

      Timestamp when the message was received.

      format: date-time

    - `from_agent_name: optional string or null`

      Name of the callable agent this message came from. Absent when received from the primary agent.

  - `BetaManagedAgentsAgentThreadMessageSentEvent object`

    Observability event emitted to the sender's output stream when an agent-to-agent message is sent.

    - `type: "agent.thread_message_sent"`

    - `id: string`

      Unique identifier for this event.

    - `content: array of BetaManagedAgentsTextBlock or BetaManagedAgentsImageBlock or BetaManagedAgentsDocumentBlock or BetaManagedAgentsRedactedBlock`

      Message content blocks.

      - `BetaManagedAgentsTextBlock object`

        Regular text content.

      - `BetaManagedAgentsImageBlock object`

        Image content specified directly as base64 data or as a reference via a URL.

      - `BetaManagedAgentsDocumentBlock object`

        Document content, either specified directly as base64 data, as text, or as a reference via a URL.

      - `BetaManagedAgentsRedactedBlock object`

        Placeholder for content withheld by Anthropic model policy.

    - `processed_at: string`

      Timestamp when the message was sent.

      format: date-time

    - `to_session_thread_id: string`

      Public `sthr_` ID of the thread the message was sent to.

    - `to_agent_name: optional string or null`

      Name of the callable agent this message was sent to. Absent when sent to the primary agent.

  - `BetaManagedAgentsAgentThreadContextCompactedEvent object`

    Indicates that context compaction (summarization) occurred during the session.

    - `type: "agent.thread_context_compacted"`

    - `id: string`

      Unique identifier for this event.

    - `processed_at: string`

      Timestamp when compaction was processed.

      format: date-time

  - `BetaManagedAgentsSessionErrorEvent object`

    An error event indicating a problem occurred during session execution.

    - `type: "session.error"`

    - `id: string`

      Unique identifier for this event.

    - `error: BetaManagedAgentsUnknownErrorObject or BetaManagedAgentsModelOverloadedErrorObject or BetaManagedAgentsModelRateLimitedErrorObject or 17 more`

      - `BetaManagedAgentsUnknownErrorObject object`

        An unknown or unexpected error occurred during session execution. A fallback variant; clients that don't recognize a new error code can match on `retry_status` and `message` alone.

        - `type: "unknown_error"`

        - `message: string`

          Human-readable error description.

        - `retry_status: BetaManagedAgentsRetryStatusRetrying or BetaManagedAgentsRetryStatusExhausted or BetaManagedAgentsRetryStatusTerminal`

          What the client should do next.

          - `BetaManagedAgentsRetryStatusRetrying object`

            The server is retrying automatically. Client should wait; the same error type may fire again as retrying, then once as exhausted when the retry budget runs out.

            - `type: "retrying"`

          - `BetaManagedAgentsRetryStatusExhausted object`

            This turn is dead and the session returns to idle. Client may send a new prompt. User messages that the agent has not yet read stay queued for a later turn. If the session has `async_tools` enabled, it can stay `running` with no time limit. The client can send a new prompt before it goes idle, which can end open tool calls. It can also go idle with `requires_action` if a tool call still waits on the client.

            - `type: "exhausted"`

          - `BetaManagedAgentsRetryStatusTerminal object`

            The session encountered a terminal error and will transition to `terminated` state.

            - `type: "terminal"`

      - `BetaManagedAgentsModelOverloadedErrorObject object`

        The model is currently overloaded. Emitted after automatic retries are exhausted.

        - `type: "model_overloaded_error"`

        - `message: string`

          Human-readable error description.

        - `retry_status: BetaManagedAgentsRetryStatusRetrying or BetaManagedAgentsRetryStatusExhausted or BetaManagedAgentsRetryStatusTerminal`

          What the client should do next.

          - `BetaManagedAgentsRetryStatusRetrying object`

            The server is retrying automatically. Client should wait; the same error type may fire again as retrying, then once as exhausted when the retry budget runs out.

          - `BetaManagedAgentsRetryStatusExhausted object`

            This turn is dead and the session returns to idle. Client may send a new prompt. User messages that the agent has not yet read stay queued for a later turn. If the session has `async_tools` enabled, it can stay `running` with no time limit. The client can send a new prompt before it goes idle, which can end open tool calls. It can also go idle with `requires_action` if a tool call still waits on the client.

          - `BetaManagedAgentsRetryStatusTerminal object`

            The session encountered a terminal error and will transition to `terminated` state.

      - `BetaManagedAgentsModelRateLimitedErrorObject object`

        The model request was rate-limited.

        - `type: "model_rate_limited_error"`

        - `message: string`

          Human-readable error description.

        - `retry_status: BetaManagedAgentsRetryStatusRetrying or BetaManagedAgentsRetryStatusExhausted or BetaManagedAgentsRetryStatusTerminal`

          What the client should do next.

          - `BetaManagedAgentsRetryStatusRetrying object`

            The server is retrying automatically. Client should wait; the same error type may fire again as retrying, then once as exhausted when the retry budget runs out.

          - `BetaManagedAgentsRetryStatusExhausted object`

            This turn is dead and the session returns to idle. Client may send a new prompt. User messages that the agent has not yet read stay queued for a later turn. If the session has `async_tools` enabled, it can stay `running` with no time limit. The client can send a new prompt before it goes idle, which can end open tool calls. It can also go idle with `requires_action` if a tool call still waits on the client.

          - `BetaManagedAgentsRetryStatusTerminal object`

            The session encountered a terminal error and will transition to `terminated` state.

      - `BetaManagedAgentsModelRequestFailedErrorObject object`

        A model request failed for a reason other than overload or rate-limiting.

        - `type: "model_request_failed_error"`

        - `message: string`

          Human-readable error description.

        - `retry_status: BetaManagedAgentsRetryStatusRetrying or BetaManagedAgentsRetryStatusExhausted or BetaManagedAgentsRetryStatusTerminal`

          What the client should do next.

          - `BetaManagedAgentsRetryStatusRetrying object`

            The server is retrying automatically. Client should wait; the same error type may fire again as retrying, then once as exhausted when the retry budget runs out.

          - `BetaManagedAgentsRetryStatusExhausted object`

            This turn is dead and the session returns to idle. Client may send a new prompt. User messages that the agent has not yet read stay queued for a later turn. If the session has `async_tools` enabled, it can stay `running` with no time limit. The client can send a new prompt before it goes idle, which can end open tool calls. It can also go idle with `requires_action` if a tool call still waits on the client.

          - `BetaManagedAgentsRetryStatusTerminal object`

            The session encountered a terminal error and will transition to `terminated` state.

      - `BetaManagedAgentsMCPConnectionFailedErrorObject object`

        Failed to connect to an MCP server.

        - `type: "mcp_connection_failed_error"`

        - `mcp_server_name: string`

          Name of the MCP server that failed to connect.

        - `message: string`

          Human-readable error description.

        - `retry_status: BetaManagedAgentsRetryStatusRetrying or BetaManagedAgentsRetryStatusExhausted or BetaManagedAgentsRetryStatusTerminal`

          What the client should do next.

          - `BetaManagedAgentsRetryStatusRetrying object`

            The server is retrying automatically. Client should wait; the same error type may fire again as retrying, then once as exhausted when the retry budget runs out.

          - `BetaManagedAgentsRetryStatusExhausted object`

            This turn is dead and the session returns to idle. Client may send a new prompt. User messages that the agent has not yet read stay queued for a later turn. If the session has `async_tools` enabled, it can stay `running` with no time limit. The client can send a new prompt before it goes idle, which can end open tool calls. It can also go idle with `requires_action` if a tool call still waits on the client.

          - `BetaManagedAgentsRetryStatusTerminal object`

            The session encountered a terminal error and will transition to `terminated` state.

      - `BetaManagedAgentsMCPAuthenticationFailedErrorObject object`

        Authentication to an MCP server failed.

        - `type: "mcp_authentication_failed_error"`

        - `mcp_server_name: string`

          Name of the MCP server that failed authentication.

        - `message: string`

          Human-readable error description.

        - `retry_status: BetaManagedAgentsRetryStatusRetrying or BetaManagedAgentsRetryStatusExhausted or BetaManagedAgentsRetryStatusTerminal`

          What the client should do next.

          - `BetaManagedAgentsRetryStatusRetrying object`

            The server is retrying automatically. Client should wait; the same error type may fire again as retrying, then once as exhausted when the retry budget runs out.

          - `BetaManagedAgentsRetryStatusExhausted object`

            This turn is dead and the session returns to idle. Client may send a new prompt. User messages that the agent has not yet read stay queued for a later turn. If the session has `async_tools` enabled, it can stay `running` with no time limit. The client can send a new prompt before it goes idle, which can end open tool calls. It can also go idle with `requires_action` if a tool call still waits on the client.

          - `BetaManagedAgentsRetryStatusTerminal object`

            The session encountered a terminal error and will transition to `terminated` state.

      - `BetaManagedAgentsBillingErrorObject object`

        The caller's organization or workspace cannot make model requests — out of credits or spend limit reached. Retrying with the same credentials will not succeed; the caller must resolve the billing state.

        - `type: "billing_error"`

        - `message: string`

          Human-readable error description.

        - `retry_status: BetaManagedAgentsRetryStatusRetrying or BetaManagedAgentsRetryStatusExhausted or BetaManagedAgentsRetryStatusTerminal`

          What the client should do next.

          - `BetaManagedAgentsRetryStatusRetrying object`

            The server is retrying automatically. Client should wait; the same error type may fire again as retrying, then once as exhausted when the retry budget runs out.

          - `BetaManagedAgentsRetryStatusExhausted object`

            This turn is dead and the session returns to idle. Client may send a new prompt. User messages that the agent has not yet read stay queued for a later turn. If the session has `async_tools` enabled, it can stay `running` with no time limit. The client can send a new prompt before it goes idle, which can end open tool calls. It can also go idle with `requires_action` if a tool call still waits on the client.

          - `BetaManagedAgentsRetryStatusTerminal object`

            The session encountered a terminal error and will transition to `terminated` state.

      - `BetaManagedAgentsCredentialHostUnreachableErrorObject object`

        An `environment_variable` credential's `auth.networking.allowed_hosts` includes a host the environment's network policy does not permit.

        - `type: "credential_host_unreachable_error"`

        - `credential_id: string`

          ID of the affected credential.

        - `message: string`

          Human-readable error description.

        - `retry_status: BetaManagedAgentsRetryStatusRetrying or BetaManagedAgentsRetryStatusExhausted or BetaManagedAgentsRetryStatusTerminal`

          What the client should do next.

          - `BetaManagedAgentsRetryStatusRetrying object`

            The server is retrying automatically. Client should wait; the same error type may fire again as retrying, then once as exhausted when the retry budget runs out.

          - `BetaManagedAgentsRetryStatusExhausted object`

            This turn is dead and the session returns to idle. Client may send a new prompt. User messages that the agent has not yet read stay queued for a later turn. If the session has `async_tools` enabled, it can stay `running` with no time limit. The client can send a new prompt before it goes idle, which can end open tool calls. It can also go idle with `requires_action` if a tool call still waits on the client.

          - `BetaManagedAgentsRetryStatusTerminal object`

            The session encountered a terminal error and will transition to `terminated` state.

        - `vault_id: string`

          ID of the vault containing the affected credential.

      - `BetaManagedAgentsToolUseLimitReachedErrorObject object`

        The turn stopped at one of two limits on tool use, not because a request failed. One limit is on tool-use rounds (one model response that calls tools, plus running those tools, is one round). The other is on model responses in a row that each request a single tool call and are cut off by the model's output or context limit before the call is complete. None of those calls runs. `message` states the limit that applied. The thread goes idle with `stop_reason: retries_exhausted` (a child thread then terminates); the next `user.message` starts a new turn. If the session has `async_tools` enabled, the thread can stay `running` first. It can also go idle with `requires_action`, without terminating, if a tool call still waits on the client.

        - `type: "tool_use_limit_reached_error"`

        - `message: string`

          Human-readable error description.

        - `retry_status: BetaManagedAgentsRetryStatusRetrying or BetaManagedAgentsRetryStatusExhausted or BetaManagedAgentsRetryStatusTerminal`

          What the client should do next.

          - `BetaManagedAgentsRetryStatusRetrying object`

            The server is retrying automatically. Client should wait; the same error type may fire again as retrying, then once as exhausted when the retry budget runs out.

          - `BetaManagedAgentsRetryStatusExhausted object`

            This turn is dead and the session returns to idle. Client may send a new prompt. User messages that the agent has not yet read stay queued for a later turn. If the session has `async_tools` enabled, it can stay `running` with no time limit. The client can send a new prompt before it goes idle, which can end open tool calls. It can also go idle with `requires_action` if a tool call still waits on the client.

          - `BetaManagedAgentsRetryStatusTerminal object`

            The session encountered a terminal error and will transition to `terminated` state.

      - `BetaManagedAgentsCompactionLimitReachedErrorObject object`

        The turn stopped because the context was compacted the maximum number of times in a row without the model producing a message or a tool call, not because a request failed. The thread goes idle with `stop_reason: retries_exhausted` (a child thread then terminates); the next `user.message` starts a new turn. If the session has `async_tools` enabled, the thread can stay `running` first. It can also go idle with `requires_action`, without terminating, if a tool call still waits on the client.

        - `type: "compaction_limit_reached_error"`

        - `message: string`

          Human-readable error description.

        - `retry_status: BetaManagedAgentsRetryStatusRetrying or BetaManagedAgentsRetryStatusExhausted or BetaManagedAgentsRetryStatusTerminal`

          What the client should do next.

          - `BetaManagedAgentsRetryStatusRetrying object`

            The server is retrying automatically. Client should wait; the same error type may fire again as retrying, then once as exhausted when the retry budget runs out.

          - `BetaManagedAgentsRetryStatusExhausted object`

            This turn is dead and the session returns to idle. Client may send a new prompt. User messages that the agent has not yet read stay queued for a later turn. If the session has `async_tools` enabled, it can stay `running` with no time limit. The client can send a new prompt before it goes idle, which can end open tool calls. It can also go idle with `requires_action` if a tool call still waits on the client.

          - `BetaManagedAgentsRetryStatusTerminal object`

            The session encountered a terminal error and will transition to `terminated` state.

      - `BetaManagedAgentsRepositoryAuthenticationErrorObject object`

        The repository host rejected the credentials, or required credentials and received none.

        - `type: "repository_authentication_error"`

        - `message: string`

          Human-readable error description.

        - `repository_url: string or null`

          URL of the repository that could not be cloned. Null when it could not be identified.

        - `retry_status: BetaManagedAgentsRetryStatusRetrying or BetaManagedAgentsRetryStatusExhausted or BetaManagedAgentsRetryStatusTerminal`

          What the client should do next. Always `retrying`: the session keeps running without the repository.

          - `BetaManagedAgentsRetryStatusRetrying object`

            The server is retrying automatically. Client should wait; the same error type may fire again as retrying, then once as exhausted when the retry budget runs out.

          - `BetaManagedAgentsRetryStatusExhausted object`

            This turn is dead and the session returns to idle. Client may send a new prompt. User messages that the agent has not yet read stay queued for a later turn. If the session has `async_tools` enabled, it can stay `running` with no time limit. The client can send a new prompt before it goes idle, which can end open tool calls. It can also go idle with `requires_action` if a tool call still waits on the client.

          - `BetaManagedAgentsRetryStatusTerminal object`

            The session encountered a terminal error and will transition to `terminated` state.

      - `BetaManagedAgentsRepositoryForbiddenErrorObject object`

        The repository host refused access to the repository.

        - `type: "repository_forbidden_error"`

        - `message: string`

          Human-readable error description.

        - `repository_url: string or null`

          URL of the repository that could not be cloned. Null when it could not be identified.

        - `retry_status: BetaManagedAgentsRetryStatusRetrying or BetaManagedAgentsRetryStatusExhausted or BetaManagedAgentsRetryStatusTerminal`

          What the client should do next. Always `retrying`: the session keeps running without the repository.

          - `BetaManagedAgentsRetryStatusRetrying object`

            The server is retrying automatically. Client should wait; the same error type may fire again as retrying, then once as exhausted when the retry budget runs out.

          - `BetaManagedAgentsRetryStatusExhausted object`

            This turn is dead and the session returns to idle. Client may send a new prompt. User messages that the agent has not yet read stay queued for a later turn. If the session has `async_tools` enabled, it can stay `running` with no time limit. The client can send a new prompt before it goes idle, which can end open tool calls. It can also go idle with `requires_action` if a tool call still waits on the client.

          - `BetaManagedAgentsRetryStatusTerminal object`

            The session encountered a terminal error and will transition to `terminated` state.

      - `BetaManagedAgentsRepositoryNotFoundErrorObject object`

        The repository host reported the repository as not found.

        - `type: "repository_not_found_error"`

        - `message: string`

          Human-readable error description.

        - `repository_url: string or null`

          URL of the repository that could not be cloned. Null when it could not be identified.

        - `retry_status: BetaManagedAgentsRetryStatusRetrying or BetaManagedAgentsRetryStatusExhausted or BetaManagedAgentsRetryStatusTerminal`

          What the client should do next. Always `retrying`: the session keeps running without the repository.

          - `BetaManagedAgentsRetryStatusRetrying object`

            The server is retrying automatically. Client should wait; the same error type may fire again as retrying, then once as exhausted when the retry budget runs out.

          - `BetaManagedAgentsRetryStatusExhausted object`

            This turn is dead and the session returns to idle. Client may send a new prompt. User messages that the agent has not yet read stay queued for a later turn. If the session has `async_tools` enabled, it can stay `running` with no time limit. The client can send a new prompt before it goes idle, which can end open tool calls. It can also go idle with `requires_action` if a tool call still waits on the client.

          - `BetaManagedAgentsRetryStatusTerminal object`

            The session encountered a terminal error and will transition to `terminated` state.

      - `BetaManagedAgentsRepositoryCheckoutErrorObject object`

        The requested branch or commit does not exist in the repository.

        - `type: "repository_checkout_error"`

        - `message: string`

          Human-readable error description.

        - `repository_url: string or null`

          URL of the repository that could not be cloned. Null when it could not be identified.

        - `retry_status: BetaManagedAgentsRetryStatusRetrying or BetaManagedAgentsRetryStatusExhausted or BetaManagedAgentsRetryStatusTerminal`

          What the client should do next. Always `retrying`: the session keeps running without the repository.

          - `BetaManagedAgentsRetryStatusRetrying object`

            The server is retrying automatically. Client should wait; the same error type may fire again as retrying, then once as exhausted when the retry budget runs out.

          - `BetaManagedAgentsRetryStatusExhausted object`

            This turn is dead and the session returns to idle. Client may send a new prompt. User messages that the agent has not yet read stay queued for a later turn. If the session has `async_tools` enabled, it can stay `running` with no time limit. The client can send a new prompt before it goes idle, which can end open tool calls. It can also go idle with `requires_action` if a tool call still waits on the client.

          - `BetaManagedAgentsRetryStatusTerminal object`

            The session encountered a terminal error and will transition to `terminated` state.

      - `BetaManagedAgentsRepositoryCloneErrorObject object`

        The repository could not be cloned.

        - `type: "repository_clone_error"`

        - `message: string`

          Human-readable error description.

        - `repository_url: string or null`

          URL of the repository that could not be cloned. Null when it could not be identified.

        - `retry_status: BetaManagedAgentsRetryStatusRetrying or BetaManagedAgentsRetryStatusExhausted or BetaManagedAgentsRetryStatusTerminal`

          What the client should do next. Always `retrying`: the session keeps running without the repository.

          - `BetaManagedAgentsRetryStatusRetrying object`

            The server is retrying automatically. Client should wait; the same error type may fire again as retrying, then once as exhausted when the retry budget runs out.

          - `BetaManagedAgentsRetryStatusExhausted object`

            This turn is dead and the session returns to idle. Client may send a new prompt. User messages that the agent has not yet read stay queued for a later turn. If the session has `async_tools` enabled, it can stay `running` with no time limit. The client can send a new prompt before it goes idle, which can end open tool calls. It can also go idle with `requires_action` if a tool call still waits on the client.

          - `BetaManagedAgentsRetryStatusTerminal object`

            The session encountered a terminal error and will transition to `terminated` state.

      - `BetaManagedAgentsMediaDownloadFailedErrorObject object`

        The agent went on without an image or document, because its URL could not be downloaded.

        - `type: "media_download_failed_error"`

        - `content_index: number or null`

          The block's zero-based position in that event's `content`. Null when the position is not known.

          format: int32

        - `event_id: string or null`

          The `id` of the event whose `content` holds the block. Null when the event is not known.

        - `message: string`

          Human-readable error description.

        - `retry_status: BetaManagedAgentsRetryStatusRetrying or BetaManagedAgentsRetryStatusExhausted or BetaManagedAgentsRetryStatusTerminal`

          What the client should do next. Always `retrying`: the session keeps running without the content block.

          - `BetaManagedAgentsRetryStatusRetrying object`

            The server is retrying automatically. Client should wait; the same error type may fire again as retrying, then once as exhausted when the retry budget runs out.

          - `BetaManagedAgentsRetryStatusExhausted object`

            This turn is dead and the session returns to idle. Client may send a new prompt. User messages that the agent has not yet read stay queued for a later turn. If the session has `async_tools` enabled, it can stay `running` with no time limit. The client can send a new prompt before it goes idle, which can end open tool calls. It can also go idle with `requires_action` if a tool call still waits on the client.

          - `BetaManagedAgentsRetryStatusTerminal object`

            The session encountered a terminal error and will transition to `terminated` state.

      - `BetaManagedAgentsMediaProcessingFailedErrorObject object`

        The agent went on without an image or document, because its content could not be read.

        - `type: "media_processing_failed_error"`

        - `content_index: number or null`

          The block's zero-based position in that event's `content`. Null when the position is not known.

          format: int32

        - `event_id: string or null`

          The `id` of the event whose `content` holds the block. Null when the event is not known.

        - `message: string`

          Human-readable error description.

        - `retry_status: BetaManagedAgentsRetryStatusRetrying or BetaManagedAgentsRetryStatusExhausted or BetaManagedAgentsRetryStatusTerminal`

          What the client should do next. Always `retrying`: the session keeps running without the content block.

          - `BetaManagedAgentsRetryStatusRetrying object`

            The server is retrying automatically. Client should wait; the same error type may fire again as retrying, then once as exhausted when the retry budget runs out.

          - `BetaManagedAgentsRetryStatusExhausted object`

            This turn is dead and the session returns to idle. Client may send a new prompt. User messages that the agent has not yet read stay queued for a later turn. If the session has `async_tools` enabled, it can stay `running` with no time limit. The client can send a new prompt before it goes idle, which can end open tool calls. It can also go idle with `requires_action` if a tool call still waits on the client.

          - `BetaManagedAgentsRetryStatusTerminal object`

            The session encountered a terminal error and will transition to `terminated` state.

      - `BetaManagedAgentsImageDimensionsTooLargeErrorObject object`

        The agent went on without an image, because its width or height is over the limit. The limit is lower on a model request with many images.

        - `type: "image_dimensions_too_large_error"`

        - `content_index: number or null`

          The block's zero-based position in that event's `content`. Null when the position is not known.

          format: int32

        - `event_id: string or null`

          The `id` of the event whose `content` holds the block. Null when the event is not known.

        - `message: string`

          Human-readable error description.

        - `retry_status: BetaManagedAgentsRetryStatusRetrying or BetaManagedAgentsRetryStatusExhausted or BetaManagedAgentsRetryStatusTerminal`

          What the client should do next. Always `retrying`: the session keeps running without the content block.

          - `BetaManagedAgentsRetryStatusRetrying object`

            The server is retrying automatically. Client should wait; the same error type may fire again as retrying, then once as exhausted when the retry budget runs out.

          - `BetaManagedAgentsRetryStatusExhausted object`

            This turn is dead and the session returns to idle. Client may send a new prompt. User messages that the agent has not yet read stay queued for a later turn. If the session has `async_tools` enabled, it can stay `running` with no time limit. The client can send a new prompt before it goes idle, which can end open tool calls. It can also go idle with `requires_action` if a tool call still waits on the client.

          - `BetaManagedAgentsRetryStatusTerminal object`

            The session encountered a terminal error and will transition to `terminated` state.

      - `BetaManagedAgentsFileNotFoundErrorObject object`

        The agent went on without an image or document, because its File no longer exists or the session cannot access it.

        - `type: "file_not_found_error"`

        - `content_index: number or null`

          The block's zero-based position in that event's `content`. Null when the position is not known.

          format: int32

        - `event_id: string or null`

          The `id` of the event whose `content` holds the block. Null when the event is not known.

        - `message: string`

          Human-readable error description.

        - `retry_status: BetaManagedAgentsRetryStatusRetrying or BetaManagedAgentsRetryStatusExhausted or BetaManagedAgentsRetryStatusTerminal`

          What the client should do next. Always `retrying`: the session keeps running without the content block.

          - `BetaManagedAgentsRetryStatusRetrying object`

            The server is retrying automatically. Client should wait; the same error type may fire again as retrying, then once as exhausted when the retry budget runs out.

          - `BetaManagedAgentsRetryStatusExhausted object`

            This turn is dead and the session returns to idle. Client may send a new prompt. User messages that the agent has not yet read stay queued for a later turn. If the session has `async_tools` enabled, it can stay `running` with no time limit. The client can send a new prompt before it goes idle, which can end open tool calls. It can also go idle with `requires_action` if a tool call still waits on the client.

          - `BetaManagedAgentsRetryStatusTerminal object`

            The session encountered a terminal error and will transition to `terminated` state.

      - `BetaManagedAgentsMediaRejectedErrorObject object`

        The agent went on without an image or document, because a model request was rejected for a cause that has no type of its own. The image or document may be fine.

        - `type: "media_rejected_error"`

        - `content_index: number or null`

          The block's zero-based position in that event's `content`. Null when the position is not known.

          format: int32

        - `event_id: string or null`

          The `id` of the event whose `content` holds the block. Null when the event is not known.

        - `message: string`

          Human-readable error description.

        - `retry_status: BetaManagedAgentsRetryStatusRetrying or BetaManagedAgentsRetryStatusExhausted or BetaManagedAgentsRetryStatusTerminal`

          What the client should do next. Always `retrying`: the session keeps running without the content block.

          - `BetaManagedAgentsRetryStatusRetrying object`

            The server is retrying automatically. Client should wait; the same error type may fire again as retrying, then once as exhausted when the retry budget runs out.

          - `BetaManagedAgentsRetryStatusExhausted object`

            This turn is dead and the session returns to idle. Client may send a new prompt. User messages that the agent has not yet read stay queued for a later turn. If the session has `async_tools` enabled, it can stay `running` with no time limit. The client can send a new prompt before it goes idle, which can end open tool calls. It can also go idle with `requires_action` if a tool call still waits on the client.

          - `BetaManagedAgentsRetryStatusTerminal object`

            The session encountered a terminal error and will transition to `terminated` state.

    - `processed_at: string`

      Timestamp when the error occurred.

      format: date-time

  - `BetaManagedAgentsSessionStatusRescheduledEvent object`

    Indicates the session is recovering from an error state and is rescheduled for execution.

    - `type: "session.status_rescheduled"`

    - `id: string`

      Unique identifier for this event.

    - `processed_at: string`

      Timestamp of status change.

      format: date-time

  - `BetaManagedAgentsSessionStatusRunningEvent object`

    Indicates the session is actively running and the agent is working.

    - `type: "session.status_running"`

    - `id: string`

      Unique identifier for this event.

    - `processed_at: string`

      Timestamp of status change.

      format: date-time

  - `BetaManagedAgentsSessionStatusIdleEvent object`

    Indicates the agent has paused and is awaiting user input.

    - `type: "session.status_idle"`

    - `id: string`

      Unique identifier for this event.

    - `processed_at: string`

      Timestamp of status change.

      format: date-time

    - `stop_details: BetaManagedAgentsSessionRefusalStopDetails or null`

      Structured information about why the session stopped. `null` when there is nothing more to report.

      - `type: "refusal"`

      - `category: "cyber" or "bio" or "frontier_llm" or 3 more or null`

        The policy category that triggered the refusal, or `null` when there is no named category. New values can be added over time.

        - `"cyber"`

        - `"bio"`

        - `"frontier_llm"`

        - `"reasoning_extraction"`

        - `"general_harms"`

        - `"cryptanalysis"`

      - `explanation: string or null`

        Human-readable explanation of the refusal, or `null` when none is available. The wording can change, so do not parse it.

    - `stop_reason: BetaManagedAgentsSessionEndTurn or BetaManagedAgentsSessionRequiresAction or BetaManagedAgentsSessionRetriesExhausted or 2 more`

      - `BetaManagedAgentsSessionEndTurn object`

        The agent completed its turn naturally and is ready for the next user message.

        - `type: "end_turn"`

      - `BetaManagedAgentsSessionRequiresAction object`

        The agent is idle waiting on one or more blocking user-input events (tool confirmation, custom tool result, etc.). Resolving all of them transitions the session back to running. If the session has `async_tools` enabled, it can also go back to running after some of them are resolved, after an accepted `user.message`, or with no input from the client.

        - `type: "requires_action"`

        - `event_ids: array of string`

          The ids of events the agent is blocked on. Resolving fewer than all re-emits `session.status_idle` with the remainder. If the session has `async_tools` enabled, it can go to `running` first, and the next idle event can list other ids. Several idle events can list the same id, so execute each call only once.

      - `BetaManagedAgentsSessionRetriesExhausted object`

        The turn ended because repeated errors exhausted the retry budget or an error escalated to `retry_status: 'exhausted'`.

        - `type: "retries_exhausted"`

      - `BetaManagedAgentsSessionBudgetReached object`

        The agent stopped because the session's tracked list cost reached its budget, or because its usage includes a model with no list price (which the budget cannot measure). Raise the budget to continue — or, if raising is rejected because a model has no list price, remove the budget.

        - `type: "budget_reached"`

      - `BetaManagedAgentsSessionRefusal object`

        The turn ended because the model's response was refused, for example by a safety classifier.

        - `type: "refusal"`

  - `BetaManagedAgentsSessionStatusTerminatedEvent object`

    Indicates the session has terminated, either due to an error or completion.

    - `type: "session.status_terminated"`

    - `id: string`

      Unique identifier for this event.

    - `processed_at: string`

      Timestamp of status change.

      format: date-time

  - `BetaManagedAgentsSessionThreadCreatedEvent object`

    Emitted when a child thread is created. Written to the parent thread's output stream so clients observing the session see child creation.

    - `type: "session.thread_created"`

    - `id: string`

      Unique identifier for this event.

    - `agent_name: string`

      Name of the callable agent the thread runs.

    - `processed_at: string`

      Timestamp when the thread was created.

      format: date-time

    - `session_thread_id: string`

      Public `sthr_` ID of the newly created thread.

    - `workflow_run_id: string or null`

      Identifier of the workflow run that created the thread, or `null` for any other thread.

  - `BetaManagedAgentsSpanOutcomeEvaluationStartEvent object`

    Emitted when an outcome evaluation cycle begins.

    - `type: "span.outcome_evaluation_start"`

    - `id: string`

      Unique identifier for this event.

    - `iteration: number`

      0-indexed revision cycle. 0 is the first evaluation; 1 is the re-evaluation after the first revision; etc.

      format: int32

    - `outcome_id: string`

      The `outc_` ID of the outcome being evaluated.

    - `processed_at: string`

      Timestamp when outcome evaluation started.

      format: date-time

  - `BetaManagedAgentsSpanOutcomeEvaluationEndEvent object`

    Emitted when an outcome evaluation cycle completes. Carries the verdict and aggregate token usage. A verdict of `needs_revision` means another evaluation cycle follows; `satisfied`, `max_iterations_reached`, `failed`, or `interrupted` are terminal — no further evaluation cycles follow.

    - `type: "span.outcome_evaluation_end"`

    - `id: string`

      Unique identifier for this event.

    - `explanation: string`

      Human-readable explanation of the verdict. For `needs_revision`, describes which criteria failed and why.

    - `iteration: number`

      0-indexed revision cycle, matching the corresponding `span.outcome_evaluation_start`.

      format: int32

    - `outcome_evaluation_start_id: string`

      The id of the corresponding `span.outcome_evaluation_start` event.

    - `outcome_id: string`

      The `outc_` ID of the outcome being evaluated.

    - `processed_at: string`

      Timestamp when outcome evaluation ended.

      format: date-time

    - `result: string`

      Evaluation verdict. 'satisfied': criteria met, session goes idle. 'needs_revision': criteria not met, another revision cycle follows. 'max_iterations_reached': evaluation budget exhausted with criteria still unmet — one final acknowledgment turn follows before the session goes idle, but no further evaluation runs. 'failed': grader determined the rubric does not apply to the deliverables. 'interrupted': user sent an interrupt while evaluation was in progress.

    - `usage: BetaManagedAgentsSpanModelUsage`

      Aggregate token usage for this evaluation cycle. Sums across all grader model requests within the cycle.

      - `cache_creation_input_tokens: number`

        Tokens used to create prompt cache in this request.

        format: int32

      - `cache_read_input_tokens: number`

        Tokens read from prompt cache in this request.

        format: int32

      - `input_tokens: number`

        Input tokens consumed by this request.

        format: int32

      - `output_tokens: number`

        Output tokens generated by this request.

        format: int32

      - `speed: optional "standard" or "fast" or null`

        Inference speed tier this request actually ran at. Mirrors `usage.speed` on /v1/messages. Only present when the fast-mode beta is active.

        - `"standard"`

        - `"fast"`

  - `BetaManagedAgentsSpanModelRequestStartEvent object`

    Emitted when a model request is initiated by the agent.

    - `type: "span.model_request_start"`

    - `id: string`

      Unique identifier for this event.

    - `processed_at: string`

      Timestamp when the model request started.

      format: date-time

  - `BetaManagedAgentsSpanModelRequestEndEvent object`

    Emitted when a model request completes.

    - `type: "span.model_request_end"`

    - `id: string`

      Unique identifier for this event.

    - `is_error: boolean or null`

      Whether the model request resulted in an error.

    - `model_request_start_id: string`

      The id of the corresponding `span.model_request_start` event.

    - `model_usage: BetaManagedAgentsSpanModelUsage`

      Token usage for this model request.

    - `processed_at: string`

      Timestamp when the model request completed.

      format: date-time

  - `BetaManagedAgentsSpanOutcomeEvaluationOngoingEvent object`

    Periodic heartbeat emitted while an outcome evaluation cycle is in progress. Distinguishes 'evaluation is actively running' from 'evaluation is stuck' between the corresponding `span.outcome_evaluation_start` and `span.outcome_evaluation_end` events.

    - `type: "span.outcome_evaluation_ongoing"`

    - `id: string`

      Unique identifier for this event.

    - `iteration: number`

      0-indexed revision cycle, matching the corresponding `span.outcome_evaluation_start`.

      format: int32

    - `outcome_id: string`

      The `outc_` ID of the outcome being evaluated.

    - `processed_at: string`

      Timestamp when this heartbeat was emitted.

      format: date-time

  - `BetaManagedAgentsUserDefineOutcomeEvent object`

    Echo of a `user.define_outcome` input event. Carries the server-generated `outcome_id` that subsequent `span.outcome_evaluation_*` events reference.

    - `type: "user.define_outcome"`

    - `id: string`

      Unique identifier for this event.

    - `description: string`

      What the agent should produce. Copied from the input event.

    - `max_iterations: number or null`

      Evaluate-then-revise cycles before giving up. Default 3, max 20.

      format: int32

    - `outcome_id: string`

      Server-generated `outc_` ID for this outcome. Referenced by `span.outcome_evaluation_*` events and the session's `outcome_evaluations` list.

    - `processed_at: string`

      Timestamp when the outcome was accepted.

      format: date-time

    - `rubric: BetaManagedAgentsFileRubric or BetaManagedAgentsTextRubric`

      How to grade the outcome. File rubrics are currently resolved to their text content; clients should handle both variants.

      - `BetaManagedAgentsFileRubric object`

        Rubric referenced by a file uploaded via the Files API.

        - `type: "file"`

        - `file_id: string`

          ID of the rubric file.

      - `BetaManagedAgentsTextRubric object`

        Rubric content provided inline as text.

        - `type: "text"`

        - `content: string`

          Rubric content. Plain text or markdown — the grader treats it as freeform text.

  - `BetaManagedAgentsSessionDeletedEvent object`

    Emitted when a session has been deleted. Terminates any active event stream — no further events will be emitted for this session.

    - `type: "session.deleted"`

    - `id: string`

      Unique identifier for this event.

    - `processed_at: string`

      Timestamp when the session was deleted.

      format: date-time

  - `BetaManagedAgentsSessionThreadStatusRunningEvent object`

    A session thread has begun executing. Emitted on the thread's own stream and cross-posted to the primary stream for child threads.

    - `type: "session.thread_status_running"`

    - `id: string`

      Unique identifier for this event.

    - `agent_name: string`

      Name of the agent the thread runs.

    - `processed_at: string`

      Timestamp of the status transition.

      format: date-time

    - `session_thread_id: string`

      Public sthr_ ID of the thread that started running.

  - `BetaManagedAgentsSessionThreadStatusIdleEvent object`

    A session thread has yielded and is awaiting input. Emitted on the thread's own stream and cross-posted to the primary stream for child threads.

    - `type: "session.thread_status_idle"`

    - `id: string`

      Unique identifier for this event.

    - `agent_name: string`

      Name of the agent the thread runs.

    - `processed_at: string`

      Timestamp of the status transition.

      format: date-time

    - `session_thread_id: string`

      Public sthr_ ID of the thread that went idle.

    - `stop_details: BetaManagedAgentsSessionRefusalStopDetails or null`

      Structured information about why the thread stopped. `null` when there is nothing more to report.

    - `stop_reason: BetaManagedAgentsSessionEndTurn or BetaManagedAgentsSessionRequiresAction or BetaManagedAgentsSessionRetriesExhausted or 2 more`

      - `BetaManagedAgentsSessionEndTurn object`

        The agent completed its turn naturally and is ready for the next user message.

      - `BetaManagedAgentsSessionRequiresAction object`

        The agent is idle waiting on one or more blocking user-input events (tool confirmation, custom tool result, etc.). Resolving all of them transitions the session back to running. If the session has `async_tools` enabled, it can also go back to running after some of them are resolved, after an accepted `user.message`, or with no input from the client.

      - `BetaManagedAgentsSessionRetriesExhausted object`

        The turn ended because repeated errors exhausted the retry budget or an error escalated to `retry_status: 'exhausted'`.

      - `BetaManagedAgentsSessionBudgetReached object`

        The agent stopped because the session's tracked list cost reached its budget, or because its usage includes a model with no list price (which the budget cannot measure). Raise the budget to continue — or, if raising is rejected because a model has no list price, remove the budget.

      - `BetaManagedAgentsSessionRefusal object`

        The turn ended because the model's response was refused, for example by a safety classifier.

  - `BetaManagedAgentsSessionThreadStatusTerminatedEvent object`

    A session thread has terminated and will accept no further input. Emitted on the thread's own stream and cross-posted to the primary stream for child threads.

    - `type: "session.thread_status_terminated"`

    - `id: string`

      Unique identifier for this event.

    - `agent_name: string`

      Name of the agent the thread runs.

    - `processed_at: string`

      Timestamp of the status transition.

      format: date-time

    - `session_thread_id: string`

      Public sthr_ ID of the thread that terminated.

  - `BetaManagedAgentsUserToolResultEvent object`

    Event sent by the client providing the result of an agent-toolset tool execution. Only valid on `self_hosted` environments, where sandbox-routed tools are executed by the client rather than the server.

    - `type: "user.tool_result"`

    - `id: string`

      Unique identifier for this event.

    - `tool_use_id: string`

      The id of the `agent.tool_use` event this result corresponds to, which can be found in the last `session.status_idle` [event's](https://platform.claude.com/docs/en/api/beta/sessions/events/list?sdk=http#beta_managed_agents_session_requires_action.event_ids) `stop_reason.event_ids` field. If the session has `async_tools` enabled, the session may never enter the idle state, so watch for `agent.tool_use` events and not session status. Run a call only if its `evaluated_permission` is `allow`, or after a `user.tool_confirmation` allows it.

    - `content: optional array of BetaManagedAgentsTextBlock or BetaManagedAgentsImageBlock or BetaManagedAgentsDocumentBlock or BetaManagedAgentsSearchResultBlock`

      The result content returned by the tool.

      - `BetaManagedAgentsTextBlock object`

        Regular text content.

      - `BetaManagedAgentsImageBlock object`

        Image content specified directly as base64 data or as a reference via a URL.

      - `BetaManagedAgentsDocumentBlock object`

        Document content, either specified directly as base64 data, as text, or as a reference via a URL.

      - `BetaManagedAgentsSearchResultBlock object`

        A block containing a web search result.

    - `is_error: optional boolean or null`

      Whether the tool execution resulted in an error.

    - `processed_at: optional string or null`

      Timestamp when this result was processed.

      format: date-time

    - `session_thread_id: optional string or null`

      Set by the server to the subagent thread this result was routed to. Omitted when it was routed to the primary thread.

  - `BetaManagedAgentsSessionThreadStatusRescheduledEvent object`

    A session thread hit a transient error and is retrying automatically. Emitted on the thread's own stream and cross-posted to the primary stream for child threads.

    - `type: "session.thread_status_rescheduled"`

    - `id: string`

      Unique identifier for this event.

    - `agent_name: string`

      Name of the agent the thread runs.

    - `processed_at: string`

      Timestamp of the status transition.

      format: date-time

    - `session_thread_id: string`

      Public sthr_ ID of the thread that is retrying.

  - `BetaManagedAgentsSessionUpdatedEvent object`

    Emitted when an UpdateSession request changed at least one field. Carries only the fields that changed; absent fields were not part of the update. The new configuration applies from the next turn.

    - `type: "session.updated"`

    - `id: string`

      Unique identifier for this event.

    - `processed_at: string`

      Timestamp when the update was applied.

      format: date-time

    - `agent: optional BetaManagedAgentsSessionAgent or null`

      The session's effective agent configuration after the update. Present only when the update changed `agent` (tools or mcp_servers); when present it is the full materialised snapshot, not a diff.

      - `type: "agent"`

      - `id: string`

      - `description: string or null`

      - `execution_identity: BetaManagedAgentsExecutionIdentity`

        Execution principal snapshotted from the agent at session creation. Always present; `{"type": "service_account"}` when runs carry no customer-named principal.

        - `BetaManagedAgentsAWSRoleExecutionIdentity object`

          An AWS IAM role principal as returned in API responses.

          - `type: "aws_role"`

          - `role_arn: string`

            The IAM role's ARN.

        - `BetaManagedAgentsServiceAccountExecutionIdentity object`

          The Anthropic-managed service account as returned in API responses.

          - `type: "service_account"`

      - `mcp_servers: array of BetaManagedAgentsMCPServerURLDefinition`

        - `type: "url"`

        - `name: string`

        - `url: string`

      - `model: BetaManagedAgentsModelConfig`

        Model identifier and configuration.

        - `id: BetaManagedAgentsModel`

          The model that will power your agent.

          See [models](https://docs.anthropic.com/en/docs/models-overview) for additional details and options.

          - `"claude-opus-5-6"`

            Powerful intelligence for coding, knowledge work, and long-running agents

          - `"claude-sonnet-5-6"`

            Efficient model for coding and agents

          - `"claude-fable-5-2"`

            Built for the most ambitious work in coding, enterprise workflows, and the sciences

          - `"claude-haiku-5-5"`

            Fastest model for high-volume, real-time tasks

          - `"claude-sonnet-5-5"`

            Efficient model for coding and agents

          - `"claude-opus-5-5"`

            Powerful intelligence for coding, knowledge work, and long-running agents

          - `"claude-fable-5-1"`

            Frontier intelligence for ambitious tasks across coding, scientific discovery, and enterprise workflows

          - `"claude-sonnet-5"`

            Efficient model for coding and agents

          - `"claude-fable-5"`

            Next generation of intelligence for the hardest knowledge work and coding problems

          - `"claude-opus-5"`

            Powerful intelligence for long-running agents and coding

          - `"claude-opus-4-8"`

            Powerful intelligence for long-running agents and coding

          - `"claude-opus-4-7"`

            Powerful intelligence for long-running agents and coding

          - `"claude-opus-4-6"`

            Powerful intelligence for long-running agents and coding

          - `"claude-sonnet-4-6"`

            Best combination of speed and intelligence

          - `"claude-haiku-4-5"`

          - `"claude-haiku-4-5-20251001"`

          - `"claude-opus-4-5"`

            **Deprecated**: Will reach end-of-life on January 22, 2027. Please migrate to claude-opus-5-5. Visit https://docs.anthropic.com/en/docs/resources/model-deprecations for more information.

            Powerful intelligence for long-running agents and coding

          - `"claude-opus-4-5-20251101"`

            **Deprecated**: Will reach end-of-life on January 22, 2027. Please migrate to claude-opus-5-5. Visit https://docs.anthropic.com/en/docs/resources/model-deprecations for more information.

            Powerful intelligence for long-running agents and coding

          - `string`

        - `effort: optional BetaManagedAgentsEffortLow or BetaManagedAgentsEffortMedium or BetaManagedAgentsEffortHigh or 2 more`

          How hard Claude works on each inference call. One of `low`, `medium`, `high`, `xhigh`, `max`. Always present; resolved to the per-model default at save time when not supplied.

          - `BetaManagedAgentsEffortLow object`

            Low effort. Favors latency over reasoning depth.

            - `type: "low"`

          - `BetaManagedAgentsEffortMedium object`

            Medium effort. Balances latency and reasoning depth.

            - `type: "medium"`

          - `BetaManagedAgentsEffortHigh object`

            High effort. Favors reasoning depth.

            - `type: "high"`

          - `BetaManagedAgentsEffortXHigh object`

            Extra-high effort. Not all models accept this level.

            - `type: "xhigh"`

          - `BetaManagedAgentsEffortMax object`

            Maximum effort. Favors reasoning depth over latency.

            - `type: "max"`

        - `inference_geo: optional string`

          Geographic region for model inference. When unset, requests fall through to the workspace's default_inference_geo.

        - `speed: optional "standard" or "fast"`

          Inference speed mode. `fast` provides significantly faster output token generation at premium pricing. Defaults to `standard`. Not all models support `fast`; invalid combinations are rejected at create time.

          - `"standard"`

          - `"fast"`

      - `multiagent: BetaManagedAgentsSessionMultiagent or null`

        Resolved multiagent orchestration configuration. Null when the agent is single-threaded.

        - `BetaManagedAgentsSessionMultiagentCoordinator object`

          Resolved coordinator topology with full agent definitions for each roster member.

          - `type: "coordinator"`

          - `agents: array of BetaManagedAgentsSessionThreadAgent or BetaManagedAgentsAdvisor`

            Full `agent` definitions the coordinator may spawn as session threads.

            - `BetaManagedAgentsSessionThreadAgent object`

              Resolved `agent` definition for a single `session_thread`. Snapshot of the agent at thread creation time. The multiagent roster is not repeated here; read it from `Session.agent`.

              - `type: "agent"`

              - `id: string`

              - `description: string or null`

              - `execution_identity: BetaManagedAgentsExecutionIdentity`

                Execution principal snapshotted from the agent at session creation. Always present; `{"type": "service_account"}` when runs carry no customer-named principal.

              - `mcp_servers: array of BetaManagedAgentsMCPServerURLDefinition`

                - `type: "url"`

                - `name: string`

                - `url: string`

              - `model: BetaManagedAgentsModelConfig`

                Model identifier and configuration.

              - `name: string`

              - `skills: array of BetaManagedAgentsAnthropicSkill or BetaManagedAgentsCustomSkill`

                - `BetaManagedAgentsAnthropicSkill object`

                  A resolved Anthropic-managed skill.

                  - `type: "anthropic"`

                  - `skill_id: string`

                  - `version: string`

                - `BetaManagedAgentsCustomSkill object`

                  A resolved user-created custom skill.

                  - `type: "custom"`

                  - `skill_id: string`

                  - `version: string`

              - `system: string or null`

              - `tools: array of BetaManagedAgentsAgentToolset20260401 or BetaManagedAgentsMCPToolset or BetaManagedAgentsCustomTool`

                - `BetaManagedAgentsAgentToolset20260401 object`

                  - `type: "agent_toolset_20260401"`

                  - `configs: array of BetaManagedAgentsAgentToolConfig`

                    - `BetaManagedAgentsBashToolConfig object`

                      Configuration for the bash tool.

                      - `type: "bash"`

                      - `enabled: boolean`

                      - `name: "bash"`

                      - `permission_policy: BetaManagedAgentsAlwaysAllowPolicy or BetaManagedAgentsAlwaysAskPolicy or BetaManagedAgentsAutoPolicy`

                        Permission policy for tool execution.

                        - `BetaManagedAgentsAlwaysAllowPolicy object`

                          Tool calls are automatically approved without user confirmation.

                          - `type: "always_allow"`

                        - `BetaManagedAgentsAlwaysAskPolicy object`

                          Tool calls require user confirmation before execution.

                          - `type: "always_ask"`

                        - `BetaManagedAgentsAutoPolicy object`

                          The server decides each tool call individually: it judges, from the tool, its input, and the session content so far, whether the call is safe to execute or high-risk, and evaluates it to allow when judged safe and to deny when judged high-risk. A call the server cannot reach a judgement on evaluates to ask, or for some causes to deny, for example when the organization is out of credits or has reached a spend limit.

                          - `type: "auto"`

                    - `BetaManagedAgentsEditToolConfig object`

                      Configuration for the edit tool.

                      - `type: "edit"`

                      - `enabled: boolean`

                      - `name: "edit"`

                      - `permission_policy: BetaManagedAgentsAlwaysAllowPolicy or BetaManagedAgentsAlwaysAskPolicy or BetaManagedAgentsAutoPolicy`

                        Permission policy for tool execution.

                        - `BetaManagedAgentsAlwaysAllowPolicy object`

                          Tool calls are automatically approved without user confirmation.

                        - `BetaManagedAgentsAlwaysAskPolicy object`

                          Tool calls require user confirmation before execution.

                        - `BetaManagedAgentsAutoPolicy object`

                          The server decides each tool call individually: it judges, from the tool, its input, and the session content so far, whether the call is safe to execute or high-risk, and evaluates it to allow when judged safe and to deny when judged high-risk. A call the server cannot reach a judgement on evaluates to ask, or for some causes to deny, for example when the organization is out of credits or has reached a spend limit.

                    - `BetaManagedAgentsReadToolConfig object`

                      Configuration for the read tool.

                      - `type: "read"`

                      - `enabled: boolean`

                      - `name: "read"`

                      - `permission_policy: BetaManagedAgentsAlwaysAllowPolicy or BetaManagedAgentsAlwaysAskPolicy or BetaManagedAgentsAutoPolicy`

                        Permission policy for tool execution.

                        - `BetaManagedAgentsAlwaysAllowPolicy object`

                          Tool calls are automatically approved without user confirmation.

                        - `BetaManagedAgentsAlwaysAskPolicy object`

                          Tool calls require user confirmation before execution.

                        - `BetaManagedAgentsAutoPolicy object`

                          The server decides each tool call individually: it judges, from the tool, its input, and the session content so far, whether the call is safe to execute or high-risk, and evaluates it to allow when judged safe and to deny when judged high-risk. A call the server cannot reach a judgement on evaluates to ask, or for some causes to deny, for example when the organization is out of credits or has reached a spend limit.

                    - `BetaManagedAgentsWriteToolConfig object`

                      Configuration for the write tool.

                      - `type: "write"`

                      - `enabled: boolean`

                      - `name: "write"`

                      - `permission_policy: BetaManagedAgentsAlwaysAllowPolicy or BetaManagedAgentsAlwaysAskPolicy or BetaManagedAgentsAutoPolicy`

                        Permission policy for tool execution.

                        - `BetaManagedAgentsAlwaysAllowPolicy object`

                          Tool calls are automatically approved without user confirmation.

                        - `BetaManagedAgentsAlwaysAskPolicy object`

                          Tool calls require user confirmation before execution.

                        - `BetaManagedAgentsAutoPolicy object`

                          The server decides each tool call individually: it judges, from the tool, its input, and the session content so far, whether the call is safe to execute or high-risk, and evaluates it to allow when judged safe and to deny when judged high-risk. A call the server cannot reach a judgement on evaluates to ask, or for some causes to deny, for example when the organization is out of credits or has reached a spend limit.

                    - `BetaManagedAgentsGlobToolConfig object`

                      Configuration for the glob tool.

                      - `type: "glob"`

                      - `enabled: boolean`

                      - `name: "glob"`

                      - `permission_policy: BetaManagedAgentsAlwaysAllowPolicy or BetaManagedAgentsAlwaysAskPolicy or BetaManagedAgentsAutoPolicy`

                        Permission policy for tool execution.

                        - `BetaManagedAgentsAlwaysAllowPolicy object`

                          Tool calls are automatically approved without user confirmation.

                        - `BetaManagedAgentsAlwaysAskPolicy object`

                          Tool calls require user confirmation before execution.

                        - `BetaManagedAgentsAutoPolicy object`

                          The server decides each tool call individually: it judges, from the tool, its input, and the session content so far, whether the call is safe to execute or high-risk, and evaluates it to allow when judged safe and to deny when judged high-risk. A call the server cannot reach a judgement on evaluates to ask, or for some causes to deny, for example when the organization is out of credits or has reached a spend limit.

                    - `BetaManagedAgentsGrepToolConfig object`

                      Configuration for the grep tool.

                      - `type: "grep"`

                      - `enabled: boolean`

                      - `name: "grep"`

                      - `permission_policy: BetaManagedAgentsAlwaysAllowPolicy or BetaManagedAgentsAlwaysAskPolicy or BetaManagedAgentsAutoPolicy`

                        Permission policy for tool execution.

                        - `BetaManagedAgentsAlwaysAllowPolicy object`

                          Tool calls are automatically approved without user confirmation.

                        - `BetaManagedAgentsAlwaysAskPolicy object`

                          Tool calls require user confirmation before execution.

                        - `BetaManagedAgentsAutoPolicy object`

                          The server decides each tool call individually: it judges, from the tool, its input, and the session content so far, whether the call is safe to execute or high-risk, and evaluates it to allow when judged safe and to deny when judged high-risk. A call the server cannot reach a judgement on evaluates to ask, or for some causes to deny, for example when the organization is out of credits or has reached a spend limit.

                    - `BetaManagedAgentsWebFetchToolConfig object`

                      Configuration for the web_fetch tool.

                      - `type: "web_fetch"`

                      - `enabled: boolean`

                      - `name: "web_fetch"`

                      - `permission_policy: BetaManagedAgentsAlwaysAllowPolicy or BetaManagedAgentsAlwaysAskPolicy or BetaManagedAgentsAutoPolicy`

                        Permission policy for tool execution.

                        - `BetaManagedAgentsAlwaysAllowPolicy object`

                          Tool calls are automatically approved without user confirmation.

                        - `BetaManagedAgentsAlwaysAskPolicy object`

                          Tool calls require user confirmation before execution.

                        - `BetaManagedAgentsAutoPolicy object`

                          The server decides each tool call individually: it judges, from the tool, its input, and the session content so far, whether the call is safe to execute or high-risk, and evaluates it to allow when judged safe and to deny when judged high-risk. A call the server cannot reach a judgement on evaluates to ask, or for some causes to deny, for example when the organization is out of credits or has reached a spend limit.

                      - `url_sources: BetaManagedAgentsWebFetchURLSources or null`

                        Which sources contribute URLs the tool may fetch, always in the object form. Null when not set, which allows every source.

                        - `client_tool_results: BetaManagedAgentsWebFetchURLSourceToolFilter or null`

                          Which custom tools' results contribute URLs that may be fetched. Null when not set, which allows every custom tool's results.

                          - `BetaManagedAgentsWebFetchURLSourceAll object`

                            Every URL from this source may be fetched. This is the default.

                            - `type: "all"`

                          - `BetaManagedAgentsWebFetchURLSourceNone object`

                            This source contributes no URLs that may be fetched.

                            - `type: "none"`

                          - `BetaManagedAgentsWebFetchURLSourceOnly object`

                            Only the named tools' results contribute URLs that may be fetched.

                            - `type: "only"`

                            - `tools: array of BetaManagedAgentsWebFetchURLSourceToolReference`

                              The tools whose results contribute. Between 1 and 128 entries, each with a different name. An empty list is rejected; use "none" to allow no tool's results.

                              - `type: "tool_reference"`

                                Must be "tool_reference".

                              - `name: string`

                                Name of the tool. Compared exactly, so upper and lower case letters are different.

                                minLength: 1, maxLength: 128

                          - `BetaManagedAgentsWebFetchURLSourceExcept object`

                            Every tool's results contribute URLs that may be fetched, except the named tools' results.

                            - `type: "except"`

                            - `tools: array of BetaManagedAgentsWebFetchURLSourceToolReference`

                              The tools whose results do not contribute. Between 1 and 128 entries, each with a different name. An empty list is rejected; use "all" to leave out no tool's results.

                              - `type: "tool_reference"`

                                Must be "tool_reference".

                              - `name: string`

                                Name of the tool. Compared exactly, so upper and lower case letters are different.

                                minLength: 1, maxLength: 128

                        - `server_tool_results: BetaManagedAgentsWebFetchURLSourceToolFilter or null`

                          Which of the web_search and web_fetch tools' results contribute URLs that may be fetched. Null when not set, which allows both.

                        - `user_input: BetaManagedAgentsWebFetchURLSourceUserInput or null`

                          Whether URLs in the text of user messages may be fetched. Null when not set, which allows them.

                          - `BetaManagedAgentsWebFetchURLSourceAll object`

                            Every URL from this source may be fetched. This is the default.

                          - `BetaManagedAgentsWebFetchURLSourceNone object`

                            This source contributes no URLs that may be fetched.

                      - `allowed_domains: optional array of string`

                      - `blocked_domains: optional array of string`

                      - `max_content_tokens: optional number or null`

                        format: int32

                    - `BetaManagedAgentsWebSearchToolConfig object`

                      Configuration for the web_search tool.

                      - `type: "web_search"`

                      - `enabled: boolean`

                      - `name: "web_search"`

                      - `permission_policy: BetaManagedAgentsAlwaysAllowPolicy or BetaManagedAgentsAlwaysAskPolicy or BetaManagedAgentsAutoPolicy`

                        Permission policy for tool execution.

                        - `BetaManagedAgentsAlwaysAllowPolicy object`

                          Tool calls are automatically approved without user confirmation.

                        - `BetaManagedAgentsAlwaysAskPolicy object`

                          Tool calls require user confirmation before execution.

                        - `BetaManagedAgentsAutoPolicy object`

                          The server decides each tool call individually: it judges, from the tool, its input, and the session content so far, whether the call is safe to execute or high-risk, and evaluates it to allow when judged safe and to deny when judged high-risk. A call the server cannot reach a judgement on evaluates to ask, or for some causes to deny, for example when the organization is out of credits or has reached a spend limit.

                      - `allowed_domains: optional array of string`

                      - `blocked_domains: optional array of string`

                      - `user_location: optional BetaManagedAgentsUserLocation or null`

                        Approximate user location for search result localization.

                        - `type: "approximate"`

                          Location precision. Only "approximate" is supported.

                        - `city: optional string or null`

                          City name.

                          minLength: 1, maxLength: 255

                        - `country: optional string or null`

                          Two-letter ISO 3166-1 country code, uppercase.

                          pattern: ^[A-Z]{2}$

                        - `region: optional string or null`

                          Region or state name.

                          minLength: 1, maxLength: 255

                        - `timezone: optional string or null`

                          IANA timezone identifier, e.g. "America/Los_Angeles".

                          minLength: 1, maxLength: 255

                  - `default_config: BetaManagedAgentsAgentToolsetDefaultConfig`

                    Resolved default configuration for agent tools.

                    - `enabled: boolean`

                    - `permission_policy: BetaManagedAgentsAlwaysAllowPolicy or BetaManagedAgentsAlwaysAskPolicy or BetaManagedAgentsAutoPolicy`

                      Permission policy for tool execution.

                      - `BetaManagedAgentsAlwaysAllowPolicy object`

                        Tool calls are automatically approved without user confirmation.

                      - `BetaManagedAgentsAlwaysAskPolicy object`

                        Tool calls require user confirmation before execution.

                      - `BetaManagedAgentsAutoPolicy object`

                        The server decides each tool call individually: it judges, from the tool, its input, and the session content so far, whether the call is safe to execute or high-risk, and evaluates it to allow when judged safe and to deny when judged high-risk. A call the server cannot reach a judgement on evaluates to ask, or for some causes to deny, for example when the organization is out of credits or has reached a spend limit.

                - `BetaManagedAgentsMCPToolset object`

                  - `type: "mcp_toolset"`

                  - `configs: array of BetaManagedAgentsMCPToolConfig`

                    - `enabled: boolean`

                    - `name: string`

                    - `permission_policy: BetaManagedAgentsAlwaysAllowPolicy or BetaManagedAgentsAlwaysAskPolicy or BetaManagedAgentsAutoPolicy`

                      Permission policy for tool execution.

                      - `BetaManagedAgentsAlwaysAllowPolicy object`

                        Tool calls are automatically approved without user confirmation.

                      - `BetaManagedAgentsAlwaysAskPolicy object`

                        Tool calls require user confirmation before execution.

                      - `BetaManagedAgentsAutoPolicy object`

                        The server decides each tool call individually: it judges, from the tool, its input, and the session content so far, whether the call is safe to execute or high-risk, and evaluates it to allow when judged safe and to deny when judged high-risk. A call the server cannot reach a judgement on evaluates to ask, or for some causes to deny, for example when the organization is out of credits or has reached a spend limit.

                  - `default_config: BetaManagedAgentsMCPToolsetDefaultConfig`

                    Resolved default configuration for all tools from an MCP server.

                    - `enabled: boolean`

                    - `permission_policy: BetaManagedAgentsAlwaysAllowPolicy or BetaManagedAgentsAlwaysAskPolicy or BetaManagedAgentsAutoPolicy`

                      Permission policy for tool execution.

                      - `BetaManagedAgentsAlwaysAllowPolicy object`

                        Tool calls are automatically approved without user confirmation.

                      - `BetaManagedAgentsAlwaysAskPolicy object`

                        Tool calls require user confirmation before execution.

                      - `BetaManagedAgentsAutoPolicy object`

                        The server decides each tool call individually: it judges, from the tool, its input, and the session content so far, whether the call is safe to execute or high-risk, and evaluates it to allow when judged safe and to deny when judged high-risk. A call the server cannot reach a judgement on evaluates to ask, or for some causes to deny, for example when the organization is out of credits or has reached a spend limit.

                  - `mcp_server_name: string`

                - `BetaManagedAgentsCustomTool object`

                  A custom tool as returned in API responses.

                  - `type: "custom"`

                  - `description: string`

                  - `input_schema: BetaManagedAgentsCustomToolInputSchema`

                    JSON Schema for custom tool input parameters.

                    - `type: "object"`

                    - `properties: optional map[unknown] or null`

                    - `required: optional array of string or null`

                  - `name: string`

                  - `permission_policy: optional BetaManagedAgentsAlwaysAllowPolicy or BetaManagedAgentsAlwaysAskPolicy or BetaManagedAgentsAutoPolicy`

                    Permission policy for this tool. Can be absent when none was set, which means always_allow.

                    - `BetaManagedAgentsAlwaysAllowPolicy object`

                      Tool calls are automatically approved without user confirmation.

                    - `BetaManagedAgentsAlwaysAskPolicy object`

                      Tool calls require user confirmation before execution.

                    - `BetaManagedAgentsAutoPolicy object`

                      The server decides each tool call individually: it judges, from the tool, its input, and the session content so far, whether the call is safe to execute or high-risk, and evaluates it to allow when judged safe and to deny when judged high-risk. A call the server cannot reach a judgement on evaluates to ask, or for some causes to deny, for example when the organization is out of credits or has reached a spend limit.

              - `version: number`

                format: int32

            - `BetaManagedAgentsAdvisor object`

              Platform advisor roster entry: a model the session's primary thread may consult mid-turn.

              - `type: "advisor"`

              - `model: string`

                The advisor model id.

        - `BetaManagedAgentsSessionMultiagent20261001 object`

          Resolved multiagent configuration with three members, as copied to the `session` at creation.

          - `type: "multiagent_20261001"`

          - `advisor: BetaManagedAgentsMultiagentAdvisor`

            Whether the session's primary thread can consult an advisor model.

            - `BetaManagedAgentsMultiagentAdvisorEnabled object`

              The session's primary thread can consult `model` mid-turn.

              - `type: "enabled"`

              - `model: string`

                The advisor model id.

            - `BetaManagedAgentsMultiagentAdvisorDisabled object`

              The agent has no advisor.

              - `type: "disabled"`

          - `subagents: BetaManagedAgentsSessionMultiagentSubagents`

            Whether the agent can spawn session threads.

            - `BetaManagedAgentsSessionMultiagentSubagentsEnabled object`

              The agent can spawn session threads.

              - `type: "enabled"`

              - `inline_agents: BetaManagedAgentsMultiagentInlineAgents`

                Whether the agent can define inline agents, which are not saved, when it spawns session threads.

                - `BetaManagedAgentsMultiagentInlineAgentsEnabled object`

                  The agent can define inline agents.

                  - `type: "enabled"`

                - `BetaManagedAgentsMultiagentInlineAgentsDisabled object`

                  The agent cannot define inline agents.

                  - `type: "disabled"`

              - `predefined_agents: array of BetaManagedAgentsSessionThreadAgent`

                Full `agent` definitions of the predefined agents, which are saved agents that this agent can spawn as session threads.

                - `type: "agent"`

                - `id: string`

                - `description: string or null`

                - `execution_identity: BetaManagedAgentsExecutionIdentity`

                  Execution principal snapshotted from the agent at session creation. Always present; `{"type": "service_account"}` when runs carry no customer-named principal.

                - `mcp_servers: array of BetaManagedAgentsMCPServerURLDefinition`

                - `model: BetaManagedAgentsModelConfig`

                  Model identifier and configuration.

                - `name: string`

                - `skills: array of BetaManagedAgentsAnthropicSkill or BetaManagedAgentsCustomSkill`

                - `system: string or null`

                - `tools: array of BetaManagedAgentsAgentToolset20260401 or BetaManagedAgentsMCPToolset or BetaManagedAgentsCustomTool`

                - `version: number`

                  format: int32

            - `BetaManagedAgentsMultiagentSubagentsDisabled object`

              The agent cannot spawn session threads.

              - `type: "disabled"`

          - `workflows: BetaManagedAgentsSessionMultiagentWorkflows`

            Whether the agent can start workflow runs.

            - `BetaManagedAgentsSessionMultiagentWorkflowsEnabled object`

              The agent can start workflow runs.

              - `type: "enabled"`

              - `inline_agents: BetaManagedAgentsMultiagentInlineAgents`

                Whether a run's plan can define inline agents, which are not saved.

              - `predefined_agents: array of BetaManagedAgentsSessionThreadAgent`

                Full `agent` definitions of the predefined agents, which are saved agents that a run's plan can use.

                - `type: "agent"`

                - `id: string`

                - `description: string or null`

                - `execution_identity: BetaManagedAgentsExecutionIdentity`

                  Execution principal snapshotted from the agent at session creation. Always present; `{"type": "service_account"}` when runs carry no customer-named principal.

                - `mcp_servers: array of BetaManagedAgentsMCPServerURLDefinition`

                - `model: BetaManagedAgentsModelConfig`

                  Model identifier and configuration.

                - `name: string`

                - `skills: array of BetaManagedAgentsAnthropicSkill or BetaManagedAgentsCustomSkill`

                - `system: string or null`

                - `tools: array of BetaManagedAgentsAgentToolset20260401 or BetaManagedAgentsMCPToolset or BetaManagedAgentsCustomTool`

                - `version: number`

                  format: int32

            - `BetaManagedAgentsMultiagentWorkflowsDisabled object`

              The agent cannot start workflow runs.

              - `type: "disabled"`

      - `name: string`

      - `skills: array of BetaManagedAgentsAnthropicSkill or BetaManagedAgentsCustomSkill`

        - `BetaManagedAgentsAnthropicSkill object`

          A resolved Anthropic-managed skill.

        - `BetaManagedAgentsCustomSkill object`

          A resolved user-created custom skill.

      - `system: string or null`

      - `tools: array of BetaManagedAgentsAgentToolset20260401 or BetaManagedAgentsMCPToolset or BetaManagedAgentsCustomTool`

        - `BetaManagedAgentsAgentToolset20260401 object`

        - `BetaManagedAgentsMCPToolset object`

        - `BetaManagedAgentsCustomTool object`

          A custom tool as returned in API responses.

      - `version: number`

        format: int32

    - `budget: optional BetaManagedAgentsBudgetLimit or null`

      The session's budget after the update: the new budget when set or replaced, or null when the update removed it. Present only when the update changed the budget.

      - `type: "limit"`

      - `max_list_cost: BetaMonetaryAmount`

        Maximum list cost the session may accrue. List price is used regardless of any negotiated discount, so the cap fires at or before the actual charge.

        - `amount: string`

          Amount in minor units of the currency, as an integer decimal string with no leading zeros: "2500" is $25.00 and "50" is fifty cents. A string rather than a number so no float rounding is ever applied.

          maxLength: 19, pattern: ^(0|[1-9]\d*)$

        - `currency: BetaCurrency`

          Uppercase ISO-4217 currency code. `USD` is the only currency currently supported; the accepted set is closed and grows only when a new currency is priced.

    - `metadata: optional map[string]`

      The session's full metadata bag after the update. Present when the update set non-empty metadata; absent when metadata was unchanged or cleared to empty.

    - `title: optional string or null`

      The session's new title. Present only when the update changed it.

  - `BetaManagedAgentsStartEvent object`

    Opens a preview of a buffered event. Carries the previewed event's type and id only. Followed by zero or more event_delta events with the same event id, normally concluded by the buffered event carrying that id. If the producing model request ends without that event (an error or interrupt mid-stream), its terminal span.model_request_end closes the preview. Only sent on stream connections that opt in via event_deltas; never appears in event history.

    - `type: "event_start"`

    - `event: BetaManagedAgentsStartEventPreview`

      The previewed event's type and id. The event type determines which delta types the preview's event_delta events carry: agent.message events stream content_delta fragments; agent.thinking previews are start-only — no deltas follow, and the buffered agent.thinking with the same id concludes them.

      - `BetaManagedAgentsAgentMessagePreview object`

        - `type: "agent.message"`

        - `id: string`

          The id the buffered agent.message will carry if it is emitted. Matches the event_id on this preview's event_delta events.

      - `BetaManagedAgentsAgentThinkingPreview object`

        - `type: "agent.thinking"`

        - `id: string`

          The id the buffered agent.thinking will carry if it is emitted. Start-only — no event_delta events follow.

  - `BetaManagedAgentsDeltaEvent object`

    An incremental update to an event that is still being streamed. Deltas are best-effort and may stop early; when the buffered event with id == event_id is produced it carries the complete content. A model request that ends early (an error or interrupt) produces no buffered event — its terminal span.model_request_end closes the preview. Only sent on stream connections that opt in via event_deltas; never appears in event history.

    - `type: "event_delta"`

    - `delta: BetaManagedAgentsDeltaContent`

      One fragment of the previewed event. The delta type is named for the previewed event's field it streams into: agent.message events stream content_delta fragments, each a partial element of the content array.

      - `type: "content_delta"`

      - `content: BetaManagedAgentsTextBlock`

        A partial element of the content array at index, typed like the element itself — the same shape the buffered agent.message carries in content.

      - `index: optional number`

        Which entry in the previewed event's content array this fragment lands in. Insert content as that entry when the index is new; append to the existing entry otherwise.

    - `event_id: string`

      The id of the event being previewed. Matches event.id on the corresponding event_start and the buffered event that reconciles the preview.

  - `BetaManagedAgentsSystemMessageEvent object`

    A mid-conversation system message event. Carries system-role content that is appended to the session as a `role: "system"` turn.

    - `type: "system.message"`

    - `id: string`

      Unique identifier for this event.

    - `content: array of BetaManagedAgentsSystemContentBlock`

      System content blocks. Text-only.

      - `type: "text"`

      - `text: string`

        The text content.

        minLength: 1

    - `processed_at: optional string or null`

      Timestamp when this system message was processed.

      format: date-time

  - `BetaManagedAgentsSessionUsageEvent object`

    Periodic snapshot of the session's cumulative usage and tracked list cost.

    - `type: "session.usage"`

    - `id: string`

      Unique identifier for this event.

    - `processed_at: string`

      Timestamp when the snapshot was taken.

      format: date-time

    - `usage: BetaManagedAgentsSessionUsageSnapshot`

      The session's cumulative usage at the snapshot time.

      - `active_seconds: optional number`

        Cumulative time in seconds during which the session had at least one thread in running status. Overlapping activity from concurrent threads is counted once. This is the duration the session's runtime cost is priced on.

        format: double

      - `cache_creation: optional BetaManagedAgentsCacheCreationUsage`

        Tokens used to create prompt cache entries, broken down by cache TTL.

        - `ephemeral_1h_input_tokens: optional number`

          Tokens used to create 1-hour ephemeral cache entries.

          format: int64

        - `ephemeral_5m_input_tokens: optional number`

          Tokens used to create 5-minute ephemeral cache entries.

          format: int64

      - `cache_read_input_tokens: optional number`

        Total tokens read from prompt cache.

        format: int64

      - `input_tokens: optional number`

        Total input tokens consumed across all turns.

        format: int64

      - `list_cost: optional BetaMonetaryAmount`

        Cumulative list cost of the session across all turns, priced at public list rates.

      - `output_tokens: optional number`

        Total output tokens generated across all turns.

        format: int64

      - `server_tool_use: optional BetaManagedAgentsServerToolUsage`

        Cumulative server-executed tool usage across all turns.

        - `web_fetch_requests: optional number`

          Number of server-executed web fetch requests.

          format: int32

        - `web_search_requests: optional number`

          Number of server-executed web search requests.

          format: int32

    - `budget: optional BetaManagedAgentsBudgetLimit or null`

      The session's configured budget at the snapshot time, or null when the session has no budget.

  - `BetaManagedAgentsWorkflowRunCreatedEvent object`

    A workflow run was created. A workflow run is background work that the session's agent starts. Emitted once per run, before the run's other `workflow_run.*` events.

    - `type: "workflow_run.created"`

    - `id: string`

      Unique identifier for this event.

    - `description: string or null`

      Description that the agent gave the run, passed on as written, or `null` if it gave none.

    - `name: string`

      Name that the agent gave the run, passed on as written, or a name that the server assigned.

    - `phases: array of BetaManagedAgentsWorkflowRunPhase`

      The phases that the run's plan declares, in the plan's order. Can be empty.

      - `id: string`

        Unique identifier for the phase.

      - `description: string or null`

        Description that the agent gave the phase, passed on as written, or `null` if it gave none.

      - `name: string`

        Name that the agent gave the phase, passed on as written.

    - `processed_at: string`

      Timestamp when this event was processed.

      format: date-time

    - `workflow_run_id: string`

      Identifier of the run. The same value is on all of the run's `workflow_run.*` events.

  - `BetaManagedAgentsWorkflowRunStatusEndedEvent object`

    A workflow run ended. Emitted once per run, as the last of the run's `workflow_run.*` events.

    - `type: "workflow_run.status_ended"`

    - `id: string`

      Unique identifier for this event.

    - `processed_at: string`

      Timestamp when this event was processed.

      format: date-time

    - `result: BetaManagedAgentsWorkflowRunResult`

      How the run ended.

      - `BetaManagedAgentsWorkflowRunResultCompleted object`

        The run's plan, a program that the agent wrote, finished. This does not say whether the work succeeded.

        - `type: "completed"`

      - `BetaManagedAgentsWorkflowRunResultErrorObject object`

        The run failed or reached its time limit.

        - `type: "error"`

        - `error: BetaManagedAgentsWorkflowRunErrorObject`

          Why the run did not finish.

          - `BetaManagedAgentsTimeoutWorkflowRunErrorObject object`

            The run reached its time limit.

            - `type: "timeout_error"`

            - `message: string`

              Short explanation written by the server. It never contains content from the run or its agents.

          - `BetaManagedAgentsProgramWorkflowRunErrorObject object`

            The plan, a program that the agent wrote, failed, or the server refused it.

            - `type: "program_error"`

            - `message: string`

              Short explanation written by the server. It never contains content from the run or its agents.

          - `BetaManagedAgentsUnknownWorkflowRunErrorObject object`

            A failure that has no type of its own.

            - `type: "unknown_error"`

            - `message: string`

              Short explanation written by the server. It never contains content from the run or its agents.

          - `BetaManagedAgentsThreadLimitWorkflowRunErrorObject object`

            The run exceeded the limit on the number of threads that a run can create.

            - `type: "thread_limit_error"`

            - `message: string`

              Short explanation written by the server. It never contains content from the run or its agents.

          - `BetaManagedAgentsMaxWorkflowRunsWorkflowRunErrorObject object`

            No run was created, because the session was at its limit of open workflow runs, which are runs that have not ended. Only `workflow_run.error` carries this type.

            - `type: "max_workflow_runs_error"`

            - `message: string`

              Short explanation written by the server. It never contains content from the run or its agents.

      - `BetaManagedAgentsWorkflowRunResultStopped object`

        The agent stopped the run.

        - `type: "stopped"`

    - `workflow_run_id: string`

      Identifier of the run. The same value is on all of the run's `workflow_run.*` events.

  - `BetaManagedAgentsWorkflowRunPhaseStartedEvent object`

    A workflow run's plan entered a phase.

    - `type: "workflow_run.phase_started"`

    - `id: string`

      Unique identifier for this event.

    - `processed_at: string`

      Timestamp when this event was processed.

      format: date-time

    - `workflow_run_id: string`

      Identifier of the run. The same value is on all of the run's `workflow_run.*` events.

    - `workflow_run_phase_id: string`

      Identifier of the phase, as in `phases` on the run's `workflow_run.created` event.

  - `BetaManagedAgentsWorkflowRunPhaseEndedEvent object`

    A workflow run's plan left a phase, or the run's end closed it. Emitted once for every `workflow_run.phase_started` event, before the run's `workflow_run.status_ended` event. The event does not say whether the plan finished the phase's work, or why it left.

    - `type: "workflow_run.phase_ended"`

    - `id: string`

      Unique identifier for this event.

    - `phase_started_id: string`

      Identifier of the `workflow_run.phase_started` event that opened the phase.

    - `processed_at: string`

      Timestamp when this event was processed.

      format: date-time

    - `workflow_run_id: string`

      Identifier of the run. The same value is on all of the run's `workflow_run.*` events.

    - `workflow_run_phase_id: string`

      Identifier of the phase, as in `phases` on the run's `workflow_run.created` event.

  - `BetaManagedAgentsWorkflowRunStatusRunningEvent object`

    A workflow run is running. Emitted when the run starts to execute, and each time it resumes after being idle. A run that starts idle emits `workflow_run.status_idle` first.

    - `type: "workflow_run.status_running"`

    - `id: string`

      Unique identifier for this event.

    - `processed_at: string`

      Timestamp when this event was processed.

      format: date-time

    - `workflow_run_id: string`

      Identifier of the run. The same value is on all of the run's `workflow_run.*` events.

  - `BetaManagedAgentsWorkflowRunStatusIdleEvent object`

    A workflow run is idle. Emitted each time the run goes idle, whatever the cause. If the run ends while idle, no `workflow_run.status_running` comes between this event and its `workflow_run.status_ended`.

    - `type: "workflow_run.status_idle"`

    - `id: string`

      Unique identifier for this event.

    - `processed_at: string`

      Timestamp when this event was processed.

      format: date-time

    - `workflow_run_id: string`

      Identifier of the run. The same value is on all of the run's `workflow_run.*` events.

  - `BetaManagedAgentsWorkflowRunErrorEvent object`

    A workflow run met an error, or an error kept a run from being created. A run that ends with a `result.type` of `error` emits this event before its `workflow_run.status_ended`, with the same `error`.

    - `type: "workflow_run.error"`

    - `id: string`

      Unique identifier for this event.

    - `error: BetaManagedAgentsWorkflowRunErrorObject`

      Why the run did not finish, or was not created.

    - `processed_at: string`

      Timestamp when this event was processed.

      format: date-time

    - `workflow_run_id: string or null`

      Identifier of the run that met the error, or `null` when the error kept a run from being created.

#### Example

```bash
curl https://api.anthropic.com/v1/sessions/$SESSION_ID/events/stream \
    -H 'anthropic-version: 2026-10-21' \
    -H 'anthropic-beta: managed-agents-2026-04-01' \
    -H "Authorization: Bearer $ANTHROPIC_API_KEY"
```

##### Response (200)

```json
{
  "id": "sevt_011CZkZGPp1iBcp4kaQSihUm",
  "content": [
    {
      "text": "Where is my order #1234?",
      "type": "text"
    }
  ],
  "type": "user.message",
  "processed_at": "2026-03-15T10:00:00Z"
}
```

#### Example (Claude Platform on AWS)

```bash
curl https://aws-external-anthropic.$AWS_REGION.api.aws/v1/sessions/$SESSION_ID/events/stream \
    -H 'anthropic-version: 2026-10-21' \
    -H 'anthropic-beta: managed-agents-2026-04-01' \
    --aws-sigv4 "aws:amz:$AWS_REGION:aws-external-anthropic" \
    --user "$AWS_ACCESS_KEY_ID:$AWS_SECRET_ACCESS_KEY" \
    -H "x-amz-security-token: $AWS_SESSION_TOKEN" \
    -H "anthropic-workspace-id: $ANTHROPIC_AWS_WORKSPACE_ID"
```

#### Example (Google Cloud, Anthropic managed)

```bash
curl https://claude.googleapis.com/v1/projects/$ANTHROPIC_GOOGLE_CLOUD_PROJECT/locations/global/workspaces/$ANTHROPIC_GOOGLE_CLOUD_WORKSPACE_ID/invoke/v1/sessions/$SESSION_ID/events/stream \
    -H 'anthropic-version: 2026-10-21' \
    -H 'anthropic-beta: managed-agents-2026-04-01' \
    -H "Authorization: Bearer $(gcloud auth application-default print-access-token)"
```

## Sessions › Resources

### Add Session Resource

**POST** `/v1/sessions/{session_id}/resources`

Add Session Resource

#### Path parameters

- `session_id: string`

#### Headers

- `"anthropic-version": optional string`

  The version of the Claude API you want to use.

  Read more about versioning and our version history [here](https://platform.claude.com/docs/en/api/versioning?sdk=http).

- `"anthropic-beta": optional array of AnthropicBeta`

  This endpoint is in beta: requests must send `managed-agents-2026-04-01` in this header.

  - `string`

  - `"computer-use-2024-10-22"`

  - `"computer-use-2025-01-24"`

  - `"output-128k-2025-02-19"`

  - `"mcp-client-2025-04-04"`

  - `"mcp-client-2025-11-20"`

  - `"dev-full-thinking-2025-05-14"`

  - `"interleaved-thinking-2025-05-14"`

  - `"code-execution-2025-05-22"`

  - `"context-1m-2025-08-07"`

  - `"context-management-2025-06-27"`

  - `"model-context-window-exceeded-2025-08-26"`

  - `"fast-mode-2026-02-01"`

  - `"output-300k-2026-03-24"`

  - `"user-profiles-2026-03-24"`

  - `"user-profiles-2026-08-18"`

  - `"user-profiles-2026-09-04"`

  - `"advisor-tool-2026-03-01"`

  - `"managed-agents-2026-04-01"`

  - `"dreaming-2026-04-21"`

  - `"thinking-token-count-2026-05-13"`

  - `"server-side-fallback-2026-06-01"`

  - `"server-side-fallback-2026-07-01"`

  - `"fallback-credit-2026-06-01"`

  - `"fallback-credit-2026-07-01"`

  - `"agent-memory-2026-07-22"`

  - `"mid-conversation-tool-changes-2026-07-01"`

  - `"compact-2026-01-12"`

  - `"computer-use-2025-11-24"`

  - `"mcp-tunnels-2026-06-22"`

  - `"structured-outputs-2025-11-13"`

  - `"task-budgets-2026-03-13"`

  - `"thinking-display-updates-2026-08-18"`

  - `"mid-conversation-output-config-2026-07-01"`

  - `"thinking-binding-controls-2026-08-01"`

  - `"mid-conversation-system-clear-at-2026-08-21"`

  - `"compact-2026-09-04"`

  - `"inline-tools-2026-09-15"`

  - `"mcp-client-2026-09-15"`

  - `"ce-plugins-2026-09-01"`

  - `"spend-limit-reads-2026-09-26"`

  - `"telemetry-destinations-2026-08-11"`

  - `"webhooks-2026-10-07"`

  - `"admin-user-sign-out-2026-10-08"`

  - `"message-threads-2026-08-12"`

  - `"analytics-usage-cost-2026-08-24"`

  - `"experimental-claude-tag-2026-10-21"`

  - `"admin-ip-allowlist-2026-10-22"`

  - `"ce-claude-code-managed-settings-2026-10-06"`

  - `"ce-connectors-2026-09-16"`

  - `"ce-project-tags-2026-10-09"`

  - `"efs-2026-10-01"`

  - `"google-managed-data-controls-2026-09-01"`

  - `"mcp-client-2026-11-21"`

  - `"platform-efs-attestation-2026-11-05"`

  - `"resumption-2026-10-08"`

  - `"thinking-display-titles-2026-12-01"`

  - `"user-profiles-billing-2026-10-01"`

- `"anthropic-workspace-id": optional string`

  Optional header to select the Workspace for this request. The value is a Workspace ID (for example, `wrkspc_011CZkZaBF1tNoB5wlCeusgy`).

  Only needed for credentials that can act on more than one Workspace. A credential that belongs to a specific Workspace may omit it; if sent, it must match that Workspace.

#### Body parameters

- `file_id: string`

  ID of a previously uploaded file.

  minLength: 1, maxLength: 128

- `type: "file"`

- `mount_path: optional string or null`

  Mount path in the container. Defaults to `/mnt/session/uploads/<file_id>`.

  minLength: 1, maxLength: 4096

#### Returns

- `BetaManagedAgentsFileResource object`

  - `type: "file"`

  - `id: string`

  - `created_at: string`

    A timestamp in RFC 3339 format

    format: date-time

  - `file_id: string`

  - `mount_path: string`

  - `updated_at: string`

    A timestamp in RFC 3339 format

    format: date-time

#### Example

```bash
curl https://api.anthropic.com/v1/sessions/$SESSION_ID/resources \
    -H 'Content-Type: application/json' \
    -H 'anthropic-version: 2026-10-21' \
    -H 'anthropic-beta: managed-agents-2026-04-01' \
    -H "Authorization: Bearer $ANTHROPIC_API_KEY" \
    -d '{
          "file_id": "file_011CNha8iCJcU1wXNR6q4V8w",
          "type": "file",
          "mount_path": "/uploads/receipt.pdf"
        }'
```

##### Response (200)

```json
{
  "id": "sesrsc_011CZkZBJq5dWxk9fVLNcPht",
  "created_at": "2026-03-15T10:00:00Z",
  "file_id": "file_011CNha8iCJcU1wXNR6q4V8w",
  "mount_path": "/uploads/receipt.pdf",
  "type": "file",
  "updated_at": "2026-03-15T10:00:00Z"
}
```

#### Example (Claude Platform on AWS)

```bash
curl https://aws-external-anthropic.$AWS_REGION.api.aws/v1/sessions/$SESSION_ID/resources \
    -H 'Content-Type: application/json' \
    -H 'anthropic-version: 2026-10-21' \
    -H 'anthropic-beta: managed-agents-2026-04-01' \
    --aws-sigv4 "aws:amz:$AWS_REGION:aws-external-anthropic" \
    --user "$AWS_ACCESS_KEY_ID:$AWS_SECRET_ACCESS_KEY" \
    -H "x-amz-security-token: $AWS_SESSION_TOKEN" \
    -H "anthropic-workspace-id: $ANTHROPIC_AWS_WORKSPACE_ID" \
    -d '{
          "file_id": "file_011CNha8iCJcU1wXNR6q4V8w",
          "type": "file",
          "mount_path": "/uploads/receipt.pdf"
        }'
```

#### Example (Google Cloud, Anthropic managed)

```bash
curl https://claude.googleapis.com/v1/projects/$ANTHROPIC_GOOGLE_CLOUD_PROJECT/locations/global/workspaces/$ANTHROPIC_GOOGLE_CLOUD_WORKSPACE_ID/invoke/v1/sessions/$SESSION_ID/resources \
    -H 'Content-Type: application/json' \
    -H 'anthropic-version: 2026-10-21' \
    -H 'anthropic-beta: managed-agents-2026-04-01' \
    -H "Authorization: Bearer $(gcloud auth application-default print-access-token)" \
    -d '{
          "file_id": "file_011CNha8iCJcU1wXNR6q4V8w",
          "type": "file",
          "mount_path": "/uploads/receipt.pdf"
        }'
```

### List Session Resources

**GET** `/v1/sessions/{session_id}/resources`

List Session Resources

#### Path parameters

- `session_id: string`

#### Query parameters

- `limit: optional number`

  Maximum number of resources to return per page (max 1000). If omitted, returns all resources.

  format: int32, maximum: 1000

- `page: optional string`

  Opaque cursor from a previous response's `next_page` field.

#### Headers

- `"anthropic-version": optional string`

  The version of the Claude API you want to use.

  Read more about versioning and our version history [here](https://platform.claude.com/docs/en/api/versioning?sdk=http).

- `"anthropic-beta": optional array of AnthropicBeta`

  This endpoint is in beta: requests must send `managed-agents-2026-04-01` in this header.

  - `string`

  - `"computer-use-2024-10-22"`

  - `"computer-use-2025-01-24"`

  - `"output-128k-2025-02-19"`

  - `"mcp-client-2025-04-04"`

  - `"mcp-client-2025-11-20"`

  - `"dev-full-thinking-2025-05-14"`

  - `"interleaved-thinking-2025-05-14"`

  - `"code-execution-2025-05-22"`

  - `"context-1m-2025-08-07"`

  - `"context-management-2025-06-27"`

  - `"model-context-window-exceeded-2025-08-26"`

  - `"fast-mode-2026-02-01"`

  - `"output-300k-2026-03-24"`

  - `"user-profiles-2026-03-24"`

  - `"user-profiles-2026-08-18"`

  - `"user-profiles-2026-09-04"`

  - `"advisor-tool-2026-03-01"`

  - `"managed-agents-2026-04-01"`

  - `"dreaming-2026-04-21"`

  - `"thinking-token-count-2026-05-13"`

  - `"server-side-fallback-2026-06-01"`

  - `"server-side-fallback-2026-07-01"`

  - `"fallback-credit-2026-06-01"`

  - `"fallback-credit-2026-07-01"`

  - `"agent-memory-2026-07-22"`

  - `"mid-conversation-tool-changes-2026-07-01"`

  - `"compact-2026-01-12"`

  - `"computer-use-2025-11-24"`

  - `"mcp-tunnels-2026-06-22"`

  - `"structured-outputs-2025-11-13"`

  - `"task-budgets-2026-03-13"`

  - `"thinking-display-updates-2026-08-18"`

  - `"mid-conversation-output-config-2026-07-01"`

  - `"thinking-binding-controls-2026-08-01"`

  - `"mid-conversation-system-clear-at-2026-08-21"`

  - `"compact-2026-09-04"`

  - `"inline-tools-2026-09-15"`

  - `"mcp-client-2026-09-15"`

  - `"ce-plugins-2026-09-01"`

  - `"spend-limit-reads-2026-09-26"`

  - `"telemetry-destinations-2026-08-11"`

  - `"webhooks-2026-10-07"`

  - `"admin-user-sign-out-2026-10-08"`

  - `"message-threads-2026-08-12"`

  - `"analytics-usage-cost-2026-08-24"`

  - `"experimental-claude-tag-2026-10-21"`

  - `"admin-ip-allowlist-2026-10-22"`

  - `"ce-claude-code-managed-settings-2026-10-06"`

  - `"ce-connectors-2026-09-16"`

  - `"ce-project-tags-2026-10-09"`

  - `"efs-2026-10-01"`

  - `"google-managed-data-controls-2026-09-01"`

  - `"mcp-client-2026-11-21"`

  - `"platform-efs-attestation-2026-11-05"`

  - `"resumption-2026-10-08"`

  - `"thinking-display-titles-2026-12-01"`

  - `"user-profiles-billing-2026-10-01"`

- `"anthropic-workspace-id": optional string`

  Optional header to select the Workspace for this request. The value is a Workspace ID (for example, `wrkspc_011CZkZaBF1tNoB5wlCeusgy`).

  Only needed for credentials that can act on more than one Workspace. A credential that belongs to a specific Workspace may omit it; if sent, it must match that Workspace.

#### Returns

- `data: array of BetaManagedAgentsSessionResource`

  Resources for the session, ordered by `created_at`.

  - `BetaManagedAgentsGitHubRepositoryResource object`

    - `type: "github_repository"`

    - `id: string`

    - `created_at: string`

      A timestamp in RFC 3339 format

      format: date-time

    - `mount_path: string`

    - `updated_at: string`

      A timestamp in RFC 3339 format

      format: date-time

    - `url: string`

    - `checkout: optional BetaManagedAgentsBranchCheckout or BetaManagedAgentsCommitCheckout or null`

      - `BetaManagedAgentsBranchCheckout object`

        - `type: "branch"`

        - `name: string`

          Branch name to check out.

          minLength: 1, maxLength: 255

      - `BetaManagedAgentsCommitCheckout object`

        - `type: "commit"`

        - `sha: string`

          Full commit SHA to check out.

          minLength: 7, maxLength: 64, pattern: ^[0-9a-fA-F]+$

  - `BetaManagedAgentsFileResource object`

    - `type: "file"`

    - `id: string`

    - `created_at: string`

      A timestamp in RFC 3339 format

      format: date-time

    - `file_id: string`

    - `mount_path: string`

    - `updated_at: string`

      A timestamp in RFC 3339 format

      format: date-time

  - `BetaManagedAgentsMemoryStoreResource object`

    A memory store attached to an agent session.

    - `type: "memory_store"`

    - `memory_store_id: string`

      The memory store ID (memstore_...). Must belong to the caller's organization and workspace.

      pattern: ^memstore_[a-zA-Z0-9_]+$

    - `access: optional "read_write" or "read_only" or null`

      Access mode for the mounted store. Defaults to `read_write`. `read_only` mounts the store as a read-only filesystem.

      - `"read_write"`

      - `"read_only"`

    - `description: optional string`

      Description of the memory store, snapshotted at attach time. Rendered into the agent's system prompt. Empty string when the store has no description.

    - `instructions: optional string or null`

      Per-attachment guidance for the agent on how to use this store. Rendered into the memory section of the system prompt. Max 4096 chars.

      maxLength: 4096

    - `mount_path: optional string or null`

      Filesystem path where the store is mounted in the session container, e.g. /mnt/memory/user-preferences. Derived from the store's name. Output-only.

    - `name: optional string or null`

      Display name of the memory store, snapshotted at attach time. Later edits to the store's name do not propagate to this resource.

- `next_page: optional string or null`

  Opaque cursor for the next page. Null when no more results.

#### Example

```bash
curl https://api.anthropic.com/v1/sessions/$SESSION_ID/resources \
    -H 'anthropic-version: 2026-10-21' \
    -H 'anthropic-beta: managed-agents-2026-04-01' \
    -H "Authorization: Bearer $ANTHROPIC_API_KEY"
```

##### Response (200)

```json
{
  "data": [
    {
      "id": "sesrsc_011CZkZBJq5dWxk9fVLNcPht",
      "created_at": "2026-03-15T10:00:00Z",
      "file_id": "file_011CNha8iCJcU1wXNR6q4V8w",
      "mount_path": "/uploads/receipt.pdf",
      "type": "file",
      "updated_at": "2026-03-15T10:00:00Z"
    },
    {
      "id": "sesrsc_011CZkZCKr6eXym1gWMPdQiu",
      "created_at": "2026-03-15T10:00:00Z",
      "mount_path": "/workspace/example-repo",
      "type": "github_repository",
      "updated_at": "2026-03-15T10:00:00Z",
      "url": "https://github.com/example-org/example-repo",
      "checkout": {
        "name": "main",
        "type": "branch"
      }
    }
  ],
  "next_page": "page_MjAyNS0wNS0xNFQwMDowMDowMFo="
}
```

#### Example (Claude Platform on AWS)

```bash
curl https://aws-external-anthropic.$AWS_REGION.api.aws/v1/sessions/$SESSION_ID/resources \
    -H 'anthropic-version: 2026-10-21' \
    -H 'anthropic-beta: managed-agents-2026-04-01' \
    --aws-sigv4 "aws:amz:$AWS_REGION:aws-external-anthropic" \
    --user "$AWS_ACCESS_KEY_ID:$AWS_SECRET_ACCESS_KEY" \
    -H "x-amz-security-token: $AWS_SESSION_TOKEN" \
    -H "anthropic-workspace-id: $ANTHROPIC_AWS_WORKSPACE_ID"
```

#### Example (Google Cloud, Anthropic managed)

```bash
curl https://claude.googleapis.com/v1/projects/$ANTHROPIC_GOOGLE_CLOUD_PROJECT/locations/global/workspaces/$ANTHROPIC_GOOGLE_CLOUD_WORKSPACE_ID/invoke/v1/sessions/$SESSION_ID/resources \
    -H 'anthropic-version: 2026-10-21' \
    -H 'anthropic-beta: managed-agents-2026-04-01' \
    -H "Authorization: Bearer $(gcloud auth application-default print-access-token)"
```

### Get Session Resource

**GET** `/v1/sessions/{session_id}/resources/{resource_id}`

Get Session Resource

#### Path parameters

- `session_id: string`

- `resource_id: string`

#### Headers

- `"anthropic-version": optional string`

  The version of the Claude API you want to use.

  Read more about versioning and our version history [here](https://platform.claude.com/docs/en/api/versioning?sdk=http).

- `"anthropic-beta": optional array of AnthropicBeta`

  This endpoint is in beta: requests must send `managed-agents-2026-04-01` in this header.

  - `string`

  - `"computer-use-2024-10-22"`

  - `"computer-use-2025-01-24"`

  - `"output-128k-2025-02-19"`

  - `"mcp-client-2025-04-04"`

  - `"mcp-client-2025-11-20"`

  - `"dev-full-thinking-2025-05-14"`

  - `"interleaved-thinking-2025-05-14"`

  - `"code-execution-2025-05-22"`

  - `"context-1m-2025-08-07"`

  - `"context-management-2025-06-27"`

  - `"model-context-window-exceeded-2025-08-26"`

  - `"fast-mode-2026-02-01"`

  - `"output-300k-2026-03-24"`

  - `"user-profiles-2026-03-24"`

  - `"user-profiles-2026-08-18"`

  - `"user-profiles-2026-09-04"`

  - `"advisor-tool-2026-03-01"`

  - `"managed-agents-2026-04-01"`

  - `"dreaming-2026-04-21"`

  - `"thinking-token-count-2026-05-13"`

  - `"server-side-fallback-2026-06-01"`

  - `"server-side-fallback-2026-07-01"`

  - `"fallback-credit-2026-06-01"`

  - `"fallback-credit-2026-07-01"`

  - `"agent-memory-2026-07-22"`

  - `"mid-conversation-tool-changes-2026-07-01"`

  - `"compact-2026-01-12"`

  - `"computer-use-2025-11-24"`

  - `"mcp-tunnels-2026-06-22"`

  - `"structured-outputs-2025-11-13"`

  - `"task-budgets-2026-03-13"`

  - `"thinking-display-updates-2026-08-18"`

  - `"mid-conversation-output-config-2026-07-01"`

  - `"thinking-binding-controls-2026-08-01"`

  - `"mid-conversation-system-clear-at-2026-08-21"`

  - `"compact-2026-09-04"`

  - `"inline-tools-2026-09-15"`

  - `"mcp-client-2026-09-15"`

  - `"ce-plugins-2026-09-01"`

  - `"spend-limit-reads-2026-09-26"`

  - `"telemetry-destinations-2026-08-11"`

  - `"webhooks-2026-10-07"`

  - `"admin-user-sign-out-2026-10-08"`

  - `"message-threads-2026-08-12"`

  - `"analytics-usage-cost-2026-08-24"`

  - `"experimental-claude-tag-2026-10-21"`

  - `"admin-ip-allowlist-2026-10-22"`

  - `"ce-claude-code-managed-settings-2026-10-06"`

  - `"ce-connectors-2026-09-16"`

  - `"ce-project-tags-2026-10-09"`

  - `"efs-2026-10-01"`

  - `"google-managed-data-controls-2026-09-01"`

  - `"mcp-client-2026-11-21"`

  - `"platform-efs-attestation-2026-11-05"`

  - `"resumption-2026-10-08"`

  - `"thinking-display-titles-2026-12-01"`

  - `"user-profiles-billing-2026-10-01"`

- `"anthropic-workspace-id": optional string`

  Optional header to select the Workspace for this request. The value is a Workspace ID (for example, `wrkspc_011CZkZaBF1tNoB5wlCeusgy`).

  Only needed for credentials that can act on more than one Workspace. A credential that belongs to a specific Workspace may omit it; if sent, it must match that Workspace.

#### Returns

- `BetaManagedAgentsGitHubRepositoryResource object`

  - `type: "github_repository"`

  - `id: string`

  - `created_at: string`

    A timestamp in RFC 3339 format

    format: date-time

  - `mount_path: string`

  - `updated_at: string`

    A timestamp in RFC 3339 format

    format: date-time

  - `url: string`

  - `checkout: optional BetaManagedAgentsBranchCheckout or BetaManagedAgentsCommitCheckout or null`

    - `BetaManagedAgentsBranchCheckout object`

      - `type: "branch"`

      - `name: string`

        Branch name to check out.

        minLength: 1, maxLength: 255

    - `BetaManagedAgentsCommitCheckout object`

      - `type: "commit"`

      - `sha: string`

        Full commit SHA to check out.

        minLength: 7, maxLength: 64, pattern: ^[0-9a-fA-F]+$

- `BetaManagedAgentsFileResource object`

  - `type: "file"`

  - `id: string`

  - `created_at: string`

    A timestamp in RFC 3339 format

    format: date-time

  - `file_id: string`

  - `mount_path: string`

  - `updated_at: string`

    A timestamp in RFC 3339 format

    format: date-time

- `BetaManagedAgentsMemoryStoreResource object`

  A memory store attached to an agent session.

  - `type: "memory_store"`

  - `memory_store_id: string`

    The memory store ID (memstore_...). Must belong to the caller's organization and workspace.

    pattern: ^memstore_[a-zA-Z0-9_]+$

  - `access: optional "read_write" or "read_only" or null`

    Access mode for the mounted store. Defaults to `read_write`. `read_only` mounts the store as a read-only filesystem.

    - `"read_write"`

    - `"read_only"`

  - `description: optional string`

    Description of the memory store, snapshotted at attach time. Rendered into the agent's system prompt. Empty string when the store has no description.

  - `instructions: optional string or null`

    Per-attachment guidance for the agent on how to use this store. Rendered into the memory section of the system prompt. Max 4096 chars.

    maxLength: 4096

  - `mount_path: optional string or null`

    Filesystem path where the store is mounted in the session container, e.g. /mnt/memory/user-preferences. Derived from the store's name. Output-only.

  - `name: optional string or null`

    Display name of the memory store, snapshotted at attach time. Later edits to the store's name do not propagate to this resource.

#### Example

```bash
curl https://api.anthropic.com/v1/sessions/$SESSION_ID/resources/$RESOURCE_ID \
    -H 'anthropic-version: 2026-10-21' \
    -H 'anthropic-beta: managed-agents-2026-04-01' \
    -H "Authorization: Bearer $ANTHROPIC_API_KEY"
```

##### Response (200)

```json
{
  "id": "sesrsc_011CZkZCKr6eXym1gWMPdQiu",
  "created_at": "2026-03-15T10:00:00Z",
  "mount_path": "/workspace/example-repo",
  "type": "github_repository",
  "updated_at": "2026-03-15T10:00:00Z",
  "url": "https://github.com/example-org/example-repo",
  "checkout": {
    "name": "main",
    "type": "branch"
  }
}
```

#### Example (Claude Platform on AWS)

```bash
curl https://aws-external-anthropic.$AWS_REGION.api.aws/v1/sessions/$SESSION_ID/resources/$RESOURCE_ID \
    -H 'anthropic-version: 2026-10-21' \
    -H 'anthropic-beta: managed-agents-2026-04-01' \
    --aws-sigv4 "aws:amz:$AWS_REGION:aws-external-anthropic" \
    --user "$AWS_ACCESS_KEY_ID:$AWS_SECRET_ACCESS_KEY" \
    -H "x-amz-security-token: $AWS_SESSION_TOKEN" \
    -H "anthropic-workspace-id: $ANTHROPIC_AWS_WORKSPACE_ID"
```

#### Example (Google Cloud, Anthropic managed)

```bash
curl https://claude.googleapis.com/v1/projects/$ANTHROPIC_GOOGLE_CLOUD_PROJECT/locations/global/workspaces/$ANTHROPIC_GOOGLE_CLOUD_WORKSPACE_ID/invoke/v1/sessions/$SESSION_ID/resources/$RESOURCE_ID \
    -H 'anthropic-version: 2026-10-21' \
    -H 'anthropic-beta: managed-agents-2026-04-01' \
    -H "Authorization: Bearer $(gcloud auth application-default print-access-token)"
```

### Update Session Resource

**POST** `/v1/sessions/{session_id}/resources/{resource_id}`

Update Session Resource

#### Path parameters

- `session_id: string`

- `resource_id: string`

#### Headers

- `"anthropic-version": optional string`

  The version of the Claude API you want to use.

  Read more about versioning and our version history [here](https://platform.claude.com/docs/en/api/versioning?sdk=http).

- `"anthropic-beta": optional array of AnthropicBeta`

  This endpoint is in beta: requests must send `managed-agents-2026-04-01` in this header.

  - `string`

  - `"computer-use-2024-10-22"`

  - `"computer-use-2025-01-24"`

  - `"output-128k-2025-02-19"`

  - `"mcp-client-2025-04-04"`

  - `"mcp-client-2025-11-20"`

  - `"dev-full-thinking-2025-05-14"`

  - `"interleaved-thinking-2025-05-14"`

  - `"code-execution-2025-05-22"`

  - `"context-1m-2025-08-07"`

  - `"context-management-2025-06-27"`

  - `"model-context-window-exceeded-2025-08-26"`

  - `"fast-mode-2026-02-01"`

  - `"output-300k-2026-03-24"`

  - `"user-profiles-2026-03-24"`

  - `"user-profiles-2026-08-18"`

  - `"user-profiles-2026-09-04"`

  - `"advisor-tool-2026-03-01"`

  - `"managed-agents-2026-04-01"`

  - `"dreaming-2026-04-21"`

  - `"thinking-token-count-2026-05-13"`

  - `"server-side-fallback-2026-06-01"`

  - `"server-side-fallback-2026-07-01"`

  - `"fallback-credit-2026-06-01"`

  - `"fallback-credit-2026-07-01"`

  - `"agent-memory-2026-07-22"`

  - `"mid-conversation-tool-changes-2026-07-01"`

  - `"compact-2026-01-12"`

  - `"computer-use-2025-11-24"`

  - `"mcp-tunnels-2026-06-22"`

  - `"structured-outputs-2025-11-13"`

  - `"task-budgets-2026-03-13"`

  - `"thinking-display-updates-2026-08-18"`

  - `"mid-conversation-output-config-2026-07-01"`

  - `"thinking-binding-controls-2026-08-01"`

  - `"mid-conversation-system-clear-at-2026-08-21"`

  - `"compact-2026-09-04"`

  - `"inline-tools-2026-09-15"`

  - `"mcp-client-2026-09-15"`

  - `"ce-plugins-2026-09-01"`

  - `"spend-limit-reads-2026-09-26"`

  - `"telemetry-destinations-2026-08-11"`

  - `"webhooks-2026-10-07"`

  - `"admin-user-sign-out-2026-10-08"`

  - `"message-threads-2026-08-12"`

  - `"analytics-usage-cost-2026-08-24"`

  - `"experimental-claude-tag-2026-10-21"`

  - `"admin-ip-allowlist-2026-10-22"`

  - `"ce-claude-code-managed-settings-2026-10-06"`

  - `"ce-connectors-2026-09-16"`

  - `"ce-project-tags-2026-10-09"`

  - `"efs-2026-10-01"`

  - `"google-managed-data-controls-2026-09-01"`

  - `"mcp-client-2026-11-21"`

  - `"platform-efs-attestation-2026-11-05"`

  - `"resumption-2026-10-08"`

  - `"thinking-display-titles-2026-12-01"`

  - `"user-profiles-billing-2026-10-01"`

- `"anthropic-workspace-id": optional string`

  Optional header to select the Workspace for this request. The value is a Workspace ID (for example, `wrkspc_011CZkZaBF1tNoB5wlCeusgy`).

  Only needed for credentials that can act on more than one Workspace. A credential that belongs to a specific Workspace may omit it; if sent, it must match that Workspace.

#### Body parameters

- `authorization_token: string`

  New authorization token for the resource. Currently only `github_repository` resources support token rotation.

  minLength: 1, maxLength: 4096

#### Returns

- `BetaManagedAgentsGitHubRepositoryResource object`

  - `type: "github_repository"`

  - `id: string`

  - `created_at: string`

    A timestamp in RFC 3339 format

    format: date-time

  - `mount_path: string`

  - `updated_at: string`

    A timestamp in RFC 3339 format

    format: date-time

  - `url: string`

  - `checkout: optional BetaManagedAgentsBranchCheckout or BetaManagedAgentsCommitCheckout or null`

    - `BetaManagedAgentsBranchCheckout object`

      - `type: "branch"`

      - `name: string`

        Branch name to check out.

        minLength: 1, maxLength: 255

    - `BetaManagedAgentsCommitCheckout object`

      - `type: "commit"`

      - `sha: string`

        Full commit SHA to check out.

        minLength: 7, maxLength: 64, pattern: ^[0-9a-fA-F]+$

- `BetaManagedAgentsFileResource object`

  - `type: "file"`

  - `id: string`

  - `created_at: string`

    A timestamp in RFC 3339 format

    format: date-time

  - `file_id: string`

  - `mount_path: string`

  - `updated_at: string`

    A timestamp in RFC 3339 format

    format: date-time

- `BetaManagedAgentsMemoryStoreResource object`

  A memory store attached to an agent session.

  - `type: "memory_store"`

  - `memory_store_id: string`

    The memory store ID (memstore_...). Must belong to the caller's organization and workspace.

    pattern: ^memstore_[a-zA-Z0-9_]+$

  - `access: optional "read_write" or "read_only" or null`

    Access mode for the mounted store. Defaults to `read_write`. `read_only` mounts the store as a read-only filesystem.

    - `"read_write"`

    - `"read_only"`

  - `description: optional string`

    Description of the memory store, snapshotted at attach time. Rendered into the agent's system prompt. Empty string when the store has no description.

  - `instructions: optional string or null`

    Per-attachment guidance for the agent on how to use this store. Rendered into the memory section of the system prompt. Max 4096 chars.

    maxLength: 4096

  - `mount_path: optional string or null`

    Filesystem path where the store is mounted in the session container, e.g. /mnt/memory/user-preferences. Derived from the store's name. Output-only.

  - `name: optional string or null`

    Display name of the memory store, snapshotted at attach time. Later edits to the store's name do not propagate to this resource.

#### Example

```bash
curl https://api.anthropic.com/v1/sessions/$SESSION_ID/resources/$RESOURCE_ID \
    -H 'Content-Type: application/json' \
    -H 'anthropic-version: 2026-10-21' \
    -H 'anthropic-beta: managed-agents-2026-04-01' \
    -H "Authorization: Bearer $ANTHROPIC_API_KEY" \
    -d '{
          "authorization_token": "ghp_exampletoken"
        }'
```

##### Response (200)

```json
{
  "id": "sesrsc_011CZkZCKr6eXym1gWMPdQiu",
  "created_at": "2026-03-15T10:00:00Z",
  "mount_path": "/workspace/example-repo",
  "type": "github_repository",
  "updated_at": "2026-03-15T10:00:00Z",
  "url": "https://github.com/example-org/example-repo",
  "checkout": {
    "name": "main",
    "type": "branch"
  }
}
```

#### Example (Claude Platform on AWS)

```bash
curl https://aws-external-anthropic.$AWS_REGION.api.aws/v1/sessions/$SESSION_ID/resources/$RESOURCE_ID \
    -H 'Content-Type: application/json' \
    -H 'anthropic-version: 2026-10-21' \
    -H 'anthropic-beta: managed-agents-2026-04-01' \
    --aws-sigv4 "aws:amz:$AWS_REGION:aws-external-anthropic" \
    --user "$AWS_ACCESS_KEY_ID:$AWS_SECRET_ACCESS_KEY" \
    -H "x-amz-security-token: $AWS_SESSION_TOKEN" \
    -H "anthropic-workspace-id: $ANTHROPIC_AWS_WORKSPACE_ID" \
    -d '{
          "authorization_token": "ghp_exampletoken"
        }'
```

#### Example (Google Cloud, Anthropic managed)

```bash
curl https://claude.googleapis.com/v1/projects/$ANTHROPIC_GOOGLE_CLOUD_PROJECT/locations/global/workspaces/$ANTHROPIC_GOOGLE_CLOUD_WORKSPACE_ID/invoke/v1/sessions/$SESSION_ID/resources/$RESOURCE_ID \
    -H 'Content-Type: application/json' \
    -H 'anthropic-version: 2026-10-21' \
    -H 'anthropic-beta: managed-agents-2026-04-01' \
    -H "Authorization: Bearer $(gcloud auth application-default print-access-token)" \
    -d '{
          "authorization_token": "ghp_exampletoken"
        }'
```

### Delete Session Resource

**DELETE** `/v1/sessions/{session_id}/resources/{resource_id}`

Delete Session Resource

#### Path parameters

- `session_id: string`

- `resource_id: string`

#### Headers

- `"anthropic-version": optional string`

  The version of the Claude API you want to use.

  Read more about versioning and our version history [here](https://platform.claude.com/docs/en/api/versioning?sdk=http).

- `"anthropic-beta": optional array of AnthropicBeta`

  This endpoint is in beta: requests must send `managed-agents-2026-04-01` in this header.

  - `string`

  - `"computer-use-2024-10-22"`

  - `"computer-use-2025-01-24"`

  - `"output-128k-2025-02-19"`

  - `"mcp-client-2025-04-04"`

  - `"mcp-client-2025-11-20"`

  - `"dev-full-thinking-2025-05-14"`

  - `"interleaved-thinking-2025-05-14"`

  - `"code-execution-2025-05-22"`

  - `"context-1m-2025-08-07"`

  - `"context-management-2025-06-27"`

  - `"model-context-window-exceeded-2025-08-26"`

  - `"fast-mode-2026-02-01"`

  - `"output-300k-2026-03-24"`

  - `"user-profiles-2026-03-24"`

  - `"user-profiles-2026-08-18"`

  - `"user-profiles-2026-09-04"`

  - `"advisor-tool-2026-03-01"`

  - `"managed-agents-2026-04-01"`

  - `"dreaming-2026-04-21"`

  - `"thinking-token-count-2026-05-13"`

  - `"server-side-fallback-2026-06-01"`

  - `"server-side-fallback-2026-07-01"`

  - `"fallback-credit-2026-06-01"`

  - `"fallback-credit-2026-07-01"`

  - `"agent-memory-2026-07-22"`

  - `"mid-conversation-tool-changes-2026-07-01"`

  - `"compact-2026-01-12"`

  - `"computer-use-2025-11-24"`

  - `"mcp-tunnels-2026-06-22"`

  - `"structured-outputs-2025-11-13"`

  - `"task-budgets-2026-03-13"`

  - `"thinking-display-updates-2026-08-18"`

  - `"mid-conversation-output-config-2026-07-01"`

  - `"thinking-binding-controls-2026-08-01"`

  - `"mid-conversation-system-clear-at-2026-08-21"`

  - `"compact-2026-09-04"`

  - `"inline-tools-2026-09-15"`

  - `"mcp-client-2026-09-15"`

  - `"ce-plugins-2026-09-01"`

  - `"spend-limit-reads-2026-09-26"`

  - `"telemetry-destinations-2026-08-11"`

  - `"webhooks-2026-10-07"`

  - `"admin-user-sign-out-2026-10-08"`

  - `"message-threads-2026-08-12"`

  - `"analytics-usage-cost-2026-08-24"`

  - `"experimental-claude-tag-2026-10-21"`

  - `"admin-ip-allowlist-2026-10-22"`

  - `"ce-claude-code-managed-settings-2026-10-06"`

  - `"ce-connectors-2026-09-16"`

  - `"ce-project-tags-2026-10-09"`

  - `"efs-2026-10-01"`

  - `"google-managed-data-controls-2026-09-01"`

  - `"mcp-client-2026-11-21"`

  - `"platform-efs-attestation-2026-11-05"`

  - `"resumption-2026-10-08"`

  - `"thinking-display-titles-2026-12-01"`

  - `"user-profiles-billing-2026-10-01"`

- `"anthropic-workspace-id": optional string`

  Optional header to select the Workspace for this request. The value is a Workspace ID (for example, `wrkspc_011CZkZaBF1tNoB5wlCeusgy`).

  Only needed for credentials that can act on more than one Workspace. A credential that belongs to a specific Workspace may omit it; if sent, it must match that Workspace.

#### Returns

- `BetaManagedAgentsDeleteSessionResource object`

  Confirmation of resource deletion.

  - `type: "session_resource_deleted"`

  - `session_resource_id: string`

    ID of the deleted session resource.

  - `id: string`

    **Deprecated**: Use `session_resource_id` instead; `id` always has the same value.

#### Example

```bash
curl https://api.anthropic.com/v1/sessions/$SESSION_ID/resources/$RESOURCE_ID \
    -X DELETE \
    -H 'anthropic-version: 2026-10-21' \
    -H 'anthropic-beta: managed-agents-2026-04-01' \
    -H "Authorization: Bearer $ANTHROPIC_API_KEY"
```

##### Response (200)

```json
{
  "id": "sesrsc_011CZkZBJq5dWxk9fVLNcPht",
  "session_resource_id": "sesrsc_011CZkZBJq5dWxk9fVLNcPht",
  "type": "session_resource_deleted"
}
```

#### Example (Claude Platform on AWS)

```bash
curl https://aws-external-anthropic.$AWS_REGION.api.aws/v1/sessions/$SESSION_ID/resources/$RESOURCE_ID \
    -X DELETE \
    -H 'anthropic-version: 2026-10-21' \
    -H 'anthropic-beta: managed-agents-2026-04-01' \
    --aws-sigv4 "aws:amz:$AWS_REGION:aws-external-anthropic" \
    --user "$AWS_ACCESS_KEY_ID:$AWS_SECRET_ACCESS_KEY" \
    -H "x-amz-security-token: $AWS_SESSION_TOKEN" \
    -H "anthropic-workspace-id: $ANTHROPIC_AWS_WORKSPACE_ID"
```

#### Example (Google Cloud, Anthropic managed)

```bash
curl https://claude.googleapis.com/v1/projects/$ANTHROPIC_GOOGLE_CLOUD_PROJECT/locations/global/workspaces/$ANTHROPIC_GOOGLE_CLOUD_WORKSPACE_ID/invoke/v1/sessions/$SESSION_ID/resources/$RESOURCE_ID \
    -X DELETE \
    -H 'anthropic-version: 2026-10-21' \
    -H 'anthropic-beta: managed-agents-2026-04-01' \
    -H "Authorization: Bearer $(gcloud auth application-default print-access-token)"
```

## Sessions › Threads

### List Session Threads

**GET** `/v1/sessions/{session_id}/threads`

List Session Threads

#### Path parameters

- `session_id: string`

#### Query parameters

- `limit: optional number`

  Maximum results per page. Defaults to 1000.

  format: int32, maximum: 1000

- `page: optional string`

  Opaque pagination cursor from a previous response's `next_page`. Forward-only.

- `"statuses[]": optional array of BetaManagedAgentsSessionThreadStatus`

  Return only threads that have one of these statuses.

  Repeat the parameter to give more than one status. Leave it out to return threads of every status.

  - `"running"`

  - `"idle"`

  - `"rescheduling"`

  - `"terminated"`

#### Headers

- `"anthropic-version": optional string`

  The version of the Claude API you want to use.

  Read more about versioning and our version history [here](https://platform.claude.com/docs/en/api/versioning?sdk=http).

- `"anthropic-beta": optional array of AnthropicBeta`

  This endpoint is in beta: requests must send `managed-agents-2026-04-01` in this header.

  - `string`

  - `"computer-use-2024-10-22"`

  - `"computer-use-2025-01-24"`

  - `"output-128k-2025-02-19"`

  - `"mcp-client-2025-04-04"`

  - `"mcp-client-2025-11-20"`

  - `"dev-full-thinking-2025-05-14"`

  - `"interleaved-thinking-2025-05-14"`

  - `"code-execution-2025-05-22"`

  - `"context-1m-2025-08-07"`

  - `"context-management-2025-06-27"`

  - `"model-context-window-exceeded-2025-08-26"`

  - `"fast-mode-2026-02-01"`

  - `"output-300k-2026-03-24"`

  - `"user-profiles-2026-03-24"`

  - `"user-profiles-2026-08-18"`

  - `"user-profiles-2026-09-04"`

  - `"advisor-tool-2026-03-01"`

  - `"managed-agents-2026-04-01"`

  - `"dreaming-2026-04-21"`

  - `"thinking-token-count-2026-05-13"`

  - `"server-side-fallback-2026-06-01"`

  - `"server-side-fallback-2026-07-01"`

  - `"fallback-credit-2026-06-01"`

  - `"fallback-credit-2026-07-01"`

  - `"agent-memory-2026-07-22"`

  - `"mid-conversation-tool-changes-2026-07-01"`

  - `"compact-2026-01-12"`

  - `"computer-use-2025-11-24"`

  - `"mcp-tunnels-2026-06-22"`

  - `"structured-outputs-2025-11-13"`

  - `"task-budgets-2026-03-13"`

  - `"thinking-display-updates-2026-08-18"`

  - `"mid-conversation-output-config-2026-07-01"`

  - `"thinking-binding-controls-2026-08-01"`

  - `"mid-conversation-system-clear-at-2026-08-21"`

  - `"compact-2026-09-04"`

  - `"inline-tools-2026-09-15"`

  - `"mcp-client-2026-09-15"`

  - `"ce-plugins-2026-09-01"`

  - `"spend-limit-reads-2026-09-26"`

  - `"telemetry-destinations-2026-08-11"`

  - `"webhooks-2026-10-07"`

  - `"admin-user-sign-out-2026-10-08"`

  - `"message-threads-2026-08-12"`

  - `"analytics-usage-cost-2026-08-24"`

  - `"experimental-claude-tag-2026-10-21"`

  - `"admin-ip-allowlist-2026-10-22"`

  - `"ce-claude-code-managed-settings-2026-10-06"`

  - `"ce-connectors-2026-09-16"`

  - `"ce-project-tags-2026-10-09"`

  - `"efs-2026-10-01"`

  - `"google-managed-data-controls-2026-09-01"`

  - `"mcp-client-2026-11-21"`

  - `"platform-efs-attestation-2026-11-05"`

  - `"resumption-2026-10-08"`

  - `"thinking-display-titles-2026-12-01"`

  - `"user-profiles-billing-2026-10-01"`

- `"anthropic-workspace-id": optional string`

  Optional header to select the Workspace for this request. The value is a Workspace ID (for example, `wrkspc_011CZkZaBF1tNoB5wlCeusgy`).

  Only needed for credentials that can act on more than one Workspace. A credential that belongs to a specific Workspace may omit it; if sent, it must match that Workspace.

#### Returns

- `data: optional array of BetaManagedAgentsSessionThread`

  Threads in the session, primary first then children in spawn order.

  - `type: "session_thread"`

  - `id: string`

    Unique identifier for this thread.

  - `agent: BetaManagedAgentsSessionThreadAgent or BetaManagedAgentsAdvisor or BetaManagedAgentsInlineAgent`

    Resolved agent definition for this thread. Snapshot of the agent at thread creation time.

    - `BetaManagedAgentsSessionThreadAgent object`

      Resolved `agent` definition for a single `session_thread`. Snapshot of the agent at thread creation time. The multiagent roster is not repeated here; read it from `Session.agent`.

      - `type: "agent"`

      - `id: string`

      - `description: string or null`

      - `execution_identity: BetaManagedAgentsExecutionIdentity`

        Execution principal snapshotted from the agent at session creation. Always present; `{"type": "service_account"}` when runs carry no customer-named principal.

        - `BetaManagedAgentsAWSRoleExecutionIdentity object`

          An AWS IAM role principal as returned in API responses.

          - `type: "aws_role"`

          - `role_arn: string`

            The IAM role's ARN.

        - `BetaManagedAgentsServiceAccountExecutionIdentity object`

          The Anthropic-managed service account as returned in API responses.

          - `type: "service_account"`

      - `mcp_servers: array of BetaManagedAgentsMCPServerURLDefinition`

        - `type: "url"`

        - `name: string`

        - `url: string`

      - `model: BetaManagedAgentsModelConfig`

        Model identifier and configuration.

        - `id: BetaManagedAgentsModel`

          The model that will power your agent.

          See [models](https://docs.anthropic.com/en/docs/models-overview) for additional details and options.

          - `"claude-opus-5-6"`

            Powerful intelligence for coding, knowledge work, and long-running agents

          - `"claude-sonnet-5-6"`

            Efficient model for coding and agents

          - `"claude-fable-5-2"`

            Built for the most ambitious work in coding, enterprise workflows, and the sciences

          - `"claude-haiku-5-5"`

            Fastest model for high-volume, real-time tasks

          - `"claude-sonnet-5-5"`

            Efficient model for coding and agents

          - `"claude-opus-5-5"`

            Powerful intelligence for coding, knowledge work, and long-running agents

          - `"claude-fable-5-1"`

            Frontier intelligence for ambitious tasks across coding, scientific discovery, and enterprise workflows

          - `"claude-sonnet-5"`

            Efficient model for coding and agents

          - `"claude-fable-5"`

            Next generation of intelligence for the hardest knowledge work and coding problems

          - `"claude-opus-5"`

            Powerful intelligence for long-running agents and coding

          - `"claude-opus-4-8"`

            Powerful intelligence for long-running agents and coding

          - `"claude-opus-4-7"`

            Powerful intelligence for long-running agents and coding

          - `"claude-opus-4-6"`

            Powerful intelligence for long-running agents and coding

          - `"claude-sonnet-4-6"`

            Best combination of speed and intelligence

          - `"claude-haiku-4-5"`

          - `"claude-haiku-4-5-20251001"`

          - `"claude-opus-4-5"`

            **Deprecated**: Will reach end-of-life on January 22, 2027. Please migrate to claude-opus-5-5. Visit https://docs.anthropic.com/en/docs/resources/model-deprecations for more information.

            Powerful intelligence for long-running agents and coding

          - `"claude-opus-4-5-20251101"`

            **Deprecated**: Will reach end-of-life on January 22, 2027. Please migrate to claude-opus-5-5. Visit https://docs.anthropic.com/en/docs/resources/model-deprecations for more information.

            Powerful intelligence for long-running agents and coding

          - `string`

        - `effort: optional BetaManagedAgentsEffortLow or BetaManagedAgentsEffortMedium or BetaManagedAgentsEffortHigh or 2 more`

          How hard Claude works on each inference call. One of `low`, `medium`, `high`, `xhigh`, `max`. Always present; resolved to the per-model default at save time when not supplied.

          - `BetaManagedAgentsEffortLow object`

            Low effort. Favors latency over reasoning depth.

            - `type: "low"`

          - `BetaManagedAgentsEffortMedium object`

            Medium effort. Balances latency and reasoning depth.

            - `type: "medium"`

          - `BetaManagedAgentsEffortHigh object`

            High effort. Favors reasoning depth.

            - `type: "high"`

          - `BetaManagedAgentsEffortXHigh object`

            Extra-high effort. Not all models accept this level.

            - `type: "xhigh"`

          - `BetaManagedAgentsEffortMax object`

            Maximum effort. Favors reasoning depth over latency.

            - `type: "max"`

        - `inference_geo: optional string`

          Geographic region for model inference. When unset, requests fall through to the workspace's default_inference_geo.

        - `speed: optional "standard" or "fast"`

          Inference speed mode. `fast` provides significantly faster output token generation at premium pricing. Defaults to `standard`. Not all models support `fast`; invalid combinations are rejected at create time.

          - `"standard"`

          - `"fast"`

      - `name: string`

      - `skills: array of BetaManagedAgentsAnthropicSkill or BetaManagedAgentsCustomSkill`

        - `BetaManagedAgentsAnthropicSkill object`

          A resolved Anthropic-managed skill.

          - `type: "anthropic"`

          - `skill_id: string`

          - `version: string`

        - `BetaManagedAgentsCustomSkill object`

          A resolved user-created custom skill.

          - `type: "custom"`

          - `skill_id: string`

          - `version: string`

      - `system: string or null`

      - `tools: array of BetaManagedAgentsAgentToolset20260401 or BetaManagedAgentsMCPToolset or BetaManagedAgentsCustomTool`

        - `BetaManagedAgentsAgentToolset20260401 object`

          - `type: "agent_toolset_20260401"`

          - `configs: array of BetaManagedAgentsAgentToolConfig`

            - `BetaManagedAgentsBashToolConfig object`

              Configuration for the bash tool.

              - `type: "bash"`

              - `enabled: boolean`

              - `name: "bash"`

              - `permission_policy: BetaManagedAgentsAlwaysAllowPolicy or BetaManagedAgentsAlwaysAskPolicy or BetaManagedAgentsAutoPolicy`

                Permission policy for tool execution.

                - `BetaManagedAgentsAlwaysAllowPolicy object`

                  Tool calls are automatically approved without user confirmation.

                  - `type: "always_allow"`

                - `BetaManagedAgentsAlwaysAskPolicy object`

                  Tool calls require user confirmation before execution.

                  - `type: "always_ask"`

                - `BetaManagedAgentsAutoPolicy object`

                  The server decides each tool call individually: it judges, from the tool, its input, and the session content so far, whether the call is safe to execute or high-risk, and evaluates it to allow when judged safe and to deny when judged high-risk. A call the server cannot reach a judgement on evaluates to ask, or for some causes to deny, for example when the organization is out of credits or has reached a spend limit.

                  - `type: "auto"`

            - `BetaManagedAgentsEditToolConfig object`

              Configuration for the edit tool.

              - `type: "edit"`

              - `enabled: boolean`

              - `name: "edit"`

              - `permission_policy: BetaManagedAgentsAlwaysAllowPolicy or BetaManagedAgentsAlwaysAskPolicy or BetaManagedAgentsAutoPolicy`

                Permission policy for tool execution.

                - `BetaManagedAgentsAlwaysAllowPolicy object`

                  Tool calls are automatically approved without user confirmation.

                - `BetaManagedAgentsAlwaysAskPolicy object`

                  Tool calls require user confirmation before execution.

                - `BetaManagedAgentsAutoPolicy object`

                  The server decides each tool call individually: it judges, from the tool, its input, and the session content so far, whether the call is safe to execute or high-risk, and evaluates it to allow when judged safe and to deny when judged high-risk. A call the server cannot reach a judgement on evaluates to ask, or for some causes to deny, for example when the organization is out of credits or has reached a spend limit.

            - `BetaManagedAgentsReadToolConfig object`

              Configuration for the read tool.

              - `type: "read"`

              - `enabled: boolean`

              - `name: "read"`

              - `permission_policy: BetaManagedAgentsAlwaysAllowPolicy or BetaManagedAgentsAlwaysAskPolicy or BetaManagedAgentsAutoPolicy`

                Permission policy for tool execution.

                - `BetaManagedAgentsAlwaysAllowPolicy object`

                  Tool calls are automatically approved without user confirmation.

                - `BetaManagedAgentsAlwaysAskPolicy object`

                  Tool calls require user confirmation before execution.

                - `BetaManagedAgentsAutoPolicy object`

                  The server decides each tool call individually: it judges, from the tool, its input, and the session content so far, whether the call is safe to execute or high-risk, and evaluates it to allow when judged safe and to deny when judged high-risk. A call the server cannot reach a judgement on evaluates to ask, or for some causes to deny, for example when the organization is out of credits or has reached a spend limit.

            - `BetaManagedAgentsWriteToolConfig object`

              Configuration for the write tool.

              - `type: "write"`

              - `enabled: boolean`

              - `name: "write"`

              - `permission_policy: BetaManagedAgentsAlwaysAllowPolicy or BetaManagedAgentsAlwaysAskPolicy or BetaManagedAgentsAutoPolicy`

                Permission policy for tool execution.

                - `BetaManagedAgentsAlwaysAllowPolicy object`

                  Tool calls are automatically approved without user confirmation.

                - `BetaManagedAgentsAlwaysAskPolicy object`

                  Tool calls require user confirmation before execution.

                - `BetaManagedAgentsAutoPolicy object`

                  The server decides each tool call individually: it judges, from the tool, its input, and the session content so far, whether the call is safe to execute or high-risk, and evaluates it to allow when judged safe and to deny when judged high-risk. A call the server cannot reach a judgement on evaluates to ask, or for some causes to deny, for example when the organization is out of credits or has reached a spend limit.

            - `BetaManagedAgentsGlobToolConfig object`

              Configuration for the glob tool.

              - `type: "glob"`

              - `enabled: boolean`

              - `name: "glob"`

              - `permission_policy: BetaManagedAgentsAlwaysAllowPolicy or BetaManagedAgentsAlwaysAskPolicy or BetaManagedAgentsAutoPolicy`

                Permission policy for tool execution.

                - `BetaManagedAgentsAlwaysAllowPolicy object`

                  Tool calls are automatically approved without user confirmation.

                - `BetaManagedAgentsAlwaysAskPolicy object`

                  Tool calls require user confirmation before execution.

                - `BetaManagedAgentsAutoPolicy object`

                  The server decides each tool call individually: it judges, from the tool, its input, and the session content so far, whether the call is safe to execute or high-risk, and evaluates it to allow when judged safe and to deny when judged high-risk. A call the server cannot reach a judgement on evaluates to ask, or for some causes to deny, for example when the organization is out of credits or has reached a spend limit.

            - `BetaManagedAgentsGrepToolConfig object`

              Configuration for the grep tool.

              - `type: "grep"`

              - `enabled: boolean`

              - `name: "grep"`

              - `permission_policy: BetaManagedAgentsAlwaysAllowPolicy or BetaManagedAgentsAlwaysAskPolicy or BetaManagedAgentsAutoPolicy`

                Permission policy for tool execution.

                - `BetaManagedAgentsAlwaysAllowPolicy object`

                  Tool calls are automatically approved without user confirmation.

                - `BetaManagedAgentsAlwaysAskPolicy object`

                  Tool calls require user confirmation before execution.

                - `BetaManagedAgentsAutoPolicy object`

                  The server decides each tool call individually: it judges, from the tool, its input, and the session content so far, whether the call is safe to execute or high-risk, and evaluates it to allow when judged safe and to deny when judged high-risk. A call the server cannot reach a judgement on evaluates to ask, or for some causes to deny, for example when the organization is out of credits or has reached a spend limit.

            - `BetaManagedAgentsWebFetchToolConfig object`

              Configuration for the web_fetch tool.

              - `type: "web_fetch"`

              - `enabled: boolean`

              - `name: "web_fetch"`

              - `permission_policy: BetaManagedAgentsAlwaysAllowPolicy or BetaManagedAgentsAlwaysAskPolicy or BetaManagedAgentsAutoPolicy`

                Permission policy for tool execution.

                - `BetaManagedAgentsAlwaysAllowPolicy object`

                  Tool calls are automatically approved without user confirmation.

                - `BetaManagedAgentsAlwaysAskPolicy object`

                  Tool calls require user confirmation before execution.

                - `BetaManagedAgentsAutoPolicy object`

                  The server decides each tool call individually: it judges, from the tool, its input, and the session content so far, whether the call is safe to execute or high-risk, and evaluates it to allow when judged safe and to deny when judged high-risk. A call the server cannot reach a judgement on evaluates to ask, or for some causes to deny, for example when the organization is out of credits or has reached a spend limit.

              - `url_sources: BetaManagedAgentsWebFetchURLSources or null`

                Which sources contribute URLs the tool may fetch, always in the object form. Null when not set, which allows every source.

                - `client_tool_results: BetaManagedAgentsWebFetchURLSourceToolFilter or null`

                  Which custom tools' results contribute URLs that may be fetched. Null when not set, which allows every custom tool's results.

                  - `BetaManagedAgentsWebFetchURLSourceAll object`

                    Every URL from this source may be fetched. This is the default.

                    - `type: "all"`

                  - `BetaManagedAgentsWebFetchURLSourceNone object`

                    This source contributes no URLs that may be fetched.

                    - `type: "none"`

                  - `BetaManagedAgentsWebFetchURLSourceOnly object`

                    Only the named tools' results contribute URLs that may be fetched.

                    - `type: "only"`

                    - `tools: array of BetaManagedAgentsWebFetchURLSourceToolReference`

                      The tools whose results contribute. Between 1 and 128 entries, each with a different name. An empty list is rejected; use "none" to allow no tool's results.

                      - `type: "tool_reference"`

                        Must be "tool_reference".

                      - `name: string`

                        Name of the tool. Compared exactly, so upper and lower case letters are different.

                        minLength: 1, maxLength: 128

                  - `BetaManagedAgentsWebFetchURLSourceExcept object`

                    Every tool's results contribute URLs that may be fetched, except the named tools' results.

                    - `type: "except"`

                    - `tools: array of BetaManagedAgentsWebFetchURLSourceToolReference`

                      The tools whose results do not contribute. Between 1 and 128 entries, each with a different name. An empty list is rejected; use "all" to leave out no tool's results.

                      - `type: "tool_reference"`

                        Must be "tool_reference".

                      - `name: string`

                        Name of the tool. Compared exactly, so upper and lower case letters are different.

                        minLength: 1, maxLength: 128

                - `server_tool_results: BetaManagedAgentsWebFetchURLSourceToolFilter or null`

                  Which of the web_search and web_fetch tools' results contribute URLs that may be fetched. Null when not set, which allows both.

                - `user_input: BetaManagedAgentsWebFetchURLSourceUserInput or null`

                  Whether URLs in the text of user messages may be fetched. Null when not set, which allows them.

                  - `BetaManagedAgentsWebFetchURLSourceAll object`

                    Every URL from this source may be fetched. This is the default.

                  - `BetaManagedAgentsWebFetchURLSourceNone object`

                    This source contributes no URLs that may be fetched.

              - `allowed_domains: optional array of string`

              - `blocked_domains: optional array of string`

              - `max_content_tokens: optional number or null`

                format: int32

            - `BetaManagedAgentsWebSearchToolConfig object`

              Configuration for the web_search tool.

              - `type: "web_search"`

              - `enabled: boolean`

              - `name: "web_search"`

              - `permission_policy: BetaManagedAgentsAlwaysAllowPolicy or BetaManagedAgentsAlwaysAskPolicy or BetaManagedAgentsAutoPolicy`

                Permission policy for tool execution.

                - `BetaManagedAgentsAlwaysAllowPolicy object`

                  Tool calls are automatically approved without user confirmation.

                - `BetaManagedAgentsAlwaysAskPolicy object`

                  Tool calls require user confirmation before execution.

                - `BetaManagedAgentsAutoPolicy object`

                  The server decides each tool call individually: it judges, from the tool, its input, and the session content so far, whether the call is safe to execute or high-risk, and evaluates it to allow when judged safe and to deny when judged high-risk. A call the server cannot reach a judgement on evaluates to ask, or for some causes to deny, for example when the organization is out of credits or has reached a spend limit.

              - `allowed_domains: optional array of string`

              - `blocked_domains: optional array of string`

              - `user_location: optional BetaManagedAgentsUserLocation or null`

                Approximate user location for search result localization.

                - `type: "approximate"`

                  Location precision. Only "approximate" is supported.

                - `city: optional string or null`

                  City name.

                  minLength: 1, maxLength: 255

                - `country: optional string or null`

                  Two-letter ISO 3166-1 country code, uppercase.

                  pattern: ^[A-Z]{2}$

                - `region: optional string or null`

                  Region or state name.

                  minLength: 1, maxLength: 255

                - `timezone: optional string or null`

                  IANA timezone identifier, e.g. "America/Los_Angeles".

                  minLength: 1, maxLength: 255

          - `default_config: BetaManagedAgentsAgentToolsetDefaultConfig`

            Resolved default configuration for agent tools.

            - `enabled: boolean`

            - `permission_policy: BetaManagedAgentsAlwaysAllowPolicy or BetaManagedAgentsAlwaysAskPolicy or BetaManagedAgentsAutoPolicy`

              Permission policy for tool execution.

              - `BetaManagedAgentsAlwaysAllowPolicy object`

                Tool calls are automatically approved without user confirmation.

              - `BetaManagedAgentsAlwaysAskPolicy object`

                Tool calls require user confirmation before execution.

              - `BetaManagedAgentsAutoPolicy object`

                The server decides each tool call individually: it judges, from the tool, its input, and the session content so far, whether the call is safe to execute or high-risk, and evaluates it to allow when judged safe and to deny when judged high-risk. A call the server cannot reach a judgement on evaluates to ask, or for some causes to deny, for example when the organization is out of credits or has reached a spend limit.

        - `BetaManagedAgentsMCPToolset object`

          - `type: "mcp_toolset"`

          - `configs: array of BetaManagedAgentsMCPToolConfig`

            - `enabled: boolean`

            - `name: string`

            - `permission_policy: BetaManagedAgentsAlwaysAllowPolicy or BetaManagedAgentsAlwaysAskPolicy or BetaManagedAgentsAutoPolicy`

              Permission policy for tool execution.

              - `BetaManagedAgentsAlwaysAllowPolicy object`

                Tool calls are automatically approved without user confirmation.

              - `BetaManagedAgentsAlwaysAskPolicy object`

                Tool calls require user confirmation before execution.

              - `BetaManagedAgentsAutoPolicy object`

                The server decides each tool call individually: it judges, from the tool, its input, and the session content so far, whether the call is safe to execute or high-risk, and evaluates it to allow when judged safe and to deny when judged high-risk. A call the server cannot reach a judgement on evaluates to ask, or for some causes to deny, for example when the organization is out of credits or has reached a spend limit.

          - `default_config: BetaManagedAgentsMCPToolsetDefaultConfig`

            Resolved default configuration for all tools from an MCP server.

            - `enabled: boolean`

            - `permission_policy: BetaManagedAgentsAlwaysAllowPolicy or BetaManagedAgentsAlwaysAskPolicy or BetaManagedAgentsAutoPolicy`

              Permission policy for tool execution.

              - `BetaManagedAgentsAlwaysAllowPolicy object`

                Tool calls are automatically approved without user confirmation.

              - `BetaManagedAgentsAlwaysAskPolicy object`

                Tool calls require user confirmation before execution.

              - `BetaManagedAgentsAutoPolicy object`

                The server decides each tool call individually: it judges, from the tool, its input, and the session content so far, whether the call is safe to execute or high-risk, and evaluates it to allow when judged safe and to deny when judged high-risk. A call the server cannot reach a judgement on evaluates to ask, or for some causes to deny, for example when the organization is out of credits or has reached a spend limit.

          - `mcp_server_name: string`

        - `BetaManagedAgentsCustomTool object`

          A custom tool as returned in API responses.

          - `type: "custom"`

          - `description: string`

          - `input_schema: BetaManagedAgentsCustomToolInputSchema`

            JSON Schema for custom tool input parameters.

            - `type: "object"`

            - `properties: optional map[unknown] or null`

            - `required: optional array of string or null`

          - `name: string`

          - `permission_policy: optional BetaManagedAgentsAlwaysAllowPolicy or BetaManagedAgentsAlwaysAskPolicy or BetaManagedAgentsAutoPolicy`

            Permission policy for this tool. Can be absent when none was set, which means always_allow.

            - `BetaManagedAgentsAlwaysAllowPolicy object`

              Tool calls are automatically approved without user confirmation.

            - `BetaManagedAgentsAlwaysAskPolicy object`

              Tool calls require user confirmation before execution.

            - `BetaManagedAgentsAutoPolicy object`

              The server decides each tool call individually: it judges, from the tool, its input, and the session content so far, whether the call is safe to execute or high-risk, and evaluates it to allow when judged safe and to deny when judged high-risk. A call the server cannot reach a judgement on evaluates to ask, or for some causes to deny, for example when the organization is out of credits or has reached a spend limit.

      - `version: number`

        format: int32

    - `BetaManagedAgentsAdvisor object`

      Platform advisor roster entry: a model the session's primary thread may consult mid-turn.

      - `type: "advisor"`

      - `model: string`

        The advisor model id.

    - `BetaManagedAgentsInlineAgent object`

      An agent that has no Agent resource, and so no `id` or `version`. It is defined inline, in a workflow run's plan or when a session thread is spawned, and is not saved.

      - `type: "inline"`

      - `description: string or null`

      - `execution_identity: BetaManagedAgentsExecutionIdentity`

        The session's execution principal.

      - `mcp_servers: array of BetaManagedAgentsMCPServerURLDefinition`

        - `type: "url"`

        - `name: string`

        - `url: string`

      - `model: BetaManagedAgentsModelConfig`

        Model identifier and configuration.

      - `name: string`

        The name that the agent's definition gave, or one that the server assigned.

      - `skills: array of BetaManagedAgentsAnthropicSkill or BetaManagedAgentsCustomSkill`

        - `BetaManagedAgentsAnthropicSkill object`

          A resolved Anthropic-managed skill.

        - `BetaManagedAgentsCustomSkill object`

          A resolved user-created custom skill.

      - `system: string or null`

      - `tools: array of BetaManagedAgentsAgentToolset20260401 or BetaManagedAgentsMCPToolset or BetaManagedAgentsCustomTool`

        - `BetaManagedAgentsAgentToolset20260401 object`

        - `BetaManagedAgentsMCPToolset object`

        - `BetaManagedAgentsCustomTool object`

          A custom tool as returned in API responses.

  - `archived_at: string or null`

    When the thread was archived. Null if not archived.

    format: date-time

  - `created_at: string`

    When the thread was created.

    format: date-time

  - `parent_thread_id: string or null`

    Parent thread that spawned this thread. Null for the primary thread.

  - `session_id: string`

    The session this thread belongs to.

  - `stats: BetaManagedAgentsSessionThreadStats or null`

    Timing statistics for this thread. Null until the thread's first status transition.

    - `active_seconds: optional number`

      Cumulative time in seconds the thread spent actively running. Excludes idle time.

      format: double

    - `duration_seconds: optional number`

      Elapsed time since thread creation in seconds. For archived threads, frozen at the final update.

      format: double

    - `startup_seconds: optional number`

      Time in seconds for the thread to begin running. Zero for child threads, which start immediately.

      format: double

  - `status: BetaManagedAgentsSessionThreadStatus`

    Current execution status of the thread.

    - `"running"`

    - `"idle"`

    - `"rescheduling"`

    - `"terminated"`

  - `updated_at: string`

    When the thread was last updated.

    format: date-time

  - `usage: BetaManagedAgentsSessionThreadUsage or null`

    Cumulative token usage for this thread. Null until the thread's first idle transition.

    - `active_seconds: optional number`

      Cumulative time in seconds this thread spent in running status. Equal to `stats.active_seconds`; surfaced here so a thread's usage carries every quantity its cost is priced on.

      format: double

    - `cache_creation: optional BetaManagedAgentsCacheCreationUsage`

      Tokens used to create prompt cache entries, broken down by cache TTL.

      - `ephemeral_1h_input_tokens: optional number`

        Tokens used to create 1-hour ephemeral cache entries.

        format: int64

      - `ephemeral_5m_input_tokens: optional number`

        Tokens used to create 5-minute ephemeral cache entries.

        format: int64

    - `cache_read_input_tokens: optional number`

      Total tokens read from prompt cache.

      format: int64

    - `input_tokens: optional number`

      Total input tokens consumed across all turns.

      format: int64

    - `list_cost: optional BetaMonetaryAmount or null`

      Cumulative list cost of this thread across all turns, priced at public list rates. Absent until cost tracking is available for the thread. Each figure is rounded to the nearest cent independently and the session's aggregate `usage.list_cost` additionally includes session runtime, so per-thread costs do not sum exactly to the session figure; the session figure is authoritative and is what a budget is enforced against.

      - `amount: string`

        Amount in minor units of the currency, as an integer decimal string with no leading zeros: "2500" is $25.00 and "50" is fifty cents. A string rather than a number so no float rounding is ever applied.

        maxLength: 19, pattern: ^(0|[1-9]\d*)$

      - `currency: BetaCurrency`

        Uppercase ISO-4217 currency code. `USD` is the only currency currently supported; the accepted set is closed and grows only when a new currency is priced.

    - `output_tokens: optional number`

      Total output tokens generated across all turns.

      format: int64

    - `server_tool_use: optional BetaManagedAgentsServerToolUsage or null`

      Cumulative server-executed tool usage across all turns of this thread. Absent until server-tool tracking is available for the thread.

      - `web_fetch_requests: optional number`

        Number of server-executed web fetch requests.

        format: int32

      - `web_search_requests: optional number`

        Number of server-executed web search requests.

        format: int32

  - `workflow_run_id: string or null`

    Identifier of the workflow run that created the thread, or `null` for any other thread.

- `next_page: optional string or null`

  Opaque cursor for the next page. Null when no more results.

#### Example

```bash
curl https://api.anthropic.com/v1/sessions/$SESSION_ID/threads \
    -H 'anthropic-version: 2026-10-21' \
    -H 'anthropic-beta: managed-agents-2026-04-01' \
    -H "Authorization: Bearer $ANTHROPIC_API_KEY"
```

##### Response (200)

```json
{
  "data": [
    {
      "id": "sthr_011CZkZVWa6oJjw1rgXZpnBt",
      "agent": {
        "id": "agent_011CZkYqphY8vELVzwCUpqiQ",
        "description": "A focused research subagent.",
        "execution_identity": {
          "type": "service_account"
        },
        "mcp_servers": [],
        "model": {
          "id": "claude-opus-5-5",
          "effort": {
            "type": "low"
          },
          "inference_geo": "inference_geo",
          "speed": "standard"
        },
        "name": "Researcher",
        "skills": [],
        "system": "You are a research subagent that gathers and summarises sources for the coordinating agent.",
        "tools": [
          {
            "configs": [],
            "default_config": {
              "enabled": true,
              "permission_policy": {
                "type": "always_ask"
              }
            },
            "type": "agent_toolset_20260401"
          }
        ],
        "type": "agent",
        "version": 1
      },
      "archived_at": null,
      "created_at": "2026-03-15T10:00:00Z",
      "parent_thread_id": null,
      "session_id": "sesn_011CZkZAtmR3yMPDzynEDxu7",
      "stats": {
        "active_seconds": 0,
        "duration_seconds": 0,
        "startup_seconds": 0
      },
      "status": "idle",
      "type": "session_thread",
      "updated_at": "2026-03-15T10:00:00Z",
      "usage": {
        "active_seconds": 0,
        "cache_creation": {
          "ephemeral_1h_input_tokens": 0,
          "ephemeral_5m_input_tokens": 0
        },
        "cache_read_input_tokens": 0,
        "input_tokens": 0,
        "list_cost": {
          "amount": "2500",
          "currency": "USD"
        },
        "output_tokens": 0,
        "server_tool_use": {
          "web_fetch_requests": 0,
          "web_search_requests": 3
        }
      },
      "workflow_run_id": null
    }
  ],
  "next_page": "page_MjAyNS0wNS0xNFQwMDowMDowMFo="
}
```

#### Example (Claude Platform on AWS)

```bash
curl https://aws-external-anthropic.$AWS_REGION.api.aws/v1/sessions/$SESSION_ID/threads \
    -H 'anthropic-version: 2026-10-21' \
    -H 'anthropic-beta: managed-agents-2026-04-01' \
    --aws-sigv4 "aws:amz:$AWS_REGION:aws-external-anthropic" \
    --user "$AWS_ACCESS_KEY_ID:$AWS_SECRET_ACCESS_KEY" \
    -H "x-amz-security-token: $AWS_SESSION_TOKEN" \
    -H "anthropic-workspace-id: $ANTHROPIC_AWS_WORKSPACE_ID"
```

#### Example (Google Cloud, Anthropic managed)

```bash
curl https://claude.googleapis.com/v1/projects/$ANTHROPIC_GOOGLE_CLOUD_PROJECT/locations/global/workspaces/$ANTHROPIC_GOOGLE_CLOUD_WORKSPACE_ID/invoke/v1/sessions/$SESSION_ID/threads \
    -H 'anthropic-version: 2026-10-21' \
    -H 'anthropic-beta: managed-agents-2026-04-01' \
    -H "Authorization: Bearer $(gcloud auth application-default print-access-token)"
```

### Get Session Thread

**GET** `/v1/sessions/{session_id}/threads/{thread_id}`

Get Session Thread

#### Path parameters

- `session_id: string`

- `thread_id: string`

#### Headers

- `"anthropic-version": optional string`

  The version of the Claude API you want to use.

  Read more about versioning and our version history [here](https://platform.claude.com/docs/en/api/versioning?sdk=http).

- `"anthropic-beta": optional array of AnthropicBeta`

  This endpoint is in beta: requests must send `managed-agents-2026-04-01` in this header.

  - `string`

  - `"computer-use-2024-10-22"`

  - `"computer-use-2025-01-24"`

  - `"output-128k-2025-02-19"`

  - `"mcp-client-2025-04-04"`

  - `"mcp-client-2025-11-20"`

  - `"dev-full-thinking-2025-05-14"`

  - `"interleaved-thinking-2025-05-14"`

  - `"code-execution-2025-05-22"`

  - `"context-1m-2025-08-07"`

  - `"context-management-2025-06-27"`

  - `"model-context-window-exceeded-2025-08-26"`

  - `"fast-mode-2026-02-01"`

  - `"output-300k-2026-03-24"`

  - `"user-profiles-2026-03-24"`

  - `"user-profiles-2026-08-18"`

  - `"user-profiles-2026-09-04"`

  - `"advisor-tool-2026-03-01"`

  - `"managed-agents-2026-04-01"`

  - `"dreaming-2026-04-21"`

  - `"thinking-token-count-2026-05-13"`

  - `"server-side-fallback-2026-06-01"`

  - `"server-side-fallback-2026-07-01"`

  - `"fallback-credit-2026-06-01"`

  - `"fallback-credit-2026-07-01"`

  - `"agent-memory-2026-07-22"`

  - `"mid-conversation-tool-changes-2026-07-01"`

  - `"compact-2026-01-12"`

  - `"computer-use-2025-11-24"`

  - `"mcp-tunnels-2026-06-22"`

  - `"structured-outputs-2025-11-13"`

  - `"task-budgets-2026-03-13"`

  - `"thinking-display-updates-2026-08-18"`

  - `"mid-conversation-output-config-2026-07-01"`

  - `"thinking-binding-controls-2026-08-01"`

  - `"mid-conversation-system-clear-at-2026-08-21"`

  - `"compact-2026-09-04"`

  - `"inline-tools-2026-09-15"`

  - `"mcp-client-2026-09-15"`

  - `"ce-plugins-2026-09-01"`

  - `"spend-limit-reads-2026-09-26"`

  - `"telemetry-destinations-2026-08-11"`

  - `"webhooks-2026-10-07"`

  - `"admin-user-sign-out-2026-10-08"`

  - `"message-threads-2026-08-12"`

  - `"analytics-usage-cost-2026-08-24"`

  - `"experimental-claude-tag-2026-10-21"`

  - `"admin-ip-allowlist-2026-10-22"`

  - `"ce-claude-code-managed-settings-2026-10-06"`

  - `"ce-connectors-2026-09-16"`

  - `"ce-project-tags-2026-10-09"`

  - `"efs-2026-10-01"`

  - `"google-managed-data-controls-2026-09-01"`

  - `"mcp-client-2026-11-21"`

  - `"platform-efs-attestation-2026-11-05"`

  - `"resumption-2026-10-08"`

  - `"thinking-display-titles-2026-12-01"`

  - `"user-profiles-billing-2026-10-01"`

- `"anthropic-workspace-id": optional string`

  Optional header to select the Workspace for this request. The value is a Workspace ID (for example, `wrkspc_011CZkZaBF1tNoB5wlCeusgy`).

  Only needed for credentials that can act on more than one Workspace. A credential that belongs to a specific Workspace may omit it; if sent, it must match that Workspace.

#### Returns

- `BetaManagedAgentsSessionThread object`

  An execution thread within a `session`. Each session has one primary thread plus zero or more child threads.

  - `type: "session_thread"`

  - `id: string`

    Unique identifier for this thread.

  - `agent: BetaManagedAgentsSessionThreadAgent or BetaManagedAgentsAdvisor or BetaManagedAgentsInlineAgent`

    Resolved agent definition for this thread. Snapshot of the agent at thread creation time.

    - `BetaManagedAgentsSessionThreadAgent object`

      Resolved `agent` definition for a single `session_thread`. Snapshot of the agent at thread creation time. The multiagent roster is not repeated here; read it from `Session.agent`.

      - `type: "agent"`

      - `id: string`

      - `description: string or null`

      - `execution_identity: BetaManagedAgentsExecutionIdentity`

        Execution principal snapshotted from the agent at session creation. Always present; `{"type": "service_account"}` when runs carry no customer-named principal.

        - `BetaManagedAgentsAWSRoleExecutionIdentity object`

          An AWS IAM role principal as returned in API responses.

          - `type: "aws_role"`

          - `role_arn: string`

            The IAM role's ARN.

        - `BetaManagedAgentsServiceAccountExecutionIdentity object`

          The Anthropic-managed service account as returned in API responses.

          - `type: "service_account"`

      - `mcp_servers: array of BetaManagedAgentsMCPServerURLDefinition`

        - `type: "url"`

        - `name: string`

        - `url: string`

      - `model: BetaManagedAgentsModelConfig`

        Model identifier and configuration.

        - `id: BetaManagedAgentsModel`

          The model that will power your agent.

          See [models](https://docs.anthropic.com/en/docs/models-overview) for additional details and options.

          - `"claude-opus-5-6"`

            Powerful intelligence for coding, knowledge work, and long-running agents

          - `"claude-sonnet-5-6"`

            Efficient model for coding and agents

          - `"claude-fable-5-2"`

            Built for the most ambitious work in coding, enterprise workflows, and the sciences

          - `"claude-haiku-5-5"`

            Fastest model for high-volume, real-time tasks

          - `"claude-sonnet-5-5"`

            Efficient model for coding and agents

          - `"claude-opus-5-5"`

            Powerful intelligence for coding, knowledge work, and long-running agents

          - `"claude-fable-5-1"`

            Frontier intelligence for ambitious tasks across coding, scientific discovery, and enterprise workflows

          - `"claude-sonnet-5"`

            Efficient model for coding and agents

          - `"claude-fable-5"`

            Next generation of intelligence for the hardest knowledge work and coding problems

          - `"claude-opus-5"`

            Powerful intelligence for long-running agents and coding

          - `"claude-opus-4-8"`

            Powerful intelligence for long-running agents and coding

          - `"claude-opus-4-7"`

            Powerful intelligence for long-running agents and coding

          - `"claude-opus-4-6"`

            Powerful intelligence for long-running agents and coding

          - `"claude-sonnet-4-6"`

            Best combination of speed and intelligence

          - `"claude-haiku-4-5"`

          - `"claude-haiku-4-5-20251001"`

          - `"claude-opus-4-5"`

            **Deprecated**: Will reach end-of-life on January 22, 2027. Please migrate to claude-opus-5-5. Visit https://docs.anthropic.com/en/docs/resources/model-deprecations for more information.

            Powerful intelligence for long-running agents and coding

          - `"claude-opus-4-5-20251101"`

            **Deprecated**: Will reach end-of-life on January 22, 2027. Please migrate to claude-opus-5-5. Visit https://docs.anthropic.com/en/docs/resources/model-deprecations for more information.

            Powerful intelligence for long-running agents and coding

          - `string`

        - `effort: optional BetaManagedAgentsEffortLow or BetaManagedAgentsEffortMedium or BetaManagedAgentsEffortHigh or 2 more`

          How hard Claude works on each inference call. One of `low`, `medium`, `high`, `xhigh`, `max`. Always present; resolved to the per-model default at save time when not supplied.

          - `BetaManagedAgentsEffortLow object`

            Low effort. Favors latency over reasoning depth.

            - `type: "low"`

          - `BetaManagedAgentsEffortMedium object`

            Medium effort. Balances latency and reasoning depth.

            - `type: "medium"`

          - `BetaManagedAgentsEffortHigh object`

            High effort. Favors reasoning depth.

            - `type: "high"`

          - `BetaManagedAgentsEffortXHigh object`

            Extra-high effort. Not all models accept this level.

            - `type: "xhigh"`

          - `BetaManagedAgentsEffortMax object`

            Maximum effort. Favors reasoning depth over latency.

            - `type: "max"`

        - `inference_geo: optional string`

          Geographic region for model inference. When unset, requests fall through to the workspace's default_inference_geo.

        - `speed: optional "standard" or "fast"`

          Inference speed mode. `fast` provides significantly faster output token generation at premium pricing. Defaults to `standard`. Not all models support `fast`; invalid combinations are rejected at create time.

          - `"standard"`

          - `"fast"`

      - `name: string`

      - `skills: array of BetaManagedAgentsAnthropicSkill or BetaManagedAgentsCustomSkill`

        - `BetaManagedAgentsAnthropicSkill object`

          A resolved Anthropic-managed skill.

          - `type: "anthropic"`

          - `skill_id: string`

          - `version: string`

        - `BetaManagedAgentsCustomSkill object`

          A resolved user-created custom skill.

          - `type: "custom"`

          - `skill_id: string`

          - `version: string`

      - `system: string or null`

      - `tools: array of BetaManagedAgentsAgentToolset20260401 or BetaManagedAgentsMCPToolset or BetaManagedAgentsCustomTool`

        - `BetaManagedAgentsAgentToolset20260401 object`

          - `type: "agent_toolset_20260401"`

          - `configs: array of BetaManagedAgentsAgentToolConfig`

            - `BetaManagedAgentsBashToolConfig object`

              Configuration for the bash tool.

              - `type: "bash"`

              - `enabled: boolean`

              - `name: "bash"`

              - `permission_policy: BetaManagedAgentsAlwaysAllowPolicy or BetaManagedAgentsAlwaysAskPolicy or BetaManagedAgentsAutoPolicy`

                Permission policy for tool execution.

                - `BetaManagedAgentsAlwaysAllowPolicy object`

                  Tool calls are automatically approved without user confirmation.

                  - `type: "always_allow"`

                - `BetaManagedAgentsAlwaysAskPolicy object`

                  Tool calls require user confirmation before execution.

                  - `type: "always_ask"`

                - `BetaManagedAgentsAutoPolicy object`

                  The server decides each tool call individually: it judges, from the tool, its input, and the session content so far, whether the call is safe to execute or high-risk, and evaluates it to allow when judged safe and to deny when judged high-risk. A call the server cannot reach a judgement on evaluates to ask, or for some causes to deny, for example when the organization is out of credits or has reached a spend limit.

                  - `type: "auto"`

            - `BetaManagedAgentsEditToolConfig object`

              Configuration for the edit tool.

              - `type: "edit"`

              - `enabled: boolean`

              - `name: "edit"`

              - `permission_policy: BetaManagedAgentsAlwaysAllowPolicy or BetaManagedAgentsAlwaysAskPolicy or BetaManagedAgentsAutoPolicy`

                Permission policy for tool execution.

                - `BetaManagedAgentsAlwaysAllowPolicy object`

                  Tool calls are automatically approved without user confirmation.

                - `BetaManagedAgentsAlwaysAskPolicy object`

                  Tool calls require user confirmation before execution.

                - `BetaManagedAgentsAutoPolicy object`

                  The server decides each tool call individually: it judges, from the tool, its input, and the session content so far, whether the call is safe to execute or high-risk, and evaluates it to allow when judged safe and to deny when judged high-risk. A call the server cannot reach a judgement on evaluates to ask, or for some causes to deny, for example when the organization is out of credits or has reached a spend limit.

            - `BetaManagedAgentsReadToolConfig object`

              Configuration for the read tool.

              - `type: "read"`

              - `enabled: boolean`

              - `name: "read"`

              - `permission_policy: BetaManagedAgentsAlwaysAllowPolicy or BetaManagedAgentsAlwaysAskPolicy or BetaManagedAgentsAutoPolicy`

                Permission policy for tool execution.

                - `BetaManagedAgentsAlwaysAllowPolicy object`

                  Tool calls are automatically approved without user confirmation.

                - `BetaManagedAgentsAlwaysAskPolicy object`

                  Tool calls require user confirmation before execution.

                - `BetaManagedAgentsAutoPolicy object`

                  The server decides each tool call individually: it judges, from the tool, its input, and the session content so far, whether the call is safe to execute or high-risk, and evaluates it to allow when judged safe and to deny when judged high-risk. A call the server cannot reach a judgement on evaluates to ask, or for some causes to deny, for example when the organization is out of credits or has reached a spend limit.

            - `BetaManagedAgentsWriteToolConfig object`

              Configuration for the write tool.

              - `type: "write"`

              - `enabled: boolean`

              - `name: "write"`

              - `permission_policy: BetaManagedAgentsAlwaysAllowPolicy or BetaManagedAgentsAlwaysAskPolicy or BetaManagedAgentsAutoPolicy`

                Permission policy for tool execution.

                - `BetaManagedAgentsAlwaysAllowPolicy object`

                  Tool calls are automatically approved without user confirmation.

                - `BetaManagedAgentsAlwaysAskPolicy object`

                  Tool calls require user confirmation before execution.

                - `BetaManagedAgentsAutoPolicy object`

                  The server decides each tool call individually: it judges, from the tool, its input, and the session content so far, whether the call is safe to execute or high-risk, and evaluates it to allow when judged safe and to deny when judged high-risk. A call the server cannot reach a judgement on evaluates to ask, or for some causes to deny, for example when the organization is out of credits or has reached a spend limit.

            - `BetaManagedAgentsGlobToolConfig object`

              Configuration for the glob tool.

              - `type: "glob"`

              - `enabled: boolean`

              - `name: "glob"`

              - `permission_policy: BetaManagedAgentsAlwaysAllowPolicy or BetaManagedAgentsAlwaysAskPolicy or BetaManagedAgentsAutoPolicy`

                Permission policy for tool execution.

                - `BetaManagedAgentsAlwaysAllowPolicy object`

                  Tool calls are automatically approved without user confirmation.

                - `BetaManagedAgentsAlwaysAskPolicy object`

                  Tool calls require user confirmation before execution.

                - `BetaManagedAgentsAutoPolicy object`

                  The server decides each tool call individually: it judges, from the tool, its input, and the session content so far, whether the call is safe to execute or high-risk, and evaluates it to allow when judged safe and to deny when judged high-risk. A call the server cannot reach a judgement on evaluates to ask, or for some causes to deny, for example when the organization is out of credits or has reached a spend limit.

            - `BetaManagedAgentsGrepToolConfig object`

              Configuration for the grep tool.

              - `type: "grep"`

              - `enabled: boolean`

              - `name: "grep"`

              - `permission_policy: BetaManagedAgentsAlwaysAllowPolicy or BetaManagedAgentsAlwaysAskPolicy or BetaManagedAgentsAutoPolicy`

                Permission policy for tool execution.

                - `BetaManagedAgentsAlwaysAllowPolicy object`

                  Tool calls are automatically approved without user confirmation.

                - `BetaManagedAgentsAlwaysAskPolicy object`

                  Tool calls require user confirmation before execution.

                - `BetaManagedAgentsAutoPolicy object`

                  The server decides each tool call individually: it judges, from the tool, its input, and the session content so far, whether the call is safe to execute or high-risk, and evaluates it to allow when judged safe and to deny when judged high-risk. A call the server cannot reach a judgement on evaluates to ask, or for some causes to deny, for example when the organization is out of credits or has reached a spend limit.

            - `BetaManagedAgentsWebFetchToolConfig object`

              Configuration for the web_fetch tool.

              - `type: "web_fetch"`

              - `enabled: boolean`

              - `name: "web_fetch"`

              - `permission_policy: BetaManagedAgentsAlwaysAllowPolicy or BetaManagedAgentsAlwaysAskPolicy or BetaManagedAgentsAutoPolicy`

                Permission policy for tool execution.

                - `BetaManagedAgentsAlwaysAllowPolicy object`

                  Tool calls are automatically approved without user confirmation.

                - `BetaManagedAgentsAlwaysAskPolicy object`

                  Tool calls require user confirmation before execution.

                - `BetaManagedAgentsAutoPolicy object`

                  The server decides each tool call individually: it judges, from the tool, its input, and the session content so far, whether the call is safe to execute or high-risk, and evaluates it to allow when judged safe and to deny when judged high-risk. A call the server cannot reach a judgement on evaluates to ask, or for some causes to deny, for example when the organization is out of credits or has reached a spend limit.

              - `url_sources: BetaManagedAgentsWebFetchURLSources or null`

                Which sources contribute URLs the tool may fetch, always in the object form. Null when not set, which allows every source.

                - `client_tool_results: BetaManagedAgentsWebFetchURLSourceToolFilter or null`

                  Which custom tools' results contribute URLs that may be fetched. Null when not set, which allows every custom tool's results.

                  - `BetaManagedAgentsWebFetchURLSourceAll object`

                    Every URL from this source may be fetched. This is the default.

                    - `type: "all"`

                  - `BetaManagedAgentsWebFetchURLSourceNone object`

                    This source contributes no URLs that may be fetched.

                    - `type: "none"`

                  - `BetaManagedAgentsWebFetchURLSourceOnly object`

                    Only the named tools' results contribute URLs that may be fetched.

                    - `type: "only"`

                    - `tools: array of BetaManagedAgentsWebFetchURLSourceToolReference`

                      The tools whose results contribute. Between 1 and 128 entries, each with a different name. An empty list is rejected; use "none" to allow no tool's results.

                      - `type: "tool_reference"`

                        Must be "tool_reference".

                      - `name: string`

                        Name of the tool. Compared exactly, so upper and lower case letters are different.

                        minLength: 1, maxLength: 128

                  - `BetaManagedAgentsWebFetchURLSourceExcept object`

                    Every tool's results contribute URLs that may be fetched, except the named tools' results.

                    - `type: "except"`

                    - `tools: array of BetaManagedAgentsWebFetchURLSourceToolReference`

                      The tools whose results do not contribute. Between 1 and 128 entries, each with a different name. An empty list is rejected; use "all" to leave out no tool's results.

                      - `type: "tool_reference"`

                        Must be "tool_reference".

                      - `name: string`

                        Name of the tool. Compared exactly, so upper and lower case letters are different.

                        minLength: 1, maxLength: 128

                - `server_tool_results: BetaManagedAgentsWebFetchURLSourceToolFilter or null`

                  Which of the web_search and web_fetch tools' results contribute URLs that may be fetched. Null when not set, which allows both.

                - `user_input: BetaManagedAgentsWebFetchURLSourceUserInput or null`

                  Whether URLs in the text of user messages may be fetched. Null when not set, which allows them.

                  - `BetaManagedAgentsWebFetchURLSourceAll object`

                    Every URL from this source may be fetched. This is the default.

                  - `BetaManagedAgentsWebFetchURLSourceNone object`

                    This source contributes no URLs that may be fetched.

              - `allowed_domains: optional array of string`

              - `blocked_domains: optional array of string`

              - `max_content_tokens: optional number or null`

                format: int32

            - `BetaManagedAgentsWebSearchToolConfig object`

              Configuration for the web_search tool.

              - `type: "web_search"`

              - `enabled: boolean`

              - `name: "web_search"`

              - `permission_policy: BetaManagedAgentsAlwaysAllowPolicy or BetaManagedAgentsAlwaysAskPolicy or BetaManagedAgentsAutoPolicy`

                Permission policy for tool execution.

                - `BetaManagedAgentsAlwaysAllowPolicy object`

                  Tool calls are automatically approved without user confirmation.

                - `BetaManagedAgentsAlwaysAskPolicy object`

                  Tool calls require user confirmation before execution.

                - `BetaManagedAgentsAutoPolicy object`

                  The server decides each tool call individually: it judges, from the tool, its input, and the session content so far, whether the call is safe to execute or high-risk, and evaluates it to allow when judged safe and to deny when judged high-risk. A call the server cannot reach a judgement on evaluates to ask, or for some causes to deny, for example when the organization is out of credits or has reached a spend limit.

              - `allowed_domains: optional array of string`

              - `blocked_domains: optional array of string`

              - `user_location: optional BetaManagedAgentsUserLocation or null`

                Approximate user location for search result localization.

                - `type: "approximate"`

                  Location precision. Only "approximate" is supported.

                - `city: optional string or null`

                  City name.

                  minLength: 1, maxLength: 255

                - `country: optional string or null`

                  Two-letter ISO 3166-1 country code, uppercase.

                  pattern: ^[A-Z]{2}$

                - `region: optional string or null`

                  Region or state name.

                  minLength: 1, maxLength: 255

                - `timezone: optional string or null`

                  IANA timezone identifier, e.g. "America/Los_Angeles".

                  minLength: 1, maxLength: 255

          - `default_config: BetaManagedAgentsAgentToolsetDefaultConfig`

            Resolved default configuration for agent tools.

            - `enabled: boolean`

            - `permission_policy: BetaManagedAgentsAlwaysAllowPolicy or BetaManagedAgentsAlwaysAskPolicy or BetaManagedAgentsAutoPolicy`

              Permission policy for tool execution.

              - `BetaManagedAgentsAlwaysAllowPolicy object`

                Tool calls are automatically approved without user confirmation.

              - `BetaManagedAgentsAlwaysAskPolicy object`

                Tool calls require user confirmation before execution.

              - `BetaManagedAgentsAutoPolicy object`

                The server decides each tool call individually: it judges, from the tool, its input, and the session content so far, whether the call is safe to execute or high-risk, and evaluates it to allow when judged safe and to deny when judged high-risk. A call the server cannot reach a judgement on evaluates to ask, or for some causes to deny, for example when the organization is out of credits or has reached a spend limit.

        - `BetaManagedAgentsMCPToolset object`

          - `type: "mcp_toolset"`

          - `configs: array of BetaManagedAgentsMCPToolConfig`

            - `enabled: boolean`

            - `name: string`

            - `permission_policy: BetaManagedAgentsAlwaysAllowPolicy or BetaManagedAgentsAlwaysAskPolicy or BetaManagedAgentsAutoPolicy`

              Permission policy for tool execution.

              - `BetaManagedAgentsAlwaysAllowPolicy object`

                Tool calls are automatically approved without user confirmation.

              - `BetaManagedAgentsAlwaysAskPolicy object`

                Tool calls require user confirmation before execution.

              - `BetaManagedAgentsAutoPolicy object`

                The server decides each tool call individually: it judges, from the tool, its input, and the session content so far, whether the call is safe to execute or high-risk, and evaluates it to allow when judged safe and to deny when judged high-risk. A call the server cannot reach a judgement on evaluates to ask, or for some causes to deny, for example when the organization is out of credits or has reached a spend limit.

          - `default_config: BetaManagedAgentsMCPToolsetDefaultConfig`

            Resolved default configuration for all tools from an MCP server.

            - `enabled: boolean`

            - `permission_policy: BetaManagedAgentsAlwaysAllowPolicy or BetaManagedAgentsAlwaysAskPolicy or BetaManagedAgentsAutoPolicy`

              Permission policy for tool execution.

              - `BetaManagedAgentsAlwaysAllowPolicy object`

                Tool calls are automatically approved without user confirmation.

              - `BetaManagedAgentsAlwaysAskPolicy object`

                Tool calls require user confirmation before execution.

              - `BetaManagedAgentsAutoPolicy object`

                The server decides each tool call individually: it judges, from the tool, its input, and the session content so far, whether the call is safe to execute or high-risk, and evaluates it to allow when judged safe and to deny when judged high-risk. A call the server cannot reach a judgement on evaluates to ask, or for some causes to deny, for example when the organization is out of credits or has reached a spend limit.

          - `mcp_server_name: string`

        - `BetaManagedAgentsCustomTool object`

          A custom tool as returned in API responses.

          - `type: "custom"`

          - `description: string`

          - `input_schema: BetaManagedAgentsCustomToolInputSchema`

            JSON Schema for custom tool input parameters.

            - `type: "object"`

            - `properties: optional map[unknown] or null`

            - `required: optional array of string or null`

          - `name: string`

          - `permission_policy: optional BetaManagedAgentsAlwaysAllowPolicy or BetaManagedAgentsAlwaysAskPolicy or BetaManagedAgentsAutoPolicy`

            Permission policy for this tool. Can be absent when none was set, which means always_allow.

            - `BetaManagedAgentsAlwaysAllowPolicy object`

              Tool calls are automatically approved without user confirmation.

            - `BetaManagedAgentsAlwaysAskPolicy object`

              Tool calls require user confirmation before execution.

            - `BetaManagedAgentsAutoPolicy object`

              The server decides each tool call individually: it judges, from the tool, its input, and the session content so far, whether the call is safe to execute or high-risk, and evaluates it to allow when judged safe and to deny when judged high-risk. A call the server cannot reach a judgement on evaluates to ask, or for some causes to deny, for example when the organization is out of credits or has reached a spend limit.

      - `version: number`

        format: int32

    - `BetaManagedAgentsAdvisor object`

      Platform advisor roster entry: a model the session's primary thread may consult mid-turn.

      - `type: "advisor"`

      - `model: string`

        The advisor model id.

    - `BetaManagedAgentsInlineAgent object`

      An agent that has no Agent resource, and so no `id` or `version`. It is defined inline, in a workflow run's plan or when a session thread is spawned, and is not saved.

      - `type: "inline"`

      - `description: string or null`

      - `execution_identity: BetaManagedAgentsExecutionIdentity`

        The session's execution principal.

      - `mcp_servers: array of BetaManagedAgentsMCPServerURLDefinition`

        - `type: "url"`

        - `name: string`

        - `url: string`

      - `model: BetaManagedAgentsModelConfig`

        Model identifier and configuration.

      - `name: string`

        The name that the agent's definition gave, or one that the server assigned.

      - `skills: array of BetaManagedAgentsAnthropicSkill or BetaManagedAgentsCustomSkill`

        - `BetaManagedAgentsAnthropicSkill object`

          A resolved Anthropic-managed skill.

        - `BetaManagedAgentsCustomSkill object`

          A resolved user-created custom skill.

      - `system: string or null`

      - `tools: array of BetaManagedAgentsAgentToolset20260401 or BetaManagedAgentsMCPToolset or BetaManagedAgentsCustomTool`

        - `BetaManagedAgentsAgentToolset20260401 object`

        - `BetaManagedAgentsMCPToolset object`

        - `BetaManagedAgentsCustomTool object`

          A custom tool as returned in API responses.

  - `archived_at: string or null`

    When the thread was archived. Null if not archived.

    format: date-time

  - `created_at: string`

    When the thread was created.

    format: date-time

  - `parent_thread_id: string or null`

    Parent thread that spawned this thread. Null for the primary thread.

  - `session_id: string`

    The session this thread belongs to.

  - `stats: BetaManagedAgentsSessionThreadStats or null`

    Timing statistics for this thread. Null until the thread's first status transition.

    - `active_seconds: optional number`

      Cumulative time in seconds the thread spent actively running. Excludes idle time.

      format: double

    - `duration_seconds: optional number`

      Elapsed time since thread creation in seconds. For archived threads, frozen at the final update.

      format: double

    - `startup_seconds: optional number`

      Time in seconds for the thread to begin running. Zero for child threads, which start immediately.

      format: double

  - `status: BetaManagedAgentsSessionThreadStatus`

    Current execution status of the thread.

    - `"running"`

    - `"idle"`

    - `"rescheduling"`

    - `"terminated"`

  - `updated_at: string`

    When the thread was last updated.

    format: date-time

  - `usage: BetaManagedAgentsSessionThreadUsage or null`

    Cumulative token usage for this thread. Null until the thread's first idle transition.

    - `active_seconds: optional number`

      Cumulative time in seconds this thread spent in running status. Equal to `stats.active_seconds`; surfaced here so a thread's usage carries every quantity its cost is priced on.

      format: double

    - `cache_creation: optional BetaManagedAgentsCacheCreationUsage`

      Tokens used to create prompt cache entries, broken down by cache TTL.

      - `ephemeral_1h_input_tokens: optional number`

        Tokens used to create 1-hour ephemeral cache entries.

        format: int64

      - `ephemeral_5m_input_tokens: optional number`

        Tokens used to create 5-minute ephemeral cache entries.

        format: int64

    - `cache_read_input_tokens: optional number`

      Total tokens read from prompt cache.

      format: int64

    - `input_tokens: optional number`

      Total input tokens consumed across all turns.

      format: int64

    - `list_cost: optional BetaMonetaryAmount or null`

      Cumulative list cost of this thread across all turns, priced at public list rates. Absent until cost tracking is available for the thread. Each figure is rounded to the nearest cent independently and the session's aggregate `usage.list_cost` additionally includes session runtime, so per-thread costs do not sum exactly to the session figure; the session figure is authoritative and is what a budget is enforced against.

      - `amount: string`

        Amount in minor units of the currency, as an integer decimal string with no leading zeros: "2500" is $25.00 and "50" is fifty cents. A string rather than a number so no float rounding is ever applied.

        maxLength: 19, pattern: ^(0|[1-9]\d*)$

      - `currency: BetaCurrency`

        Uppercase ISO-4217 currency code. `USD` is the only currency currently supported; the accepted set is closed and grows only when a new currency is priced.

    - `output_tokens: optional number`

      Total output tokens generated across all turns.

      format: int64

    - `server_tool_use: optional BetaManagedAgentsServerToolUsage or null`

      Cumulative server-executed tool usage across all turns of this thread. Absent until server-tool tracking is available for the thread.

      - `web_fetch_requests: optional number`

        Number of server-executed web fetch requests.

        format: int32

      - `web_search_requests: optional number`

        Number of server-executed web search requests.

        format: int32

  - `workflow_run_id: string or null`

    Identifier of the workflow run that created the thread, or `null` for any other thread.

#### Example

```bash
curl https://api.anthropic.com/v1/sessions/$SESSION_ID/threads/$THREAD_ID \
    -H 'anthropic-version: 2026-10-21' \
    -H 'anthropic-beta: managed-agents-2026-04-01' \
    -H "Authorization: Bearer $ANTHROPIC_API_KEY"
```

##### Response (200)

```json
{
  "id": "sthr_011CZkZVWa6oJjw1rgXZpnBt",
  "agent": {
    "id": "agent_011CZkYqphY8vELVzwCUpqiQ",
    "description": "A focused research subagent.",
    "execution_identity": {
      "type": "service_account"
    },
    "mcp_servers": [],
    "model": {
      "id": "claude-opus-5-5",
      "effort": {
        "type": "low"
      },
      "inference_geo": "inference_geo",
      "speed": "standard"
    },
    "name": "Researcher",
    "skills": [],
    "system": "You are a research subagent that gathers and summarises sources for the coordinating agent.",
    "tools": [
      {
        "configs": [],
        "default_config": {
          "enabled": true,
          "permission_policy": {
            "type": "always_ask"
          }
        },
        "type": "agent_toolset_20260401"
      }
    ],
    "type": "agent",
    "version": 1
  },
  "archived_at": null,
  "created_at": "2026-03-15T10:00:00Z",
  "parent_thread_id": null,
  "session_id": "sesn_011CZkZAtmR3yMPDzynEDxu7",
  "stats": {
    "active_seconds": 0,
    "duration_seconds": 0,
    "startup_seconds": 0
  },
  "status": "idle",
  "type": "session_thread",
  "updated_at": "2026-03-15T10:00:00Z",
  "usage": {
    "active_seconds": 0,
    "cache_creation": {
      "ephemeral_1h_input_tokens": 0,
      "ephemeral_5m_input_tokens": 0
    },
    "cache_read_input_tokens": 0,
    "input_tokens": 0,
    "list_cost": {
      "amount": "2500",
      "currency": "USD"
    },
    "output_tokens": 0,
    "server_tool_use": {
      "web_fetch_requests": 0,
      "web_search_requests": 3
    }
  },
  "workflow_run_id": null
}
```

#### Example (Claude Platform on AWS)

```bash
curl https://aws-external-anthropic.$AWS_REGION.api.aws/v1/sessions/$SESSION_ID/threads/$THREAD_ID \
    -H 'anthropic-version: 2026-10-21' \
    -H 'anthropic-beta: managed-agents-2026-04-01' \
    --aws-sigv4 "aws:amz:$AWS_REGION:aws-external-anthropic" \
    --user "$AWS_ACCESS_KEY_ID:$AWS_SECRET_ACCESS_KEY" \
    -H "x-amz-security-token: $AWS_SESSION_TOKEN" \
    -H "anthropic-workspace-id: $ANTHROPIC_AWS_WORKSPACE_ID"
```

#### Example (Google Cloud, Anthropic managed)

```bash
curl https://claude.googleapis.com/v1/projects/$ANTHROPIC_GOOGLE_CLOUD_PROJECT/locations/global/workspaces/$ANTHROPIC_GOOGLE_CLOUD_WORKSPACE_ID/invoke/v1/sessions/$SESSION_ID/threads/$THREAD_ID \
    -H 'anthropic-version: 2026-10-21' \
    -H 'anthropic-beta: managed-agents-2026-04-01' \
    -H "Authorization: Bearer $(gcloud auth application-default print-access-token)"
```

### Archive Session Thread

**POST** `/v1/sessions/{session_id}/threads/{thread_id}/archive`

Archive Session Thread

#### Path parameters

- `session_id: string`

- `thread_id: string`

#### Headers

- `"anthropic-version": optional string`

  The version of the Claude API you want to use.

  Read more about versioning and our version history [here](https://platform.claude.com/docs/en/api/versioning?sdk=http).

- `"anthropic-beta": optional array of AnthropicBeta`

  This endpoint is in beta: requests must send `managed-agents-2026-04-01` in this header.

  - `string`

  - `"computer-use-2024-10-22"`

  - `"computer-use-2025-01-24"`

  - `"output-128k-2025-02-19"`

  - `"mcp-client-2025-04-04"`

  - `"mcp-client-2025-11-20"`

  - `"dev-full-thinking-2025-05-14"`

  - `"interleaved-thinking-2025-05-14"`

  - `"code-execution-2025-05-22"`

  - `"context-1m-2025-08-07"`

  - `"context-management-2025-06-27"`

  - `"model-context-window-exceeded-2025-08-26"`

  - `"fast-mode-2026-02-01"`

  - `"output-300k-2026-03-24"`

  - `"user-profiles-2026-03-24"`

  - `"user-profiles-2026-08-18"`

  - `"user-profiles-2026-09-04"`

  - `"advisor-tool-2026-03-01"`

  - `"managed-agents-2026-04-01"`

  - `"dreaming-2026-04-21"`

  - `"thinking-token-count-2026-05-13"`

  - `"server-side-fallback-2026-06-01"`

  - `"server-side-fallback-2026-07-01"`

  - `"fallback-credit-2026-06-01"`

  - `"fallback-credit-2026-07-01"`

  - `"agent-memory-2026-07-22"`

  - `"mid-conversation-tool-changes-2026-07-01"`

  - `"compact-2026-01-12"`

  - `"computer-use-2025-11-24"`

  - `"mcp-tunnels-2026-06-22"`

  - `"structured-outputs-2025-11-13"`

  - `"task-budgets-2026-03-13"`

  - `"thinking-display-updates-2026-08-18"`

  - `"mid-conversation-output-config-2026-07-01"`

  - `"thinking-binding-controls-2026-08-01"`

  - `"mid-conversation-system-clear-at-2026-08-21"`

  - `"compact-2026-09-04"`

  - `"inline-tools-2026-09-15"`

  - `"mcp-client-2026-09-15"`

  - `"ce-plugins-2026-09-01"`

  - `"spend-limit-reads-2026-09-26"`

  - `"telemetry-destinations-2026-08-11"`

  - `"webhooks-2026-10-07"`

  - `"admin-user-sign-out-2026-10-08"`

  - `"message-threads-2026-08-12"`

  - `"analytics-usage-cost-2026-08-24"`

  - `"experimental-claude-tag-2026-10-21"`

  - `"admin-ip-allowlist-2026-10-22"`

  - `"ce-claude-code-managed-settings-2026-10-06"`

  - `"ce-connectors-2026-09-16"`

  - `"ce-project-tags-2026-10-09"`

  - `"efs-2026-10-01"`

  - `"google-managed-data-controls-2026-09-01"`

  - `"mcp-client-2026-11-21"`

  - `"platform-efs-attestation-2026-11-05"`

  - `"resumption-2026-10-08"`

  - `"thinking-display-titles-2026-12-01"`

  - `"user-profiles-billing-2026-10-01"`

- `"anthropic-workspace-id": optional string`

  Optional header to select the Workspace for this request. The value is a Workspace ID (for example, `wrkspc_011CZkZaBF1tNoB5wlCeusgy`).

  Only needed for credentials that can act on more than one Workspace. A credential that belongs to a specific Workspace may omit it; if sent, it must match that Workspace.

#### Returns

- `BetaManagedAgentsSessionThread object`

  An execution thread within a `session`. Each session has one primary thread plus zero or more child threads.

  - `type: "session_thread"`

  - `id: string`

    Unique identifier for this thread.

  - `agent: BetaManagedAgentsSessionThreadAgent or BetaManagedAgentsAdvisor or BetaManagedAgentsInlineAgent`

    Resolved agent definition for this thread. Snapshot of the agent at thread creation time.

    - `BetaManagedAgentsSessionThreadAgent object`

      Resolved `agent` definition for a single `session_thread`. Snapshot of the agent at thread creation time. The multiagent roster is not repeated here; read it from `Session.agent`.

      - `type: "agent"`

      - `id: string`

      - `description: string or null`

      - `execution_identity: BetaManagedAgentsExecutionIdentity`

        Execution principal snapshotted from the agent at session creation. Always present; `{"type": "service_account"}` when runs carry no customer-named principal.

        - `BetaManagedAgentsAWSRoleExecutionIdentity object`

          An AWS IAM role principal as returned in API responses.

          - `type: "aws_role"`

          - `role_arn: string`

            The IAM role's ARN.

        - `BetaManagedAgentsServiceAccountExecutionIdentity object`

          The Anthropic-managed service account as returned in API responses.

          - `type: "service_account"`

      - `mcp_servers: array of BetaManagedAgentsMCPServerURLDefinition`

        - `type: "url"`

        - `name: string`

        - `url: string`

      - `model: BetaManagedAgentsModelConfig`

        Model identifier and configuration.

        - `id: BetaManagedAgentsModel`

          The model that will power your agent.

          See [models](https://docs.anthropic.com/en/docs/models-overview) for additional details and options.

          - `"claude-opus-5-6"`

            Powerful intelligence for coding, knowledge work, and long-running agents

          - `"claude-sonnet-5-6"`

            Efficient model for coding and agents

          - `"claude-fable-5-2"`

            Built for the most ambitious work in coding, enterprise workflows, and the sciences

          - `"claude-haiku-5-5"`

            Fastest model for high-volume, real-time tasks

          - `"claude-sonnet-5-5"`

            Efficient model for coding and agents

          - `"claude-opus-5-5"`

            Powerful intelligence for coding, knowledge work, and long-running agents

          - `"claude-fable-5-1"`

            Frontier intelligence for ambitious tasks across coding, scientific discovery, and enterprise workflows

          - `"claude-sonnet-5"`

            Efficient model for coding and agents

          - `"claude-fable-5"`

            Next generation of intelligence for the hardest knowledge work and coding problems

          - `"claude-opus-5"`

            Powerful intelligence for long-running agents and coding

          - `"claude-opus-4-8"`

            Powerful intelligence for long-running agents and coding

          - `"claude-opus-4-7"`

            Powerful intelligence for long-running agents and coding

          - `"claude-opus-4-6"`

            Powerful intelligence for long-running agents and coding

          - `"claude-sonnet-4-6"`

            Best combination of speed and intelligence

          - `"claude-haiku-4-5"`

          - `"claude-haiku-4-5-20251001"`

          - `"claude-opus-4-5"`

            **Deprecated**: Will reach end-of-life on January 22, 2027. Please migrate to claude-opus-5-5. Visit https://docs.anthropic.com/en/docs/resources/model-deprecations for more information.

            Powerful intelligence for long-running agents and coding

          - `"claude-opus-4-5-20251101"`

            **Deprecated**: Will reach end-of-life on January 22, 2027. Please migrate to claude-opus-5-5. Visit https://docs.anthropic.com/en/docs/resources/model-deprecations for more information.

            Powerful intelligence for long-running agents and coding

          - `string`

        - `effort: optional BetaManagedAgentsEffortLow or BetaManagedAgentsEffortMedium or BetaManagedAgentsEffortHigh or 2 more`

          How hard Claude works on each inference call. One of `low`, `medium`, `high`, `xhigh`, `max`. Always present; resolved to the per-model default at save time when not supplied.

          - `BetaManagedAgentsEffortLow object`

            Low effort. Favors latency over reasoning depth.

            - `type: "low"`

          - `BetaManagedAgentsEffortMedium object`

            Medium effort. Balances latency and reasoning depth.

            - `type: "medium"`

          - `BetaManagedAgentsEffortHigh object`

            High effort. Favors reasoning depth.

            - `type: "high"`

          - `BetaManagedAgentsEffortXHigh object`

            Extra-high effort. Not all models accept this level.

            - `type: "xhigh"`

          - `BetaManagedAgentsEffortMax object`

            Maximum effort. Favors reasoning depth over latency.

            - `type: "max"`

        - `inference_geo: optional string`

          Geographic region for model inference. When unset, requests fall through to the workspace's default_inference_geo.

        - `speed: optional "standard" or "fast"`

          Inference speed mode. `fast` provides significantly faster output token generation at premium pricing. Defaults to `standard`. Not all models support `fast`; invalid combinations are rejected at create time.

          - `"standard"`

          - `"fast"`

      - `name: string`

      - `skills: array of BetaManagedAgentsAnthropicSkill or BetaManagedAgentsCustomSkill`

        - `BetaManagedAgentsAnthropicSkill object`

          A resolved Anthropic-managed skill.

          - `type: "anthropic"`

          - `skill_id: string`

          - `version: string`

        - `BetaManagedAgentsCustomSkill object`

          A resolved user-created custom skill.

          - `type: "custom"`

          - `skill_id: string`

          - `version: string`

      - `system: string or null`

      - `tools: array of BetaManagedAgentsAgentToolset20260401 or BetaManagedAgentsMCPToolset or BetaManagedAgentsCustomTool`

        - `BetaManagedAgentsAgentToolset20260401 object`

          - `type: "agent_toolset_20260401"`

          - `configs: array of BetaManagedAgentsAgentToolConfig`

            - `BetaManagedAgentsBashToolConfig object`

              Configuration for the bash tool.

              - `type: "bash"`

              - `enabled: boolean`

              - `name: "bash"`

              - `permission_policy: BetaManagedAgentsAlwaysAllowPolicy or BetaManagedAgentsAlwaysAskPolicy or BetaManagedAgentsAutoPolicy`

                Permission policy for tool execution.

                - `BetaManagedAgentsAlwaysAllowPolicy object`

                  Tool calls are automatically approved without user confirmation.

                  - `type: "always_allow"`

                - `BetaManagedAgentsAlwaysAskPolicy object`

                  Tool calls require user confirmation before execution.

                  - `type: "always_ask"`

                - `BetaManagedAgentsAutoPolicy object`

                  The server decides each tool call individually: it judges, from the tool, its input, and the session content so far, whether the call is safe to execute or high-risk, and evaluates it to allow when judged safe and to deny when judged high-risk. A call the server cannot reach a judgement on evaluates to ask, or for some causes to deny, for example when the organization is out of credits or has reached a spend limit.

                  - `type: "auto"`

            - `BetaManagedAgentsEditToolConfig object`

              Configuration for the edit tool.

              - `type: "edit"`

              - `enabled: boolean`

              - `name: "edit"`

              - `permission_policy: BetaManagedAgentsAlwaysAllowPolicy or BetaManagedAgentsAlwaysAskPolicy or BetaManagedAgentsAutoPolicy`

                Permission policy for tool execution.

                - `BetaManagedAgentsAlwaysAllowPolicy object`

                  Tool calls are automatically approved without user confirmation.

                - `BetaManagedAgentsAlwaysAskPolicy object`

                  Tool calls require user confirmation before execution.

                - `BetaManagedAgentsAutoPolicy object`

                  The server decides each tool call individually: it judges, from the tool, its input, and the session content so far, whether the call is safe to execute or high-risk, and evaluates it to allow when judged safe and to deny when judged high-risk. A call the server cannot reach a judgement on evaluates to ask, or for some causes to deny, for example when the organization is out of credits or has reached a spend limit.

            - `BetaManagedAgentsReadToolConfig object`

              Configuration for the read tool.

              - `type: "read"`

              - `enabled: boolean`

              - `name: "read"`

              - `permission_policy: BetaManagedAgentsAlwaysAllowPolicy or BetaManagedAgentsAlwaysAskPolicy or BetaManagedAgentsAutoPolicy`

                Permission policy for tool execution.

                - `BetaManagedAgentsAlwaysAllowPolicy object`

                  Tool calls are automatically approved without user confirmation.

                - `BetaManagedAgentsAlwaysAskPolicy object`

                  Tool calls require user confirmation before execution.

                - `BetaManagedAgentsAutoPolicy object`

                  The server decides each tool call individually: it judges, from the tool, its input, and the session content so far, whether the call is safe to execute or high-risk, and evaluates it to allow when judged safe and to deny when judged high-risk. A call the server cannot reach a judgement on evaluates to ask, or for some causes to deny, for example when the organization is out of credits or has reached a spend limit.

            - `BetaManagedAgentsWriteToolConfig object`

              Configuration for the write tool.

              - `type: "write"`

              - `enabled: boolean`

              - `name: "write"`

              - `permission_policy: BetaManagedAgentsAlwaysAllowPolicy or BetaManagedAgentsAlwaysAskPolicy or BetaManagedAgentsAutoPolicy`

                Permission policy for tool execution.

                - `BetaManagedAgentsAlwaysAllowPolicy object`

                  Tool calls are automatically approved without user confirmation.

                - `BetaManagedAgentsAlwaysAskPolicy object`

                  Tool calls require user confirmation before execution.

                - `BetaManagedAgentsAutoPolicy object`

                  The server decides each tool call individually: it judges, from the tool, its input, and the session content so far, whether the call is safe to execute or high-risk, and evaluates it to allow when judged safe and to deny when judged high-risk. A call the server cannot reach a judgement on evaluates to ask, or for some causes to deny, for example when the organization is out of credits or has reached a spend limit.

            - `BetaManagedAgentsGlobToolConfig object`

              Configuration for the glob tool.

              - `type: "glob"`

              - `enabled: boolean`

              - `name: "glob"`

              - `permission_policy: BetaManagedAgentsAlwaysAllowPolicy or BetaManagedAgentsAlwaysAskPolicy or BetaManagedAgentsAutoPolicy`

                Permission policy for tool execution.

                - `BetaManagedAgentsAlwaysAllowPolicy object`

                  Tool calls are automatically approved without user confirmation.

                - `BetaManagedAgentsAlwaysAskPolicy object`

                  Tool calls require user confirmation before execution.

                - `BetaManagedAgentsAutoPolicy object`

                  The server decides each tool call individually: it judges, from the tool, its input, and the session content so far, whether the call is safe to execute or high-risk, and evaluates it to allow when judged safe and to deny when judged high-risk. A call the server cannot reach a judgement on evaluates to ask, or for some causes to deny, for example when the organization is out of credits or has reached a spend limit.

            - `BetaManagedAgentsGrepToolConfig object`

              Configuration for the grep tool.

              - `type: "grep"`

              - `enabled: boolean`

              - `name: "grep"`

              - `permission_policy: BetaManagedAgentsAlwaysAllowPolicy or BetaManagedAgentsAlwaysAskPolicy or BetaManagedAgentsAutoPolicy`

                Permission policy for tool execution.

                - `BetaManagedAgentsAlwaysAllowPolicy object`

                  Tool calls are automatically approved without user confirmation.

                - `BetaManagedAgentsAlwaysAskPolicy object`

                  Tool calls require user confirmation before execution.

                - `BetaManagedAgentsAutoPolicy object`

                  The server decides each tool call individually: it judges, from the tool, its input, and the session content so far, whether the call is safe to execute or high-risk, and evaluates it to allow when judged safe and to deny when judged high-risk. A call the server cannot reach a judgement on evaluates to ask, or for some causes to deny, for example when the organization is out of credits or has reached a spend limit.

            - `BetaManagedAgentsWebFetchToolConfig object`

              Configuration for the web_fetch tool.

              - `type: "web_fetch"`

              - `enabled: boolean`

              - `name: "web_fetch"`

              - `permission_policy: BetaManagedAgentsAlwaysAllowPolicy or BetaManagedAgentsAlwaysAskPolicy or BetaManagedAgentsAutoPolicy`

                Permission policy for tool execution.

                - `BetaManagedAgentsAlwaysAllowPolicy object`

                  Tool calls are automatically approved without user confirmation.

                - `BetaManagedAgentsAlwaysAskPolicy object`

                  Tool calls require user confirmation before execution.

                - `BetaManagedAgentsAutoPolicy object`

                  The server decides each tool call individually: it judges, from the tool, its input, and the session content so far, whether the call is safe to execute or high-risk, and evaluates it to allow when judged safe and to deny when judged high-risk. A call the server cannot reach a judgement on evaluates to ask, or for some causes to deny, for example when the organization is out of credits or has reached a spend limit.

              - `url_sources: BetaManagedAgentsWebFetchURLSources or null`

                Which sources contribute URLs the tool may fetch, always in the object form. Null when not set, which allows every source.

                - `client_tool_results: BetaManagedAgentsWebFetchURLSourceToolFilter or null`

                  Which custom tools' results contribute URLs that may be fetched. Null when not set, which allows every custom tool's results.

                  - `BetaManagedAgentsWebFetchURLSourceAll object`

                    Every URL from this source may be fetched. This is the default.

                    - `type: "all"`

                  - `BetaManagedAgentsWebFetchURLSourceNone object`

                    This source contributes no URLs that may be fetched.

                    - `type: "none"`

                  - `BetaManagedAgentsWebFetchURLSourceOnly object`

                    Only the named tools' results contribute URLs that may be fetched.

                    - `type: "only"`

                    - `tools: array of BetaManagedAgentsWebFetchURLSourceToolReference`

                      The tools whose results contribute. Between 1 and 128 entries, each with a different name. An empty list is rejected; use "none" to allow no tool's results.

                      - `type: "tool_reference"`

                        Must be "tool_reference".

                      - `name: string`

                        Name of the tool. Compared exactly, so upper and lower case letters are different.

                        minLength: 1, maxLength: 128

                  - `BetaManagedAgentsWebFetchURLSourceExcept object`

                    Every tool's results contribute URLs that may be fetched, except the named tools' results.

                    - `type: "except"`

                    - `tools: array of BetaManagedAgentsWebFetchURLSourceToolReference`

                      The tools whose results do not contribute. Between 1 and 128 entries, each with a different name. An empty list is rejected; use "all" to leave out no tool's results.

                      - `type: "tool_reference"`

                        Must be "tool_reference".

                      - `name: string`

                        Name of the tool. Compared exactly, so upper and lower case letters are different.

                        minLength: 1, maxLength: 128

                - `server_tool_results: BetaManagedAgentsWebFetchURLSourceToolFilter or null`

                  Which of the web_search and web_fetch tools' results contribute URLs that may be fetched. Null when not set, which allows both.

                - `user_input: BetaManagedAgentsWebFetchURLSourceUserInput or null`

                  Whether URLs in the text of user messages may be fetched. Null when not set, which allows them.

                  - `BetaManagedAgentsWebFetchURLSourceAll object`

                    Every URL from this source may be fetched. This is the default.

                  - `BetaManagedAgentsWebFetchURLSourceNone object`

                    This source contributes no URLs that may be fetched.

              - `allowed_domains: optional array of string`

              - `blocked_domains: optional array of string`

              - `max_content_tokens: optional number or null`

                format: int32

            - `BetaManagedAgentsWebSearchToolConfig object`

              Configuration for the web_search tool.

              - `type: "web_search"`

              - `enabled: boolean`

              - `name: "web_search"`

              - `permission_policy: BetaManagedAgentsAlwaysAllowPolicy or BetaManagedAgentsAlwaysAskPolicy or BetaManagedAgentsAutoPolicy`

                Permission policy for tool execution.

                - `BetaManagedAgentsAlwaysAllowPolicy object`

                  Tool calls are automatically approved without user confirmation.

                - `BetaManagedAgentsAlwaysAskPolicy object`

                  Tool calls require user confirmation before execution.

                - `BetaManagedAgentsAutoPolicy object`

                  The server decides each tool call individually: it judges, from the tool, its input, and the session content so far, whether the call is safe to execute or high-risk, and evaluates it to allow when judged safe and to deny when judged high-risk. A call the server cannot reach a judgement on evaluates to ask, or for some causes to deny, for example when the organization is out of credits or has reached a spend limit.

              - `allowed_domains: optional array of string`

              - `blocked_domains: optional array of string`

              - `user_location: optional BetaManagedAgentsUserLocation or null`

                Approximate user location for search result localization.

                - `type: "approximate"`

                  Location precision. Only "approximate" is supported.

                - `city: optional string or null`

                  City name.

                  minLength: 1, maxLength: 255

                - `country: optional string or null`

                  Two-letter ISO 3166-1 country code, uppercase.

                  pattern: ^[A-Z]{2}$

                - `region: optional string or null`

                  Region or state name.

                  minLength: 1, maxLength: 255

                - `timezone: optional string or null`

                  IANA timezone identifier, e.g. "America/Los_Angeles".

                  minLength: 1, maxLength: 255

          - `default_config: BetaManagedAgentsAgentToolsetDefaultConfig`

            Resolved default configuration for agent tools.

            - `enabled: boolean`

            - `permission_policy: BetaManagedAgentsAlwaysAllowPolicy or BetaManagedAgentsAlwaysAskPolicy or BetaManagedAgentsAutoPolicy`

              Permission policy for tool execution.

              - `BetaManagedAgentsAlwaysAllowPolicy object`

                Tool calls are automatically approved without user confirmation.

              - `BetaManagedAgentsAlwaysAskPolicy object`

                Tool calls require user confirmation before execution.

              - `BetaManagedAgentsAutoPolicy object`

                The server decides each tool call individually: it judges, from the tool, its input, and the session content so far, whether the call is safe to execute or high-risk, and evaluates it to allow when judged safe and to deny when judged high-risk. A call the server cannot reach a judgement on evaluates to ask, or for some causes to deny, for example when the organization is out of credits or has reached a spend limit.

        - `BetaManagedAgentsMCPToolset object`

          - `type: "mcp_toolset"`

          - `configs: array of BetaManagedAgentsMCPToolConfig`

            - `enabled: boolean`

            - `name: string`

            - `permission_policy: BetaManagedAgentsAlwaysAllowPolicy or BetaManagedAgentsAlwaysAskPolicy or BetaManagedAgentsAutoPolicy`

              Permission policy for tool execution.

              - `BetaManagedAgentsAlwaysAllowPolicy object`

                Tool calls are automatically approved without user confirmation.

              - `BetaManagedAgentsAlwaysAskPolicy object`

                Tool calls require user confirmation before execution.

              - `BetaManagedAgentsAutoPolicy object`

                The server decides each tool call individually: it judges, from the tool, its input, and the session content so far, whether the call is safe to execute or high-risk, and evaluates it to allow when judged safe and to deny when judged high-risk. A call the server cannot reach a judgement on evaluates to ask, or for some causes to deny, for example when the organization is out of credits or has reached a spend limit.

          - `default_config: BetaManagedAgentsMCPToolsetDefaultConfig`

            Resolved default configuration for all tools from an MCP server.

            - `enabled: boolean`

            - `permission_policy: BetaManagedAgentsAlwaysAllowPolicy or BetaManagedAgentsAlwaysAskPolicy or BetaManagedAgentsAutoPolicy`

              Permission policy for tool execution.

              - `BetaManagedAgentsAlwaysAllowPolicy object`

                Tool calls are automatically approved without user confirmation.

              - `BetaManagedAgentsAlwaysAskPolicy object`

                Tool calls require user confirmation before execution.

              - `BetaManagedAgentsAutoPolicy object`

                The server decides each tool call individually: it judges, from the tool, its input, and the session content so far, whether the call is safe to execute or high-risk, and evaluates it to allow when judged safe and to deny when judged high-risk. A call the server cannot reach a judgement on evaluates to ask, or for some causes to deny, for example when the organization is out of credits or has reached a spend limit.

          - `mcp_server_name: string`

        - `BetaManagedAgentsCustomTool object`

          A custom tool as returned in API responses.

          - `type: "custom"`

          - `description: string`

          - `input_schema: BetaManagedAgentsCustomToolInputSchema`

            JSON Schema for custom tool input parameters.

            - `type: "object"`

            - `properties: optional map[unknown] or null`

            - `required: optional array of string or null`

          - `name: string`

          - `permission_policy: optional BetaManagedAgentsAlwaysAllowPolicy or BetaManagedAgentsAlwaysAskPolicy or BetaManagedAgentsAutoPolicy`

            Permission policy for this tool. Can be absent when none was set, which means always_allow.

            - `BetaManagedAgentsAlwaysAllowPolicy object`

              Tool calls are automatically approved without user confirmation.

            - `BetaManagedAgentsAlwaysAskPolicy object`

              Tool calls require user confirmation before execution.

            - `BetaManagedAgentsAutoPolicy object`

              The server decides each tool call individually: it judges, from the tool, its input, and the session content so far, whether the call is safe to execute or high-risk, and evaluates it to allow when judged safe and to deny when judged high-risk. A call the server cannot reach a judgement on evaluates to ask, or for some causes to deny, for example when the organization is out of credits or has reached a spend limit.

      - `version: number`

        format: int32

    - `BetaManagedAgentsAdvisor object`

      Platform advisor roster entry: a model the session's primary thread may consult mid-turn.

      - `type: "advisor"`

      - `model: string`

        The advisor model id.

    - `BetaManagedAgentsInlineAgent object`

      An agent that has no Agent resource, and so no `id` or `version`. It is defined inline, in a workflow run's plan or when a session thread is spawned, and is not saved.

      - `type: "inline"`

      - `description: string or null`

      - `execution_identity: BetaManagedAgentsExecutionIdentity`

        The session's execution principal.

      - `mcp_servers: array of BetaManagedAgentsMCPServerURLDefinition`

        - `type: "url"`

        - `name: string`

        - `url: string`

      - `model: BetaManagedAgentsModelConfig`

        Model identifier and configuration.

      - `name: string`

        The name that the agent's definition gave, or one that the server assigned.

      - `skills: array of BetaManagedAgentsAnthropicSkill or BetaManagedAgentsCustomSkill`

        - `BetaManagedAgentsAnthropicSkill object`

          A resolved Anthropic-managed skill.

        - `BetaManagedAgentsCustomSkill object`

          A resolved user-created custom skill.

      - `system: string or null`

      - `tools: array of BetaManagedAgentsAgentToolset20260401 or BetaManagedAgentsMCPToolset or BetaManagedAgentsCustomTool`

        - `BetaManagedAgentsAgentToolset20260401 object`

        - `BetaManagedAgentsMCPToolset object`

        - `BetaManagedAgentsCustomTool object`

          A custom tool as returned in API responses.

  - `archived_at: string or null`

    When the thread was archived. Null if not archived.

    format: date-time

  - `created_at: string`

    When the thread was created.

    format: date-time

  - `parent_thread_id: string or null`

    Parent thread that spawned this thread. Null for the primary thread.

  - `session_id: string`

    The session this thread belongs to.

  - `stats: BetaManagedAgentsSessionThreadStats or null`

    Timing statistics for this thread. Null until the thread's first status transition.

    - `active_seconds: optional number`

      Cumulative time in seconds the thread spent actively running. Excludes idle time.

      format: double

    - `duration_seconds: optional number`

      Elapsed time since thread creation in seconds. For archived threads, frozen at the final update.

      format: double

    - `startup_seconds: optional number`

      Time in seconds for the thread to begin running. Zero for child threads, which start immediately.

      format: double

  - `status: BetaManagedAgentsSessionThreadStatus`

    Current execution status of the thread.

    - `"running"`

    - `"idle"`

    - `"rescheduling"`

    - `"terminated"`

  - `updated_at: string`

    When the thread was last updated.

    format: date-time

  - `usage: BetaManagedAgentsSessionThreadUsage or null`

    Cumulative token usage for this thread. Null until the thread's first idle transition.

    - `active_seconds: optional number`

      Cumulative time in seconds this thread spent in running status. Equal to `stats.active_seconds`; surfaced here so a thread's usage carries every quantity its cost is priced on.

      format: double

    - `cache_creation: optional BetaManagedAgentsCacheCreationUsage`

      Tokens used to create prompt cache entries, broken down by cache TTL.

      - `ephemeral_1h_input_tokens: optional number`

        Tokens used to create 1-hour ephemeral cache entries.

        format: int64

      - `ephemeral_5m_input_tokens: optional number`

        Tokens used to create 5-minute ephemeral cache entries.

        format: int64

    - `cache_read_input_tokens: optional number`

      Total tokens read from prompt cache.

      format: int64

    - `input_tokens: optional number`

      Total input tokens consumed across all turns.

      format: int64

    - `list_cost: optional BetaMonetaryAmount or null`

      Cumulative list cost of this thread across all turns, priced at public list rates. Absent until cost tracking is available for the thread. Each figure is rounded to the nearest cent independently and the session's aggregate `usage.list_cost` additionally includes session runtime, so per-thread costs do not sum exactly to the session figure; the session figure is authoritative and is what a budget is enforced against.

      - `amount: string`

        Amount in minor units of the currency, as an integer decimal string with no leading zeros: "2500" is $25.00 and "50" is fifty cents. A string rather than a number so no float rounding is ever applied.

        maxLength: 19, pattern: ^(0|[1-9]\d*)$

      - `currency: BetaCurrency`

        Uppercase ISO-4217 currency code. `USD` is the only currency currently supported; the accepted set is closed and grows only when a new currency is priced.

    - `output_tokens: optional number`

      Total output tokens generated across all turns.

      format: int64

    - `server_tool_use: optional BetaManagedAgentsServerToolUsage or null`

      Cumulative server-executed tool usage across all turns of this thread. Absent until server-tool tracking is available for the thread.

      - `web_fetch_requests: optional number`

        Number of server-executed web fetch requests.

        format: int32

      - `web_search_requests: optional number`

        Number of server-executed web search requests.

        format: int32

  - `workflow_run_id: string or null`

    Identifier of the workflow run that created the thread, or `null` for any other thread.

#### Example

```bash
curl https://api.anthropic.com/v1/sessions/$SESSION_ID/threads/$THREAD_ID/archive \
    -X POST \
    -H 'Content-Length: 0' \
    -H 'anthropic-version: 2026-10-21' \
    -H 'anthropic-beta: managed-agents-2026-04-01' \
    -H "Authorization: Bearer $ANTHROPIC_API_KEY"
```

##### Response (200)

```json
{
  "id": "sthr_011CZkZVWa6oJjw1rgXZpnBt",
  "agent": {
    "id": "agent_011CZkYqphY8vELVzwCUpqiQ",
    "description": "A focused research subagent.",
    "execution_identity": {
      "type": "service_account"
    },
    "mcp_servers": [],
    "model": {
      "id": "claude-opus-5-5",
      "effort": {
        "type": "low"
      },
      "inference_geo": "inference_geo",
      "speed": "standard"
    },
    "name": "Researcher",
    "skills": [],
    "system": "You are a research subagent that gathers and summarises sources for the coordinating agent.",
    "tools": [
      {
        "configs": [],
        "default_config": {
          "enabled": true,
          "permission_policy": {
            "type": "always_ask"
          }
        },
        "type": "agent_toolset_20260401"
      }
    ],
    "type": "agent",
    "version": 1
  },
  "archived_at": null,
  "created_at": "2026-03-15T10:00:00Z",
  "parent_thread_id": null,
  "session_id": "sesn_011CZkZAtmR3yMPDzynEDxu7",
  "stats": {
    "active_seconds": 0,
    "duration_seconds": 0,
    "startup_seconds": 0
  },
  "status": "idle",
  "type": "session_thread",
  "updated_at": "2026-03-15T10:00:00Z",
  "usage": {
    "active_seconds": 0,
    "cache_creation": {
      "ephemeral_1h_input_tokens": 0,
      "ephemeral_5m_input_tokens": 0
    },
    "cache_read_input_tokens": 0,
    "input_tokens": 0,
    "list_cost": {
      "amount": "2500",
      "currency": "USD"
    },
    "output_tokens": 0,
    "server_tool_use": {
      "web_fetch_requests": 0,
      "web_search_requests": 3
    }
  },
  "workflow_run_id": null
}
```

#### Example (Claude Platform on AWS)

```bash
curl https://aws-external-anthropic.$AWS_REGION.api.aws/v1/sessions/$SESSION_ID/threads/$THREAD_ID/archive \
    -X POST \
    -H 'anthropic-version: 2026-10-21' \
    -H 'anthropic-beta: managed-agents-2026-04-01' \
    --aws-sigv4 "aws:amz:$AWS_REGION:aws-external-anthropic" \
    --user "$AWS_ACCESS_KEY_ID:$AWS_SECRET_ACCESS_KEY" \
    -H "x-amz-security-token: $AWS_SESSION_TOKEN" \
    -H "anthropic-workspace-id: $ANTHROPIC_AWS_WORKSPACE_ID"
```

#### Example (Google Cloud, Anthropic managed)

```bash
curl https://claude.googleapis.com/v1/projects/$ANTHROPIC_GOOGLE_CLOUD_PROJECT/locations/global/workspaces/$ANTHROPIC_GOOGLE_CLOUD_WORKSPACE_ID/invoke/v1/sessions/$SESSION_ID/threads/$THREAD_ID/archive \
    -X POST \
    -H 'Content-Length: 0' \
    -H 'anthropic-version: 2026-10-21' \
    -H 'anthropic-beta: managed-agents-2026-04-01' \
    -H "Authorization: Bearer $(gcloud auth application-default print-access-token)"
```

## Sessions › Threads › Events

### List Session Thread Events

**GET** `/v1/sessions/{session_id}/threads/{thread_id}/events`

List Session Thread Events

#### Path parameters

- `session_id: string`

- `thread_id: string`

#### Query parameters

- `limit: optional number`

  format: int32, maximum: 1000

- `page: optional string`

#### Headers

- `"anthropic-version": optional string`

  The version of the Claude API you want to use.

  Read more about versioning and our version history [here](https://platform.claude.com/docs/en/api/versioning?sdk=http).

- `"anthropic-beta": optional array of AnthropicBeta`

  This endpoint is in beta: requests must send `managed-agents-2026-04-01` in this header.

  - `string`

  - `"computer-use-2024-10-22"`

  - `"computer-use-2025-01-24"`

  - `"output-128k-2025-02-19"`

  - `"mcp-client-2025-04-04"`

  - `"mcp-client-2025-11-20"`

  - `"dev-full-thinking-2025-05-14"`

  - `"interleaved-thinking-2025-05-14"`

  - `"code-execution-2025-05-22"`

  - `"context-1m-2025-08-07"`

  - `"context-management-2025-06-27"`

  - `"model-context-window-exceeded-2025-08-26"`

  - `"fast-mode-2026-02-01"`

  - `"output-300k-2026-03-24"`

  - `"user-profiles-2026-03-24"`

  - `"user-profiles-2026-08-18"`

  - `"user-profiles-2026-09-04"`

  - `"advisor-tool-2026-03-01"`

  - `"managed-agents-2026-04-01"`

  - `"dreaming-2026-04-21"`

  - `"thinking-token-count-2026-05-13"`

  - `"server-side-fallback-2026-06-01"`

  - `"server-side-fallback-2026-07-01"`

  - `"fallback-credit-2026-06-01"`

  - `"fallback-credit-2026-07-01"`

  - `"agent-memory-2026-07-22"`

  - `"mid-conversation-tool-changes-2026-07-01"`

  - `"compact-2026-01-12"`

  - `"computer-use-2025-11-24"`

  - `"mcp-tunnels-2026-06-22"`

  - `"structured-outputs-2025-11-13"`

  - `"task-budgets-2026-03-13"`

  - `"thinking-display-updates-2026-08-18"`

  - `"mid-conversation-output-config-2026-07-01"`

  - `"thinking-binding-controls-2026-08-01"`

  - `"mid-conversation-system-clear-at-2026-08-21"`

  - `"compact-2026-09-04"`

  - `"inline-tools-2026-09-15"`

  - `"mcp-client-2026-09-15"`

  - `"ce-plugins-2026-09-01"`

  - `"spend-limit-reads-2026-09-26"`

  - `"telemetry-destinations-2026-08-11"`

  - `"webhooks-2026-10-07"`

  - `"admin-user-sign-out-2026-10-08"`

  - `"message-threads-2026-08-12"`

  - `"analytics-usage-cost-2026-08-24"`

  - `"experimental-claude-tag-2026-10-21"`

  - `"admin-ip-allowlist-2026-10-22"`

  - `"ce-claude-code-managed-settings-2026-10-06"`

  - `"ce-connectors-2026-09-16"`

  - `"ce-project-tags-2026-10-09"`

  - `"efs-2026-10-01"`

  - `"google-managed-data-controls-2026-09-01"`

  - `"mcp-client-2026-11-21"`

  - `"platform-efs-attestation-2026-11-05"`

  - `"resumption-2026-10-08"`

  - `"thinking-display-titles-2026-12-01"`

  - `"user-profiles-billing-2026-10-01"`

- `"anthropic-workspace-id": optional string`

  Optional header to select the Workspace for this request. The value is a Workspace ID (for example, `wrkspc_011CZkZaBF1tNoB5wlCeusgy`).

  Only needed for credentials that can act on more than one Workspace. A credential that belongs to a specific Workspace may omit it; if sent, it must match that Workspace.

#### Returns

- `data: optional array of BetaManagedAgentsSessionEvent`

  Events for the thread, ordered by `processed_at`.

  - `BetaManagedAgentsUserMessageEvent object`

    A user message event in the session conversation.

    - `type: "user.message"`

    - `id: string`

      Unique identifier for this event.

    - `content: array of BetaManagedAgentsTextBlock or BetaManagedAgentsImageBlock or BetaManagedAgentsDocumentBlock or BetaManagedAgentsRedactedBlock`

      Array of content blocks comprising the user message.

      - `BetaManagedAgentsTextBlock object`

        Regular text content.

        - `type: "text"`

        - `text: string`

          The text content.

          minLength: 1

      - `BetaManagedAgentsImageBlock object`

        Image content specified directly as base64 data or as a reference via a URL.

        - `type: "image"`

        - `source: BetaManagedAgentsBase64ImageSource or BetaManagedAgentsURLImageSource or BetaManagedAgentsFileImageSource`

          The source of the image data.

          - `BetaManagedAgentsBase64ImageSource object`

            Base64-encoded image data.

            - `type: "base64"`

            - `data: string`

              Base64-encoded image data.

              minLength: 1

            - `media_type: string`

              MIME type of the image (e.g., "image/png", "image/jpeg", "image/gif", "image/webp").

              minLength: 1

          - `BetaManagedAgentsURLImageSource object`

            Image referenced by URL.

            - `type: "url"`

            - `url: string`

              URL of the image to fetch.

              minLength: 1

          - `BetaManagedAgentsFileImageSource object`

            Image referenced by file ID.

            - `type: "file"`

            - `file_id: string`

              ID of a previously uploaded file.

              minLength: 1

      - `BetaManagedAgentsDocumentBlock object`

        Document content, either specified directly as base64 data, as text, or as a reference via a URL.

        - `type: "document"`

        - `source: BetaManagedAgentsBase64DocumentSource or BetaManagedAgentsPlainTextDocumentSource or BetaManagedAgentsURLDocumentSource or BetaManagedAgentsFileDocumentSource`

          The source of the document data.

          - `BetaManagedAgentsBase64DocumentSource object`

            Base64-encoded document data.

            - `type: "base64"`

            - `data: string`

              Base64-encoded document data.

              minLength: 1

            - `media_type: string`

              MIME type of the document (e.g., "application/pdf").

              minLength: 1

          - `BetaManagedAgentsPlainTextDocumentSource object`

            Plain text document content.

            - `type: "text"`

            - `data: string`

              The plain text content.

              minLength: 1

            - `media_type: "text/plain"`

              MIME type of the text content. Must be "text/plain".

          - `BetaManagedAgentsURLDocumentSource object`

            Document referenced by URL.

            - `type: "url"`

            - `url: string`

              URL of the document to fetch.

              minLength: 1

          - `BetaManagedAgentsFileDocumentSource object`

            Document referenced by file ID.

            - `type: "file"`

            - `file_id: string`

              ID of a previously uploaded file.

              minLength: 1

        - `context: optional string or null`

          Additional context about the document for the model.

        - `title: optional string or null`

          The title of the document.

      - `BetaManagedAgentsRedactedBlock object`

        Placeholder for content withheld by Anthropic model policy.

        - `type: "redacted"`

    - `processed_at: optional string or null`

      Timestamp when the agent finished processing this message.

      format: date-time

  - `BetaManagedAgentsUserInterruptEvent object`

    An interrupt event that pauses agent execution and returns control to the user.

    - `type: "user.interrupt"`

    - `id: string`

      Unique identifier for this event.

    - `processed_at: optional string or null`

      Timestamp when the interrupt was processed.

      format: date-time

    - `session_thread_id: optional string or null`

      If absent, interrupts every non-archived thread in a multiagent session (or the primary alone in a single-agent session). If present, interrupts only the named thread.

  - `BetaManagedAgentsUserToolConfirmationEvent object`

    A tool confirmation event that approves or denies a pending tool execution.

    - `type: "user.tool_confirmation"`

    - `id: string`

      Unique identifier for this event.

    - `result: "allow" or "deny"`

      The confirmation result: 'allow' or 'deny'.

      - `"allow"`

      - `"deny"`

    - `tool_use_id: string`

      The id of the `agent.tool_use`, `agent.mcp_tool_use` or `agent.custom_tool_use` event this confirmation answers. That event has `evaluated_permission` `ask`. A `session.status_idle` [event's](https://platform.claude.com/docs/en/api/beta/sessions/events/list?sdk=http#beta_managed_agents_session_requires_action.event_ids) `stop_reason.event_ids` field can also list the id, but that event can come much later, or never.

    - `deny_message: optional string or null`

      Optional message providing context for a 'deny' decision. Only allowed when result is 'deny'.

      maxLength: 10000

    - `processed_at: optional string or null`

      Timestamp when the confirmation was processed.

      format: date-time

    - `session_thread_id: optional string or null`

      Set by the server to the subagent thread this confirmation was routed to. Omitted when it was routed to the primary thread.

  - `BetaManagedAgentsUserCustomToolResultEvent object`

    Event sent by the client providing the result of a custom tool execution.

    - `type: "user.custom_tool_result"`

    - `id: string`

      Unique identifier for this event.

    - `custom_tool_use_id: string`

      The id of the `agent.custom_tool_use` event this result corresponds to. A `session.status_idle` [event's](https://platform.claude.com/docs/en/api/beta/sessions/events/list?sdk=http#beta_managed_agents_session_requires_action.event_ids) `stop_reason.event_ids` field can also list the id, but that event can come much later, or never.

    - `content: optional array of BetaManagedAgentsTextBlock or BetaManagedAgentsImageBlock or BetaManagedAgentsDocumentBlock or BetaManagedAgentsSearchResultBlock`

      The result content returned by the tool.

      - `BetaManagedAgentsTextBlock object`

        Regular text content.

      - `BetaManagedAgentsImageBlock object`

        Image content specified directly as base64 data or as a reference via a URL.

      - `BetaManagedAgentsDocumentBlock object`

        Document content, either specified directly as base64 data, as text, or as a reference via a URL.

      - `BetaManagedAgentsSearchResultBlock object`

        A block containing a web search result.

        - `type: "search_result"`

        - `citations: BetaManagedAgentsSearchResultCitations`

          Citation settings for this search result.

          - `enabled: boolean`

            Whether citations are enabled for this search result.

        - `content: array of BetaManagedAgentsSearchResultContent`

          Array of text content blocks from the search result.

          - `type: "text"`

          - `text: string`

            The text content.

            minLength: 1

        - `source: string`

          The URL source of the search result.

          minLength: 1

        - `title: string`

          The title of the search result.

          minLength: 1

    - `is_error: optional boolean or null`

      Whether the tool execution resulted in an error.

    - `processed_at: optional string or null`

      Timestamp when this result was processed.

      format: date-time

    - `session_thread_id: optional string or null`

      Set by the server to the subagent thread this result was routed to. Omitted when it was routed to the primary thread.

  - `BetaManagedAgentsAgentCustomToolUseEvent object`

    Event emitted when the agent calls a custom tool. When `evaluated_permission` is present, act on it as soon as this event arrives, without waiting for `session.status_idle`: on `allow`, run the tool and send `user.custom_tool_result`; on `ask`, send `user.tool_confirmation`; on `deny`, do not run the tool. The session stays `running` while it has other work to do, so an idle event for this call can come much later, or never. When `evaluated_permission` is absent, no decision is shown and the server may have refused the call: run it only once a `session.status_idle` lists its id in `stop_reason.event_ids`, even if that takes a long time or never happens. In either case, the server can close a call before the client answers it, for example at an interrupt: a result for this event's id that the client did not send then appears on the thread that made the call. The call is then over: do not start the tool, stop it if it is running, and send nothing more for this id.

    - `type: "agent.custom_tool_use"`

    - `id: string`

      Unique identifier for this event.

    - `input: map[unknown]`

      Input parameters for the tool call.

    - `name: string`

      Name of the custom tool being called.

    - `processed_at: string`

      Timestamp when this tool use was processed.

      format: date-time

    - `evaluated_permission: optional BetaManagedAgentsAgentEvaluatedPermission`

      The server's permission decision for this call. allow: the call waits for the client to run the tool and send `user.custom_tool_result`. ask: the call waits for a `user.tool_confirmation` naming this event's id; if the client allows the call, it then runs the tool and sends `user.custom_tool_result` for the same id, and no new `agent.custom_tool_use` event comes for it. deny: the call is not for the client to run; the server closes it with an error result itself, and any result the client sends for this id has no effect. Can be absent, for example on events recorded before custom tools carried a permission policy. An absent value is not a decision, and the server may have refused the call: run such a call only once a `session.status_idle` lists its id in `stop_reason.event_ids`. If `evaluated_permission` is present, do not wait for an idle event.

      - `"allow"`

      - `"ask"`

      - `"deny"`

    - `evaluation: optional BetaManagedAgentsAgentToolEvaluation`

      Which resolved permission_policy produced evaluated_permission: always_allow, always_ask, or auto (with the server's per-invocation judgement). Absent when evaluated_permission is absent, and when the server refused the call before any policy applied (for example, the tool was removed from the session); such a refusal has evaluated_permission deny.

      - `BetaManagedAgentsAgentToolEvaluationAlwaysAllow object`

        The resolved permission_policy was always_allow; accompanies evaluated_permission "allow".

        - `type: "always_allow"`

      - `BetaManagedAgentsAgentToolEvaluationAlwaysAsk object`

        The resolved permission_policy was always_ask; accompanies evaluated_permission "ask".

        - `type: "always_ask"`

      - `BetaManagedAgentsAgentToolEvaluationAuto object`

        The resolved permission_policy was auto: the server judged this invocation individually.

        - `type: "auto"`

        - `evaluated_permission: BetaManagedAgentsAgentAutoEvaluatedPermission`

          The server's judgement for this invocation.

          - `BetaManagedAgentsAgentAutoEvaluatedPermissionAllow object`

            The server judged the invocation safe to execute without client approval.

            - `type: "allow"`

          - `BetaManagedAgentsAgentAutoEvaluatedPermissionAsk object`

            The server reached no judgement; the invocation is held for client approval.

            - `type: "ask"`

            - `reason_code: string`

              The judgement's grounds in registry-bound terms, for client branching and audit rather than end-user display. Open registry; currently "indeterminate" (no judgement was reached). Clients must tolerate values outside this set.

              maxLength: 64

          - `BetaManagedAgentsAgentAutoEvaluatedPermissionDeny object`

            The server judged the invocation high-risk, or reached no judgement and did not hold it for client approval (for example, because the organization is out of credits or has reached a spend limit): it is not executed, and an error tool result is appended in its place.

            - `type: "deny"`

            - `reason_code: string`

              The judgement's grounds in registry-bound terms. Open registry; currently "high_risk" (judged high-risk; the call does not run) and "indeterminate" (no judgement was reached; the call does not run). Clients must tolerate values outside this set.

              maxLength: 64

    - `session_thread_id: optional string or null`

      When set, this event was cross-posted from a subagent's thread to surface its custom tool use on the primary thread's stream. Empty on the thread's own events. Informational only: the server routes the matching `user.custom_tool_result` by `custom_tool_use_id`, so clients do not send it back.

  - `BetaManagedAgentsAgentMessageEvent object`

    An agent response event in the session conversation.

    - `type: "agent.message"`

    - `id: string`

      Unique identifier for this event.

    - `content: array of BetaManagedAgentsTextBlock or BetaManagedAgentsRedactedBlock`

      Array of text blocks comprising the agent response.

      - `BetaManagedAgentsTextBlock object`

        Regular text content.

      - `BetaManagedAgentsRedactedBlock object`

        Placeholder for content withheld by Anthropic model policy.

    - `processed_at: string`

      Timestamp when this response was generated.

      format: date-time

  - `BetaManagedAgentsAgentThinkingEvent object`

    Indicates the agent is making forward progress via extended thinking. A progress signal, not a content carrier.

    - `type: "agent.thinking"`

    - `id: string`

      Unique identifier for this event.

    - `processed_at: string`

      Timestamp when this thinking was produced.

      format: date-time

  - `BetaManagedAgentsAgentMCPToolUseEvent object`

    Event emitted when the agent invokes a tool provided by an MCP server.

    - `type: "agent.mcp_tool_use"`

    - `id: string`

      Unique identifier for this event.

    - `input: map[unknown]`

      Input parameters for the tool call.

    - `mcp_server_name: string`

      Name of the MCP server providing the tool.

    - `name: string`

      Name of the MCP tool being used.

    - `processed_at: string`

      Timestamp when this event was processed.

      format: date-time

    - `evaluated_permission: optional BetaManagedAgentsAgentEvaluatedPermission`

      The evaluated permission policy for this tool invocation.

    - `evaluation: optional BetaManagedAgentsAgentToolEvaluation`

      Which resolved permission_policy produced evaluated_permission: always_allow, always_ask, or auto (with the server's per-invocation judgement). Absent only when the server refused the call before any policy applied (for example, the named tool is not enabled in the session); such a refusal has evaluated_permission deny. An event recorded before this field existed reads as the arm its evaluated_permission implies (always_allow for allow, always_ask for ask).

    - `session_thread_id: optional string or null`

      When set, this event was cross-posted from a subagent's thread to surface its permission request on the primary thread's stream. Empty on the thread's own events. Informational only: the server routes the matching `user.tool_confirmation` by `tool_use_id`, so clients do not send it back.

  - `BetaManagedAgentsAgentMCPToolResultEvent object`

    Event representing the result of an MCP tool execution.

    - `type: "agent.mcp_tool_result"`

    - `id: string`

      Unique identifier for this event.

    - `mcp_tool_use_id: string`

      The id of the `agent.mcp_tool_use` event this result corresponds to.

    - `processed_at: string`

      Timestamp when this event was processed.

      format: date-time

    - `content: optional array of BetaManagedAgentsTextBlock or BetaManagedAgentsImageBlock or BetaManagedAgentsDocumentBlock or BetaManagedAgentsSearchResultBlock`

      The result content returned by the tool.

      - `BetaManagedAgentsTextBlock object`

        Regular text content.

      - `BetaManagedAgentsImageBlock object`

        Image content specified directly as base64 data or as a reference via a URL.

      - `BetaManagedAgentsDocumentBlock object`

        Document content, either specified directly as base64 data, as text, or as a reference via a URL.

      - `BetaManagedAgentsSearchResultBlock object`

        A block containing a web search result.

    - `is_error: optional boolean or null`

      Whether the tool execution resulted in an error.

  - `BetaManagedAgentsAgentToolUseEvent object`

    Event emitted when the agent invokes a built-in agent tool.

    - `type: "agent.tool_use"`

    - `id: string`

      Unique identifier for this event.

    - `input: map[unknown]`

      Input parameters for the tool call.

    - `name: string`

      Name of the agent tool being used.

    - `processed_at: string`

      Timestamp when this event was processed.

      format: date-time

    - `evaluated_permission: optional BetaManagedAgentsAgentEvaluatedPermission`

      The evaluated permission policy for this tool invocation.

    - `evaluation: optional BetaManagedAgentsAgentToolEvaluation`

      Which resolved permission_policy produced evaluated_permission: always_allow, always_ask, or auto (with the server's per-invocation judgement). Absent only when the server refused the call before any policy applied (for example, the named tool is not enabled in the session); such a refusal has evaluated_permission deny. An event recorded before this field existed reads as the arm its evaluated_permission implies (always_allow for allow, always_ask for ask).

    - `session_thread_id: optional string or null`

      When set, this event was cross-posted from a subagent's thread to surface its permission request on the primary thread's stream. Empty on the thread's own events. Informational only: the server routes the matching `user.tool_confirmation` or `user.tool_result` by `tool_use_id`, so clients do not send it back.

  - `BetaManagedAgentsAgentToolResultEvent object`

    Event representing the result of an agent tool execution.

    - `type: "agent.tool_result"`

    - `id: string`

      Unique identifier for this event.

    - `processed_at: string`

      Timestamp when this event was processed.

      format: date-time

    - `tool_use_id: string`

      The id of the `agent.tool_use` event this result corresponds to.

    - `content: optional array of BetaManagedAgentsTextBlock or BetaManagedAgentsImageBlock or BetaManagedAgentsDocumentBlock or BetaManagedAgentsSearchResultBlock`

      The result content returned by the tool.

      - `BetaManagedAgentsTextBlock object`

        Regular text content.

      - `BetaManagedAgentsImageBlock object`

        Image content specified directly as base64 data or as a reference via a URL.

      - `BetaManagedAgentsDocumentBlock object`

        Document content, either specified directly as base64 data, as text, or as a reference via a URL.

      - `BetaManagedAgentsSearchResultBlock object`

        A block containing a web search result.

    - `is_error: optional boolean or null`

      Whether the tool execution resulted in an error.

  - `BetaManagedAgentsAgentThreadMessageReceivedEvent object`

    Delivery event written to the target thread's input stream when an agent-to-agent message arrives.

    - `type: "agent.thread_message_received"`

    - `id: string`

      Unique identifier for this event.

    - `content: array of BetaManagedAgentsTextBlock or BetaManagedAgentsImageBlock or BetaManagedAgentsDocumentBlock or BetaManagedAgentsRedactedBlock`

      Message content blocks.

      - `BetaManagedAgentsTextBlock object`

        Regular text content.

      - `BetaManagedAgentsImageBlock object`

        Image content specified directly as base64 data or as a reference via a URL.

      - `BetaManagedAgentsDocumentBlock object`

        Document content, either specified directly as base64 data, as text, or as a reference via a URL.

      - `BetaManagedAgentsRedactedBlock object`

        Placeholder for content withheld by Anthropic model policy.

    - `from_session_thread_id: string`

      Public `sthr_` ID of the thread that sent the message.

    - `processed_at: string`

      Timestamp when the message was received.

      format: date-time

    - `from_agent_name: optional string or null`

      Name of the callable agent this message came from. Absent when received from the primary agent.

  - `BetaManagedAgentsAgentThreadMessageSentEvent object`

    Observability event emitted to the sender's output stream when an agent-to-agent message is sent.

    - `type: "agent.thread_message_sent"`

    - `id: string`

      Unique identifier for this event.

    - `content: array of BetaManagedAgentsTextBlock or BetaManagedAgentsImageBlock or BetaManagedAgentsDocumentBlock or BetaManagedAgentsRedactedBlock`

      Message content blocks.

      - `BetaManagedAgentsTextBlock object`

        Regular text content.

      - `BetaManagedAgentsImageBlock object`

        Image content specified directly as base64 data or as a reference via a URL.

      - `BetaManagedAgentsDocumentBlock object`

        Document content, either specified directly as base64 data, as text, or as a reference via a URL.

      - `BetaManagedAgentsRedactedBlock object`

        Placeholder for content withheld by Anthropic model policy.

    - `processed_at: string`

      Timestamp when the message was sent.

      format: date-time

    - `to_session_thread_id: string`

      Public `sthr_` ID of the thread the message was sent to.

    - `to_agent_name: optional string or null`

      Name of the callable agent this message was sent to. Absent when sent to the primary agent.

  - `BetaManagedAgentsAgentThreadContextCompactedEvent object`

    Indicates that context compaction (summarization) occurred during the session.

    - `type: "agent.thread_context_compacted"`

    - `id: string`

      Unique identifier for this event.

    - `processed_at: string`

      Timestamp when compaction was processed.

      format: date-time

  - `BetaManagedAgentsSessionErrorEvent object`

    An error event indicating a problem occurred during session execution.

    - `type: "session.error"`

    - `id: string`

      Unique identifier for this event.

    - `error: BetaManagedAgentsUnknownErrorObject or BetaManagedAgentsModelOverloadedErrorObject or BetaManagedAgentsModelRateLimitedErrorObject or 17 more`

      - `BetaManagedAgentsUnknownErrorObject object`

        An unknown or unexpected error occurred during session execution. A fallback variant; clients that don't recognize a new error code can match on `retry_status` and `message` alone.

        - `type: "unknown_error"`

        - `message: string`

          Human-readable error description.

        - `retry_status: BetaManagedAgentsRetryStatusRetrying or BetaManagedAgentsRetryStatusExhausted or BetaManagedAgentsRetryStatusTerminal`

          What the client should do next.

          - `BetaManagedAgentsRetryStatusRetrying object`

            The server is retrying automatically. Client should wait; the same error type may fire again as retrying, then once as exhausted when the retry budget runs out.

            - `type: "retrying"`

          - `BetaManagedAgentsRetryStatusExhausted object`

            This turn is dead and the session returns to idle. Client may send a new prompt. User messages that the agent has not yet read stay queued for a later turn. If the session has `async_tools` enabled, it can stay `running` with no time limit. The client can send a new prompt before it goes idle, which can end open tool calls. It can also go idle with `requires_action` if a tool call still waits on the client.

            - `type: "exhausted"`

          - `BetaManagedAgentsRetryStatusTerminal object`

            The session encountered a terminal error and will transition to `terminated` state.

            - `type: "terminal"`

      - `BetaManagedAgentsModelOverloadedErrorObject object`

        The model is currently overloaded. Emitted after automatic retries are exhausted.

        - `type: "model_overloaded_error"`

        - `message: string`

          Human-readable error description.

        - `retry_status: BetaManagedAgentsRetryStatusRetrying or BetaManagedAgentsRetryStatusExhausted or BetaManagedAgentsRetryStatusTerminal`

          What the client should do next.

          - `BetaManagedAgentsRetryStatusRetrying object`

            The server is retrying automatically. Client should wait; the same error type may fire again as retrying, then once as exhausted when the retry budget runs out.

          - `BetaManagedAgentsRetryStatusExhausted object`

            This turn is dead and the session returns to idle. Client may send a new prompt. User messages that the agent has not yet read stay queued for a later turn. If the session has `async_tools` enabled, it can stay `running` with no time limit. The client can send a new prompt before it goes idle, which can end open tool calls. It can also go idle with `requires_action` if a tool call still waits on the client.

          - `BetaManagedAgentsRetryStatusTerminal object`

            The session encountered a terminal error and will transition to `terminated` state.

      - `BetaManagedAgentsModelRateLimitedErrorObject object`

        The model request was rate-limited.

        - `type: "model_rate_limited_error"`

        - `message: string`

          Human-readable error description.

        - `retry_status: BetaManagedAgentsRetryStatusRetrying or BetaManagedAgentsRetryStatusExhausted or BetaManagedAgentsRetryStatusTerminal`

          What the client should do next.

          - `BetaManagedAgentsRetryStatusRetrying object`

            The server is retrying automatically. Client should wait; the same error type may fire again as retrying, then once as exhausted when the retry budget runs out.

          - `BetaManagedAgentsRetryStatusExhausted object`

            This turn is dead and the session returns to idle. Client may send a new prompt. User messages that the agent has not yet read stay queued for a later turn. If the session has `async_tools` enabled, it can stay `running` with no time limit. The client can send a new prompt before it goes idle, which can end open tool calls. It can also go idle with `requires_action` if a tool call still waits on the client.

          - `BetaManagedAgentsRetryStatusTerminal object`

            The session encountered a terminal error and will transition to `terminated` state.

      - `BetaManagedAgentsModelRequestFailedErrorObject object`

        A model request failed for a reason other than overload or rate-limiting.

        - `type: "model_request_failed_error"`

        - `message: string`

          Human-readable error description.

        - `retry_status: BetaManagedAgentsRetryStatusRetrying or BetaManagedAgentsRetryStatusExhausted or BetaManagedAgentsRetryStatusTerminal`

          What the client should do next.

          - `BetaManagedAgentsRetryStatusRetrying object`

            The server is retrying automatically. Client should wait; the same error type may fire again as retrying, then once as exhausted when the retry budget runs out.

          - `BetaManagedAgentsRetryStatusExhausted object`

            This turn is dead and the session returns to idle. Client may send a new prompt. User messages that the agent has not yet read stay queued for a later turn. If the session has `async_tools` enabled, it can stay `running` with no time limit. The client can send a new prompt before it goes idle, which can end open tool calls. It can also go idle with `requires_action` if a tool call still waits on the client.

          - `BetaManagedAgentsRetryStatusTerminal object`

            The session encountered a terminal error and will transition to `terminated` state.

      - `BetaManagedAgentsMCPConnectionFailedErrorObject object`

        Failed to connect to an MCP server.

        - `type: "mcp_connection_failed_error"`

        - `mcp_server_name: string`

          Name of the MCP server that failed to connect.

        - `message: string`

          Human-readable error description.

        - `retry_status: BetaManagedAgentsRetryStatusRetrying or BetaManagedAgentsRetryStatusExhausted or BetaManagedAgentsRetryStatusTerminal`

          What the client should do next.

          - `BetaManagedAgentsRetryStatusRetrying object`

            The server is retrying automatically. Client should wait; the same error type may fire again as retrying, then once as exhausted when the retry budget runs out.

          - `BetaManagedAgentsRetryStatusExhausted object`

            This turn is dead and the session returns to idle. Client may send a new prompt. User messages that the agent has not yet read stay queued for a later turn. If the session has `async_tools` enabled, it can stay `running` with no time limit. The client can send a new prompt before it goes idle, which can end open tool calls. It can also go idle with `requires_action` if a tool call still waits on the client.

          - `BetaManagedAgentsRetryStatusTerminal object`

            The session encountered a terminal error and will transition to `terminated` state.

      - `BetaManagedAgentsMCPAuthenticationFailedErrorObject object`

        Authentication to an MCP server failed.

        - `type: "mcp_authentication_failed_error"`

        - `mcp_server_name: string`

          Name of the MCP server that failed authentication.

        - `message: string`

          Human-readable error description.

        - `retry_status: BetaManagedAgentsRetryStatusRetrying or BetaManagedAgentsRetryStatusExhausted or BetaManagedAgentsRetryStatusTerminal`

          What the client should do next.

          - `BetaManagedAgentsRetryStatusRetrying object`

            The server is retrying automatically. Client should wait; the same error type may fire again as retrying, then once as exhausted when the retry budget runs out.

          - `BetaManagedAgentsRetryStatusExhausted object`

            This turn is dead and the session returns to idle. Client may send a new prompt. User messages that the agent has not yet read stay queued for a later turn. If the session has `async_tools` enabled, it can stay `running` with no time limit. The client can send a new prompt before it goes idle, which can end open tool calls. It can also go idle with `requires_action` if a tool call still waits on the client.

          - `BetaManagedAgentsRetryStatusTerminal object`

            The session encountered a terminal error and will transition to `terminated` state.

      - `BetaManagedAgentsBillingErrorObject object`

        The caller's organization or workspace cannot make model requests — out of credits or spend limit reached. Retrying with the same credentials will not succeed; the caller must resolve the billing state.

        - `type: "billing_error"`

        - `message: string`

          Human-readable error description.

        - `retry_status: BetaManagedAgentsRetryStatusRetrying or BetaManagedAgentsRetryStatusExhausted or BetaManagedAgentsRetryStatusTerminal`

          What the client should do next.

          - `BetaManagedAgentsRetryStatusRetrying object`

            The server is retrying automatically. Client should wait; the same error type may fire again as retrying, then once as exhausted when the retry budget runs out.

          - `BetaManagedAgentsRetryStatusExhausted object`

            This turn is dead and the session returns to idle. Client may send a new prompt. User messages that the agent has not yet read stay queued for a later turn. If the session has `async_tools` enabled, it can stay `running` with no time limit. The client can send a new prompt before it goes idle, which can end open tool calls. It can also go idle with `requires_action` if a tool call still waits on the client.

          - `BetaManagedAgentsRetryStatusTerminal object`

            The session encountered a terminal error and will transition to `terminated` state.

      - `BetaManagedAgentsCredentialHostUnreachableErrorObject object`

        An `environment_variable` credential's `auth.networking.allowed_hosts` includes a host the environment's network policy does not permit.

        - `type: "credential_host_unreachable_error"`

        - `credential_id: string`

          ID of the affected credential.

        - `message: string`

          Human-readable error description.

        - `retry_status: BetaManagedAgentsRetryStatusRetrying or BetaManagedAgentsRetryStatusExhausted or BetaManagedAgentsRetryStatusTerminal`

          What the client should do next.

          - `BetaManagedAgentsRetryStatusRetrying object`

            The server is retrying automatically. Client should wait; the same error type may fire again as retrying, then once as exhausted when the retry budget runs out.

          - `BetaManagedAgentsRetryStatusExhausted object`

            This turn is dead and the session returns to idle. Client may send a new prompt. User messages that the agent has not yet read stay queued for a later turn. If the session has `async_tools` enabled, it can stay `running` with no time limit. The client can send a new prompt before it goes idle, which can end open tool calls. It can also go idle with `requires_action` if a tool call still waits on the client.

          - `BetaManagedAgentsRetryStatusTerminal object`

            The session encountered a terminal error and will transition to `terminated` state.

        - `vault_id: string`

          ID of the vault containing the affected credential.

      - `BetaManagedAgentsToolUseLimitReachedErrorObject object`

        The turn stopped at one of two limits on tool use, not because a request failed. One limit is on tool-use rounds (one model response that calls tools, plus running those tools, is one round). The other is on model responses in a row that each request a single tool call and are cut off by the model's output or context limit before the call is complete. None of those calls runs. `message` states the limit that applied. The thread goes idle with `stop_reason: retries_exhausted` (a child thread then terminates); the next `user.message` starts a new turn. If the session has `async_tools` enabled, the thread can stay `running` first. It can also go idle with `requires_action`, without terminating, if a tool call still waits on the client.

        - `type: "tool_use_limit_reached_error"`

        - `message: string`

          Human-readable error description.

        - `retry_status: BetaManagedAgentsRetryStatusRetrying or BetaManagedAgentsRetryStatusExhausted or BetaManagedAgentsRetryStatusTerminal`

          What the client should do next.

          - `BetaManagedAgentsRetryStatusRetrying object`

            The server is retrying automatically. Client should wait; the same error type may fire again as retrying, then once as exhausted when the retry budget runs out.

          - `BetaManagedAgentsRetryStatusExhausted object`

            This turn is dead and the session returns to idle. Client may send a new prompt. User messages that the agent has not yet read stay queued for a later turn. If the session has `async_tools` enabled, it can stay `running` with no time limit. The client can send a new prompt before it goes idle, which can end open tool calls. It can also go idle with `requires_action` if a tool call still waits on the client.

          - `BetaManagedAgentsRetryStatusTerminal object`

            The session encountered a terminal error and will transition to `terminated` state.

      - `BetaManagedAgentsCompactionLimitReachedErrorObject object`

        The turn stopped because the context was compacted the maximum number of times in a row without the model producing a message or a tool call, not because a request failed. The thread goes idle with `stop_reason: retries_exhausted` (a child thread then terminates); the next `user.message` starts a new turn. If the session has `async_tools` enabled, the thread can stay `running` first. It can also go idle with `requires_action`, without terminating, if a tool call still waits on the client.

        - `type: "compaction_limit_reached_error"`

        - `message: string`

          Human-readable error description.

        - `retry_status: BetaManagedAgentsRetryStatusRetrying or BetaManagedAgentsRetryStatusExhausted or BetaManagedAgentsRetryStatusTerminal`

          What the client should do next.

          - `BetaManagedAgentsRetryStatusRetrying object`

            The server is retrying automatically. Client should wait; the same error type may fire again as retrying, then once as exhausted when the retry budget runs out.

          - `BetaManagedAgentsRetryStatusExhausted object`

            This turn is dead and the session returns to idle. Client may send a new prompt. User messages that the agent has not yet read stay queued for a later turn. If the session has `async_tools` enabled, it can stay `running` with no time limit. The client can send a new prompt before it goes idle, which can end open tool calls. It can also go idle with `requires_action` if a tool call still waits on the client.

          - `BetaManagedAgentsRetryStatusTerminal object`

            The session encountered a terminal error and will transition to `terminated` state.

      - `BetaManagedAgentsRepositoryAuthenticationErrorObject object`

        The repository host rejected the credentials, or required credentials and received none.

        - `type: "repository_authentication_error"`

        - `message: string`

          Human-readable error description.

        - `repository_url: string or null`

          URL of the repository that could not be cloned. Null when it could not be identified.

        - `retry_status: BetaManagedAgentsRetryStatusRetrying or BetaManagedAgentsRetryStatusExhausted or BetaManagedAgentsRetryStatusTerminal`

          What the client should do next. Always `retrying`: the session keeps running without the repository.

          - `BetaManagedAgentsRetryStatusRetrying object`

            The server is retrying automatically. Client should wait; the same error type may fire again as retrying, then once as exhausted when the retry budget runs out.

          - `BetaManagedAgentsRetryStatusExhausted object`

            This turn is dead and the session returns to idle. Client may send a new prompt. User messages that the agent has not yet read stay queued for a later turn. If the session has `async_tools` enabled, it can stay `running` with no time limit. The client can send a new prompt before it goes idle, which can end open tool calls. It can also go idle with `requires_action` if a tool call still waits on the client.

          - `BetaManagedAgentsRetryStatusTerminal object`

            The session encountered a terminal error and will transition to `terminated` state.

      - `BetaManagedAgentsRepositoryForbiddenErrorObject object`

        The repository host refused access to the repository.

        - `type: "repository_forbidden_error"`

        - `message: string`

          Human-readable error description.

        - `repository_url: string or null`

          URL of the repository that could not be cloned. Null when it could not be identified.

        - `retry_status: BetaManagedAgentsRetryStatusRetrying or BetaManagedAgentsRetryStatusExhausted or BetaManagedAgentsRetryStatusTerminal`

          What the client should do next. Always `retrying`: the session keeps running without the repository.

          - `BetaManagedAgentsRetryStatusRetrying object`

            The server is retrying automatically. Client should wait; the same error type may fire again as retrying, then once as exhausted when the retry budget runs out.

          - `BetaManagedAgentsRetryStatusExhausted object`

            This turn is dead and the session returns to idle. Client may send a new prompt. User messages that the agent has not yet read stay queued for a later turn. If the session has `async_tools` enabled, it can stay `running` with no time limit. The client can send a new prompt before it goes idle, which can end open tool calls. It can also go idle with `requires_action` if a tool call still waits on the client.

          - `BetaManagedAgentsRetryStatusTerminal object`

            The session encountered a terminal error and will transition to `terminated` state.

      - `BetaManagedAgentsRepositoryNotFoundErrorObject object`

        The repository host reported the repository as not found.

        - `type: "repository_not_found_error"`

        - `message: string`

          Human-readable error description.

        - `repository_url: string or null`

          URL of the repository that could not be cloned. Null when it could not be identified.

        - `retry_status: BetaManagedAgentsRetryStatusRetrying or BetaManagedAgentsRetryStatusExhausted or BetaManagedAgentsRetryStatusTerminal`

          What the client should do next. Always `retrying`: the session keeps running without the repository.

          - `BetaManagedAgentsRetryStatusRetrying object`

            The server is retrying automatically. Client should wait; the same error type may fire again as retrying, then once as exhausted when the retry budget runs out.

          - `BetaManagedAgentsRetryStatusExhausted object`

            This turn is dead and the session returns to idle. Client may send a new prompt. User messages that the agent has not yet read stay queued for a later turn. If the session has `async_tools` enabled, it can stay `running` with no time limit. The client can send a new prompt before it goes idle, which can end open tool calls. It can also go idle with `requires_action` if a tool call still waits on the client.

          - `BetaManagedAgentsRetryStatusTerminal object`

            The session encountered a terminal error and will transition to `terminated` state.

      - `BetaManagedAgentsRepositoryCheckoutErrorObject object`

        The requested branch or commit does not exist in the repository.

        - `type: "repository_checkout_error"`

        - `message: string`

          Human-readable error description.

        - `repository_url: string or null`

          URL of the repository that could not be cloned. Null when it could not be identified.

        - `retry_status: BetaManagedAgentsRetryStatusRetrying or BetaManagedAgentsRetryStatusExhausted or BetaManagedAgentsRetryStatusTerminal`

          What the client should do next. Always `retrying`: the session keeps running without the repository.

          - `BetaManagedAgentsRetryStatusRetrying object`

            The server is retrying automatically. Client should wait; the same error type may fire again as retrying, then once as exhausted when the retry budget runs out.

          - `BetaManagedAgentsRetryStatusExhausted object`

            This turn is dead and the session returns to idle. Client may send a new prompt. User messages that the agent has not yet read stay queued for a later turn. If the session has `async_tools` enabled, it can stay `running` with no time limit. The client can send a new prompt before it goes idle, which can end open tool calls. It can also go idle with `requires_action` if a tool call still waits on the client.

          - `BetaManagedAgentsRetryStatusTerminal object`

            The session encountered a terminal error and will transition to `terminated` state.

      - `BetaManagedAgentsRepositoryCloneErrorObject object`

        The repository could not be cloned.

        - `type: "repository_clone_error"`

        - `message: string`

          Human-readable error description.

        - `repository_url: string or null`

          URL of the repository that could not be cloned. Null when it could not be identified.

        - `retry_status: BetaManagedAgentsRetryStatusRetrying or BetaManagedAgentsRetryStatusExhausted or BetaManagedAgentsRetryStatusTerminal`

          What the client should do next. Always `retrying`: the session keeps running without the repository.

          - `BetaManagedAgentsRetryStatusRetrying object`

            The server is retrying automatically. Client should wait; the same error type may fire again as retrying, then once as exhausted when the retry budget runs out.

          - `BetaManagedAgentsRetryStatusExhausted object`

            This turn is dead and the session returns to idle. Client may send a new prompt. User messages that the agent has not yet read stay queued for a later turn. If the session has `async_tools` enabled, it can stay `running` with no time limit. The client can send a new prompt before it goes idle, which can end open tool calls. It can also go idle with `requires_action` if a tool call still waits on the client.

          - `BetaManagedAgentsRetryStatusTerminal object`

            The session encountered a terminal error and will transition to `terminated` state.

      - `BetaManagedAgentsMediaDownloadFailedErrorObject object`

        The agent went on without an image or document, because its URL could not be downloaded.

        - `type: "media_download_failed_error"`

        - `content_index: number or null`

          The block's zero-based position in that event's `content`. Null when the position is not known.

          format: int32

        - `event_id: string or null`

          The `id` of the event whose `content` holds the block. Null when the event is not known.

        - `message: string`

          Human-readable error description.

        - `retry_status: BetaManagedAgentsRetryStatusRetrying or BetaManagedAgentsRetryStatusExhausted or BetaManagedAgentsRetryStatusTerminal`

          What the client should do next. Always `retrying`: the session keeps running without the content block.

          - `BetaManagedAgentsRetryStatusRetrying object`

            The server is retrying automatically. Client should wait; the same error type may fire again as retrying, then once as exhausted when the retry budget runs out.

          - `BetaManagedAgentsRetryStatusExhausted object`

            This turn is dead and the session returns to idle. Client may send a new prompt. User messages that the agent has not yet read stay queued for a later turn. If the session has `async_tools` enabled, it can stay `running` with no time limit. The client can send a new prompt before it goes idle, which can end open tool calls. It can also go idle with `requires_action` if a tool call still waits on the client.

          - `BetaManagedAgentsRetryStatusTerminal object`

            The session encountered a terminal error and will transition to `terminated` state.

      - `BetaManagedAgentsMediaProcessingFailedErrorObject object`

        The agent went on without an image or document, because its content could not be read.

        - `type: "media_processing_failed_error"`

        - `content_index: number or null`

          The block's zero-based position in that event's `content`. Null when the position is not known.

          format: int32

        - `event_id: string or null`

          The `id` of the event whose `content` holds the block. Null when the event is not known.

        - `message: string`

          Human-readable error description.

        - `retry_status: BetaManagedAgentsRetryStatusRetrying or BetaManagedAgentsRetryStatusExhausted or BetaManagedAgentsRetryStatusTerminal`

          What the client should do next. Always `retrying`: the session keeps running without the content block.

          - `BetaManagedAgentsRetryStatusRetrying object`

            The server is retrying automatically. Client should wait; the same error type may fire again as retrying, then once as exhausted when the retry budget runs out.

          - `BetaManagedAgentsRetryStatusExhausted object`

            This turn is dead and the session returns to idle. Client may send a new prompt. User messages that the agent has not yet read stay queued for a later turn. If the session has `async_tools` enabled, it can stay `running` with no time limit. The client can send a new prompt before it goes idle, which can end open tool calls. It can also go idle with `requires_action` if a tool call still waits on the client.

          - `BetaManagedAgentsRetryStatusTerminal object`

            The session encountered a terminal error and will transition to `terminated` state.

      - `BetaManagedAgentsImageDimensionsTooLargeErrorObject object`

        The agent went on without an image, because its width or height is over the limit. The limit is lower on a model request with many images.

        - `type: "image_dimensions_too_large_error"`

        - `content_index: number or null`

          The block's zero-based position in that event's `content`. Null when the position is not known.

          format: int32

        - `event_id: string or null`

          The `id` of the event whose `content` holds the block. Null when the event is not known.

        - `message: string`

          Human-readable error description.

        - `retry_status: BetaManagedAgentsRetryStatusRetrying or BetaManagedAgentsRetryStatusExhausted or BetaManagedAgentsRetryStatusTerminal`

          What the client should do next. Always `retrying`: the session keeps running without the content block.

          - `BetaManagedAgentsRetryStatusRetrying object`

            The server is retrying automatically. Client should wait; the same error type may fire again as retrying, then once as exhausted when the retry budget runs out.

          - `BetaManagedAgentsRetryStatusExhausted object`

            This turn is dead and the session returns to idle. Client may send a new prompt. User messages that the agent has not yet read stay queued for a later turn. If the session has `async_tools` enabled, it can stay `running` with no time limit. The client can send a new prompt before it goes idle, which can end open tool calls. It can also go idle with `requires_action` if a tool call still waits on the client.

          - `BetaManagedAgentsRetryStatusTerminal object`

            The session encountered a terminal error and will transition to `terminated` state.

      - `BetaManagedAgentsFileNotFoundErrorObject object`

        The agent went on without an image or document, because its File no longer exists or the session cannot access it.

        - `type: "file_not_found_error"`

        - `content_index: number or null`

          The block's zero-based position in that event's `content`. Null when the position is not known.

          format: int32

        - `event_id: string or null`

          The `id` of the event whose `content` holds the block. Null when the event is not known.

        - `message: string`

          Human-readable error description.

        - `retry_status: BetaManagedAgentsRetryStatusRetrying or BetaManagedAgentsRetryStatusExhausted or BetaManagedAgentsRetryStatusTerminal`

          What the client should do next. Always `retrying`: the session keeps running without the content block.

          - `BetaManagedAgentsRetryStatusRetrying object`

            The server is retrying automatically. Client should wait; the same error type may fire again as retrying, then once as exhausted when the retry budget runs out.

          - `BetaManagedAgentsRetryStatusExhausted object`

            This turn is dead and the session returns to idle. Client may send a new prompt. User messages that the agent has not yet read stay queued for a later turn. If the session has `async_tools` enabled, it can stay `running` with no time limit. The client can send a new prompt before it goes idle, which can end open tool calls. It can also go idle with `requires_action` if a tool call still waits on the client.

          - `BetaManagedAgentsRetryStatusTerminal object`

            The session encountered a terminal error and will transition to `terminated` state.

      - `BetaManagedAgentsMediaRejectedErrorObject object`

        The agent went on without an image or document, because a model request was rejected for a cause that has no type of its own. The image or document may be fine.

        - `type: "media_rejected_error"`

        - `content_index: number or null`

          The block's zero-based position in that event's `content`. Null when the position is not known.

          format: int32

        - `event_id: string or null`

          The `id` of the event whose `content` holds the block. Null when the event is not known.

        - `message: string`

          Human-readable error description.

        - `retry_status: BetaManagedAgentsRetryStatusRetrying or BetaManagedAgentsRetryStatusExhausted or BetaManagedAgentsRetryStatusTerminal`

          What the client should do next. Always `retrying`: the session keeps running without the content block.

          - `BetaManagedAgentsRetryStatusRetrying object`

            The server is retrying automatically. Client should wait; the same error type may fire again as retrying, then once as exhausted when the retry budget runs out.

          - `BetaManagedAgentsRetryStatusExhausted object`

            This turn is dead and the session returns to idle. Client may send a new prompt. User messages that the agent has not yet read stay queued for a later turn. If the session has `async_tools` enabled, it can stay `running` with no time limit. The client can send a new prompt before it goes idle, which can end open tool calls. It can also go idle with `requires_action` if a tool call still waits on the client.

          - `BetaManagedAgentsRetryStatusTerminal object`

            The session encountered a terminal error and will transition to `terminated` state.

    - `processed_at: string`

      Timestamp when the error occurred.

      format: date-time

  - `BetaManagedAgentsSessionStatusRescheduledEvent object`

    Indicates the session is recovering from an error state and is rescheduled for execution.

    - `type: "session.status_rescheduled"`

    - `id: string`

      Unique identifier for this event.

    - `processed_at: string`

      Timestamp of status change.

      format: date-time

  - `BetaManagedAgentsSessionStatusRunningEvent object`

    Indicates the session is actively running and the agent is working.

    - `type: "session.status_running"`

    - `id: string`

      Unique identifier for this event.

    - `processed_at: string`

      Timestamp of status change.

      format: date-time

  - `BetaManagedAgentsSessionStatusIdleEvent object`

    Indicates the agent has paused and is awaiting user input.

    - `type: "session.status_idle"`

    - `id: string`

      Unique identifier for this event.

    - `processed_at: string`

      Timestamp of status change.

      format: date-time

    - `stop_details: BetaManagedAgentsSessionRefusalStopDetails or null`

      Structured information about why the session stopped. `null` when there is nothing more to report.

      - `type: "refusal"`

      - `category: "cyber" or "bio" or "frontier_llm" or 3 more or null`

        The policy category that triggered the refusal, or `null` when there is no named category. New values can be added over time.

        - `"cyber"`

        - `"bio"`

        - `"frontier_llm"`

        - `"reasoning_extraction"`

        - `"general_harms"`

        - `"cryptanalysis"`

      - `explanation: string or null`

        Human-readable explanation of the refusal, or `null` when none is available. The wording can change, so do not parse it.

    - `stop_reason: BetaManagedAgentsSessionEndTurn or BetaManagedAgentsSessionRequiresAction or BetaManagedAgentsSessionRetriesExhausted or 2 more`

      - `BetaManagedAgentsSessionEndTurn object`

        The agent completed its turn naturally and is ready for the next user message.

        - `type: "end_turn"`

      - `BetaManagedAgentsSessionRequiresAction object`

        The agent is idle waiting on one or more blocking user-input events (tool confirmation, custom tool result, etc.). Resolving all of them transitions the session back to running. If the session has `async_tools` enabled, it can also go back to running after some of them are resolved, after an accepted `user.message`, or with no input from the client.

        - `type: "requires_action"`

        - `event_ids: array of string`

          The ids of events the agent is blocked on. Resolving fewer than all re-emits `session.status_idle` with the remainder. If the session has `async_tools` enabled, it can go to `running` first, and the next idle event can list other ids. Several idle events can list the same id, so execute each call only once.

      - `BetaManagedAgentsSessionRetriesExhausted object`

        The turn ended because repeated errors exhausted the retry budget or an error escalated to `retry_status: 'exhausted'`.

        - `type: "retries_exhausted"`

      - `BetaManagedAgentsSessionBudgetReached object`

        The agent stopped because the session's tracked list cost reached its budget, or because its usage includes a model with no list price (which the budget cannot measure). Raise the budget to continue — or, if raising is rejected because a model has no list price, remove the budget.

        - `type: "budget_reached"`

      - `BetaManagedAgentsSessionRefusal object`

        The turn ended because the model's response was refused, for example by a safety classifier.

        - `type: "refusal"`

  - `BetaManagedAgentsSessionStatusTerminatedEvent object`

    Indicates the session has terminated, either due to an error or completion.

    - `type: "session.status_terminated"`

    - `id: string`

      Unique identifier for this event.

    - `processed_at: string`

      Timestamp of status change.

      format: date-time

  - `BetaManagedAgentsSessionThreadCreatedEvent object`

    Emitted when a child thread is created. Written to the parent thread's output stream so clients observing the session see child creation.

    - `type: "session.thread_created"`

    - `id: string`

      Unique identifier for this event.

    - `agent_name: string`

      Name of the callable agent the thread runs.

    - `processed_at: string`

      Timestamp when the thread was created.

      format: date-time

    - `session_thread_id: string`

      Public `sthr_` ID of the newly created thread.

    - `workflow_run_id: string or null`

      Identifier of the workflow run that created the thread, or `null` for any other thread.

  - `BetaManagedAgentsSpanOutcomeEvaluationStartEvent object`

    Emitted when an outcome evaluation cycle begins.

    - `type: "span.outcome_evaluation_start"`

    - `id: string`

      Unique identifier for this event.

    - `iteration: number`

      0-indexed revision cycle. 0 is the first evaluation; 1 is the re-evaluation after the first revision; etc.

      format: int32

    - `outcome_id: string`

      The `outc_` ID of the outcome being evaluated.

    - `processed_at: string`

      Timestamp when outcome evaluation started.

      format: date-time

  - `BetaManagedAgentsSpanOutcomeEvaluationEndEvent object`

    Emitted when an outcome evaluation cycle completes. Carries the verdict and aggregate token usage. A verdict of `needs_revision` means another evaluation cycle follows; `satisfied`, `max_iterations_reached`, `failed`, or `interrupted` are terminal — no further evaluation cycles follow.

    - `type: "span.outcome_evaluation_end"`

    - `id: string`

      Unique identifier for this event.

    - `explanation: string`

      Human-readable explanation of the verdict. For `needs_revision`, describes which criteria failed and why.

    - `iteration: number`

      0-indexed revision cycle, matching the corresponding `span.outcome_evaluation_start`.

      format: int32

    - `outcome_evaluation_start_id: string`

      The id of the corresponding `span.outcome_evaluation_start` event.

    - `outcome_id: string`

      The `outc_` ID of the outcome being evaluated.

    - `processed_at: string`

      Timestamp when outcome evaluation ended.

      format: date-time

    - `result: string`

      Evaluation verdict. 'satisfied': criteria met, session goes idle. 'needs_revision': criteria not met, another revision cycle follows. 'max_iterations_reached': evaluation budget exhausted with criteria still unmet — one final acknowledgment turn follows before the session goes idle, but no further evaluation runs. 'failed': grader determined the rubric does not apply to the deliverables. 'interrupted': user sent an interrupt while evaluation was in progress.

    - `usage: BetaManagedAgentsSpanModelUsage`

      Aggregate token usage for this evaluation cycle. Sums across all grader model requests within the cycle.

      - `cache_creation_input_tokens: number`

        Tokens used to create prompt cache in this request.

        format: int32

      - `cache_read_input_tokens: number`

        Tokens read from prompt cache in this request.

        format: int32

      - `input_tokens: number`

        Input tokens consumed by this request.

        format: int32

      - `output_tokens: number`

        Output tokens generated by this request.

        format: int32

      - `speed: optional "standard" or "fast" or null`

        Inference speed tier this request actually ran at. Mirrors `usage.speed` on /v1/messages. Only present when the fast-mode beta is active.

        - `"standard"`

        - `"fast"`

  - `BetaManagedAgentsSpanModelRequestStartEvent object`

    Emitted when a model request is initiated by the agent.

    - `type: "span.model_request_start"`

    - `id: string`

      Unique identifier for this event.

    - `processed_at: string`

      Timestamp when the model request started.

      format: date-time

  - `BetaManagedAgentsSpanModelRequestEndEvent object`

    Emitted when a model request completes.

    - `type: "span.model_request_end"`

    - `id: string`

      Unique identifier for this event.

    - `is_error: boolean or null`

      Whether the model request resulted in an error.

    - `model_request_start_id: string`

      The id of the corresponding `span.model_request_start` event.

    - `model_usage: BetaManagedAgentsSpanModelUsage`

      Token usage for this model request.

    - `processed_at: string`

      Timestamp when the model request completed.

      format: date-time

  - `BetaManagedAgentsSpanOutcomeEvaluationOngoingEvent object`

    Periodic heartbeat emitted while an outcome evaluation cycle is in progress. Distinguishes 'evaluation is actively running' from 'evaluation is stuck' between the corresponding `span.outcome_evaluation_start` and `span.outcome_evaluation_end` events.

    - `type: "span.outcome_evaluation_ongoing"`

    - `id: string`

      Unique identifier for this event.

    - `iteration: number`

      0-indexed revision cycle, matching the corresponding `span.outcome_evaluation_start`.

      format: int32

    - `outcome_id: string`

      The `outc_` ID of the outcome being evaluated.

    - `processed_at: string`

      Timestamp when this heartbeat was emitted.

      format: date-time

  - `BetaManagedAgentsUserDefineOutcomeEvent object`

    Echo of a `user.define_outcome` input event. Carries the server-generated `outcome_id` that subsequent `span.outcome_evaluation_*` events reference.

    - `type: "user.define_outcome"`

    - `id: string`

      Unique identifier for this event.

    - `description: string`

      What the agent should produce. Copied from the input event.

    - `max_iterations: number or null`

      Evaluate-then-revise cycles before giving up. Default 3, max 20.

      format: int32

    - `outcome_id: string`

      Server-generated `outc_` ID for this outcome. Referenced by `span.outcome_evaluation_*` events and the session's `outcome_evaluations` list.

    - `processed_at: string`

      Timestamp when the outcome was accepted.

      format: date-time

    - `rubric: BetaManagedAgentsFileRubric or BetaManagedAgentsTextRubric`

      How to grade the outcome. File rubrics are currently resolved to their text content; clients should handle both variants.

      - `BetaManagedAgentsFileRubric object`

        Rubric referenced by a file uploaded via the Files API.

        - `type: "file"`

        - `file_id: string`

          ID of the rubric file.

      - `BetaManagedAgentsTextRubric object`

        Rubric content provided inline as text.

        - `type: "text"`

        - `content: string`

          Rubric content. Plain text or markdown — the grader treats it as freeform text.

  - `BetaManagedAgentsSessionDeletedEvent object`

    Emitted when a session has been deleted. Terminates any active event stream — no further events will be emitted for this session.

    - `type: "session.deleted"`

    - `id: string`

      Unique identifier for this event.

    - `processed_at: string`

      Timestamp when the session was deleted.

      format: date-time

  - `BetaManagedAgentsSessionThreadStatusRunningEvent object`

    A session thread has begun executing. Emitted on the thread's own stream and cross-posted to the primary stream for child threads.

    - `type: "session.thread_status_running"`

    - `id: string`

      Unique identifier for this event.

    - `agent_name: string`

      Name of the agent the thread runs.

    - `processed_at: string`

      Timestamp of the status transition.

      format: date-time

    - `session_thread_id: string`

      Public sthr_ ID of the thread that started running.

  - `BetaManagedAgentsSessionThreadStatusIdleEvent object`

    A session thread has yielded and is awaiting input. Emitted on the thread's own stream and cross-posted to the primary stream for child threads.

    - `type: "session.thread_status_idle"`

    - `id: string`

      Unique identifier for this event.

    - `agent_name: string`

      Name of the agent the thread runs.

    - `processed_at: string`

      Timestamp of the status transition.

      format: date-time

    - `session_thread_id: string`

      Public sthr_ ID of the thread that went idle.

    - `stop_details: BetaManagedAgentsSessionRefusalStopDetails or null`

      Structured information about why the thread stopped. `null` when there is nothing more to report.

    - `stop_reason: BetaManagedAgentsSessionEndTurn or BetaManagedAgentsSessionRequiresAction or BetaManagedAgentsSessionRetriesExhausted or 2 more`

      - `BetaManagedAgentsSessionEndTurn object`

        The agent completed its turn naturally and is ready for the next user message.

      - `BetaManagedAgentsSessionRequiresAction object`

        The agent is idle waiting on one or more blocking user-input events (tool confirmation, custom tool result, etc.). Resolving all of them transitions the session back to running. If the session has `async_tools` enabled, it can also go back to running after some of them are resolved, after an accepted `user.message`, or with no input from the client.

      - `BetaManagedAgentsSessionRetriesExhausted object`

        The turn ended because repeated errors exhausted the retry budget or an error escalated to `retry_status: 'exhausted'`.

      - `BetaManagedAgentsSessionBudgetReached object`

        The agent stopped because the session's tracked list cost reached its budget, or because its usage includes a model with no list price (which the budget cannot measure). Raise the budget to continue — or, if raising is rejected because a model has no list price, remove the budget.

      - `BetaManagedAgentsSessionRefusal object`

        The turn ended because the model's response was refused, for example by a safety classifier.

  - `BetaManagedAgentsSessionThreadStatusTerminatedEvent object`

    A session thread has terminated and will accept no further input. Emitted on the thread's own stream and cross-posted to the primary stream for child threads.

    - `type: "session.thread_status_terminated"`

    - `id: string`

      Unique identifier for this event.

    - `agent_name: string`

      Name of the agent the thread runs.

    - `processed_at: string`

      Timestamp of the status transition.

      format: date-time

    - `session_thread_id: string`

      Public sthr_ ID of the thread that terminated.

  - `BetaManagedAgentsUserToolResultEvent object`

    Event sent by the client providing the result of an agent-toolset tool execution. Only valid on `self_hosted` environments, where sandbox-routed tools are executed by the client rather than the server.

    - `type: "user.tool_result"`

    - `id: string`

      Unique identifier for this event.

    - `tool_use_id: string`

      The id of the `agent.tool_use` event this result corresponds to, which can be found in the last `session.status_idle` [event's](https://platform.claude.com/docs/en/api/beta/sessions/events/list?sdk=http#beta_managed_agents_session_requires_action.event_ids) `stop_reason.event_ids` field. If the session has `async_tools` enabled, the session may never enter the idle state, so watch for `agent.tool_use` events and not session status. Run a call only if its `evaluated_permission` is `allow`, or after a `user.tool_confirmation` allows it.

    - `content: optional array of BetaManagedAgentsTextBlock or BetaManagedAgentsImageBlock or BetaManagedAgentsDocumentBlock or BetaManagedAgentsSearchResultBlock`

      The result content returned by the tool.

      - `BetaManagedAgentsTextBlock object`

        Regular text content.

      - `BetaManagedAgentsImageBlock object`

        Image content specified directly as base64 data or as a reference via a URL.

      - `BetaManagedAgentsDocumentBlock object`

        Document content, either specified directly as base64 data, as text, or as a reference via a URL.

      - `BetaManagedAgentsSearchResultBlock object`

        A block containing a web search result.

    - `is_error: optional boolean or null`

      Whether the tool execution resulted in an error.

    - `processed_at: optional string or null`

      Timestamp when this result was processed.

      format: date-time

    - `session_thread_id: optional string or null`

      Set by the server to the subagent thread this result was routed to. Omitted when it was routed to the primary thread.

  - `BetaManagedAgentsSessionThreadStatusRescheduledEvent object`

    A session thread hit a transient error and is retrying automatically. Emitted on the thread's own stream and cross-posted to the primary stream for child threads.

    - `type: "session.thread_status_rescheduled"`

    - `id: string`

      Unique identifier for this event.

    - `agent_name: string`

      Name of the agent the thread runs.

    - `processed_at: string`

      Timestamp of the status transition.

      format: date-time

    - `session_thread_id: string`

      Public sthr_ ID of the thread that is retrying.

  - `BetaManagedAgentsSessionUpdatedEvent object`

    Emitted when an UpdateSession request changed at least one field. Carries only the fields that changed; absent fields were not part of the update. The new configuration applies from the next turn.

    - `type: "session.updated"`

    - `id: string`

      Unique identifier for this event.

    - `processed_at: string`

      Timestamp when the update was applied.

      format: date-time

    - `agent: optional BetaManagedAgentsSessionAgent or null`

      The session's effective agent configuration after the update. Present only when the update changed `agent` (tools or mcp_servers); when present it is the full materialised snapshot, not a diff.

      - `type: "agent"`

      - `id: string`

      - `description: string or null`

      - `execution_identity: BetaManagedAgentsExecutionIdentity`

        Execution principal snapshotted from the agent at session creation. Always present; `{"type": "service_account"}` when runs carry no customer-named principal.

        - `BetaManagedAgentsAWSRoleExecutionIdentity object`

          An AWS IAM role principal as returned in API responses.

          - `type: "aws_role"`

          - `role_arn: string`

            The IAM role's ARN.

        - `BetaManagedAgentsServiceAccountExecutionIdentity object`

          The Anthropic-managed service account as returned in API responses.

          - `type: "service_account"`

      - `mcp_servers: array of BetaManagedAgentsMCPServerURLDefinition`

        - `type: "url"`

        - `name: string`

        - `url: string`

      - `model: BetaManagedAgentsModelConfig`

        Model identifier and configuration.

        - `id: BetaManagedAgentsModel`

          The model that will power your agent.

          See [models](https://docs.anthropic.com/en/docs/models-overview) for additional details and options.

          - `"claude-opus-5-6"`

            Powerful intelligence for coding, knowledge work, and long-running agents

          - `"claude-sonnet-5-6"`

            Efficient model for coding and agents

          - `"claude-fable-5-2"`

            Built for the most ambitious work in coding, enterprise workflows, and the sciences

          - `"claude-haiku-5-5"`

            Fastest model for high-volume, real-time tasks

          - `"claude-sonnet-5-5"`

            Efficient model for coding and agents

          - `"claude-opus-5-5"`

            Powerful intelligence for coding, knowledge work, and long-running agents

          - `"claude-fable-5-1"`

            Frontier intelligence for ambitious tasks across coding, scientific discovery, and enterprise workflows

          - `"claude-sonnet-5"`

            Efficient model for coding and agents

          - `"claude-fable-5"`

            Next generation of intelligence for the hardest knowledge work and coding problems

          - `"claude-opus-5"`

            Powerful intelligence for long-running agents and coding

          - `"claude-opus-4-8"`

            Powerful intelligence for long-running agents and coding

          - `"claude-opus-4-7"`

            Powerful intelligence for long-running agents and coding

          - `"claude-opus-4-6"`

            Powerful intelligence for long-running agents and coding

          - `"claude-sonnet-4-6"`

            Best combination of speed and intelligence

          - `"claude-haiku-4-5"`

          - `"claude-haiku-4-5-20251001"`

          - `"claude-opus-4-5"`

            **Deprecated**: Will reach end-of-life on January 22, 2027. Please migrate to claude-opus-5-5. Visit https://docs.anthropic.com/en/docs/resources/model-deprecations for more information.

            Powerful intelligence for long-running agents and coding

          - `"claude-opus-4-5-20251101"`

            **Deprecated**: Will reach end-of-life on January 22, 2027. Please migrate to claude-opus-5-5. Visit https://docs.anthropic.com/en/docs/resources/model-deprecations for more information.

            Powerful intelligence for long-running agents and coding

          - `string`

        - `effort: optional BetaManagedAgentsEffortLow or BetaManagedAgentsEffortMedium or BetaManagedAgentsEffortHigh or 2 more`

          How hard Claude works on each inference call. One of `low`, `medium`, `high`, `xhigh`, `max`. Always present; resolved to the per-model default at save time when not supplied.

          - `BetaManagedAgentsEffortLow object`

            Low effort. Favors latency over reasoning depth.

            - `type: "low"`

          - `BetaManagedAgentsEffortMedium object`

            Medium effort. Balances latency and reasoning depth.

            - `type: "medium"`

          - `BetaManagedAgentsEffortHigh object`

            High effort. Favors reasoning depth.

            - `type: "high"`

          - `BetaManagedAgentsEffortXHigh object`

            Extra-high effort. Not all models accept this level.

            - `type: "xhigh"`

          - `BetaManagedAgentsEffortMax object`

            Maximum effort. Favors reasoning depth over latency.

            - `type: "max"`

        - `inference_geo: optional string`

          Geographic region for model inference. When unset, requests fall through to the workspace's default_inference_geo.

        - `speed: optional "standard" or "fast"`

          Inference speed mode. `fast` provides significantly faster output token generation at premium pricing. Defaults to `standard`. Not all models support `fast`; invalid combinations are rejected at create time.

          - `"standard"`

          - `"fast"`

      - `multiagent: BetaManagedAgentsSessionMultiagent or null`

        Resolved multiagent orchestration configuration. Null when the agent is single-threaded.

        - `BetaManagedAgentsSessionMultiagentCoordinator object`

          Resolved coordinator topology with full agent definitions for each roster member.

          - `type: "coordinator"`

          - `agents: array of BetaManagedAgentsSessionThreadAgent or BetaManagedAgentsAdvisor`

            Full `agent` definitions the coordinator may spawn as session threads.

            - `BetaManagedAgentsSessionThreadAgent object`

              Resolved `agent` definition for a single `session_thread`. Snapshot of the agent at thread creation time. The multiagent roster is not repeated here; read it from `Session.agent`.

              - `type: "agent"`

              - `id: string`

              - `description: string or null`

              - `execution_identity: BetaManagedAgentsExecutionIdentity`

                Execution principal snapshotted from the agent at session creation. Always present; `{"type": "service_account"}` when runs carry no customer-named principal.

              - `mcp_servers: array of BetaManagedAgentsMCPServerURLDefinition`

                - `type: "url"`

                - `name: string`

                - `url: string`

              - `model: BetaManagedAgentsModelConfig`

                Model identifier and configuration.

              - `name: string`

              - `skills: array of BetaManagedAgentsAnthropicSkill or BetaManagedAgentsCustomSkill`

                - `BetaManagedAgentsAnthropicSkill object`

                  A resolved Anthropic-managed skill.

                  - `type: "anthropic"`

                  - `skill_id: string`

                  - `version: string`

                - `BetaManagedAgentsCustomSkill object`

                  A resolved user-created custom skill.

                  - `type: "custom"`

                  - `skill_id: string`

                  - `version: string`

              - `system: string or null`

              - `tools: array of BetaManagedAgentsAgentToolset20260401 or BetaManagedAgentsMCPToolset or BetaManagedAgentsCustomTool`

                - `BetaManagedAgentsAgentToolset20260401 object`

                  - `type: "agent_toolset_20260401"`

                  - `configs: array of BetaManagedAgentsAgentToolConfig`

                    - `BetaManagedAgentsBashToolConfig object`

                      Configuration for the bash tool.

                      - `type: "bash"`

                      - `enabled: boolean`

                      - `name: "bash"`

                      - `permission_policy: BetaManagedAgentsAlwaysAllowPolicy or BetaManagedAgentsAlwaysAskPolicy or BetaManagedAgentsAutoPolicy`

                        Permission policy for tool execution.

                        - `BetaManagedAgentsAlwaysAllowPolicy object`

                          Tool calls are automatically approved without user confirmation.

                          - `type: "always_allow"`

                        - `BetaManagedAgentsAlwaysAskPolicy object`

                          Tool calls require user confirmation before execution.

                          - `type: "always_ask"`

                        - `BetaManagedAgentsAutoPolicy object`

                          The server decides each tool call individually: it judges, from the tool, its input, and the session content so far, whether the call is safe to execute or high-risk, and evaluates it to allow when judged safe and to deny when judged high-risk. A call the server cannot reach a judgement on evaluates to ask, or for some causes to deny, for example when the organization is out of credits or has reached a spend limit.

                          - `type: "auto"`

                    - `BetaManagedAgentsEditToolConfig object`

                      Configuration for the edit tool.

                      - `type: "edit"`

                      - `enabled: boolean`

                      - `name: "edit"`

                      - `permission_policy: BetaManagedAgentsAlwaysAllowPolicy or BetaManagedAgentsAlwaysAskPolicy or BetaManagedAgentsAutoPolicy`

                        Permission policy for tool execution.

                        - `BetaManagedAgentsAlwaysAllowPolicy object`

                          Tool calls are automatically approved without user confirmation.

                        - `BetaManagedAgentsAlwaysAskPolicy object`

                          Tool calls require user confirmation before execution.

                        - `BetaManagedAgentsAutoPolicy object`

                          The server decides each tool call individually: it judges, from the tool, its input, and the session content so far, whether the call is safe to execute or high-risk, and evaluates it to allow when judged safe and to deny when judged high-risk. A call the server cannot reach a judgement on evaluates to ask, or for some causes to deny, for example when the organization is out of credits or has reached a spend limit.

                    - `BetaManagedAgentsReadToolConfig object`

                      Configuration for the read tool.

                      - `type: "read"`

                      - `enabled: boolean`

                      - `name: "read"`

                      - `permission_policy: BetaManagedAgentsAlwaysAllowPolicy or BetaManagedAgentsAlwaysAskPolicy or BetaManagedAgentsAutoPolicy`

                        Permission policy for tool execution.

                        - `BetaManagedAgentsAlwaysAllowPolicy object`

                          Tool calls are automatically approved without user confirmation.

                        - `BetaManagedAgentsAlwaysAskPolicy object`

                          Tool calls require user confirmation before execution.

                        - `BetaManagedAgentsAutoPolicy object`

                          The server decides each tool call individually: it judges, from the tool, its input, and the session content so far, whether the call is safe to execute or high-risk, and evaluates it to allow when judged safe and to deny when judged high-risk. A call the server cannot reach a judgement on evaluates to ask, or for some causes to deny, for example when the organization is out of credits or has reached a spend limit.

                    - `BetaManagedAgentsWriteToolConfig object`

                      Configuration for the write tool.

                      - `type: "write"`

                      - `enabled: boolean`

                      - `name: "write"`

                      - `permission_policy: BetaManagedAgentsAlwaysAllowPolicy or BetaManagedAgentsAlwaysAskPolicy or BetaManagedAgentsAutoPolicy`

                        Permission policy for tool execution.

                        - `BetaManagedAgentsAlwaysAllowPolicy object`

                          Tool calls are automatically approved without user confirmation.

                        - `BetaManagedAgentsAlwaysAskPolicy object`

                          Tool calls require user confirmation before execution.

                        - `BetaManagedAgentsAutoPolicy object`

                          The server decides each tool call individually: it judges, from the tool, its input, and the session content so far, whether the call is safe to execute or high-risk, and evaluates it to allow when judged safe and to deny when judged high-risk. A call the server cannot reach a judgement on evaluates to ask, or for some causes to deny, for example when the organization is out of credits or has reached a spend limit.

                    - `BetaManagedAgentsGlobToolConfig object`

                      Configuration for the glob tool.

                      - `type: "glob"`

                      - `enabled: boolean`

                      - `name: "glob"`

                      - `permission_policy: BetaManagedAgentsAlwaysAllowPolicy or BetaManagedAgentsAlwaysAskPolicy or BetaManagedAgentsAutoPolicy`

                        Permission policy for tool execution.

                        - `BetaManagedAgentsAlwaysAllowPolicy object`

                          Tool calls are automatically approved without user confirmation.

                        - `BetaManagedAgentsAlwaysAskPolicy object`

                          Tool calls require user confirmation before execution.

                        - `BetaManagedAgentsAutoPolicy object`

                          The server decides each tool call individually: it judges, from the tool, its input, and the session content so far, whether the call is safe to execute or high-risk, and evaluates it to allow when judged safe and to deny when judged high-risk. A call the server cannot reach a judgement on evaluates to ask, or for some causes to deny, for example when the organization is out of credits or has reached a spend limit.

                    - `BetaManagedAgentsGrepToolConfig object`

                      Configuration for the grep tool.

                      - `type: "grep"`

                      - `enabled: boolean`

                      - `name: "grep"`

                      - `permission_policy: BetaManagedAgentsAlwaysAllowPolicy or BetaManagedAgentsAlwaysAskPolicy or BetaManagedAgentsAutoPolicy`

                        Permission policy for tool execution.

                        - `BetaManagedAgentsAlwaysAllowPolicy object`

                          Tool calls are automatically approved without user confirmation.

                        - `BetaManagedAgentsAlwaysAskPolicy object`

                          Tool calls require user confirmation before execution.

                        - `BetaManagedAgentsAutoPolicy object`

                          The server decides each tool call individually: it judges, from the tool, its input, and the session content so far, whether the call is safe to execute or high-risk, and evaluates it to allow when judged safe and to deny when judged high-risk. A call the server cannot reach a judgement on evaluates to ask, or for some causes to deny, for example when the organization is out of credits or has reached a spend limit.

                    - `BetaManagedAgentsWebFetchToolConfig object`

                      Configuration for the web_fetch tool.

                      - `type: "web_fetch"`

                      - `enabled: boolean`

                      - `name: "web_fetch"`

                      - `permission_policy: BetaManagedAgentsAlwaysAllowPolicy or BetaManagedAgentsAlwaysAskPolicy or BetaManagedAgentsAutoPolicy`

                        Permission policy for tool execution.

                        - `BetaManagedAgentsAlwaysAllowPolicy object`

                          Tool calls are automatically approved without user confirmation.

                        - `BetaManagedAgentsAlwaysAskPolicy object`

                          Tool calls require user confirmation before execution.

                        - `BetaManagedAgentsAutoPolicy object`

                          The server decides each tool call individually: it judges, from the tool, its input, and the session content so far, whether the call is safe to execute or high-risk, and evaluates it to allow when judged safe and to deny when judged high-risk. A call the server cannot reach a judgement on evaluates to ask, or for some causes to deny, for example when the organization is out of credits or has reached a spend limit.

                      - `url_sources: BetaManagedAgentsWebFetchURLSources or null`

                        Which sources contribute URLs the tool may fetch, always in the object form. Null when not set, which allows every source.

                        - `client_tool_results: BetaManagedAgentsWebFetchURLSourceToolFilter or null`

                          Which custom tools' results contribute URLs that may be fetched. Null when not set, which allows every custom tool's results.

                          - `BetaManagedAgentsWebFetchURLSourceAll object`

                            Every URL from this source may be fetched. This is the default.

                            - `type: "all"`

                          - `BetaManagedAgentsWebFetchURLSourceNone object`

                            This source contributes no URLs that may be fetched.

                            - `type: "none"`

                          - `BetaManagedAgentsWebFetchURLSourceOnly object`

                            Only the named tools' results contribute URLs that may be fetched.

                            - `type: "only"`

                            - `tools: array of BetaManagedAgentsWebFetchURLSourceToolReference`

                              The tools whose results contribute. Between 1 and 128 entries, each with a different name. An empty list is rejected; use "none" to allow no tool's results.

                              - `type: "tool_reference"`

                                Must be "tool_reference".

                              - `name: string`

                                Name of the tool. Compared exactly, so upper and lower case letters are different.

                                minLength: 1, maxLength: 128

                          - `BetaManagedAgentsWebFetchURLSourceExcept object`

                            Every tool's results contribute URLs that may be fetched, except the named tools' results.

                            - `type: "except"`

                            - `tools: array of BetaManagedAgentsWebFetchURLSourceToolReference`

                              The tools whose results do not contribute. Between 1 and 128 entries, each with a different name. An empty list is rejected; use "all" to leave out no tool's results.

                              - `type: "tool_reference"`

                                Must be "tool_reference".

                              - `name: string`

                                Name of the tool. Compared exactly, so upper and lower case letters are different.

                                minLength: 1, maxLength: 128

                        - `server_tool_results: BetaManagedAgentsWebFetchURLSourceToolFilter or null`

                          Which of the web_search and web_fetch tools' results contribute URLs that may be fetched. Null when not set, which allows both.

                        - `user_input: BetaManagedAgentsWebFetchURLSourceUserInput or null`

                          Whether URLs in the text of user messages may be fetched. Null when not set, which allows them.

                          - `BetaManagedAgentsWebFetchURLSourceAll object`

                            Every URL from this source may be fetched. This is the default.

                          - `BetaManagedAgentsWebFetchURLSourceNone object`

                            This source contributes no URLs that may be fetched.

                      - `allowed_domains: optional array of string`

                      - `blocked_domains: optional array of string`

                      - `max_content_tokens: optional number or null`

                        format: int32

                    - `BetaManagedAgentsWebSearchToolConfig object`

                      Configuration for the web_search tool.

                      - `type: "web_search"`

                      - `enabled: boolean`

                      - `name: "web_search"`

                      - `permission_policy: BetaManagedAgentsAlwaysAllowPolicy or BetaManagedAgentsAlwaysAskPolicy or BetaManagedAgentsAutoPolicy`

                        Permission policy for tool execution.

                        - `BetaManagedAgentsAlwaysAllowPolicy object`

                          Tool calls are automatically approved without user confirmation.

                        - `BetaManagedAgentsAlwaysAskPolicy object`

                          Tool calls require user confirmation before execution.

                        - `BetaManagedAgentsAutoPolicy object`

                          The server decides each tool call individually: it judges, from the tool, its input, and the session content so far, whether the call is safe to execute or high-risk, and evaluates it to allow when judged safe and to deny when judged high-risk. A call the server cannot reach a judgement on evaluates to ask, or for some causes to deny, for example when the organization is out of credits or has reached a spend limit.

                      - `allowed_domains: optional array of string`

                      - `blocked_domains: optional array of string`

                      - `user_location: optional BetaManagedAgentsUserLocation or null`

                        Approximate user location for search result localization.

                        - `type: "approximate"`

                          Location precision. Only "approximate" is supported.

                        - `city: optional string or null`

                          City name.

                          minLength: 1, maxLength: 255

                        - `country: optional string or null`

                          Two-letter ISO 3166-1 country code, uppercase.

                          pattern: ^[A-Z]{2}$

                        - `region: optional string or null`

                          Region or state name.

                          minLength: 1, maxLength: 255

                        - `timezone: optional string or null`

                          IANA timezone identifier, e.g. "America/Los_Angeles".

                          minLength: 1, maxLength: 255

                  - `default_config: BetaManagedAgentsAgentToolsetDefaultConfig`

                    Resolved default configuration for agent tools.

                    - `enabled: boolean`

                    - `permission_policy: BetaManagedAgentsAlwaysAllowPolicy or BetaManagedAgentsAlwaysAskPolicy or BetaManagedAgentsAutoPolicy`

                      Permission policy for tool execution.

                      - `BetaManagedAgentsAlwaysAllowPolicy object`

                        Tool calls are automatically approved without user confirmation.

                      - `BetaManagedAgentsAlwaysAskPolicy object`

                        Tool calls require user confirmation before execution.

                      - `BetaManagedAgentsAutoPolicy object`

                        The server decides each tool call individually: it judges, from the tool, its input, and the session content so far, whether the call is safe to execute or high-risk, and evaluates it to allow when judged safe and to deny when judged high-risk. A call the server cannot reach a judgement on evaluates to ask, or for some causes to deny, for example when the organization is out of credits or has reached a spend limit.

                - `BetaManagedAgentsMCPToolset object`

                  - `type: "mcp_toolset"`

                  - `configs: array of BetaManagedAgentsMCPToolConfig`

                    - `enabled: boolean`

                    - `name: string`

                    - `permission_policy: BetaManagedAgentsAlwaysAllowPolicy or BetaManagedAgentsAlwaysAskPolicy or BetaManagedAgentsAutoPolicy`

                      Permission policy for tool execution.

                      - `BetaManagedAgentsAlwaysAllowPolicy object`

                        Tool calls are automatically approved without user confirmation.

                      - `BetaManagedAgentsAlwaysAskPolicy object`

                        Tool calls require user confirmation before execution.

                      - `BetaManagedAgentsAutoPolicy object`

                        The server decides each tool call individually: it judges, from the tool, its input, and the session content so far, whether the call is safe to execute or high-risk, and evaluates it to allow when judged safe and to deny when judged high-risk. A call the server cannot reach a judgement on evaluates to ask, or for some causes to deny, for example when the organization is out of credits or has reached a spend limit.

                  - `default_config: BetaManagedAgentsMCPToolsetDefaultConfig`

                    Resolved default configuration for all tools from an MCP server.

                    - `enabled: boolean`

                    - `permission_policy: BetaManagedAgentsAlwaysAllowPolicy or BetaManagedAgentsAlwaysAskPolicy or BetaManagedAgentsAutoPolicy`

                      Permission policy for tool execution.

                      - `BetaManagedAgentsAlwaysAllowPolicy object`

                        Tool calls are automatically approved without user confirmation.

                      - `BetaManagedAgentsAlwaysAskPolicy object`

                        Tool calls require user confirmation before execution.

                      - `BetaManagedAgentsAutoPolicy object`

                        The server decides each tool call individually: it judges, from the tool, its input, and the session content so far, whether the call is safe to execute or high-risk, and evaluates it to allow when judged safe and to deny when judged high-risk. A call the server cannot reach a judgement on evaluates to ask, or for some causes to deny, for example when the organization is out of credits or has reached a spend limit.

                  - `mcp_server_name: string`

                - `BetaManagedAgentsCustomTool object`

                  A custom tool as returned in API responses.

                  - `type: "custom"`

                  - `description: string`

                  - `input_schema: BetaManagedAgentsCustomToolInputSchema`

                    JSON Schema for custom tool input parameters.

                    - `type: "object"`

                    - `properties: optional map[unknown] or null`

                    - `required: optional array of string or null`

                  - `name: string`

                  - `permission_policy: optional BetaManagedAgentsAlwaysAllowPolicy or BetaManagedAgentsAlwaysAskPolicy or BetaManagedAgentsAutoPolicy`

                    Permission policy for this tool. Can be absent when none was set, which means always_allow.

                    - `BetaManagedAgentsAlwaysAllowPolicy object`

                      Tool calls are automatically approved without user confirmation.

                    - `BetaManagedAgentsAlwaysAskPolicy object`

                      Tool calls require user confirmation before execution.

                    - `BetaManagedAgentsAutoPolicy object`

                      The server decides each tool call individually: it judges, from the tool, its input, and the session content so far, whether the call is safe to execute or high-risk, and evaluates it to allow when judged safe and to deny when judged high-risk. A call the server cannot reach a judgement on evaluates to ask, or for some causes to deny, for example when the organization is out of credits or has reached a spend limit.

              - `version: number`

                format: int32

            - `BetaManagedAgentsAdvisor object`

              Platform advisor roster entry: a model the session's primary thread may consult mid-turn.

              - `type: "advisor"`

              - `model: string`

                The advisor model id.

        - `BetaManagedAgentsSessionMultiagent20261001 object`

          Resolved multiagent configuration with three members, as copied to the `session` at creation.

          - `type: "multiagent_20261001"`

          - `advisor: BetaManagedAgentsMultiagentAdvisor`

            Whether the session's primary thread can consult an advisor model.

            - `BetaManagedAgentsMultiagentAdvisorEnabled object`

              The session's primary thread can consult `model` mid-turn.

              - `type: "enabled"`

              - `model: string`

                The advisor model id.

            - `BetaManagedAgentsMultiagentAdvisorDisabled object`

              The agent has no advisor.

              - `type: "disabled"`

          - `subagents: BetaManagedAgentsSessionMultiagentSubagents`

            Whether the agent can spawn session threads.

            - `BetaManagedAgentsSessionMultiagentSubagentsEnabled object`

              The agent can spawn session threads.

              - `type: "enabled"`

              - `inline_agents: BetaManagedAgentsMultiagentInlineAgents`

                Whether the agent can define inline agents, which are not saved, when it spawns session threads.

                - `BetaManagedAgentsMultiagentInlineAgentsEnabled object`

                  The agent can define inline agents.

                  - `type: "enabled"`

                - `BetaManagedAgentsMultiagentInlineAgentsDisabled object`

                  The agent cannot define inline agents.

                  - `type: "disabled"`

              - `predefined_agents: array of BetaManagedAgentsSessionThreadAgent`

                Full `agent` definitions of the predefined agents, which are saved agents that this agent can spawn as session threads.

                - `type: "agent"`

                - `id: string`

                - `description: string or null`

                - `execution_identity: BetaManagedAgentsExecutionIdentity`

                  Execution principal snapshotted from the agent at session creation. Always present; `{"type": "service_account"}` when runs carry no customer-named principal.

                - `mcp_servers: array of BetaManagedAgentsMCPServerURLDefinition`

                - `model: BetaManagedAgentsModelConfig`

                  Model identifier and configuration.

                - `name: string`

                - `skills: array of BetaManagedAgentsAnthropicSkill or BetaManagedAgentsCustomSkill`

                - `system: string or null`

                - `tools: array of BetaManagedAgentsAgentToolset20260401 or BetaManagedAgentsMCPToolset or BetaManagedAgentsCustomTool`

                - `version: number`

                  format: int32

            - `BetaManagedAgentsMultiagentSubagentsDisabled object`

              The agent cannot spawn session threads.

              - `type: "disabled"`

          - `workflows: BetaManagedAgentsSessionMultiagentWorkflows`

            Whether the agent can start workflow runs.

            - `BetaManagedAgentsSessionMultiagentWorkflowsEnabled object`

              The agent can start workflow runs.

              - `type: "enabled"`

              - `inline_agents: BetaManagedAgentsMultiagentInlineAgents`

                Whether a run's plan can define inline agents, which are not saved.

              - `predefined_agents: array of BetaManagedAgentsSessionThreadAgent`

                Full `agent` definitions of the predefined agents, which are saved agents that a run's plan can use.

                - `type: "agent"`

                - `id: string`

                - `description: string or null`

                - `execution_identity: BetaManagedAgentsExecutionIdentity`

                  Execution principal snapshotted from the agent at session creation. Always present; `{"type": "service_account"}` when runs carry no customer-named principal.

                - `mcp_servers: array of BetaManagedAgentsMCPServerURLDefinition`

                - `model: BetaManagedAgentsModelConfig`

                  Model identifier and configuration.

                - `name: string`

                - `skills: array of BetaManagedAgentsAnthropicSkill or BetaManagedAgentsCustomSkill`

                - `system: string or null`

                - `tools: array of BetaManagedAgentsAgentToolset20260401 or BetaManagedAgentsMCPToolset or BetaManagedAgentsCustomTool`

                - `version: number`

                  format: int32

            - `BetaManagedAgentsMultiagentWorkflowsDisabled object`

              The agent cannot start workflow runs.

              - `type: "disabled"`

      - `name: string`

      - `skills: array of BetaManagedAgentsAnthropicSkill or BetaManagedAgentsCustomSkill`

        - `BetaManagedAgentsAnthropicSkill object`

          A resolved Anthropic-managed skill.

        - `BetaManagedAgentsCustomSkill object`

          A resolved user-created custom skill.

      - `system: string or null`

      - `tools: array of BetaManagedAgentsAgentToolset20260401 or BetaManagedAgentsMCPToolset or BetaManagedAgentsCustomTool`

        - `BetaManagedAgentsAgentToolset20260401 object`

        - `BetaManagedAgentsMCPToolset object`

        - `BetaManagedAgentsCustomTool object`

          A custom tool as returned in API responses.

      - `version: number`

        format: int32

    - `budget: optional BetaManagedAgentsBudgetLimit or null`

      The session's budget after the update: the new budget when set or replaced, or null when the update removed it. Present only when the update changed the budget.

      - `type: "limit"`

      - `max_list_cost: BetaMonetaryAmount`

        Maximum list cost the session may accrue. List price is used regardless of any negotiated discount, so the cap fires at or before the actual charge.

        - `amount: string`

          Amount in minor units of the currency, as an integer decimal string with no leading zeros: "2500" is $25.00 and "50" is fifty cents. A string rather than a number so no float rounding is ever applied.

          maxLength: 19, pattern: ^(0|[1-9]\d*)$

        - `currency: BetaCurrency`

          Uppercase ISO-4217 currency code. `USD` is the only currency currently supported; the accepted set is closed and grows only when a new currency is priced.

    - `metadata: optional map[string]`

      The session's full metadata bag after the update. Present when the update set non-empty metadata; absent when metadata was unchanged or cleared to empty.

    - `title: optional string or null`

      The session's new title. Present only when the update changed it.

  - `BetaManagedAgentsSystemMessageEvent object`

    A mid-conversation system message event. Carries system-role content that is appended to the session as a `role: "system"` turn.

    - `type: "system.message"`

    - `id: string`

      Unique identifier for this event.

    - `content: array of BetaManagedAgentsSystemContentBlock`

      System content blocks. Text-only.

      - `type: "text"`

      - `text: string`

        The text content.

        minLength: 1

    - `processed_at: optional string or null`

      Timestamp when this system message was processed.

      format: date-time

  - `BetaManagedAgentsSessionUsageEvent object`

    Periodic snapshot of the session's cumulative usage and tracked list cost.

    - `type: "session.usage"`

    - `id: string`

      Unique identifier for this event.

    - `processed_at: string`

      Timestamp when the snapshot was taken.

      format: date-time

    - `usage: BetaManagedAgentsSessionUsageSnapshot`

      The session's cumulative usage at the snapshot time.

      - `active_seconds: optional number`

        Cumulative time in seconds during which the session had at least one thread in running status. Overlapping activity from concurrent threads is counted once. This is the duration the session's runtime cost is priced on.

        format: double

      - `cache_creation: optional BetaManagedAgentsCacheCreationUsage`

        Tokens used to create prompt cache entries, broken down by cache TTL.

        - `ephemeral_1h_input_tokens: optional number`

          Tokens used to create 1-hour ephemeral cache entries.

          format: int64

        - `ephemeral_5m_input_tokens: optional number`

          Tokens used to create 5-minute ephemeral cache entries.

          format: int64

      - `cache_read_input_tokens: optional number`

        Total tokens read from prompt cache.

        format: int64

      - `input_tokens: optional number`

        Total input tokens consumed across all turns.

        format: int64

      - `list_cost: optional BetaMonetaryAmount`

        Cumulative list cost of the session across all turns, priced at public list rates.

      - `output_tokens: optional number`

        Total output tokens generated across all turns.

        format: int64

      - `server_tool_use: optional BetaManagedAgentsServerToolUsage`

        Cumulative server-executed tool usage across all turns.

        - `web_fetch_requests: optional number`

          Number of server-executed web fetch requests.

          format: int32

        - `web_search_requests: optional number`

          Number of server-executed web search requests.

          format: int32

    - `budget: optional BetaManagedAgentsBudgetLimit or null`

      The session's configured budget at the snapshot time, or null when the session has no budget.

  - `BetaManagedAgentsWorkflowRunCreatedEvent object`

    A workflow run was created. A workflow run is background work that the session's agent starts. Emitted once per run, before the run's other `workflow_run.*` events.

    - `type: "workflow_run.created"`

    - `id: string`

      Unique identifier for this event.

    - `description: string or null`

      Description that the agent gave the run, passed on as written, or `null` if it gave none.

    - `name: string`

      Name that the agent gave the run, passed on as written, or a name that the server assigned.

    - `phases: array of BetaManagedAgentsWorkflowRunPhase`

      The phases that the run's plan declares, in the plan's order. Can be empty.

      - `id: string`

        Unique identifier for the phase.

      - `description: string or null`

        Description that the agent gave the phase, passed on as written, or `null` if it gave none.

      - `name: string`

        Name that the agent gave the phase, passed on as written.

    - `processed_at: string`

      Timestamp when this event was processed.

      format: date-time

    - `workflow_run_id: string`

      Identifier of the run. The same value is on all of the run's `workflow_run.*` events.

  - `BetaManagedAgentsWorkflowRunStatusEndedEvent object`

    A workflow run ended. Emitted once per run, as the last of the run's `workflow_run.*` events.

    - `type: "workflow_run.status_ended"`

    - `id: string`

      Unique identifier for this event.

    - `processed_at: string`

      Timestamp when this event was processed.

      format: date-time

    - `result: BetaManagedAgentsWorkflowRunResult`

      How the run ended.

      - `BetaManagedAgentsWorkflowRunResultCompleted object`

        The run's plan, a program that the agent wrote, finished. This does not say whether the work succeeded.

        - `type: "completed"`

      - `BetaManagedAgentsWorkflowRunResultErrorObject object`

        The run failed or reached its time limit.

        - `type: "error"`

        - `error: BetaManagedAgentsWorkflowRunErrorObject`

          Why the run did not finish.

          - `BetaManagedAgentsTimeoutWorkflowRunErrorObject object`

            The run reached its time limit.

            - `type: "timeout_error"`

            - `message: string`

              Short explanation written by the server. It never contains content from the run or its agents.

          - `BetaManagedAgentsProgramWorkflowRunErrorObject object`

            The plan, a program that the agent wrote, failed, or the server refused it.

            - `type: "program_error"`

            - `message: string`

              Short explanation written by the server. It never contains content from the run or its agents.

          - `BetaManagedAgentsUnknownWorkflowRunErrorObject object`

            A failure that has no type of its own.

            - `type: "unknown_error"`

            - `message: string`

              Short explanation written by the server. It never contains content from the run or its agents.

          - `BetaManagedAgentsThreadLimitWorkflowRunErrorObject object`

            The run exceeded the limit on the number of threads that a run can create.

            - `type: "thread_limit_error"`

            - `message: string`

              Short explanation written by the server. It never contains content from the run or its agents.

          - `BetaManagedAgentsMaxWorkflowRunsWorkflowRunErrorObject object`

            No run was created, because the session was at its limit of open workflow runs, which are runs that have not ended. Only `workflow_run.error` carries this type.

            - `type: "max_workflow_runs_error"`

            - `message: string`

              Short explanation written by the server. It never contains content from the run or its agents.

      - `BetaManagedAgentsWorkflowRunResultStopped object`

        The agent stopped the run.

        - `type: "stopped"`

    - `workflow_run_id: string`

      Identifier of the run. The same value is on all of the run's `workflow_run.*` events.

  - `BetaManagedAgentsWorkflowRunPhaseStartedEvent object`

    A workflow run's plan entered a phase.

    - `type: "workflow_run.phase_started"`

    - `id: string`

      Unique identifier for this event.

    - `processed_at: string`

      Timestamp when this event was processed.

      format: date-time

    - `workflow_run_id: string`

      Identifier of the run. The same value is on all of the run's `workflow_run.*` events.

    - `workflow_run_phase_id: string`

      Identifier of the phase, as in `phases` on the run's `workflow_run.created` event.

  - `BetaManagedAgentsWorkflowRunPhaseEndedEvent object`

    A workflow run's plan left a phase, or the run's end closed it. Emitted once for every `workflow_run.phase_started` event, before the run's `workflow_run.status_ended` event. The event does not say whether the plan finished the phase's work, or why it left.

    - `type: "workflow_run.phase_ended"`

    - `id: string`

      Unique identifier for this event.

    - `phase_started_id: string`

      Identifier of the `workflow_run.phase_started` event that opened the phase.

    - `processed_at: string`

      Timestamp when this event was processed.

      format: date-time

    - `workflow_run_id: string`

      Identifier of the run. The same value is on all of the run's `workflow_run.*` events.

    - `workflow_run_phase_id: string`

      Identifier of the phase, as in `phases` on the run's `workflow_run.created` event.

  - `BetaManagedAgentsWorkflowRunStatusRunningEvent object`

    A workflow run is running. Emitted when the run starts to execute, and each time it resumes after being idle. A run that starts idle emits `workflow_run.status_idle` first.

    - `type: "workflow_run.status_running"`

    - `id: string`

      Unique identifier for this event.

    - `processed_at: string`

      Timestamp when this event was processed.

      format: date-time

    - `workflow_run_id: string`

      Identifier of the run. The same value is on all of the run's `workflow_run.*` events.

  - `BetaManagedAgentsWorkflowRunStatusIdleEvent object`

    A workflow run is idle. Emitted each time the run goes idle, whatever the cause. If the run ends while idle, no `workflow_run.status_running` comes between this event and its `workflow_run.status_ended`.

    - `type: "workflow_run.status_idle"`

    - `id: string`

      Unique identifier for this event.

    - `processed_at: string`

      Timestamp when this event was processed.

      format: date-time

    - `workflow_run_id: string`

      Identifier of the run. The same value is on all of the run's `workflow_run.*` events.

  - `BetaManagedAgentsWorkflowRunErrorEvent object`

    A workflow run met an error, or an error kept a run from being created. A run that ends with a `result.type` of `error` emits this event before its `workflow_run.status_ended`, with the same `error`.

    - `type: "workflow_run.error"`

    - `id: string`

      Unique identifier for this event.

    - `error: BetaManagedAgentsWorkflowRunErrorObject`

      Why the run did not finish, or was not created.

    - `processed_at: string`

      Timestamp when this event was processed.

      format: date-time

    - `workflow_run_id: string or null`

      Identifier of the run that met the error, or `null` when the error kept a run from being created.

- `next_page: optional string or null`

  Opaque cursor for the next page. Null when no more results.

#### Example

```bash
curl https://api.anthropic.com/v1/sessions/$SESSION_ID/threads/$THREAD_ID/events \
    -H 'anthropic-version: 2026-10-21' \
    -H 'anthropic-beta: managed-agents-2026-04-01' \
    -H "Authorization: Bearer $ANTHROPIC_API_KEY"
```

##### Response (200)

```json
{
  "data": [
    {
      "id": "sevt_011CZkZGPp1iBcp4kaQSihUm",
      "content": [
        {
          "text": "Where is my order #1234?",
          "type": "text"
        }
      ],
      "type": "user.message",
      "processed_at": "2026-03-15T10:00:00Z"
    },
    {
      "id": "sevt_011CZkZHPq1jCdq5mbRTjiVn",
      "content": [
        {
          "text": "Let me look up order #1234 for you.",
          "type": "text"
        }
      ],
      "processed_at": "2026-03-15T10:00:00Z",
      "type": "agent.message"
    }
  ],
  "next_page": "page_MjAyNS0wNS0xNFQwMDowMDowMFo="
}
```

#### Example (Claude Platform on AWS)

```bash
curl https://aws-external-anthropic.$AWS_REGION.api.aws/v1/sessions/$SESSION_ID/threads/$THREAD_ID/events \
    -H 'anthropic-version: 2026-10-21' \
    -H 'anthropic-beta: managed-agents-2026-04-01' \
    --aws-sigv4 "aws:amz:$AWS_REGION:aws-external-anthropic" \
    --user "$AWS_ACCESS_KEY_ID:$AWS_SECRET_ACCESS_KEY" \
    -H "x-amz-security-token: $AWS_SESSION_TOKEN" \
    -H "anthropic-workspace-id: $ANTHROPIC_AWS_WORKSPACE_ID"
```

#### Example (Google Cloud, Anthropic managed)

```bash
curl https://claude.googleapis.com/v1/projects/$ANTHROPIC_GOOGLE_CLOUD_PROJECT/locations/global/workspaces/$ANTHROPIC_GOOGLE_CLOUD_WORKSPACE_ID/invoke/v1/sessions/$SESSION_ID/threads/$THREAD_ID/events \
    -H 'anthropic-version: 2026-10-21' \
    -H 'anthropic-beta: managed-agents-2026-04-01' \
    -H "Authorization: Bearer $(gcloud auth application-default print-access-token)"
```

### Stream Session Thread Events

**GET** `/v1/sessions/{session_id}/threads/{thread_id}/stream`

Stream Session Thread Events

#### Path parameters

- `session_id: string`

- `thread_id: string`

#### Query parameters

- `"event_deltas[]": optional array of BetaManagedAgentsDeltaType`

  When set, this connection also receives streaming deltas (`event_start`, `event_delta`) while an event is being produced, before the event itself arrives. Deltas are best-effort; when the final event is produced it carries the complete content. A model request that ends early (an error or interrupt) produces no final event — its terminal `span.model_request_end` closes the preview. Accepts one or more event types to preview and may be repeated: `agent.message` streams `content_delta` fragments; `agent.thinking` is start-only — a signal that the agent has begun extended thinking, concluded by the `agent.thinking` event itself. Only previews of the requested event types are sent.

  - `"agent.message"`

  - `"agent.thinking"`

#### Headers

- `"anthropic-version": optional string`

  The version of the Claude API you want to use.

  Read more about versioning and our version history [here](https://platform.claude.com/docs/en/api/versioning?sdk=http).

- `"anthropic-beta": optional array of AnthropicBeta`

  This endpoint is in beta: requests must send `managed-agents-2026-04-01` in this header.

  - `string`

  - `"computer-use-2024-10-22"`

  - `"computer-use-2025-01-24"`

  - `"output-128k-2025-02-19"`

  - `"mcp-client-2025-04-04"`

  - `"mcp-client-2025-11-20"`

  - `"dev-full-thinking-2025-05-14"`

  - `"interleaved-thinking-2025-05-14"`

  - `"code-execution-2025-05-22"`

  - `"context-1m-2025-08-07"`

  - `"context-management-2025-06-27"`

  - `"model-context-window-exceeded-2025-08-26"`

  - `"fast-mode-2026-02-01"`

  - `"output-300k-2026-03-24"`

  - `"user-profiles-2026-03-24"`

  - `"user-profiles-2026-08-18"`

  - `"user-profiles-2026-09-04"`

  - `"advisor-tool-2026-03-01"`

  - `"managed-agents-2026-04-01"`

  - `"dreaming-2026-04-21"`

  - `"thinking-token-count-2026-05-13"`

  - `"server-side-fallback-2026-06-01"`

  - `"server-side-fallback-2026-07-01"`

  - `"fallback-credit-2026-06-01"`

  - `"fallback-credit-2026-07-01"`

  - `"agent-memory-2026-07-22"`

  - `"mid-conversation-tool-changes-2026-07-01"`

  - `"compact-2026-01-12"`

  - `"computer-use-2025-11-24"`

  - `"mcp-tunnels-2026-06-22"`

  - `"structured-outputs-2025-11-13"`

  - `"task-budgets-2026-03-13"`

  - `"thinking-display-updates-2026-08-18"`

  - `"mid-conversation-output-config-2026-07-01"`

  - `"thinking-binding-controls-2026-08-01"`

  - `"mid-conversation-system-clear-at-2026-08-21"`

  - `"compact-2026-09-04"`

  - `"inline-tools-2026-09-15"`

  - `"mcp-client-2026-09-15"`

  - `"ce-plugins-2026-09-01"`

  - `"spend-limit-reads-2026-09-26"`

  - `"telemetry-destinations-2026-08-11"`

  - `"webhooks-2026-10-07"`

  - `"admin-user-sign-out-2026-10-08"`

  - `"message-threads-2026-08-12"`

  - `"analytics-usage-cost-2026-08-24"`

  - `"experimental-claude-tag-2026-10-21"`

  - `"admin-ip-allowlist-2026-10-22"`

  - `"ce-claude-code-managed-settings-2026-10-06"`

  - `"ce-connectors-2026-09-16"`

  - `"ce-project-tags-2026-10-09"`

  - `"efs-2026-10-01"`

  - `"google-managed-data-controls-2026-09-01"`

  - `"mcp-client-2026-11-21"`

  - `"platform-efs-attestation-2026-11-05"`

  - `"resumption-2026-10-08"`

  - `"thinking-display-titles-2026-12-01"`

  - `"user-profiles-billing-2026-10-01"`

- `"anthropic-workspace-id": optional string`

  Optional header to select the Workspace for this request. The value is a Workspace ID (for example, `wrkspc_011CZkZaBF1tNoB5wlCeusgy`).

  Only needed for credentials that can act on more than one Workspace. A credential that belongs to a specific Workspace may omit it; if sent, it must match that Workspace.

#### Returns

- `BetaManagedAgentsStreamSessionThreadEvents = BetaManagedAgentsUserMessageEvent or BetaManagedAgentsUserInterruptEvent or BetaManagedAgentsUserToolConfirmationEvent or 41 more`

  Server-sent event in a single thread's stream.

  - `BetaManagedAgentsUserMessageEvent object`

    A user message event in the session conversation.

    - `type: "user.message"`

    - `id: string`

      Unique identifier for this event.

    - `content: array of BetaManagedAgentsTextBlock or BetaManagedAgentsImageBlock or BetaManagedAgentsDocumentBlock or BetaManagedAgentsRedactedBlock`

      Array of content blocks comprising the user message.

      - `BetaManagedAgentsTextBlock object`

        Regular text content.

        - `type: "text"`

        - `text: string`

          The text content.

          minLength: 1

      - `BetaManagedAgentsImageBlock object`

        Image content specified directly as base64 data or as a reference via a URL.

        - `type: "image"`

        - `source: BetaManagedAgentsBase64ImageSource or BetaManagedAgentsURLImageSource or BetaManagedAgentsFileImageSource`

          The source of the image data.

          - `BetaManagedAgentsBase64ImageSource object`

            Base64-encoded image data.

            - `type: "base64"`

            - `data: string`

              Base64-encoded image data.

              minLength: 1

            - `media_type: string`

              MIME type of the image (e.g., "image/png", "image/jpeg", "image/gif", "image/webp").

              minLength: 1

          - `BetaManagedAgentsURLImageSource object`

            Image referenced by URL.

            - `type: "url"`

            - `url: string`

              URL of the image to fetch.

              minLength: 1

          - `BetaManagedAgentsFileImageSource object`

            Image referenced by file ID.

            - `type: "file"`

            - `file_id: string`

              ID of a previously uploaded file.

              minLength: 1

      - `BetaManagedAgentsDocumentBlock object`

        Document content, either specified directly as base64 data, as text, or as a reference via a URL.

        - `type: "document"`

        - `source: BetaManagedAgentsBase64DocumentSource or BetaManagedAgentsPlainTextDocumentSource or BetaManagedAgentsURLDocumentSource or BetaManagedAgentsFileDocumentSource`

          The source of the document data.

          - `BetaManagedAgentsBase64DocumentSource object`

            Base64-encoded document data.

            - `type: "base64"`

            - `data: string`

              Base64-encoded document data.

              minLength: 1

            - `media_type: string`

              MIME type of the document (e.g., "application/pdf").

              minLength: 1

          - `BetaManagedAgentsPlainTextDocumentSource object`

            Plain text document content.

            - `type: "text"`

            - `data: string`

              The plain text content.

              minLength: 1

            - `media_type: "text/plain"`

              MIME type of the text content. Must be "text/plain".

          - `BetaManagedAgentsURLDocumentSource object`

            Document referenced by URL.

            - `type: "url"`

            - `url: string`

              URL of the document to fetch.

              minLength: 1

          - `BetaManagedAgentsFileDocumentSource object`

            Document referenced by file ID.

            - `type: "file"`

            - `file_id: string`

              ID of a previously uploaded file.

              minLength: 1

        - `context: optional string or null`

          Additional context about the document for the model.

        - `title: optional string or null`

          The title of the document.

      - `BetaManagedAgentsRedactedBlock object`

        Placeholder for content withheld by Anthropic model policy.

        - `type: "redacted"`

    - `processed_at: optional string or null`

      Timestamp when the agent finished processing this message.

      format: date-time

  - `BetaManagedAgentsUserInterruptEvent object`

    An interrupt event that pauses agent execution and returns control to the user.

    - `type: "user.interrupt"`

    - `id: string`

      Unique identifier for this event.

    - `processed_at: optional string or null`

      Timestamp when the interrupt was processed.

      format: date-time

    - `session_thread_id: optional string or null`

      If absent, interrupts every non-archived thread in a multiagent session (or the primary alone in a single-agent session). If present, interrupts only the named thread.

  - `BetaManagedAgentsUserToolConfirmationEvent object`

    A tool confirmation event that approves or denies a pending tool execution.

    - `type: "user.tool_confirmation"`

    - `id: string`

      Unique identifier for this event.

    - `result: "allow" or "deny"`

      The confirmation result: 'allow' or 'deny'.

      - `"allow"`

      - `"deny"`

    - `tool_use_id: string`

      The id of the `agent.tool_use`, `agent.mcp_tool_use` or `agent.custom_tool_use` event this confirmation answers. That event has `evaluated_permission` `ask`. A `session.status_idle` [event's](https://platform.claude.com/docs/en/api/beta/sessions/events/list?sdk=http#beta_managed_agents_session_requires_action.event_ids) `stop_reason.event_ids` field can also list the id, but that event can come much later, or never.

    - `deny_message: optional string or null`

      Optional message providing context for a 'deny' decision. Only allowed when result is 'deny'.

      maxLength: 10000

    - `processed_at: optional string or null`

      Timestamp when the confirmation was processed.

      format: date-time

    - `session_thread_id: optional string or null`

      Set by the server to the subagent thread this confirmation was routed to. Omitted when it was routed to the primary thread.

  - `BetaManagedAgentsUserCustomToolResultEvent object`

    Event sent by the client providing the result of a custom tool execution.

    - `type: "user.custom_tool_result"`

    - `id: string`

      Unique identifier for this event.

    - `custom_tool_use_id: string`

      The id of the `agent.custom_tool_use` event this result corresponds to. A `session.status_idle` [event's](https://platform.claude.com/docs/en/api/beta/sessions/events/list?sdk=http#beta_managed_agents_session_requires_action.event_ids) `stop_reason.event_ids` field can also list the id, but that event can come much later, or never.

    - `content: optional array of BetaManagedAgentsTextBlock or BetaManagedAgentsImageBlock or BetaManagedAgentsDocumentBlock or BetaManagedAgentsSearchResultBlock`

      The result content returned by the tool.

      - `BetaManagedAgentsTextBlock object`

        Regular text content.

      - `BetaManagedAgentsImageBlock object`

        Image content specified directly as base64 data or as a reference via a URL.

      - `BetaManagedAgentsDocumentBlock object`

        Document content, either specified directly as base64 data, as text, or as a reference via a URL.

      - `BetaManagedAgentsSearchResultBlock object`

        A block containing a web search result.

        - `type: "search_result"`

        - `citations: BetaManagedAgentsSearchResultCitations`

          Citation settings for this search result.

          - `enabled: boolean`

            Whether citations are enabled for this search result.

        - `content: array of BetaManagedAgentsSearchResultContent`

          Array of text content blocks from the search result.

          - `type: "text"`

          - `text: string`

            The text content.

            minLength: 1

        - `source: string`

          The URL source of the search result.

          minLength: 1

        - `title: string`

          The title of the search result.

          minLength: 1

    - `is_error: optional boolean or null`

      Whether the tool execution resulted in an error.

    - `processed_at: optional string or null`

      Timestamp when this result was processed.

      format: date-time

    - `session_thread_id: optional string or null`

      Set by the server to the subagent thread this result was routed to. Omitted when it was routed to the primary thread.

  - `BetaManagedAgentsAgentCustomToolUseEvent object`

    Event emitted when the agent calls a custom tool. When `evaluated_permission` is present, act on it as soon as this event arrives, without waiting for `session.status_idle`: on `allow`, run the tool and send `user.custom_tool_result`; on `ask`, send `user.tool_confirmation`; on `deny`, do not run the tool. The session stays `running` while it has other work to do, so an idle event for this call can come much later, or never. When `evaluated_permission` is absent, no decision is shown and the server may have refused the call: run it only once a `session.status_idle` lists its id in `stop_reason.event_ids`, even if that takes a long time or never happens. In either case, the server can close a call before the client answers it, for example at an interrupt: a result for this event's id that the client did not send then appears on the thread that made the call. The call is then over: do not start the tool, stop it if it is running, and send nothing more for this id.

    - `type: "agent.custom_tool_use"`

    - `id: string`

      Unique identifier for this event.

    - `input: map[unknown]`

      Input parameters for the tool call.

    - `name: string`

      Name of the custom tool being called.

    - `processed_at: string`

      Timestamp when this tool use was processed.

      format: date-time

    - `evaluated_permission: optional BetaManagedAgentsAgentEvaluatedPermission`

      The server's permission decision for this call. allow: the call waits for the client to run the tool and send `user.custom_tool_result`. ask: the call waits for a `user.tool_confirmation` naming this event's id; if the client allows the call, it then runs the tool and sends `user.custom_tool_result` for the same id, and no new `agent.custom_tool_use` event comes for it. deny: the call is not for the client to run; the server closes it with an error result itself, and any result the client sends for this id has no effect. Can be absent, for example on events recorded before custom tools carried a permission policy. An absent value is not a decision, and the server may have refused the call: run such a call only once a `session.status_idle` lists its id in `stop_reason.event_ids`. If `evaluated_permission` is present, do not wait for an idle event.

      - `"allow"`

      - `"ask"`

      - `"deny"`

    - `evaluation: optional BetaManagedAgentsAgentToolEvaluation`

      Which resolved permission_policy produced evaluated_permission: always_allow, always_ask, or auto (with the server's per-invocation judgement). Absent when evaluated_permission is absent, and when the server refused the call before any policy applied (for example, the tool was removed from the session); such a refusal has evaluated_permission deny.

      - `BetaManagedAgentsAgentToolEvaluationAlwaysAllow object`

        The resolved permission_policy was always_allow; accompanies evaluated_permission "allow".

        - `type: "always_allow"`

      - `BetaManagedAgentsAgentToolEvaluationAlwaysAsk object`

        The resolved permission_policy was always_ask; accompanies evaluated_permission "ask".

        - `type: "always_ask"`

      - `BetaManagedAgentsAgentToolEvaluationAuto object`

        The resolved permission_policy was auto: the server judged this invocation individually.

        - `type: "auto"`

        - `evaluated_permission: BetaManagedAgentsAgentAutoEvaluatedPermission`

          The server's judgement for this invocation.

          - `BetaManagedAgentsAgentAutoEvaluatedPermissionAllow object`

            The server judged the invocation safe to execute without client approval.

            - `type: "allow"`

          - `BetaManagedAgentsAgentAutoEvaluatedPermissionAsk object`

            The server reached no judgement; the invocation is held for client approval.

            - `type: "ask"`

            - `reason_code: string`

              The judgement's grounds in registry-bound terms, for client branching and audit rather than end-user display. Open registry; currently "indeterminate" (no judgement was reached). Clients must tolerate values outside this set.

              maxLength: 64

          - `BetaManagedAgentsAgentAutoEvaluatedPermissionDeny object`

            The server judged the invocation high-risk, or reached no judgement and did not hold it for client approval (for example, because the organization is out of credits or has reached a spend limit): it is not executed, and an error tool result is appended in its place.

            - `type: "deny"`

            - `reason_code: string`

              The judgement's grounds in registry-bound terms. Open registry; currently "high_risk" (judged high-risk; the call does not run) and "indeterminate" (no judgement was reached; the call does not run). Clients must tolerate values outside this set.

              maxLength: 64

    - `session_thread_id: optional string or null`

      When set, this event was cross-posted from a subagent's thread to surface its custom tool use on the primary thread's stream. Empty on the thread's own events. Informational only: the server routes the matching `user.custom_tool_result` by `custom_tool_use_id`, so clients do not send it back.

  - `BetaManagedAgentsAgentMessageEvent object`

    An agent response event in the session conversation.

    - `type: "agent.message"`

    - `id: string`

      Unique identifier for this event.

    - `content: array of BetaManagedAgentsTextBlock or BetaManagedAgentsRedactedBlock`

      Array of text blocks comprising the agent response.

      - `BetaManagedAgentsTextBlock object`

        Regular text content.

      - `BetaManagedAgentsRedactedBlock object`

        Placeholder for content withheld by Anthropic model policy.

    - `processed_at: string`

      Timestamp when this response was generated.

      format: date-time

  - `BetaManagedAgentsAgentThinkingEvent object`

    Indicates the agent is making forward progress via extended thinking. A progress signal, not a content carrier.

    - `type: "agent.thinking"`

    - `id: string`

      Unique identifier for this event.

    - `processed_at: string`

      Timestamp when this thinking was produced.

      format: date-time

  - `BetaManagedAgentsAgentMCPToolUseEvent object`

    Event emitted when the agent invokes a tool provided by an MCP server.

    - `type: "agent.mcp_tool_use"`

    - `id: string`

      Unique identifier for this event.

    - `input: map[unknown]`

      Input parameters for the tool call.

    - `mcp_server_name: string`

      Name of the MCP server providing the tool.

    - `name: string`

      Name of the MCP tool being used.

    - `processed_at: string`

      Timestamp when this event was processed.

      format: date-time

    - `evaluated_permission: optional BetaManagedAgentsAgentEvaluatedPermission`

      The evaluated permission policy for this tool invocation.

    - `evaluation: optional BetaManagedAgentsAgentToolEvaluation`

      Which resolved permission_policy produced evaluated_permission: always_allow, always_ask, or auto (with the server's per-invocation judgement). Absent only when the server refused the call before any policy applied (for example, the named tool is not enabled in the session); such a refusal has evaluated_permission deny. An event recorded before this field existed reads as the arm its evaluated_permission implies (always_allow for allow, always_ask for ask).

    - `session_thread_id: optional string or null`

      When set, this event was cross-posted from a subagent's thread to surface its permission request on the primary thread's stream. Empty on the thread's own events. Informational only: the server routes the matching `user.tool_confirmation` by `tool_use_id`, so clients do not send it back.

  - `BetaManagedAgentsAgentMCPToolResultEvent object`

    Event representing the result of an MCP tool execution.

    - `type: "agent.mcp_tool_result"`

    - `id: string`

      Unique identifier for this event.

    - `mcp_tool_use_id: string`

      The id of the `agent.mcp_tool_use` event this result corresponds to.

    - `processed_at: string`

      Timestamp when this event was processed.

      format: date-time

    - `content: optional array of BetaManagedAgentsTextBlock or BetaManagedAgentsImageBlock or BetaManagedAgentsDocumentBlock or BetaManagedAgentsSearchResultBlock`

      The result content returned by the tool.

      - `BetaManagedAgentsTextBlock object`

        Regular text content.

      - `BetaManagedAgentsImageBlock object`

        Image content specified directly as base64 data or as a reference via a URL.

      - `BetaManagedAgentsDocumentBlock object`

        Document content, either specified directly as base64 data, as text, or as a reference via a URL.

      - `BetaManagedAgentsSearchResultBlock object`

        A block containing a web search result.

    - `is_error: optional boolean or null`

      Whether the tool execution resulted in an error.

  - `BetaManagedAgentsAgentToolUseEvent object`

    Event emitted when the agent invokes a built-in agent tool.

    - `type: "agent.tool_use"`

    - `id: string`

      Unique identifier for this event.

    - `input: map[unknown]`

      Input parameters for the tool call.

    - `name: string`

      Name of the agent tool being used.

    - `processed_at: string`

      Timestamp when this event was processed.

      format: date-time

    - `evaluated_permission: optional BetaManagedAgentsAgentEvaluatedPermission`

      The evaluated permission policy for this tool invocation.

    - `evaluation: optional BetaManagedAgentsAgentToolEvaluation`

      Which resolved permission_policy produced evaluated_permission: always_allow, always_ask, or auto (with the server's per-invocation judgement). Absent only when the server refused the call before any policy applied (for example, the named tool is not enabled in the session); such a refusal has evaluated_permission deny. An event recorded before this field existed reads as the arm its evaluated_permission implies (always_allow for allow, always_ask for ask).

    - `session_thread_id: optional string or null`

      When set, this event was cross-posted from a subagent's thread to surface its permission request on the primary thread's stream. Empty on the thread's own events. Informational only: the server routes the matching `user.tool_confirmation` or `user.tool_result` by `tool_use_id`, so clients do not send it back.

  - `BetaManagedAgentsAgentToolResultEvent object`

    Event representing the result of an agent tool execution.

    - `type: "agent.tool_result"`

    - `id: string`

      Unique identifier for this event.

    - `processed_at: string`

      Timestamp when this event was processed.

      format: date-time

    - `tool_use_id: string`

      The id of the `agent.tool_use` event this result corresponds to.

    - `content: optional array of BetaManagedAgentsTextBlock or BetaManagedAgentsImageBlock or BetaManagedAgentsDocumentBlock or BetaManagedAgentsSearchResultBlock`

      The result content returned by the tool.

      - `BetaManagedAgentsTextBlock object`

        Regular text content.

      - `BetaManagedAgentsImageBlock object`

        Image content specified directly as base64 data or as a reference via a URL.

      - `BetaManagedAgentsDocumentBlock object`

        Document content, either specified directly as base64 data, as text, or as a reference via a URL.

      - `BetaManagedAgentsSearchResultBlock object`

        A block containing a web search result.

    - `is_error: optional boolean or null`

      Whether the tool execution resulted in an error.

  - `BetaManagedAgentsAgentThreadMessageReceivedEvent object`

    Delivery event written to the target thread's input stream when an agent-to-agent message arrives.

    - `type: "agent.thread_message_received"`

    - `id: string`

      Unique identifier for this event.

    - `content: array of BetaManagedAgentsTextBlock or BetaManagedAgentsImageBlock or BetaManagedAgentsDocumentBlock or BetaManagedAgentsRedactedBlock`

      Message content blocks.

      - `BetaManagedAgentsTextBlock object`

        Regular text content.

      - `BetaManagedAgentsImageBlock object`

        Image content specified directly as base64 data or as a reference via a URL.

      - `BetaManagedAgentsDocumentBlock object`

        Document content, either specified directly as base64 data, as text, or as a reference via a URL.

      - `BetaManagedAgentsRedactedBlock object`

        Placeholder for content withheld by Anthropic model policy.

    - `from_session_thread_id: string`

      Public `sthr_` ID of the thread that sent the message.

    - `processed_at: string`

      Timestamp when the message was received.

      format: date-time

    - `from_agent_name: optional string or null`

      Name of the callable agent this message came from. Absent when received from the primary agent.

  - `BetaManagedAgentsAgentThreadMessageSentEvent object`

    Observability event emitted to the sender's output stream when an agent-to-agent message is sent.

    - `type: "agent.thread_message_sent"`

    - `id: string`

      Unique identifier for this event.

    - `content: array of BetaManagedAgentsTextBlock or BetaManagedAgentsImageBlock or BetaManagedAgentsDocumentBlock or BetaManagedAgentsRedactedBlock`

      Message content blocks.

      - `BetaManagedAgentsTextBlock object`

        Regular text content.

      - `BetaManagedAgentsImageBlock object`

        Image content specified directly as base64 data or as a reference via a URL.

      - `BetaManagedAgentsDocumentBlock object`

        Document content, either specified directly as base64 data, as text, or as a reference via a URL.

      - `BetaManagedAgentsRedactedBlock object`

        Placeholder for content withheld by Anthropic model policy.

    - `processed_at: string`

      Timestamp when the message was sent.

      format: date-time

    - `to_session_thread_id: string`

      Public `sthr_` ID of the thread the message was sent to.

    - `to_agent_name: optional string or null`

      Name of the callable agent this message was sent to. Absent when sent to the primary agent.

  - `BetaManagedAgentsAgentThreadContextCompactedEvent object`

    Indicates that context compaction (summarization) occurred during the session.

    - `type: "agent.thread_context_compacted"`

    - `id: string`

      Unique identifier for this event.

    - `processed_at: string`

      Timestamp when compaction was processed.

      format: date-time

  - `BetaManagedAgentsSessionErrorEvent object`

    An error event indicating a problem occurred during session execution.

    - `type: "session.error"`

    - `id: string`

      Unique identifier for this event.

    - `error: BetaManagedAgentsUnknownErrorObject or BetaManagedAgentsModelOverloadedErrorObject or BetaManagedAgentsModelRateLimitedErrorObject or 17 more`

      - `BetaManagedAgentsUnknownErrorObject object`

        An unknown or unexpected error occurred during session execution. A fallback variant; clients that don't recognize a new error code can match on `retry_status` and `message` alone.

        - `type: "unknown_error"`

        - `message: string`

          Human-readable error description.

        - `retry_status: BetaManagedAgentsRetryStatusRetrying or BetaManagedAgentsRetryStatusExhausted or BetaManagedAgentsRetryStatusTerminal`

          What the client should do next.

          - `BetaManagedAgentsRetryStatusRetrying object`

            The server is retrying automatically. Client should wait; the same error type may fire again as retrying, then once as exhausted when the retry budget runs out.

            - `type: "retrying"`

          - `BetaManagedAgentsRetryStatusExhausted object`

            This turn is dead and the session returns to idle. Client may send a new prompt. User messages that the agent has not yet read stay queued for a later turn. If the session has `async_tools` enabled, it can stay `running` with no time limit. The client can send a new prompt before it goes idle, which can end open tool calls. It can also go idle with `requires_action` if a tool call still waits on the client.

            - `type: "exhausted"`

          - `BetaManagedAgentsRetryStatusTerminal object`

            The session encountered a terminal error and will transition to `terminated` state.

            - `type: "terminal"`

      - `BetaManagedAgentsModelOverloadedErrorObject object`

        The model is currently overloaded. Emitted after automatic retries are exhausted.

        - `type: "model_overloaded_error"`

        - `message: string`

          Human-readable error description.

        - `retry_status: BetaManagedAgentsRetryStatusRetrying or BetaManagedAgentsRetryStatusExhausted or BetaManagedAgentsRetryStatusTerminal`

          What the client should do next.

          - `BetaManagedAgentsRetryStatusRetrying object`

            The server is retrying automatically. Client should wait; the same error type may fire again as retrying, then once as exhausted when the retry budget runs out.

          - `BetaManagedAgentsRetryStatusExhausted object`

            This turn is dead and the session returns to idle. Client may send a new prompt. User messages that the agent has not yet read stay queued for a later turn. If the session has `async_tools` enabled, it can stay `running` with no time limit. The client can send a new prompt before it goes idle, which can end open tool calls. It can also go idle with `requires_action` if a tool call still waits on the client.

          - `BetaManagedAgentsRetryStatusTerminal object`

            The session encountered a terminal error and will transition to `terminated` state.

      - `BetaManagedAgentsModelRateLimitedErrorObject object`

        The model request was rate-limited.

        - `type: "model_rate_limited_error"`

        - `message: string`

          Human-readable error description.

        - `retry_status: BetaManagedAgentsRetryStatusRetrying or BetaManagedAgentsRetryStatusExhausted or BetaManagedAgentsRetryStatusTerminal`

          What the client should do next.

          - `BetaManagedAgentsRetryStatusRetrying object`

            The server is retrying automatically. Client should wait; the same error type may fire again as retrying, then once as exhausted when the retry budget runs out.

          - `BetaManagedAgentsRetryStatusExhausted object`

            This turn is dead and the session returns to idle. Client may send a new prompt. User messages that the agent has not yet read stay queued for a later turn. If the session has `async_tools` enabled, it can stay `running` with no time limit. The client can send a new prompt before it goes idle, which can end open tool calls. It can also go idle with `requires_action` if a tool call still waits on the client.

          - `BetaManagedAgentsRetryStatusTerminal object`

            The session encountered a terminal error and will transition to `terminated` state.

      - `BetaManagedAgentsModelRequestFailedErrorObject object`

        A model request failed for a reason other than overload or rate-limiting.

        - `type: "model_request_failed_error"`

        - `message: string`

          Human-readable error description.

        - `retry_status: BetaManagedAgentsRetryStatusRetrying or BetaManagedAgentsRetryStatusExhausted or BetaManagedAgentsRetryStatusTerminal`

          What the client should do next.

          - `BetaManagedAgentsRetryStatusRetrying object`

            The server is retrying automatically. Client should wait; the same error type may fire again as retrying, then once as exhausted when the retry budget runs out.

          - `BetaManagedAgentsRetryStatusExhausted object`

            This turn is dead and the session returns to idle. Client may send a new prompt. User messages that the agent has not yet read stay queued for a later turn. If the session has `async_tools` enabled, it can stay `running` with no time limit. The client can send a new prompt before it goes idle, which can end open tool calls. It can also go idle with `requires_action` if a tool call still waits on the client.

          - `BetaManagedAgentsRetryStatusTerminal object`

            The session encountered a terminal error and will transition to `terminated` state.

      - `BetaManagedAgentsMCPConnectionFailedErrorObject object`

        Failed to connect to an MCP server.

        - `type: "mcp_connection_failed_error"`

        - `mcp_server_name: string`

          Name of the MCP server that failed to connect.

        - `message: string`

          Human-readable error description.

        - `retry_status: BetaManagedAgentsRetryStatusRetrying or BetaManagedAgentsRetryStatusExhausted or BetaManagedAgentsRetryStatusTerminal`

          What the client should do next.

          - `BetaManagedAgentsRetryStatusRetrying object`

            The server is retrying automatically. Client should wait; the same error type may fire again as retrying, then once as exhausted when the retry budget runs out.

          - `BetaManagedAgentsRetryStatusExhausted object`

            This turn is dead and the session returns to idle. Client may send a new prompt. User messages that the agent has not yet read stay queued for a later turn. If the session has `async_tools` enabled, it can stay `running` with no time limit. The client can send a new prompt before it goes idle, which can end open tool calls. It can also go idle with `requires_action` if a tool call still waits on the client.

          - `BetaManagedAgentsRetryStatusTerminal object`

            The session encountered a terminal error and will transition to `terminated` state.

      - `BetaManagedAgentsMCPAuthenticationFailedErrorObject object`

        Authentication to an MCP server failed.

        - `type: "mcp_authentication_failed_error"`

        - `mcp_server_name: string`

          Name of the MCP server that failed authentication.

        - `message: string`

          Human-readable error description.

        - `retry_status: BetaManagedAgentsRetryStatusRetrying or BetaManagedAgentsRetryStatusExhausted or BetaManagedAgentsRetryStatusTerminal`

          What the client should do next.

          - `BetaManagedAgentsRetryStatusRetrying object`

            The server is retrying automatically. Client should wait; the same error type may fire again as retrying, then once as exhausted when the retry budget runs out.

          - `BetaManagedAgentsRetryStatusExhausted object`

            This turn is dead and the session returns to idle. Client may send a new prompt. User messages that the agent has not yet read stay queued for a later turn. If the session has `async_tools` enabled, it can stay `running` with no time limit. The client can send a new prompt before it goes idle, which can end open tool calls. It can also go idle with `requires_action` if a tool call still waits on the client.

          - `BetaManagedAgentsRetryStatusTerminal object`

            The session encountered a terminal error and will transition to `terminated` state.

      - `BetaManagedAgentsBillingErrorObject object`

        The caller's organization or workspace cannot make model requests — out of credits or spend limit reached. Retrying with the same credentials will not succeed; the caller must resolve the billing state.

        - `type: "billing_error"`

        - `message: string`

          Human-readable error description.

        - `retry_status: BetaManagedAgentsRetryStatusRetrying or BetaManagedAgentsRetryStatusExhausted or BetaManagedAgentsRetryStatusTerminal`

          What the client should do next.

          - `BetaManagedAgentsRetryStatusRetrying object`

            The server is retrying automatically. Client should wait; the same error type may fire again as retrying, then once as exhausted when the retry budget runs out.

          - `BetaManagedAgentsRetryStatusExhausted object`

            This turn is dead and the session returns to idle. Client may send a new prompt. User messages that the agent has not yet read stay queued for a later turn. If the session has `async_tools` enabled, it can stay `running` with no time limit. The client can send a new prompt before it goes idle, which can end open tool calls. It can also go idle with `requires_action` if a tool call still waits on the client.

          - `BetaManagedAgentsRetryStatusTerminal object`

            The session encountered a terminal error and will transition to `terminated` state.

      - `BetaManagedAgentsCredentialHostUnreachableErrorObject object`

        An `environment_variable` credential's `auth.networking.allowed_hosts` includes a host the environment's network policy does not permit.

        - `type: "credential_host_unreachable_error"`

        - `credential_id: string`

          ID of the affected credential.

        - `message: string`

          Human-readable error description.

        - `retry_status: BetaManagedAgentsRetryStatusRetrying or BetaManagedAgentsRetryStatusExhausted or BetaManagedAgentsRetryStatusTerminal`

          What the client should do next.

          - `BetaManagedAgentsRetryStatusRetrying object`

            The server is retrying automatically. Client should wait; the same error type may fire again as retrying, then once as exhausted when the retry budget runs out.

          - `BetaManagedAgentsRetryStatusExhausted object`

            This turn is dead and the session returns to idle. Client may send a new prompt. User messages that the agent has not yet read stay queued for a later turn. If the session has `async_tools` enabled, it can stay `running` with no time limit. The client can send a new prompt before it goes idle, which can end open tool calls. It can also go idle with `requires_action` if a tool call still waits on the client.

          - `BetaManagedAgentsRetryStatusTerminal object`

            The session encountered a terminal error and will transition to `terminated` state.

        - `vault_id: string`

          ID of the vault containing the affected credential.

      - `BetaManagedAgentsToolUseLimitReachedErrorObject object`

        The turn stopped at one of two limits on tool use, not because a request failed. One limit is on tool-use rounds (one model response that calls tools, plus running those tools, is one round). The other is on model responses in a row that each request a single tool call and are cut off by the model's output or context limit before the call is complete. None of those calls runs. `message` states the limit that applied. The thread goes idle with `stop_reason: retries_exhausted` (a child thread then terminates); the next `user.message` starts a new turn. If the session has `async_tools` enabled, the thread can stay `running` first. It can also go idle with `requires_action`, without terminating, if a tool call still waits on the client.

        - `type: "tool_use_limit_reached_error"`

        - `message: string`

          Human-readable error description.

        - `retry_status: BetaManagedAgentsRetryStatusRetrying or BetaManagedAgentsRetryStatusExhausted or BetaManagedAgentsRetryStatusTerminal`

          What the client should do next.

          - `BetaManagedAgentsRetryStatusRetrying object`

            The server is retrying automatically. Client should wait; the same error type may fire again as retrying, then once as exhausted when the retry budget runs out.

          - `BetaManagedAgentsRetryStatusExhausted object`

            This turn is dead and the session returns to idle. Client may send a new prompt. User messages that the agent has not yet read stay queued for a later turn. If the session has `async_tools` enabled, it can stay `running` with no time limit. The client can send a new prompt before it goes idle, which can end open tool calls. It can also go idle with `requires_action` if a tool call still waits on the client.

          - `BetaManagedAgentsRetryStatusTerminal object`

            The session encountered a terminal error and will transition to `terminated` state.

      - `BetaManagedAgentsCompactionLimitReachedErrorObject object`

        The turn stopped because the context was compacted the maximum number of times in a row without the model producing a message or a tool call, not because a request failed. The thread goes idle with `stop_reason: retries_exhausted` (a child thread then terminates); the next `user.message` starts a new turn. If the session has `async_tools` enabled, the thread can stay `running` first. It can also go idle with `requires_action`, without terminating, if a tool call still waits on the client.

        - `type: "compaction_limit_reached_error"`

        - `message: string`

          Human-readable error description.

        - `retry_status: BetaManagedAgentsRetryStatusRetrying or BetaManagedAgentsRetryStatusExhausted or BetaManagedAgentsRetryStatusTerminal`

          What the client should do next.

          - `BetaManagedAgentsRetryStatusRetrying object`

            The server is retrying automatically. Client should wait; the same error type may fire again as retrying, then once as exhausted when the retry budget runs out.

          - `BetaManagedAgentsRetryStatusExhausted object`

            This turn is dead and the session returns to idle. Client may send a new prompt. User messages that the agent has not yet read stay queued for a later turn. If the session has `async_tools` enabled, it can stay `running` with no time limit. The client can send a new prompt before it goes idle, which can end open tool calls. It can also go idle with `requires_action` if a tool call still waits on the client.

          - `BetaManagedAgentsRetryStatusTerminal object`

            The session encountered a terminal error and will transition to `terminated` state.

      - `BetaManagedAgentsRepositoryAuthenticationErrorObject object`

        The repository host rejected the credentials, or required credentials and received none.

        - `type: "repository_authentication_error"`

        - `message: string`

          Human-readable error description.

        - `repository_url: string or null`

          URL of the repository that could not be cloned. Null when it could not be identified.

        - `retry_status: BetaManagedAgentsRetryStatusRetrying or BetaManagedAgentsRetryStatusExhausted or BetaManagedAgentsRetryStatusTerminal`

          What the client should do next. Always `retrying`: the session keeps running without the repository.

          - `BetaManagedAgentsRetryStatusRetrying object`

            The server is retrying automatically. Client should wait; the same error type may fire again as retrying, then once as exhausted when the retry budget runs out.

          - `BetaManagedAgentsRetryStatusExhausted object`

            This turn is dead and the session returns to idle. Client may send a new prompt. User messages that the agent has not yet read stay queued for a later turn. If the session has `async_tools` enabled, it can stay `running` with no time limit. The client can send a new prompt before it goes idle, which can end open tool calls. It can also go idle with `requires_action` if a tool call still waits on the client.

          - `BetaManagedAgentsRetryStatusTerminal object`

            The session encountered a terminal error and will transition to `terminated` state.

      - `BetaManagedAgentsRepositoryForbiddenErrorObject object`

        The repository host refused access to the repository.

        - `type: "repository_forbidden_error"`

        - `message: string`

          Human-readable error description.

        - `repository_url: string or null`

          URL of the repository that could not be cloned. Null when it could not be identified.

        - `retry_status: BetaManagedAgentsRetryStatusRetrying or BetaManagedAgentsRetryStatusExhausted or BetaManagedAgentsRetryStatusTerminal`

          What the client should do next. Always `retrying`: the session keeps running without the repository.

          - `BetaManagedAgentsRetryStatusRetrying object`

            The server is retrying automatically. Client should wait; the same error type may fire again as retrying, then once as exhausted when the retry budget runs out.

          - `BetaManagedAgentsRetryStatusExhausted object`

            This turn is dead and the session returns to idle. Client may send a new prompt. User messages that the agent has not yet read stay queued for a later turn. If the session has `async_tools` enabled, it can stay `running` with no time limit. The client can send a new prompt before it goes idle, which can end open tool calls. It can also go idle with `requires_action` if a tool call still waits on the client.

          - `BetaManagedAgentsRetryStatusTerminal object`

            The session encountered a terminal error and will transition to `terminated` state.

      - `BetaManagedAgentsRepositoryNotFoundErrorObject object`

        The repository host reported the repository as not found.

        - `type: "repository_not_found_error"`

        - `message: string`

          Human-readable error description.

        - `repository_url: string or null`

          URL of the repository that could not be cloned. Null when it could not be identified.

        - `retry_status: BetaManagedAgentsRetryStatusRetrying or BetaManagedAgentsRetryStatusExhausted or BetaManagedAgentsRetryStatusTerminal`

          What the client should do next. Always `retrying`: the session keeps running without the repository.

          - `BetaManagedAgentsRetryStatusRetrying object`

            The server is retrying automatically. Client should wait; the same error type may fire again as retrying, then once as exhausted when the retry budget runs out.

          - `BetaManagedAgentsRetryStatusExhausted object`

            This turn is dead and the session returns to idle. Client may send a new prompt. User messages that the agent has not yet read stay queued for a later turn. If the session has `async_tools` enabled, it can stay `running` with no time limit. The client can send a new prompt before it goes idle, which can end open tool calls. It can also go idle with `requires_action` if a tool call still waits on the client.

          - `BetaManagedAgentsRetryStatusTerminal object`

            The session encountered a terminal error and will transition to `terminated` state.

      - `BetaManagedAgentsRepositoryCheckoutErrorObject object`

        The requested branch or commit does not exist in the repository.

        - `type: "repository_checkout_error"`

        - `message: string`

          Human-readable error description.

        - `repository_url: string or null`

          URL of the repository that could not be cloned. Null when it could not be identified.

        - `retry_status: BetaManagedAgentsRetryStatusRetrying or BetaManagedAgentsRetryStatusExhausted or BetaManagedAgentsRetryStatusTerminal`

          What the client should do next. Always `retrying`: the session keeps running without the repository.

          - `BetaManagedAgentsRetryStatusRetrying object`

            The server is retrying automatically. Client should wait; the same error type may fire again as retrying, then once as exhausted when the retry budget runs out.

          - `BetaManagedAgentsRetryStatusExhausted object`

            This turn is dead and the session returns to idle. Client may send a new prompt. User messages that the agent has not yet read stay queued for a later turn. If the session has `async_tools` enabled, it can stay `running` with no time limit. The client can send a new prompt before it goes idle, which can end open tool calls. It can also go idle with `requires_action` if a tool call still waits on the client.

          - `BetaManagedAgentsRetryStatusTerminal object`

            The session encountered a terminal error and will transition to `terminated` state.

      - `BetaManagedAgentsRepositoryCloneErrorObject object`

        The repository could not be cloned.

        - `type: "repository_clone_error"`

        - `message: string`

          Human-readable error description.

        - `repository_url: string or null`

          URL of the repository that could not be cloned. Null when it could not be identified.

        - `retry_status: BetaManagedAgentsRetryStatusRetrying or BetaManagedAgentsRetryStatusExhausted or BetaManagedAgentsRetryStatusTerminal`

          What the client should do next. Always `retrying`: the session keeps running without the repository.

          - `BetaManagedAgentsRetryStatusRetrying object`

            The server is retrying automatically. Client should wait; the same error type may fire again as retrying, then once as exhausted when the retry budget runs out.

          - `BetaManagedAgentsRetryStatusExhausted object`

            This turn is dead and the session returns to idle. Client may send a new prompt. User messages that the agent has not yet read stay queued for a later turn. If the session has `async_tools` enabled, it can stay `running` with no time limit. The client can send a new prompt before it goes idle, which can end open tool calls. It can also go idle with `requires_action` if a tool call still waits on the client.

          - `BetaManagedAgentsRetryStatusTerminal object`

            The session encountered a terminal error and will transition to `terminated` state.

      - `BetaManagedAgentsMediaDownloadFailedErrorObject object`

        The agent went on without an image or document, because its URL could not be downloaded.

        - `type: "media_download_failed_error"`

        - `content_index: number or null`

          The block's zero-based position in that event's `content`. Null when the position is not known.

          format: int32

        - `event_id: string or null`

          The `id` of the event whose `content` holds the block. Null when the event is not known.

        - `message: string`

          Human-readable error description.

        - `retry_status: BetaManagedAgentsRetryStatusRetrying or BetaManagedAgentsRetryStatusExhausted or BetaManagedAgentsRetryStatusTerminal`

          What the client should do next. Always `retrying`: the session keeps running without the content block.

          - `BetaManagedAgentsRetryStatusRetrying object`

            The server is retrying automatically. Client should wait; the same error type may fire again as retrying, then once as exhausted when the retry budget runs out.

          - `BetaManagedAgentsRetryStatusExhausted object`

            This turn is dead and the session returns to idle. Client may send a new prompt. User messages that the agent has not yet read stay queued for a later turn. If the session has `async_tools` enabled, it can stay `running` with no time limit. The client can send a new prompt before it goes idle, which can end open tool calls. It can also go idle with `requires_action` if a tool call still waits on the client.

          - `BetaManagedAgentsRetryStatusTerminal object`

            The session encountered a terminal error and will transition to `terminated` state.

      - `BetaManagedAgentsMediaProcessingFailedErrorObject object`

        The agent went on without an image or document, because its content could not be read.

        - `type: "media_processing_failed_error"`

        - `content_index: number or null`

          The block's zero-based position in that event's `content`. Null when the position is not known.

          format: int32

        - `event_id: string or null`

          The `id` of the event whose `content` holds the block. Null when the event is not known.

        - `message: string`

          Human-readable error description.

        - `retry_status: BetaManagedAgentsRetryStatusRetrying or BetaManagedAgentsRetryStatusExhausted or BetaManagedAgentsRetryStatusTerminal`

          What the client should do next. Always `retrying`: the session keeps running without the content block.

          - `BetaManagedAgentsRetryStatusRetrying object`

            The server is retrying automatically. Client should wait; the same error type may fire again as retrying, then once as exhausted when the retry budget runs out.

          - `BetaManagedAgentsRetryStatusExhausted object`

            This turn is dead and the session returns to idle. Client may send a new prompt. User messages that the agent has not yet read stay queued for a later turn. If the session has `async_tools` enabled, it can stay `running` with no time limit. The client can send a new prompt before it goes idle, which can end open tool calls. It can also go idle with `requires_action` if a tool call still waits on the client.

          - `BetaManagedAgentsRetryStatusTerminal object`

            The session encountered a terminal error and will transition to `terminated` state.

      - `BetaManagedAgentsImageDimensionsTooLargeErrorObject object`

        The agent went on without an image, because its width or height is over the limit. The limit is lower on a model request with many images.

        - `type: "image_dimensions_too_large_error"`

        - `content_index: number or null`

          The block's zero-based position in that event's `content`. Null when the position is not known.

          format: int32

        - `event_id: string or null`

          The `id` of the event whose `content` holds the block. Null when the event is not known.

        - `message: string`

          Human-readable error description.

        - `retry_status: BetaManagedAgentsRetryStatusRetrying or BetaManagedAgentsRetryStatusExhausted or BetaManagedAgentsRetryStatusTerminal`

          What the client should do next. Always `retrying`: the session keeps running without the content block.

          - `BetaManagedAgentsRetryStatusRetrying object`

            The server is retrying automatically. Client should wait; the same error type may fire again as retrying, then once as exhausted when the retry budget runs out.

          - `BetaManagedAgentsRetryStatusExhausted object`

            This turn is dead and the session returns to idle. Client may send a new prompt. User messages that the agent has not yet read stay queued for a later turn. If the session has `async_tools` enabled, it can stay `running` with no time limit. The client can send a new prompt before it goes idle, which can end open tool calls. It can also go idle with `requires_action` if a tool call still waits on the client.

          - `BetaManagedAgentsRetryStatusTerminal object`

            The session encountered a terminal error and will transition to `terminated` state.

      - `BetaManagedAgentsFileNotFoundErrorObject object`

        The agent went on without an image or document, because its File no longer exists or the session cannot access it.

        - `type: "file_not_found_error"`

        - `content_index: number or null`

          The block's zero-based position in that event's `content`. Null when the position is not known.

          format: int32

        - `event_id: string or null`

          The `id` of the event whose `content` holds the block. Null when the event is not known.

        - `message: string`

          Human-readable error description.

        - `retry_status: BetaManagedAgentsRetryStatusRetrying or BetaManagedAgentsRetryStatusExhausted or BetaManagedAgentsRetryStatusTerminal`

          What the client should do next. Always `retrying`: the session keeps running without the content block.

          - `BetaManagedAgentsRetryStatusRetrying object`

            The server is retrying automatically. Client should wait; the same error type may fire again as retrying, then once as exhausted when the retry budget runs out.

          - `BetaManagedAgentsRetryStatusExhausted object`

            This turn is dead and the session returns to idle. Client may send a new prompt. User messages that the agent has not yet read stay queued for a later turn. If the session has `async_tools` enabled, it can stay `running` with no time limit. The client can send a new prompt before it goes idle, which can end open tool calls. It can also go idle with `requires_action` if a tool call still waits on the client.

          - `BetaManagedAgentsRetryStatusTerminal object`

            The session encountered a terminal error and will transition to `terminated` state.

      - `BetaManagedAgentsMediaRejectedErrorObject object`

        The agent went on without an image or document, because a model request was rejected for a cause that has no type of its own. The image or document may be fine.

        - `type: "media_rejected_error"`

        - `content_index: number or null`

          The block's zero-based position in that event's `content`. Null when the position is not known.

          format: int32

        - `event_id: string or null`

          The `id` of the event whose `content` holds the block. Null when the event is not known.

        - `message: string`

          Human-readable error description.

        - `retry_status: BetaManagedAgentsRetryStatusRetrying or BetaManagedAgentsRetryStatusExhausted or BetaManagedAgentsRetryStatusTerminal`

          What the client should do next. Always `retrying`: the session keeps running without the content block.

          - `BetaManagedAgentsRetryStatusRetrying object`

            The server is retrying automatically. Client should wait; the same error type may fire again as retrying, then once as exhausted when the retry budget runs out.

          - `BetaManagedAgentsRetryStatusExhausted object`

            This turn is dead and the session returns to idle. Client may send a new prompt. User messages that the agent has not yet read stay queued for a later turn. If the session has `async_tools` enabled, it can stay `running` with no time limit. The client can send a new prompt before it goes idle, which can end open tool calls. It can also go idle with `requires_action` if a tool call still waits on the client.

          - `BetaManagedAgentsRetryStatusTerminal object`

            The session encountered a terminal error and will transition to `terminated` state.

    - `processed_at: string`

      Timestamp when the error occurred.

      format: date-time

  - `BetaManagedAgentsSessionStatusRescheduledEvent object`

    Indicates the session is recovering from an error state and is rescheduled for execution.

    - `type: "session.status_rescheduled"`

    - `id: string`

      Unique identifier for this event.

    - `processed_at: string`

      Timestamp of status change.

      format: date-time

  - `BetaManagedAgentsSessionStatusRunningEvent object`

    Indicates the session is actively running and the agent is working.

    - `type: "session.status_running"`

    - `id: string`

      Unique identifier for this event.

    - `processed_at: string`

      Timestamp of status change.

      format: date-time

  - `BetaManagedAgentsSessionStatusIdleEvent object`

    Indicates the agent has paused and is awaiting user input.

    - `type: "session.status_idle"`

    - `id: string`

      Unique identifier for this event.

    - `processed_at: string`

      Timestamp of status change.

      format: date-time

    - `stop_details: BetaManagedAgentsSessionRefusalStopDetails or null`

      Structured information about why the session stopped. `null` when there is nothing more to report.

      - `type: "refusal"`

      - `category: "cyber" or "bio" or "frontier_llm" or 3 more or null`

        The policy category that triggered the refusal, or `null` when there is no named category. New values can be added over time.

        - `"cyber"`

        - `"bio"`

        - `"frontier_llm"`

        - `"reasoning_extraction"`

        - `"general_harms"`

        - `"cryptanalysis"`

      - `explanation: string or null`

        Human-readable explanation of the refusal, or `null` when none is available. The wording can change, so do not parse it.

    - `stop_reason: BetaManagedAgentsSessionEndTurn or BetaManagedAgentsSessionRequiresAction or BetaManagedAgentsSessionRetriesExhausted or 2 more`

      - `BetaManagedAgentsSessionEndTurn object`

        The agent completed its turn naturally and is ready for the next user message.

        - `type: "end_turn"`

      - `BetaManagedAgentsSessionRequiresAction object`

        The agent is idle waiting on one or more blocking user-input events (tool confirmation, custom tool result, etc.). Resolving all of them transitions the session back to running. If the session has `async_tools` enabled, it can also go back to running after some of them are resolved, after an accepted `user.message`, or with no input from the client.

        - `type: "requires_action"`

        - `event_ids: array of string`

          The ids of events the agent is blocked on. Resolving fewer than all re-emits `session.status_idle` with the remainder. If the session has `async_tools` enabled, it can go to `running` first, and the next idle event can list other ids. Several idle events can list the same id, so execute each call only once.

      - `BetaManagedAgentsSessionRetriesExhausted object`

        The turn ended because repeated errors exhausted the retry budget or an error escalated to `retry_status: 'exhausted'`.

        - `type: "retries_exhausted"`

      - `BetaManagedAgentsSessionBudgetReached object`

        The agent stopped because the session's tracked list cost reached its budget, or because its usage includes a model with no list price (which the budget cannot measure). Raise the budget to continue — or, if raising is rejected because a model has no list price, remove the budget.

        - `type: "budget_reached"`

      - `BetaManagedAgentsSessionRefusal object`

        The turn ended because the model's response was refused, for example by a safety classifier.

        - `type: "refusal"`

  - `BetaManagedAgentsSessionStatusTerminatedEvent object`

    Indicates the session has terminated, either due to an error or completion.

    - `type: "session.status_terminated"`

    - `id: string`

      Unique identifier for this event.

    - `processed_at: string`

      Timestamp of status change.

      format: date-time

  - `BetaManagedAgentsSessionThreadCreatedEvent object`

    Emitted when a child thread is created. Written to the parent thread's output stream so clients observing the session see child creation.

    - `type: "session.thread_created"`

    - `id: string`

      Unique identifier for this event.

    - `agent_name: string`

      Name of the callable agent the thread runs.

    - `processed_at: string`

      Timestamp when the thread was created.

      format: date-time

    - `session_thread_id: string`

      Public `sthr_` ID of the newly created thread.

    - `workflow_run_id: string or null`

      Identifier of the workflow run that created the thread, or `null` for any other thread.

  - `BetaManagedAgentsSpanOutcomeEvaluationStartEvent object`

    Emitted when an outcome evaluation cycle begins.

    - `type: "span.outcome_evaluation_start"`

    - `id: string`

      Unique identifier for this event.

    - `iteration: number`

      0-indexed revision cycle. 0 is the first evaluation; 1 is the re-evaluation after the first revision; etc.

      format: int32

    - `outcome_id: string`

      The `outc_` ID of the outcome being evaluated.

    - `processed_at: string`

      Timestamp when outcome evaluation started.

      format: date-time

  - `BetaManagedAgentsSpanOutcomeEvaluationEndEvent object`

    Emitted when an outcome evaluation cycle completes. Carries the verdict and aggregate token usage. A verdict of `needs_revision` means another evaluation cycle follows; `satisfied`, `max_iterations_reached`, `failed`, or `interrupted` are terminal — no further evaluation cycles follow.

    - `type: "span.outcome_evaluation_end"`

    - `id: string`

      Unique identifier for this event.

    - `explanation: string`

      Human-readable explanation of the verdict. For `needs_revision`, describes which criteria failed and why.

    - `iteration: number`

      0-indexed revision cycle, matching the corresponding `span.outcome_evaluation_start`.

      format: int32

    - `outcome_evaluation_start_id: string`

      The id of the corresponding `span.outcome_evaluation_start` event.

    - `outcome_id: string`

      The `outc_` ID of the outcome being evaluated.

    - `processed_at: string`

      Timestamp when outcome evaluation ended.

      format: date-time

    - `result: string`

      Evaluation verdict. 'satisfied': criteria met, session goes idle. 'needs_revision': criteria not met, another revision cycle follows. 'max_iterations_reached': evaluation budget exhausted with criteria still unmet — one final acknowledgment turn follows before the session goes idle, but no further evaluation runs. 'failed': grader determined the rubric does not apply to the deliverables. 'interrupted': user sent an interrupt while evaluation was in progress.

    - `usage: BetaManagedAgentsSpanModelUsage`

      Aggregate token usage for this evaluation cycle. Sums across all grader model requests within the cycle.

      - `cache_creation_input_tokens: number`

        Tokens used to create prompt cache in this request.

        format: int32

      - `cache_read_input_tokens: number`

        Tokens read from prompt cache in this request.

        format: int32

      - `input_tokens: number`

        Input tokens consumed by this request.

        format: int32

      - `output_tokens: number`

        Output tokens generated by this request.

        format: int32

      - `speed: optional "standard" or "fast" or null`

        Inference speed tier this request actually ran at. Mirrors `usage.speed` on /v1/messages. Only present when the fast-mode beta is active.

        - `"standard"`

        - `"fast"`

  - `BetaManagedAgentsSpanModelRequestStartEvent object`

    Emitted when a model request is initiated by the agent.

    - `type: "span.model_request_start"`

    - `id: string`

      Unique identifier for this event.

    - `processed_at: string`

      Timestamp when the model request started.

      format: date-time

  - `BetaManagedAgentsSpanModelRequestEndEvent object`

    Emitted when a model request completes.

    - `type: "span.model_request_end"`

    - `id: string`

      Unique identifier for this event.

    - `is_error: boolean or null`

      Whether the model request resulted in an error.

    - `model_request_start_id: string`

      The id of the corresponding `span.model_request_start` event.

    - `model_usage: BetaManagedAgentsSpanModelUsage`

      Token usage for this model request.

    - `processed_at: string`

      Timestamp when the model request completed.

      format: date-time

  - `BetaManagedAgentsSpanOutcomeEvaluationOngoingEvent object`

    Periodic heartbeat emitted while an outcome evaluation cycle is in progress. Distinguishes 'evaluation is actively running' from 'evaluation is stuck' between the corresponding `span.outcome_evaluation_start` and `span.outcome_evaluation_end` events.

    - `type: "span.outcome_evaluation_ongoing"`

    - `id: string`

      Unique identifier for this event.

    - `iteration: number`

      0-indexed revision cycle, matching the corresponding `span.outcome_evaluation_start`.

      format: int32

    - `outcome_id: string`

      The `outc_` ID of the outcome being evaluated.

    - `processed_at: string`

      Timestamp when this heartbeat was emitted.

      format: date-time

  - `BetaManagedAgentsUserDefineOutcomeEvent object`

    Echo of a `user.define_outcome` input event. Carries the server-generated `outcome_id` that subsequent `span.outcome_evaluation_*` events reference.

    - `type: "user.define_outcome"`

    - `id: string`

      Unique identifier for this event.

    - `description: string`

      What the agent should produce. Copied from the input event.

    - `max_iterations: number or null`

      Evaluate-then-revise cycles before giving up. Default 3, max 20.

      format: int32

    - `outcome_id: string`

      Server-generated `outc_` ID for this outcome. Referenced by `span.outcome_evaluation_*` events and the session's `outcome_evaluations` list.

    - `processed_at: string`

      Timestamp when the outcome was accepted.

      format: date-time

    - `rubric: BetaManagedAgentsFileRubric or BetaManagedAgentsTextRubric`

      How to grade the outcome. File rubrics are currently resolved to their text content; clients should handle both variants.

      - `BetaManagedAgentsFileRubric object`

        Rubric referenced by a file uploaded via the Files API.

        - `type: "file"`

        - `file_id: string`

          ID of the rubric file.

      - `BetaManagedAgentsTextRubric object`

        Rubric content provided inline as text.

        - `type: "text"`

        - `content: string`

          Rubric content. Plain text or markdown — the grader treats it as freeform text.

  - `BetaManagedAgentsSessionDeletedEvent object`

    Emitted when a session has been deleted. Terminates any active event stream — no further events will be emitted for this session.

    - `type: "session.deleted"`

    - `id: string`

      Unique identifier for this event.

    - `processed_at: string`

      Timestamp when the session was deleted.

      format: date-time

  - `BetaManagedAgentsSessionThreadStatusRunningEvent object`

    A session thread has begun executing. Emitted on the thread's own stream and cross-posted to the primary stream for child threads.

    - `type: "session.thread_status_running"`

    - `id: string`

      Unique identifier for this event.

    - `agent_name: string`

      Name of the agent the thread runs.

    - `processed_at: string`

      Timestamp of the status transition.

      format: date-time

    - `session_thread_id: string`

      Public sthr_ ID of the thread that started running.

  - `BetaManagedAgentsSessionThreadStatusIdleEvent object`

    A session thread has yielded and is awaiting input. Emitted on the thread's own stream and cross-posted to the primary stream for child threads.

    - `type: "session.thread_status_idle"`

    - `id: string`

      Unique identifier for this event.

    - `agent_name: string`

      Name of the agent the thread runs.

    - `processed_at: string`

      Timestamp of the status transition.

      format: date-time

    - `session_thread_id: string`

      Public sthr_ ID of the thread that went idle.

    - `stop_details: BetaManagedAgentsSessionRefusalStopDetails or null`

      Structured information about why the thread stopped. `null` when there is nothing more to report.

    - `stop_reason: BetaManagedAgentsSessionEndTurn or BetaManagedAgentsSessionRequiresAction or BetaManagedAgentsSessionRetriesExhausted or 2 more`

      - `BetaManagedAgentsSessionEndTurn object`

        The agent completed its turn naturally and is ready for the next user message.

      - `BetaManagedAgentsSessionRequiresAction object`

        The agent is idle waiting on one or more blocking user-input events (tool confirmation, custom tool result, etc.). Resolving all of them transitions the session back to running. If the session has `async_tools` enabled, it can also go back to running after some of them are resolved, after an accepted `user.message`, or with no input from the client.

      - `BetaManagedAgentsSessionRetriesExhausted object`

        The turn ended because repeated errors exhausted the retry budget or an error escalated to `retry_status: 'exhausted'`.

      - `BetaManagedAgentsSessionBudgetReached object`

        The agent stopped because the session's tracked list cost reached its budget, or because its usage includes a model with no list price (which the budget cannot measure). Raise the budget to continue — or, if raising is rejected because a model has no list price, remove the budget.

      - `BetaManagedAgentsSessionRefusal object`

        The turn ended because the model's response was refused, for example by a safety classifier.

  - `BetaManagedAgentsSessionThreadStatusTerminatedEvent object`

    A session thread has terminated and will accept no further input. Emitted on the thread's own stream and cross-posted to the primary stream for child threads.

    - `type: "session.thread_status_terminated"`

    - `id: string`

      Unique identifier for this event.

    - `agent_name: string`

      Name of the agent the thread runs.

    - `processed_at: string`

      Timestamp of the status transition.

      format: date-time

    - `session_thread_id: string`

      Public sthr_ ID of the thread that terminated.

  - `BetaManagedAgentsUserToolResultEvent object`

    Event sent by the client providing the result of an agent-toolset tool execution. Only valid on `self_hosted` environments, where sandbox-routed tools are executed by the client rather than the server.

    - `type: "user.tool_result"`

    - `id: string`

      Unique identifier for this event.

    - `tool_use_id: string`

      The id of the `agent.tool_use` event this result corresponds to, which can be found in the last `session.status_idle` [event's](https://platform.claude.com/docs/en/api/beta/sessions/events/list?sdk=http#beta_managed_agents_session_requires_action.event_ids) `stop_reason.event_ids` field. If the session has `async_tools` enabled, the session may never enter the idle state, so watch for `agent.tool_use` events and not session status. Run a call only if its `evaluated_permission` is `allow`, or after a `user.tool_confirmation` allows it.

    - `content: optional array of BetaManagedAgentsTextBlock or BetaManagedAgentsImageBlock or BetaManagedAgentsDocumentBlock or BetaManagedAgentsSearchResultBlock`

      The result content returned by the tool.

      - `BetaManagedAgentsTextBlock object`

        Regular text content.

      - `BetaManagedAgentsImageBlock object`

        Image content specified directly as base64 data or as a reference via a URL.

      - `BetaManagedAgentsDocumentBlock object`

        Document content, either specified directly as base64 data, as text, or as a reference via a URL.

      - `BetaManagedAgentsSearchResultBlock object`

        A block containing a web search result.

    - `is_error: optional boolean or null`

      Whether the tool execution resulted in an error.

    - `processed_at: optional string or null`

      Timestamp when this result was processed.

      format: date-time

    - `session_thread_id: optional string or null`

      Set by the server to the subagent thread this result was routed to. Omitted when it was routed to the primary thread.

  - `BetaManagedAgentsSessionThreadStatusRescheduledEvent object`

    A session thread hit a transient error and is retrying automatically. Emitted on the thread's own stream and cross-posted to the primary stream for child threads.

    - `type: "session.thread_status_rescheduled"`

    - `id: string`

      Unique identifier for this event.

    - `agent_name: string`

      Name of the agent the thread runs.

    - `processed_at: string`

      Timestamp of the status transition.

      format: date-time

    - `session_thread_id: string`

      Public sthr_ ID of the thread that is retrying.

  - `BetaManagedAgentsSessionUpdatedEvent object`

    Emitted when an UpdateSession request changed at least one field. Carries only the fields that changed; absent fields were not part of the update. The new configuration applies from the next turn.

    - `type: "session.updated"`

    - `id: string`

      Unique identifier for this event.

    - `processed_at: string`

      Timestamp when the update was applied.

      format: date-time

    - `agent: optional BetaManagedAgentsSessionAgent or null`

      The session's effective agent configuration after the update. Present only when the update changed `agent` (tools or mcp_servers); when present it is the full materialised snapshot, not a diff.

      - `type: "agent"`

      - `id: string`

      - `description: string or null`

      - `execution_identity: BetaManagedAgentsExecutionIdentity`

        Execution principal snapshotted from the agent at session creation. Always present; `{"type": "service_account"}` when runs carry no customer-named principal.

        - `BetaManagedAgentsAWSRoleExecutionIdentity object`

          An AWS IAM role principal as returned in API responses.

          - `type: "aws_role"`

          - `role_arn: string`

            The IAM role's ARN.

        - `BetaManagedAgentsServiceAccountExecutionIdentity object`

          The Anthropic-managed service account as returned in API responses.

          - `type: "service_account"`

      - `mcp_servers: array of BetaManagedAgentsMCPServerURLDefinition`

        - `type: "url"`

        - `name: string`

        - `url: string`

      - `model: BetaManagedAgentsModelConfig`

        Model identifier and configuration.

        - `id: BetaManagedAgentsModel`

          The model that will power your agent.

          See [models](https://docs.anthropic.com/en/docs/models-overview) for additional details and options.

          - `"claude-opus-5-6"`

            Powerful intelligence for coding, knowledge work, and long-running agents

          - `"claude-sonnet-5-6"`

            Efficient model for coding and agents

          - `"claude-fable-5-2"`

            Built for the most ambitious work in coding, enterprise workflows, and the sciences

          - `"claude-haiku-5-5"`

            Fastest model for high-volume, real-time tasks

          - `"claude-sonnet-5-5"`

            Efficient model for coding and agents

          - `"claude-opus-5-5"`

            Powerful intelligence for coding, knowledge work, and long-running agents

          - `"claude-fable-5-1"`

            Frontier intelligence for ambitious tasks across coding, scientific discovery, and enterprise workflows

          - `"claude-sonnet-5"`

            Efficient model for coding and agents

          - `"claude-fable-5"`

            Next generation of intelligence for the hardest knowledge work and coding problems

          - `"claude-opus-5"`

            Powerful intelligence for long-running agents and coding

          - `"claude-opus-4-8"`

            Powerful intelligence for long-running agents and coding

          - `"claude-opus-4-7"`

            Powerful intelligence for long-running agents and coding

          - `"claude-opus-4-6"`

            Powerful intelligence for long-running agents and coding

          - `"claude-sonnet-4-6"`

            Best combination of speed and intelligence

          - `"claude-haiku-4-5"`

          - `"claude-haiku-4-5-20251001"`

          - `"claude-opus-4-5"`

            **Deprecated**: Will reach end-of-life on January 22, 2027. Please migrate to claude-opus-5-5. Visit https://docs.anthropic.com/en/docs/resources/model-deprecations for more information.

            Powerful intelligence for long-running agents and coding

          - `"claude-opus-4-5-20251101"`

            **Deprecated**: Will reach end-of-life on January 22, 2027. Please migrate to claude-opus-5-5. Visit https://docs.anthropic.com/en/docs/resources/model-deprecations for more information.

            Powerful intelligence for long-running agents and coding

          - `string`

        - `effort: optional BetaManagedAgentsEffortLow or BetaManagedAgentsEffortMedium or BetaManagedAgentsEffortHigh or 2 more`

          How hard Claude works on each inference call. One of `low`, `medium`, `high`, `xhigh`, `max`. Always present; resolved to the per-model default at save time when not supplied.

          - `BetaManagedAgentsEffortLow object`

            Low effort. Favors latency over reasoning depth.

            - `type: "low"`

          - `BetaManagedAgentsEffortMedium object`

            Medium effort. Balances latency and reasoning depth.

            - `type: "medium"`

          - `BetaManagedAgentsEffortHigh object`

            High effort. Favors reasoning depth.

            - `type: "high"`

          - `BetaManagedAgentsEffortXHigh object`

            Extra-high effort. Not all models accept this level.

            - `type: "xhigh"`

          - `BetaManagedAgentsEffortMax object`

            Maximum effort. Favors reasoning depth over latency.

            - `type: "max"`

        - `inference_geo: optional string`

          Geographic region for model inference. When unset, requests fall through to the workspace's default_inference_geo.

        - `speed: optional "standard" or "fast"`

          Inference speed mode. `fast` provides significantly faster output token generation at premium pricing. Defaults to `standard`. Not all models support `fast`; invalid combinations are rejected at create time.

          - `"standard"`

          - `"fast"`

      - `multiagent: BetaManagedAgentsSessionMultiagent or null`

        Resolved multiagent orchestration configuration. Null when the agent is single-threaded.

        - `BetaManagedAgentsSessionMultiagentCoordinator object`

          Resolved coordinator topology with full agent definitions for each roster member.

          - `type: "coordinator"`

          - `agents: array of BetaManagedAgentsSessionThreadAgent or BetaManagedAgentsAdvisor`

            Full `agent` definitions the coordinator may spawn as session threads.

            - `BetaManagedAgentsSessionThreadAgent object`

              Resolved `agent` definition for a single `session_thread`. Snapshot of the agent at thread creation time. The multiagent roster is not repeated here; read it from `Session.agent`.

              - `type: "agent"`

              - `id: string`

              - `description: string or null`

              - `execution_identity: BetaManagedAgentsExecutionIdentity`

                Execution principal snapshotted from the agent at session creation. Always present; `{"type": "service_account"}` when runs carry no customer-named principal.

              - `mcp_servers: array of BetaManagedAgentsMCPServerURLDefinition`

                - `type: "url"`

                - `name: string`

                - `url: string`

              - `model: BetaManagedAgentsModelConfig`

                Model identifier and configuration.

              - `name: string`

              - `skills: array of BetaManagedAgentsAnthropicSkill or BetaManagedAgentsCustomSkill`

                - `BetaManagedAgentsAnthropicSkill object`

                  A resolved Anthropic-managed skill.

                  - `type: "anthropic"`

                  - `skill_id: string`

                  - `version: string`

                - `BetaManagedAgentsCustomSkill object`

                  A resolved user-created custom skill.

                  - `type: "custom"`

                  - `skill_id: string`

                  - `version: string`

              - `system: string or null`

              - `tools: array of BetaManagedAgentsAgentToolset20260401 or BetaManagedAgentsMCPToolset or BetaManagedAgentsCustomTool`

                - `BetaManagedAgentsAgentToolset20260401 object`

                  - `type: "agent_toolset_20260401"`

                  - `configs: array of BetaManagedAgentsAgentToolConfig`

                    - `BetaManagedAgentsBashToolConfig object`

                      Configuration for the bash tool.

                      - `type: "bash"`

                      - `enabled: boolean`

                      - `name: "bash"`

                      - `permission_policy: BetaManagedAgentsAlwaysAllowPolicy or BetaManagedAgentsAlwaysAskPolicy or BetaManagedAgentsAutoPolicy`

                        Permission policy for tool execution.

                        - `BetaManagedAgentsAlwaysAllowPolicy object`

                          Tool calls are automatically approved without user confirmation.

                          - `type: "always_allow"`

                        - `BetaManagedAgentsAlwaysAskPolicy object`

                          Tool calls require user confirmation before execution.

                          - `type: "always_ask"`

                        - `BetaManagedAgentsAutoPolicy object`

                          The server decides each tool call individually: it judges, from the tool, its input, and the session content so far, whether the call is safe to execute or high-risk, and evaluates it to allow when judged safe and to deny when judged high-risk. A call the server cannot reach a judgement on evaluates to ask, or for some causes to deny, for example when the organization is out of credits or has reached a spend limit.

                          - `type: "auto"`

                    - `BetaManagedAgentsEditToolConfig object`

                      Configuration for the edit tool.

                      - `type: "edit"`

                      - `enabled: boolean`

                      - `name: "edit"`

                      - `permission_policy: BetaManagedAgentsAlwaysAllowPolicy or BetaManagedAgentsAlwaysAskPolicy or BetaManagedAgentsAutoPolicy`

                        Permission policy for tool execution.

                        - `BetaManagedAgentsAlwaysAllowPolicy object`

                          Tool calls are automatically approved without user confirmation.

                        - `BetaManagedAgentsAlwaysAskPolicy object`

                          Tool calls require user confirmation before execution.

                        - `BetaManagedAgentsAutoPolicy object`

                          The server decides each tool call individually: it judges, from the tool, its input, and the session content so far, whether the call is safe to execute or high-risk, and evaluates it to allow when judged safe and to deny when judged high-risk. A call the server cannot reach a judgement on evaluates to ask, or for some causes to deny, for example when the organization is out of credits or has reached a spend limit.

                    - `BetaManagedAgentsReadToolConfig object`

                      Configuration for the read tool.

                      - `type: "read"`

                      - `enabled: boolean`

                      - `name: "read"`

                      - `permission_policy: BetaManagedAgentsAlwaysAllowPolicy or BetaManagedAgentsAlwaysAskPolicy or BetaManagedAgentsAutoPolicy`

                        Permission policy for tool execution.

                        - `BetaManagedAgentsAlwaysAllowPolicy object`

                          Tool calls are automatically approved without user confirmation.

                        - `BetaManagedAgentsAlwaysAskPolicy object`

                          Tool calls require user confirmation before execution.

                        - `BetaManagedAgentsAutoPolicy object`

                          The server decides each tool call individually: it judges, from the tool, its input, and the session content so far, whether the call is safe to execute or high-risk, and evaluates it to allow when judged safe and to deny when judged high-risk. A call the server cannot reach a judgement on evaluates to ask, or for some causes to deny, for example when the organization is out of credits or has reached a spend limit.

                    - `BetaManagedAgentsWriteToolConfig object`

                      Configuration for the write tool.

                      - `type: "write"`

                      - `enabled: boolean`

                      - `name: "write"`

                      - `permission_policy: BetaManagedAgentsAlwaysAllowPolicy or BetaManagedAgentsAlwaysAskPolicy or BetaManagedAgentsAutoPolicy`

                        Permission policy for tool execution.

                        - `BetaManagedAgentsAlwaysAllowPolicy object`

                          Tool calls are automatically approved without user confirmation.

                        - `BetaManagedAgentsAlwaysAskPolicy object`

                          Tool calls require user confirmation before execution.

                        - `BetaManagedAgentsAutoPolicy object`

                          The server decides each tool call individually: it judges, from the tool, its input, and the session content so far, whether the call is safe to execute or high-risk, and evaluates it to allow when judged safe and to deny when judged high-risk. A call the server cannot reach a judgement on evaluates to ask, or for some causes to deny, for example when the organization is out of credits or has reached a spend limit.

                    - `BetaManagedAgentsGlobToolConfig object`

                      Configuration for the glob tool.

                      - `type: "glob"`

                      - `enabled: boolean`

                      - `name: "glob"`

                      - `permission_policy: BetaManagedAgentsAlwaysAllowPolicy or BetaManagedAgentsAlwaysAskPolicy or BetaManagedAgentsAutoPolicy`

                        Permission policy for tool execution.

                        - `BetaManagedAgentsAlwaysAllowPolicy object`

                          Tool calls are automatically approved without user confirmation.

                        - `BetaManagedAgentsAlwaysAskPolicy object`

                          Tool calls require user confirmation before execution.

                        - `BetaManagedAgentsAutoPolicy object`

                          The server decides each tool call individually: it judges, from the tool, its input, and the session content so far, whether the call is safe to execute or high-risk, and evaluates it to allow when judged safe and to deny when judged high-risk. A call the server cannot reach a judgement on evaluates to ask, or for some causes to deny, for example when the organization is out of credits or has reached a spend limit.

                    - `BetaManagedAgentsGrepToolConfig object`

                      Configuration for the grep tool.

                      - `type: "grep"`

                      - `enabled: boolean`

                      - `name: "grep"`

                      - `permission_policy: BetaManagedAgentsAlwaysAllowPolicy or BetaManagedAgentsAlwaysAskPolicy or BetaManagedAgentsAutoPolicy`

                        Permission policy for tool execution.

                        - `BetaManagedAgentsAlwaysAllowPolicy object`

                          Tool calls are automatically approved without user confirmation.

                        - `BetaManagedAgentsAlwaysAskPolicy object`

                          Tool calls require user confirmation before execution.

                        - `BetaManagedAgentsAutoPolicy object`

                          The server decides each tool call individually: it judges, from the tool, its input, and the session content so far, whether the call is safe to execute or high-risk, and evaluates it to allow when judged safe and to deny when judged high-risk. A call the server cannot reach a judgement on evaluates to ask, or for some causes to deny, for example when the organization is out of credits or has reached a spend limit.

                    - `BetaManagedAgentsWebFetchToolConfig object`

                      Configuration for the web_fetch tool.

                      - `type: "web_fetch"`

                      - `enabled: boolean`

                      - `name: "web_fetch"`

                      - `permission_policy: BetaManagedAgentsAlwaysAllowPolicy or BetaManagedAgentsAlwaysAskPolicy or BetaManagedAgentsAutoPolicy`

                        Permission policy for tool execution.

                        - `BetaManagedAgentsAlwaysAllowPolicy object`

                          Tool calls are automatically approved without user confirmation.

                        - `BetaManagedAgentsAlwaysAskPolicy object`

                          Tool calls require user confirmation before execution.

                        - `BetaManagedAgentsAutoPolicy object`

                          The server decides each tool call individually: it judges, from the tool, its input, and the session content so far, whether the call is safe to execute or high-risk, and evaluates it to allow when judged safe and to deny when judged high-risk. A call the server cannot reach a judgement on evaluates to ask, or for some causes to deny, for example when the organization is out of credits or has reached a spend limit.

                      - `url_sources: BetaManagedAgentsWebFetchURLSources or null`

                        Which sources contribute URLs the tool may fetch, always in the object form. Null when not set, which allows every source.

                        - `client_tool_results: BetaManagedAgentsWebFetchURLSourceToolFilter or null`

                          Which custom tools' results contribute URLs that may be fetched. Null when not set, which allows every custom tool's results.

                          - `BetaManagedAgentsWebFetchURLSourceAll object`

                            Every URL from this source may be fetched. This is the default.

                            - `type: "all"`

                          - `BetaManagedAgentsWebFetchURLSourceNone object`

                            This source contributes no URLs that may be fetched.

                            - `type: "none"`

                          - `BetaManagedAgentsWebFetchURLSourceOnly object`

                            Only the named tools' results contribute URLs that may be fetched.

                            - `type: "only"`

                            - `tools: array of BetaManagedAgentsWebFetchURLSourceToolReference`

                              The tools whose results contribute. Between 1 and 128 entries, each with a different name. An empty list is rejected; use "none" to allow no tool's results.

                              - `type: "tool_reference"`

                                Must be "tool_reference".

                              - `name: string`

                                Name of the tool. Compared exactly, so upper and lower case letters are different.

                                minLength: 1, maxLength: 128

                          - `BetaManagedAgentsWebFetchURLSourceExcept object`

                            Every tool's results contribute URLs that may be fetched, except the named tools' results.

                            - `type: "except"`

                            - `tools: array of BetaManagedAgentsWebFetchURLSourceToolReference`

                              The tools whose results do not contribute. Between 1 and 128 entries, each with a different name. An empty list is rejected; use "all" to leave out no tool's results.

                              - `type: "tool_reference"`

                                Must be "tool_reference".

                              - `name: string`

                                Name of the tool. Compared exactly, so upper and lower case letters are different.

                                minLength: 1, maxLength: 128

                        - `server_tool_results: BetaManagedAgentsWebFetchURLSourceToolFilter or null`

                          Which of the web_search and web_fetch tools' results contribute URLs that may be fetched. Null when not set, which allows both.

                        - `user_input: BetaManagedAgentsWebFetchURLSourceUserInput or null`

                          Whether URLs in the text of user messages may be fetched. Null when not set, which allows them.

                          - `BetaManagedAgentsWebFetchURLSourceAll object`

                            Every URL from this source may be fetched. This is the default.

                          - `BetaManagedAgentsWebFetchURLSourceNone object`

                            This source contributes no URLs that may be fetched.

                      - `allowed_domains: optional array of string`

                      - `blocked_domains: optional array of string`

                      - `max_content_tokens: optional number or null`

                        format: int32

                    - `BetaManagedAgentsWebSearchToolConfig object`

                      Configuration for the web_search tool.

                      - `type: "web_search"`

                      - `enabled: boolean`

                      - `name: "web_search"`

                      - `permission_policy: BetaManagedAgentsAlwaysAllowPolicy or BetaManagedAgentsAlwaysAskPolicy or BetaManagedAgentsAutoPolicy`

                        Permission policy for tool execution.

                        - `BetaManagedAgentsAlwaysAllowPolicy object`

                          Tool calls are automatically approved without user confirmation.

                        - `BetaManagedAgentsAlwaysAskPolicy object`

                          Tool calls require user confirmation before execution.

                        - `BetaManagedAgentsAutoPolicy object`

                          The server decides each tool call individually: it judges, from the tool, its input, and the session content so far, whether the call is safe to execute or high-risk, and evaluates it to allow when judged safe and to deny when judged high-risk. A call the server cannot reach a judgement on evaluates to ask, or for some causes to deny, for example when the organization is out of credits or has reached a spend limit.

                      - `allowed_domains: optional array of string`

                      - `blocked_domains: optional array of string`

                      - `user_location: optional BetaManagedAgentsUserLocation or null`

                        Approximate user location for search result localization.

                        - `type: "approximate"`

                          Location precision. Only "approximate" is supported.

                        - `city: optional string or null`

                          City name.

                          minLength: 1, maxLength: 255

                        - `country: optional string or null`

                          Two-letter ISO 3166-1 country code, uppercase.

                          pattern: ^[A-Z]{2}$

                        - `region: optional string or null`

                          Region or state name.

                          minLength: 1, maxLength: 255

                        - `timezone: optional string or null`

                          IANA timezone identifier, e.g. "America/Los_Angeles".

                          minLength: 1, maxLength: 255

                  - `default_config: BetaManagedAgentsAgentToolsetDefaultConfig`

                    Resolved default configuration for agent tools.

                    - `enabled: boolean`

                    - `permission_policy: BetaManagedAgentsAlwaysAllowPolicy or BetaManagedAgentsAlwaysAskPolicy or BetaManagedAgentsAutoPolicy`

                      Permission policy for tool execution.

                      - `BetaManagedAgentsAlwaysAllowPolicy object`

                        Tool calls are automatically approved without user confirmation.

                      - `BetaManagedAgentsAlwaysAskPolicy object`

                        Tool calls require user confirmation before execution.

                      - `BetaManagedAgentsAutoPolicy object`

                        The server decides each tool call individually: it judges, from the tool, its input, and the session content so far, whether the call is safe to execute or high-risk, and evaluates it to allow when judged safe and to deny when judged high-risk. A call the server cannot reach a judgement on evaluates to ask, or for some causes to deny, for example when the organization is out of credits or has reached a spend limit.

                - `BetaManagedAgentsMCPToolset object`

                  - `type: "mcp_toolset"`

                  - `configs: array of BetaManagedAgentsMCPToolConfig`

                    - `enabled: boolean`

                    - `name: string`

                    - `permission_policy: BetaManagedAgentsAlwaysAllowPolicy or BetaManagedAgentsAlwaysAskPolicy or BetaManagedAgentsAutoPolicy`

                      Permission policy for tool execution.

                      - `BetaManagedAgentsAlwaysAllowPolicy object`

                        Tool calls are automatically approved without user confirmation.

                      - `BetaManagedAgentsAlwaysAskPolicy object`

                        Tool calls require user confirmation before execution.

                      - `BetaManagedAgentsAutoPolicy object`

                        The server decides each tool call individually: it judges, from the tool, its input, and the session content so far, whether the call is safe to execute or high-risk, and evaluates it to allow when judged safe and to deny when judged high-risk. A call the server cannot reach a judgement on evaluates to ask, or for some causes to deny, for example when the organization is out of credits or has reached a spend limit.

                  - `default_config: BetaManagedAgentsMCPToolsetDefaultConfig`

                    Resolved default configuration for all tools from an MCP server.

                    - `enabled: boolean`

                    - `permission_policy: BetaManagedAgentsAlwaysAllowPolicy or BetaManagedAgentsAlwaysAskPolicy or BetaManagedAgentsAutoPolicy`

                      Permission policy for tool execution.

                      - `BetaManagedAgentsAlwaysAllowPolicy object`

                        Tool calls are automatically approved without user confirmation.

                      - `BetaManagedAgentsAlwaysAskPolicy object`

                        Tool calls require user confirmation before execution.

                      - `BetaManagedAgentsAutoPolicy object`

                        The server decides each tool call individually: it judges, from the tool, its input, and the session content so far, whether the call is safe to execute or high-risk, and evaluates it to allow when judged safe and to deny when judged high-risk. A call the server cannot reach a judgement on evaluates to ask, or for some causes to deny, for example when the organization is out of credits or has reached a spend limit.

                  - `mcp_server_name: string`

                - `BetaManagedAgentsCustomTool object`

                  A custom tool as returned in API responses.

                  - `type: "custom"`

                  - `description: string`

                  - `input_schema: BetaManagedAgentsCustomToolInputSchema`

                    JSON Schema for custom tool input parameters.

                    - `type: "object"`

                    - `properties: optional map[unknown] or null`

                    - `required: optional array of string or null`

                  - `name: string`

                  - `permission_policy: optional BetaManagedAgentsAlwaysAllowPolicy or BetaManagedAgentsAlwaysAskPolicy or BetaManagedAgentsAutoPolicy`

                    Permission policy for this tool. Can be absent when none was set, which means always_allow.

                    - `BetaManagedAgentsAlwaysAllowPolicy object`

                      Tool calls are automatically approved without user confirmation.

                    - `BetaManagedAgentsAlwaysAskPolicy object`

                      Tool calls require user confirmation before execution.

                    - `BetaManagedAgentsAutoPolicy object`

                      The server decides each tool call individually: it judges, from the tool, its input, and the session content so far, whether the call is safe to execute or high-risk, and evaluates it to allow when judged safe and to deny when judged high-risk. A call the server cannot reach a judgement on evaluates to ask, or for some causes to deny, for example when the organization is out of credits or has reached a spend limit.

              - `version: number`

                format: int32

            - `BetaManagedAgentsAdvisor object`

              Platform advisor roster entry: a model the session's primary thread may consult mid-turn.

              - `type: "advisor"`

              - `model: string`

                The advisor model id.

        - `BetaManagedAgentsSessionMultiagent20261001 object`

          Resolved multiagent configuration with three members, as copied to the `session` at creation.

          - `type: "multiagent_20261001"`

          - `advisor: BetaManagedAgentsMultiagentAdvisor`

            Whether the session's primary thread can consult an advisor model.

            - `BetaManagedAgentsMultiagentAdvisorEnabled object`

              The session's primary thread can consult `model` mid-turn.

              - `type: "enabled"`

              - `model: string`

                The advisor model id.

            - `BetaManagedAgentsMultiagentAdvisorDisabled object`

              The agent has no advisor.

              - `type: "disabled"`

          - `subagents: BetaManagedAgentsSessionMultiagentSubagents`

            Whether the agent can spawn session threads.

            - `BetaManagedAgentsSessionMultiagentSubagentsEnabled object`

              The agent can spawn session threads.

              - `type: "enabled"`

              - `inline_agents: BetaManagedAgentsMultiagentInlineAgents`

                Whether the agent can define inline agents, which are not saved, when it spawns session threads.

                - `BetaManagedAgentsMultiagentInlineAgentsEnabled object`

                  The agent can define inline agents.

                  - `type: "enabled"`

                - `BetaManagedAgentsMultiagentInlineAgentsDisabled object`

                  The agent cannot define inline agents.

                  - `type: "disabled"`

              - `predefined_agents: array of BetaManagedAgentsSessionThreadAgent`

                Full `agent` definitions of the predefined agents, which are saved agents that this agent can spawn as session threads.

                - `type: "agent"`

                - `id: string`

                - `description: string or null`

                - `execution_identity: BetaManagedAgentsExecutionIdentity`

                  Execution principal snapshotted from the agent at session creation. Always present; `{"type": "service_account"}` when runs carry no customer-named principal.

                - `mcp_servers: array of BetaManagedAgentsMCPServerURLDefinition`

                - `model: BetaManagedAgentsModelConfig`

                  Model identifier and configuration.

                - `name: string`

                - `skills: array of BetaManagedAgentsAnthropicSkill or BetaManagedAgentsCustomSkill`

                - `system: string or null`

                - `tools: array of BetaManagedAgentsAgentToolset20260401 or BetaManagedAgentsMCPToolset or BetaManagedAgentsCustomTool`

                - `version: number`

                  format: int32

            - `BetaManagedAgentsMultiagentSubagentsDisabled object`

              The agent cannot spawn session threads.

              - `type: "disabled"`

          - `workflows: BetaManagedAgentsSessionMultiagentWorkflows`

            Whether the agent can start workflow runs.

            - `BetaManagedAgentsSessionMultiagentWorkflowsEnabled object`

              The agent can start workflow runs.

              - `type: "enabled"`

              - `inline_agents: BetaManagedAgentsMultiagentInlineAgents`

                Whether a run's plan can define inline agents, which are not saved.

              - `predefined_agents: array of BetaManagedAgentsSessionThreadAgent`

                Full `agent` definitions of the predefined agents, which are saved agents that a run's plan can use.

                - `type: "agent"`

                - `id: string`

                - `description: string or null`

                - `execution_identity: BetaManagedAgentsExecutionIdentity`

                  Execution principal snapshotted from the agent at session creation. Always present; `{"type": "service_account"}` when runs carry no customer-named principal.

                - `mcp_servers: array of BetaManagedAgentsMCPServerURLDefinition`

                - `model: BetaManagedAgentsModelConfig`

                  Model identifier and configuration.

                - `name: string`

                - `skills: array of BetaManagedAgentsAnthropicSkill or BetaManagedAgentsCustomSkill`

                - `system: string or null`

                - `tools: array of BetaManagedAgentsAgentToolset20260401 or BetaManagedAgentsMCPToolset or BetaManagedAgentsCustomTool`

                - `version: number`

                  format: int32

            - `BetaManagedAgentsMultiagentWorkflowsDisabled object`

              The agent cannot start workflow runs.

              - `type: "disabled"`

      - `name: string`

      - `skills: array of BetaManagedAgentsAnthropicSkill or BetaManagedAgentsCustomSkill`

        - `BetaManagedAgentsAnthropicSkill object`

          A resolved Anthropic-managed skill.

        - `BetaManagedAgentsCustomSkill object`

          A resolved user-created custom skill.

      - `system: string or null`

      - `tools: array of BetaManagedAgentsAgentToolset20260401 or BetaManagedAgentsMCPToolset or BetaManagedAgentsCustomTool`

        - `BetaManagedAgentsAgentToolset20260401 object`

        - `BetaManagedAgentsMCPToolset object`

        - `BetaManagedAgentsCustomTool object`

          A custom tool as returned in API responses.

      - `version: number`

        format: int32

    - `budget: optional BetaManagedAgentsBudgetLimit or null`

      The session's budget after the update: the new budget when set or replaced, or null when the update removed it. Present only when the update changed the budget.

      - `type: "limit"`

      - `max_list_cost: BetaMonetaryAmount`

        Maximum list cost the session may accrue. List price is used regardless of any negotiated discount, so the cap fires at or before the actual charge.

        - `amount: string`

          Amount in minor units of the currency, as an integer decimal string with no leading zeros: "2500" is $25.00 and "50" is fifty cents. A string rather than a number so no float rounding is ever applied.

          maxLength: 19, pattern: ^(0|[1-9]\d*)$

        - `currency: BetaCurrency`

          Uppercase ISO-4217 currency code. `USD` is the only currency currently supported; the accepted set is closed and grows only when a new currency is priced.

    - `metadata: optional map[string]`

      The session's full metadata bag after the update. Present when the update set non-empty metadata; absent when metadata was unchanged or cleared to empty.

    - `title: optional string or null`

      The session's new title. Present only when the update changed it.

  - `BetaManagedAgentsStartEvent object`

    Opens a preview of a buffered event. Carries the previewed event's type and id only. Followed by zero or more event_delta events with the same event id, normally concluded by the buffered event carrying that id. If the producing model request ends without that event (an error or interrupt mid-stream), its terminal span.model_request_end closes the preview. Only sent on stream connections that opt in via event_deltas; never appears in event history.

    - `type: "event_start"`

    - `event: BetaManagedAgentsStartEventPreview`

      The previewed event's type and id. The event type determines which delta types the preview's event_delta events carry: agent.message events stream content_delta fragments; agent.thinking previews are start-only — no deltas follow, and the buffered agent.thinking with the same id concludes them.

      - `BetaManagedAgentsAgentMessagePreview object`

        - `type: "agent.message"`

        - `id: string`

          The id the buffered agent.message will carry if it is emitted. Matches the event_id on this preview's event_delta events.

      - `BetaManagedAgentsAgentThinkingPreview object`

        - `type: "agent.thinking"`

        - `id: string`

          The id the buffered agent.thinking will carry if it is emitted. Start-only — no event_delta events follow.

  - `BetaManagedAgentsDeltaEvent object`

    An incremental update to an event that is still being streamed. Deltas are best-effort and may stop early; when the buffered event with id == event_id is produced it carries the complete content. A model request that ends early (an error or interrupt) produces no buffered event — its terminal span.model_request_end closes the preview. Only sent on stream connections that opt in via event_deltas; never appears in event history.

    - `type: "event_delta"`

    - `delta: BetaManagedAgentsDeltaContent`

      One fragment of the previewed event. The delta type is named for the previewed event's field it streams into: agent.message events stream content_delta fragments, each a partial element of the content array.

      - `type: "content_delta"`

      - `content: BetaManagedAgentsTextBlock`

        A partial element of the content array at index, typed like the element itself — the same shape the buffered agent.message carries in content.

      - `index: optional number`

        Which entry in the previewed event's content array this fragment lands in. Insert content as that entry when the index is new; append to the existing entry otherwise.

    - `event_id: string`

      The id of the event being previewed. Matches event.id on the corresponding event_start and the buffered event that reconciles the preview.

  - `BetaManagedAgentsSystemMessageEvent object`

    A mid-conversation system message event. Carries system-role content that is appended to the session as a `role: "system"` turn.

    - `type: "system.message"`

    - `id: string`

      Unique identifier for this event.

    - `content: array of BetaManagedAgentsSystemContentBlock`

      System content blocks. Text-only.

      - `type: "text"`

      - `text: string`

        The text content.

        minLength: 1

    - `processed_at: optional string or null`

      Timestamp when this system message was processed.

      format: date-time

  - `BetaManagedAgentsSessionUsageEvent object`

    Periodic snapshot of the session's cumulative usage and tracked list cost.

    - `type: "session.usage"`

    - `id: string`

      Unique identifier for this event.

    - `processed_at: string`

      Timestamp when the snapshot was taken.

      format: date-time

    - `usage: BetaManagedAgentsSessionUsageSnapshot`

      The session's cumulative usage at the snapshot time.

      - `active_seconds: optional number`

        Cumulative time in seconds during which the session had at least one thread in running status. Overlapping activity from concurrent threads is counted once. This is the duration the session's runtime cost is priced on.

        format: double

      - `cache_creation: optional BetaManagedAgentsCacheCreationUsage`

        Tokens used to create prompt cache entries, broken down by cache TTL.

        - `ephemeral_1h_input_tokens: optional number`

          Tokens used to create 1-hour ephemeral cache entries.

          format: int64

        - `ephemeral_5m_input_tokens: optional number`

          Tokens used to create 5-minute ephemeral cache entries.

          format: int64

      - `cache_read_input_tokens: optional number`

        Total tokens read from prompt cache.

        format: int64

      - `input_tokens: optional number`

        Total input tokens consumed across all turns.

        format: int64

      - `list_cost: optional BetaMonetaryAmount`

        Cumulative list cost of the session across all turns, priced at public list rates.

      - `output_tokens: optional number`

        Total output tokens generated across all turns.

        format: int64

      - `server_tool_use: optional BetaManagedAgentsServerToolUsage`

        Cumulative server-executed tool usage across all turns.

        - `web_fetch_requests: optional number`

          Number of server-executed web fetch requests.

          format: int32

        - `web_search_requests: optional number`

          Number of server-executed web search requests.

          format: int32

    - `budget: optional BetaManagedAgentsBudgetLimit or null`

      The session's configured budget at the snapshot time, or null when the session has no budget.

  - `BetaManagedAgentsWorkflowRunCreatedEvent object`

    A workflow run was created. A workflow run is background work that the session's agent starts. Emitted once per run, before the run's other `workflow_run.*` events.

    - `type: "workflow_run.created"`

    - `id: string`

      Unique identifier for this event.

    - `description: string or null`

      Description that the agent gave the run, passed on as written, or `null` if it gave none.

    - `name: string`

      Name that the agent gave the run, passed on as written, or a name that the server assigned.

    - `phases: array of BetaManagedAgentsWorkflowRunPhase`

      The phases that the run's plan declares, in the plan's order. Can be empty.

      - `id: string`

        Unique identifier for the phase.

      - `description: string or null`

        Description that the agent gave the phase, passed on as written, or `null` if it gave none.

      - `name: string`

        Name that the agent gave the phase, passed on as written.

    - `processed_at: string`

      Timestamp when this event was processed.

      format: date-time

    - `workflow_run_id: string`

      Identifier of the run. The same value is on all of the run's `workflow_run.*` events.

  - `BetaManagedAgentsWorkflowRunStatusEndedEvent object`

    A workflow run ended. Emitted once per run, as the last of the run's `workflow_run.*` events.

    - `type: "workflow_run.status_ended"`

    - `id: string`

      Unique identifier for this event.

    - `processed_at: string`

      Timestamp when this event was processed.

      format: date-time

    - `result: BetaManagedAgentsWorkflowRunResult`

      How the run ended.

      - `BetaManagedAgentsWorkflowRunResultCompleted object`

        The run's plan, a program that the agent wrote, finished. This does not say whether the work succeeded.

        - `type: "completed"`

      - `BetaManagedAgentsWorkflowRunResultErrorObject object`

        The run failed or reached its time limit.

        - `type: "error"`

        - `error: BetaManagedAgentsWorkflowRunErrorObject`

          Why the run did not finish.

          - `BetaManagedAgentsTimeoutWorkflowRunErrorObject object`

            The run reached its time limit.

            - `type: "timeout_error"`

            - `message: string`

              Short explanation written by the server. It never contains content from the run or its agents.

          - `BetaManagedAgentsProgramWorkflowRunErrorObject object`

            The plan, a program that the agent wrote, failed, or the server refused it.

            - `type: "program_error"`

            - `message: string`

              Short explanation written by the server. It never contains content from the run or its agents.

          - `BetaManagedAgentsUnknownWorkflowRunErrorObject object`

            A failure that has no type of its own.

            - `type: "unknown_error"`

            - `message: string`

              Short explanation written by the server. It never contains content from the run or its agents.

          - `BetaManagedAgentsThreadLimitWorkflowRunErrorObject object`

            The run exceeded the limit on the number of threads that a run can create.

            - `type: "thread_limit_error"`

            - `message: string`

              Short explanation written by the server. It never contains content from the run or its agents.

          - `BetaManagedAgentsMaxWorkflowRunsWorkflowRunErrorObject object`

            No run was created, because the session was at its limit of open workflow runs, which are runs that have not ended. Only `workflow_run.error` carries this type.

            - `type: "max_workflow_runs_error"`

            - `message: string`

              Short explanation written by the server. It never contains content from the run or its agents.

      - `BetaManagedAgentsWorkflowRunResultStopped object`

        The agent stopped the run.

        - `type: "stopped"`

    - `workflow_run_id: string`

      Identifier of the run. The same value is on all of the run's `workflow_run.*` events.

  - `BetaManagedAgentsWorkflowRunPhaseStartedEvent object`

    A workflow run's plan entered a phase.

    - `type: "workflow_run.phase_started"`

    - `id: string`

      Unique identifier for this event.

    - `processed_at: string`

      Timestamp when this event was processed.

      format: date-time

    - `workflow_run_id: string`

      Identifier of the run. The same value is on all of the run's `workflow_run.*` events.

    - `workflow_run_phase_id: string`

      Identifier of the phase, as in `phases` on the run's `workflow_run.created` event.

  - `BetaManagedAgentsWorkflowRunPhaseEndedEvent object`

    A workflow run's plan left a phase, or the run's end closed it. Emitted once for every `workflow_run.phase_started` event, before the run's `workflow_run.status_ended` event. The event does not say whether the plan finished the phase's work, or why it left.

    - `type: "workflow_run.phase_ended"`

    - `id: string`

      Unique identifier for this event.

    - `phase_started_id: string`

      Identifier of the `workflow_run.phase_started` event that opened the phase.

    - `processed_at: string`

      Timestamp when this event was processed.

      format: date-time

    - `workflow_run_id: string`

      Identifier of the run. The same value is on all of the run's `workflow_run.*` events.

    - `workflow_run_phase_id: string`

      Identifier of the phase, as in `phases` on the run's `workflow_run.created` event.

  - `BetaManagedAgentsWorkflowRunStatusRunningEvent object`

    A workflow run is running. Emitted when the run starts to execute, and each time it resumes after being idle. A run that starts idle emits `workflow_run.status_idle` first.

    - `type: "workflow_run.status_running"`

    - `id: string`

      Unique identifier for this event.

    - `processed_at: string`

      Timestamp when this event was processed.

      format: date-time

    - `workflow_run_id: string`

      Identifier of the run. The same value is on all of the run's `workflow_run.*` events.

  - `BetaManagedAgentsWorkflowRunStatusIdleEvent object`

    A workflow run is idle. Emitted each time the run goes idle, whatever the cause. If the run ends while idle, no `workflow_run.status_running` comes between this event and its `workflow_run.status_ended`.

    - `type: "workflow_run.status_idle"`

    - `id: string`

      Unique identifier for this event.

    - `processed_at: string`

      Timestamp when this event was processed.

      format: date-time

    - `workflow_run_id: string`

      Identifier of the run. The same value is on all of the run's `workflow_run.*` events.

  - `BetaManagedAgentsWorkflowRunErrorEvent object`

    A workflow run met an error, or an error kept a run from being created. A run that ends with a `result.type` of `error` emits this event before its `workflow_run.status_ended`, with the same `error`.

    - `type: "workflow_run.error"`

    - `id: string`

      Unique identifier for this event.

    - `error: BetaManagedAgentsWorkflowRunErrorObject`

      Why the run did not finish, or was not created.

    - `processed_at: string`

      Timestamp when this event was processed.

      format: date-time

    - `workflow_run_id: string or null`

      Identifier of the run that met the error, or `null` when the error kept a run from being created.

#### Example

```bash
curl https://api.anthropic.com/v1/sessions/$SESSION_ID/threads/$THREAD_ID/stream \
    -H 'anthropic-version: 2026-10-21' \
    -H 'anthropic-beta: managed-agents-2026-04-01' \
    -H "Authorization: Bearer $ANTHROPIC_API_KEY"
```

##### Response (200)

```json
{
  "id": "sevt_011CZkZGPp1iBcp4kaQSihUm",
  "content": [
    {
      "text": "Where is my order #1234?",
      "type": "text"
    }
  ],
  "type": "user.message",
  "processed_at": "2026-03-15T10:00:00Z"
}
```

#### Example (Claude Platform on AWS)

```bash
curl https://aws-external-anthropic.$AWS_REGION.api.aws/v1/sessions/$SESSION_ID/threads/$THREAD_ID/stream \
    -H 'anthropic-version: 2026-10-21' \
    -H 'anthropic-beta: managed-agents-2026-04-01' \
    --aws-sigv4 "aws:amz:$AWS_REGION:aws-external-anthropic" \
    --user "$AWS_ACCESS_KEY_ID:$AWS_SECRET_ACCESS_KEY" \
    -H "x-amz-security-token: $AWS_SESSION_TOKEN" \
    -H "anthropic-workspace-id: $ANTHROPIC_AWS_WORKSPACE_ID"
```

#### Example (Google Cloud, Anthropic managed)

```bash
curl https://claude.googleapis.com/v1/projects/$ANTHROPIC_GOOGLE_CLOUD_PROJECT/locations/global/workspaces/$ANTHROPIC_GOOGLE_CLOUD_WORKSPACE_ID/invoke/v1/sessions/$SESSION_ID/threads/$THREAD_ID/stream \
    -H 'anthropic-version: 2026-10-21' \
    -H 'anthropic-beta: managed-agents-2026-04-01' \
    -H "Authorization: Bearer $(gcloud auth application-default print-access-token)"
```