---
title: Set Connector Request Block
url: https://platform.claude.com/docs/en/api/beta/organization/connector_request_blocks/set
---

# Set Connector Request Block

**POST** `/v1/organizations/connector_request_blocks/{directory_connector_id}`

Block one directory connector for the organization, whether or not any member asked
for it.

Members can no longer ask for the connector, and every member waiting on it is denied,
as the Deny Connector Request endpoint does. The block is set whatever the Connector
Request's `status`. A block that is already present is left as it is and returned. Only
a connector that the connector directory lists and shows to the organization can be
blocked with this endpoint, and any other returns `404`. To block one that it no longer
shows, deny its Connector Request with `block`. A block on a connector that the
organization has enabled takes effect once the connector is removed.

Setting a block is done in steps that each take effect on their own. A `503` means the
call may have stopped part of the way: members it denied stay denied, no block was
recorded, and repeating the call finishes it. A `503` with error code
`block_not_recorded` means that every waiting member was denied but the block was not
recorded. Repeat the call to finish. If the directory has stopped showing the
connector meanwhile, the repeat returns `404`, and denying its Connector Request with
`block` sets the block instead.

**Accepted credentials:** an Admin API key with the `write:connector_requests` scope.

Every request must include the beta header `anthropic-beta: ce-connectors-2026-09-16`. A request without it returns `404`, exactly as if the endpoint did not exist. The Connectors API is in beta and is available to Claude Enterprise organizations only. It is not available to Claude Platform (Claude Console) organizations, or to organizations with HIPAA readiness enabled.

## Path parameters

- `directory_connector_id: string`

  ID of the connector's listing in the connector directory (prefixed `mcpd_`), the same ID as `directory_connector.id` on Connector Requests and Connector Request Blocks.

## Headers

- `"anthropic-beta": array of AnthropicBeta`

  This endpoint is in beta: requests must send `ce-connectors-2026-09-16` in this header.

  - `string`

  - `"computer-use-2024-10-22"`

  - `"computer-use-2025-01-24"`

  - `"output-128k-2025-02-19"`

  - `"mcp-client-2025-04-04"`

  - `"mcp-client-2025-11-20"`

  - `"dev-full-thinking-2025-05-14"`

  - `"interleaved-thinking-2025-05-14"`

  - `"code-execution-2025-05-22"`

  - `"context-1m-2025-08-07"`

  - `"context-management-2025-06-27"`

  - `"model-context-window-exceeded-2025-08-26"`

  - `"fast-mode-2026-02-01"`

  - `"output-300k-2026-03-24"`

  - `"user-profiles-2026-03-24"`

  - `"user-profiles-2026-08-18"`

  - `"user-profiles-2026-09-04"`

  - `"advisor-tool-2026-03-01"`

  - `"managed-agents-2026-04-01"`

  - `"dreaming-2026-04-21"`

  - `"thinking-token-count-2026-05-13"`

  - `"server-side-fallback-2026-06-01"`

  - `"server-side-fallback-2026-07-01"`

  - `"fallback-credit-2026-06-01"`

  - `"fallback-credit-2026-07-01"`

  - `"agent-memory-2026-07-22"`

  - `"mid-conversation-tool-changes-2026-07-01"`

  - `"compact-2026-01-12"`

  - `"computer-use-2025-11-24"`

  - `"mcp-tunnels-2026-06-22"`

  - `"structured-outputs-2025-11-13"`

  - `"task-budgets-2026-03-13"`

  - `"thinking-display-updates-2026-08-18"`

  - `"mid-conversation-output-config-2026-07-01"`

  - `"thinking-binding-controls-2026-08-01"`

  - `"mid-conversation-system-clear-at-2026-08-21"`

  - `"compact-2026-09-04"`

  - `"inline-tools-2026-09-15"`

  - `"mcp-client-2026-09-15"`

  - `"ce-plugins-2026-09-01"`

  - `"spend-limit-reads-2026-09-26"`

  - `"telemetry-destinations-2026-08-11"`

  - `"webhooks-2026-10-07"`

  - `"admin-user-sign-out-2026-10-08"`

  - `"message-threads-2026-08-12"`

  - `"analytics-usage-cost-2026-08-24"`

  - `"experimental-claude-tag-2026-10-21"`

  - `"admin-ip-allowlist-2026-10-22"`

  - `"ce-claude-code-managed-settings-2026-10-06"`

  - `"ce-connectors-2026-09-16"`

  - `"ce-project-tags-2026-10-09"`

  - `"efs-2026-10-01"`

  - `"google-managed-data-controls-2026-09-01"`

  - `"mcp-client-2026-11-21"`

  - `"platform-efs-attestation-2026-11-05"`

  - `"resumption-2026-10-08"`

  - `"thinking-display-titles-2026-12-01"`

  - `"user-profiles-billing-2026-10-01"`

## Returns

- `BetaConnectorRequestBlock object`

  Stops the organization's members from asking for one directory connector. It has
  no ID of its own and is addressed by `directory_connector.id`.

  - `type: "connector_request_block"`

    Object type. Always `connector_request_block`.

    default: connector_request_block

  - `created_at: string`

    RFC 3339 datetime string: when the block was last set. Setting a block through this API when one is already present does not change it, and an owner who declines the connector with a block again in claude.ai moves it.

    format: date-time

  - `directory_connector: BetaDirectoryConnector`

    The blocked directory connector. When the connector directory does not show the listing to the organization, only `id` is set.

    - `type: "directory_connector"`

      Object type. Always `directory_connector`.

      default: directory_connector

    - `id: string`

      Tagged ID of the directory listing (`mcpd_` prefix). The same for every organization; distinct from the `mcpsrv_` ID an organization's enabled connector has.

    - `description: string or null`

      The listing's one-line description; null when the listing gives none, or once delisted.

    - `directory_url: string or null`

      The listing's page in the connector directory on claude.ai; null when the listing has no page yet, or once delisted.

    - `name: string or null`

      The listing's display name as members see it; when the directory no longer lists the connector, the name it last gave it, or null.

    - `url: string or null`

      The origin (scheme://host[:port]) of the server's URL, never its path or query; null when the listing has no fixed URL (none, or one chosen at enable time), or once delisted.

## Errors

Any method can also return the general [HTTP errors](https://platform.claude.com/docs/en/api/errors?sdk=http).

Each code below is the value of `error.details.error_code` in the response body.

- `sandbox_egress_restricted` (HTTP status 403)

  The request came from a Claude sandbox with restricted network access, which is not allowed to make this request. Send it from outside the sandbox, or from a sandbox with unrestricted network access.

- `block_not_recorded` (HTTP status 503)

  The members waiting on the connector were denied, but the Connector Request Block could not be recorded. Repeat the request to finish.

## Example

```bash
curl https://api.anthropic.com/v1/organizations/connector_request_blocks/$DIRECTORY_CONNECTOR_ID \
    -X POST \
    -H 'Content-Length: 0' \
    -H 'anthropic-version: 2026-10-21' \
    -H 'anthropic-beta: ce-connectors-2026-09-16' \
    -H "Authorization: Bearer $ANTHROPIC_API_KEY"
```

### Response (200)

```json
{
  "created_at": "2019-12-27T18:11:19.117Z",
  "directory_connector": {
    "id": "id",
    "description": "description",
    "directory_url": "directory_url",
    "name": "name",
    "type": "directory_connector",
    "url": "url"
  },
  "type": "connector_request_block"
}
```