---
title: Set Plugin Installation Setting
url: https://platform.claude.com/docs/en/api/beta/organization/plugins/installation_settings/update
---

# Set Plugin Installation Setting

**POST** `/v1/organizations/plugins/{plugin_id}/installation_settings/{target}`

Set or change an organization-owned Plugin's installation setting for the whole
organization or for one RBAC Group.

Writing the value a target already holds of its own changes nothing.

A member-owned Plugin has shares instead of installation settings, so this path
returns 404 for one.

Send a Plugin's installation-setting writes one at a time. If several writes for the
same Plugin arrive at the same time, the server handles them one after another and
can answer some of them with `503` instead of applying them. That `503` carries
`x-should-retry: true`, and the write is safe to repeat: wait a second or two, then
send it again.

**Accepted credentials:** an Admin API key with the `write:plugins` scope.

**Rate limit:** 60 requests per minute per organization, shared by all Plugins API requests that create, change, or delete something.

The `anthropic-beta: ce-plugins-2026-09-01` header is accepted but not required. A request without it must send `anthropic-version`. The Plugins API is available to Claude Enterprise organizations only. It is not available to Claude Platform (Claude Console) organizations, or to organizations with HIPAA readiness enabled.

## Path parameters

- `plugin_id: string`

  ID of the Plugin (prefixed `plugin_`).

- `target: string`

  The target whose setting is written: the literal `organization` for the Plugin's organization-wide setting, or an RBAC Group's ID (prefixed `rbac_group_`) for that group's own setting. Writing the `organization` target stops the Plugin from inheriting its marketplace's default, even when the value written equals that default.

## Headers

- `"anthropic-version": optional string`

  The version of the Claude API you want to use.

  Read more about versioning and our version history [here](https://platform.claude.com/docs/en/api/versioning?sdk=http).

- `"anthropic-beta": optional array of AnthropicBeta`

  Optional header to specify the beta version(s) you want to use.

  - `string`

  - `"computer-use-2024-10-22"`

  - `"computer-use-2025-01-24"`

  - `"output-128k-2025-02-19"`

  - `"mcp-client-2025-04-04"`

  - `"mcp-client-2025-11-20"`

  - `"dev-full-thinking-2025-05-14"`

  - `"interleaved-thinking-2025-05-14"`

  - `"code-execution-2025-05-22"`

  - `"context-1m-2025-08-07"`

  - `"context-management-2025-06-27"`

  - `"model-context-window-exceeded-2025-08-26"`

  - `"fast-mode-2026-02-01"`

  - `"output-300k-2026-03-24"`

  - `"user-profiles-2026-03-24"`

  - `"user-profiles-2026-08-18"`

  - `"user-profiles-2026-09-04"`

  - `"advisor-tool-2026-03-01"`

  - `"managed-agents-2026-04-01"`

  - `"dreaming-2026-04-21"`

  - `"thinking-token-count-2026-05-13"`

  - `"server-side-fallback-2026-06-01"`

  - `"server-side-fallback-2026-07-01"`

  - `"fallback-credit-2026-06-01"`

  - `"fallback-credit-2026-07-01"`

  - `"agent-memory-2026-07-22"`

  - `"mid-conversation-tool-changes-2026-07-01"`

  - `"compact-2026-01-12"`

  - `"computer-use-2025-11-24"`

  - `"mcp-tunnels-2026-06-22"`

  - `"structured-outputs-2025-11-13"`

  - `"task-budgets-2026-03-13"`

  - `"thinking-display-updates-2026-08-18"`

  - `"mid-conversation-output-config-2026-07-01"`

  - `"thinking-binding-controls-2026-08-01"`

  - `"mid-conversation-system-clear-at-2026-08-21"`

  - `"compact-2026-09-04"`

  - `"inline-tools-2026-09-15"`

  - `"mcp-client-2026-09-15"`

  - `"ce-plugins-2026-09-01"`

  - `"spend-limit-reads-2026-09-26"`

  - `"telemetry-destinations-2026-08-11"`

  - `"webhooks-2026-10-07"`

  - `"admin-user-sign-out-2026-10-08"`

  - `"message-threads-2026-08-12"`

  - `"analytics-usage-cost-2026-08-24"`

  - `"experimental-claude-tag-2026-10-21"`

  - `"admin-ip-allowlist-2026-10-22"`

  - `"ce-claude-code-managed-settings-2026-10-06"`

  - `"ce-connectors-2026-09-16"`

  - `"ce-project-tags-2026-10-09"`

  - `"efs-2026-10-01"`

  - `"google-managed-data-controls-2026-09-01"`

  - `"mcp-client-2026-11-21"`

  - `"platform-efs-attestation-2026-11-05"`

  - `"resumption-2026-10-08"`

  - `"thinking-display-titles-2026-12-01"`

  - `"user-profiles-billing-2026-10-01"`

## Body parameters

- `installation_preference: BetaPluginInstallationPreference`

  The installation setting the target is to hold for this Plugin: one of `required`, `auto_install`, `available`, `not_available`.

  - `"auto_install"`

  - `"available"`

  - `"not_available"`

  - `"required"`

## Returns

- `BetaPluginInstallationSetting object`

  The installation setting an organization-owned Plugin holds for one
  target. It has no ID of its own: it is addressed by the Plugin's ID and the
  target.

  - `type: "plugin_installation_setting"`

    Always `plugin_installation_setting`.

    default: plugin_installation_setting

  - `created_at: string`

    When the target was first given a setting for this Plugin.

    format: date-time

  - `installation_preference: BetaPluginInstallationPreference`

    The setting the target holds for this Plugin. One of `required`, `auto_install`, `available`, `not_available`; a value this API does not yet name is returned as stored.

    - `"auto_install"`

    - `"available"`

    - `"not_available"`

    - `"required"`

  - `plugin_id: string`

    The Plugin's ID.

  - `target: BetaPluginInstallationTarget`

    Whose setting this is: `organization` (the Plugin's own organization-wide setting) or `rbac_group` (one RBAC Group's own setting).

    - `BetaPluginTargetOrganization object`

      - `type: "organization"`

        Every member of the organization.

        default: organization

    - `BetaPluginTargetRBACGroup object`

      - `type: "rbac_group"`

        An RBAC Group.

        default: rbac_group

      - `rbac_group_id: string`

        The RBAC Group's ID.

  - `updated_at: string`

    When its setting last changed.

    format: date-time

## Errors

Any method can also return the general [HTTP errors](https://platform.claude.com/docs/en/api/errors?sdk=http).

Each code below is the value of `error.details.error_code` in the response body.

- `sandbox_egress_restricted` (HTTP status 403)

  The request came from a Claude sandbox with restricted network access, which is not allowed to make this request. Send it from outside the sandbox, or from a sandbox with unrestricted network access.

## Example

```bash
curl https://api.anthropic.com/v1/organizations/plugins/$PLUGIN_ID/installation_settings/$TARGET \
    -H 'Content-Type: application/json' \
    -H 'anthropic-version: 2026-10-21' \
    -H "Authorization: Bearer $ANTHROPIC_API_KEY" \
    -d '{
          "installation_preference": "required"
        }'
```

### Response (200)

```json
{
  "created_at": "2026-03-14T09:26:53.589793Z",
  "installation_preference": "auto_install",
  "plugin_id": "plugin_01JyHfbRkZvD1gW7oTqXc3Ne",
  "target": {
    "type": "organization"
  },
  "type": "plugin_installation_setting",
  "updated_at": "2026-03-14T09:26:53.589793Z"
}
```