---
title: Set RBAC Group Claude Code Managed Settings
url: https://platform.claude.com/docs/en/api/beta/organization/claude_code/managed_settings/rbac_groups/set
---

# Set RBAC Group Claude Code Managed Settings

**POST** `/v1/organizations/claude_code/managed_settings/rbac_groups/{rbac_group_id}`

Create or replace an RBAC Group's Claude Code managed settings.

New settings join the end of `rbac_group_order`, and existing settings keep their place. Until the group is moved up, its members who also belong to an earlier group keep that group's settings. In `organization` mode a write changes no member's settings until the organization switches to `rbac_groups` mode. Once a group has settings, that switch no longer copies the organization settings into default settings, so members in no RBAC Group in `rbac_group_order` receive no settings unless you set the default settings before the switch.

Get the group's ID from the RBAC Groups API. One key can hold `read:rbac_groups` and `write:claude_code_managed_settings`.

**Accepted credentials:** an organization-level Admin API key with the `write:claude_code_managed_settings` scope.

Every request must include the beta header `anthropic-beta: ce-claude-code-managed-settings-2026-10-06`. A request without it, or from an organization not enabled for this beta, returns `404`. The Claude Code Managed Settings API is in beta and is available to Claude Enterprise organizations only.

A write that returns `503` may have applied. Retrying it is safe.

## Path parameters

- `rbac_group_id: string`

  The RBAC Group's ID, prefixed `rbac_group_`.

## Headers

- `"anthropic-version": optional string`

  The version of the Claude API you want to use.

  Read more about versioning and our version history [here](https://platform.claude.com/docs/en/api/versioning?sdk=http).

- `"anthropic-beta": array of AnthropicBeta`

  This endpoint is in beta: requests must send `ce-claude-code-managed-settings-2026-10-06` in this header.

  - `string`

  - `"computer-use-2024-10-22"`

  - `"computer-use-2025-01-24"`

  - `"output-128k-2025-02-19"`

  - `"mcp-client-2025-04-04"`

  - `"mcp-client-2025-11-20"`

  - `"dev-full-thinking-2025-05-14"`

  - `"interleaved-thinking-2025-05-14"`

  - `"code-execution-2025-05-22"`

  - `"context-1m-2025-08-07"`

  - `"context-management-2025-06-27"`

  - `"model-context-window-exceeded-2025-08-26"`

  - `"fast-mode-2026-02-01"`

  - `"output-300k-2026-03-24"`

  - `"user-profiles-2026-03-24"`

  - `"user-profiles-2026-08-18"`

  - `"user-profiles-2026-09-04"`

  - `"advisor-tool-2026-03-01"`

  - `"managed-agents-2026-04-01"`

  - `"dreaming-2026-04-21"`

  - `"thinking-token-count-2026-05-13"`

  - `"server-side-fallback-2026-06-01"`

  - `"server-side-fallback-2026-07-01"`

  - `"fallback-credit-2026-06-01"`

  - `"fallback-credit-2026-07-01"`

  - `"agent-memory-2026-07-22"`

  - `"mid-conversation-tool-changes-2026-07-01"`

  - `"compact-2026-01-12"`

  - `"computer-use-2025-11-24"`

  - `"mcp-tunnels-2026-06-22"`

  - `"structured-outputs-2025-11-13"`

  - `"task-budgets-2026-03-13"`

  - `"thinking-display-updates-2026-08-18"`

  - `"mid-conversation-output-config-2026-07-01"`

  - `"thinking-binding-controls-2026-08-01"`

  - `"mid-conversation-system-clear-at-2026-08-21"`

  - `"compact-2026-09-04"`

  - `"inline-tools-2026-09-15"`

  - `"mcp-client-2026-09-15"`

  - `"ce-plugins-2026-09-01"`

  - `"spend-limit-reads-2026-09-26"`

  - `"telemetry-destinations-2026-08-11"`

  - `"webhooks-2026-10-07"`

  - `"admin-user-sign-out-2026-10-08"`

  - `"message-threads-2026-08-12"`

  - `"analytics-usage-cost-2026-08-24"`

  - `"experimental-claude-tag-2026-10-21"`

  - `"admin-ip-allowlist-2026-10-22"`

  - `"ce-claude-code-managed-settings-2026-10-06"`

  - `"ce-connectors-2026-09-16"`

  - `"ce-project-tags-2026-10-09"`

  - `"efs-2026-10-01"`

  - `"google-managed-data-controls-2026-09-01"`

  - `"mcp-client-2026-11-21"`

  - `"platform-efs-attestation-2026-11-05"`

  - `"resumption-2026-10-08"`

  - `"thinking-display-titles-2026-12-01"`

  - `"user-profiles-billing-2026-10-01"`

## Body parameters

- `settings: map[unknown]`

  The whole settings document, a JSON object of Claude Code managed settings. It replaces any stored document. At most 1 MiB, measured as compact JSON with non-ASCII characters written as Unicode escapes.

## Returns

- `BetaClaudeCodeRBACGroupManagedSettings object`

  - `type: "claude_code_rbac_group_managed_settings"`

    Always `claude_code_rbac_group_managed_settings`.

    default: claude_code_rbac_group_managed_settings

  - `created_at: string`

    When the settings document this group uses was first stored, in RFC 3339 format. This can be earlier than when the group got its settings, and it changes if the group gets a different document.

    format: date-time

  - `rbac_group_id: string`

    The RBAC Group's ID, prefixed `rbac_group_`.

  - `rbac_group_status: BetaClaudeCodeRBACGroupStatus`

    Whether the group is still one of the organization's RBAC Groups. Its `type` is `active` if it is, `deleted` if it is not, and `unknown` if that cannot be checked right now. A deleted group's settings stay in `rbac_group_order` but match no member.

    - `BetaClaudeCodeRBACGroupStatusActive object`

      - `type: "active"`

        Always `active`.

        default: active

    - `BetaClaudeCodeRBACGroupStatusDeleted object`

      - `type: "deleted"`

        Always `deleted`.

        default: deleted

    - `BetaClaudeCodeRBACGroupStatusUnknown object`

      - `type: "unknown"`

        Always `unknown`.

        default: unknown

  - `settings: map[unknown] or null`

    The group's settings document, or `null` if it can no longer be read. Replacing it fixes this.

  - `updated_at: string`

    When this group's settings or its position in the order last changed, in RFC 3339 format. Its position changes whenever the number of groups ahead of it changes.

    format: date-time

## Errors

Any method can also return the general [HTTP errors](https://platform.claude.com/docs/en/api/errors?sdk=http).

Each code below is the value of `error.details.error_code` in the response body.

- `cmek_feature_unsupported` (HTTP status 400)

  This stored settings document currently cannot be read or replaced. Contact support, or, if you no longer need these settings, delete the group's settings or clear the default.

- `cmek_key_disabled` (HTTP status 400)

  The workspace's customer-managed encryption key is disabled or revoked. Re-enable the key, then retry.

- `rbac_group_order_limit_exceeded` (HTTP status 400)

  The RBAC Group order already has the most groups allowed. Delete another group's settings first.

- `request_body_timeout` (HTTP status 400)

  The request body did not finish arriving in time, so nothing was done. Send a smaller body, or send it over a faster connection.

- `settings_document_limit_exceeded` (HTTP status 400)

  The organization has reached its limit of settings documents, counting unused ones. An owner can remove unused documents in claude.ai. Deleting a group's settings or clearing the default settings also frees a document, if nothing else uses it. None of these works once the organization has also reached its settings history limit.

- `settings_history_limit_exceeded` (HTTP status 400)

  The organization has reached its settings history limit, a cap on stored versions of its settings documents. Nothing in the API or claude.ai lowers the count, so contact support. Creating or deleting group settings, creating or clearing the default settings, and reordering are refused. Changing the mode still works, unless it would copy the organization settings into a new default.

- `sandbox_egress_restricted` (HTTP status 403)

  The request came from a Claude sandbox with restricted network access, which is not allowed to make this request. Send it from outside the sandbox, or from a sandbox with unrestricted network access.

- `rbac_group_not_found` (HTTP status 404)

  The RBAC Group is not one of the organization's groups.

## Example

```bash
curl https://api.anthropic.com/v1/organizations/claude_code/managed_settings/rbac_groups/$RBAC_GROUP_ID \
    -H 'Content-Type: application/json' \
    -H 'anthropic-version: 2026-10-21' \
    -H 'anthropic-beta: ce-claude-code-managed-settings-2026-10-06' \
    -H "Authorization: Bearer $ANTHROPIC_API_KEY" \
    -d '{
          "settings": {
            "permissions": {
              "deny": [
                "Read(./.env)"
              ]
            }
          }
        }'
```

### Response (200)

```json
{
  "created_at": "2019-12-27T18:11:19.117Z",
  "rbac_group_id": "rbac_group_012rppKaSVsmTo6NqRDXQXNF",
  "rbac_group_status": {
    "type": "active"
  },
  "settings": {
    "foo": "bar"
  },
  "type": "claude_code_rbac_group_managed_settings",
  "updated_at": "2019-12-27T18:11:19.117Z"
}
```