---
title: Set Spend Limit
url: https://platform.claude.com/docs/en/api/beta/organization/spend_limits/set
---

# Set Spend Limit

**POST** `/v1/organizations/spend_limits`

Set a spend limit.

Upsert keyed on (scope, period): setting a limit that already exists
overwrites it in place. A Claude Enterprise organization sets `user`
limits. Its seat-tier, group, and organization-level defaults are configured
in claude.ai. A Claude Console organization sets `organization` and
`workspace` limits, which are monthly and always carry an amount. Setting those
limits is in an early access preview. To request access, contact your
Anthropic account team.

## Headers

- `"anthropic-version": optional string`

  The version of the Claude API you want to use.

  Read more about versioning and our version history [here](https://platform.claude.com/docs/en/api/versioning?sdk=http).

- `"anthropic-beta": optional array of AnthropicBeta`

  Optional header to specify the beta version(s) you want to use.

  - `string`

  - `"computer-use-2024-10-22"`

  - `"computer-use-2025-01-24"`

  - `"output-128k-2025-02-19"`

  - `"mcp-client-2025-04-04"`

  - `"mcp-client-2025-11-20"`

  - `"dev-full-thinking-2025-05-14"`

  - `"interleaved-thinking-2025-05-14"`

  - `"code-execution-2025-05-22"`

  - `"context-1m-2025-08-07"`

  - `"context-management-2025-06-27"`

  - `"model-context-window-exceeded-2025-08-26"`

  - `"fast-mode-2026-02-01"`

  - `"output-300k-2026-03-24"`

  - `"user-profiles-2026-03-24"`

  - `"user-profiles-2026-08-18"`

  - `"user-profiles-2026-09-04"`

  - `"advisor-tool-2026-03-01"`

  - `"managed-agents-2026-04-01"`

  - `"dreaming-2026-04-21"`

  - `"thinking-token-count-2026-05-13"`

  - `"server-side-fallback-2026-06-01"`

  - `"server-side-fallback-2026-07-01"`

  - `"fallback-credit-2026-06-01"`

  - `"fallback-credit-2026-07-01"`

  - `"agent-memory-2026-07-22"`

  - `"mid-conversation-tool-changes-2026-07-01"`

  - `"compact-2026-01-12"`

  - `"computer-use-2025-11-24"`

  - `"mcp-tunnels-2026-06-22"`

  - `"structured-outputs-2025-11-13"`

  - `"task-budgets-2026-03-13"`

  - `"thinking-display-updates-2026-08-18"`

  - `"mid-conversation-output-config-2026-07-01"`

  - `"thinking-binding-controls-2026-08-01"`

  - `"mid-conversation-system-clear-at-2026-08-21"`

  - `"compact-2026-09-04"`

  - `"inline-tools-2026-09-15"`

  - `"mcp-client-2026-09-15"`

  - `"ce-plugins-2026-09-01"`

  - `"spend-limit-reads-2026-09-26"`

  - `"telemetry-destinations-2026-08-11"`

  - `"webhooks-2026-10-07"`

  - `"admin-user-sign-out-2026-10-08"`

  - `"message-threads-2026-08-12"`

  - `"analytics-usage-cost-2026-08-24"`

  - `"experimental-claude-tag-2026-10-21"`

  - `"admin-ip-allowlist-2026-10-22"`

  - `"ce-claude-code-managed-settings-2026-10-06"`

  - `"ce-connectors-2026-09-16"`

  - `"ce-project-tags-2026-10-09"`

  - `"efs-2026-10-01"`

  - `"google-managed-data-controls-2026-09-01"`

  - `"mcp-client-2026-11-21"`

  - `"platform-efs-attestation-2026-11-05"`

  - `"resumption-2026-10-08"`

  - `"thinking-display-titles-2026-12-01"`

  - `"user-profiles-billing-2026-10-01"`

## Body parameters

- `amount: string or null`

  Limit amount as a non-negative integer decimal string in the minor unit of the organization's billing currency (cents for USD): "50000" is $500.00. `null` sets an explicit no-limit override for this scope and `period` only — each period resolves independently, so caps for other periods still apply.

- `scope: BetaSpendLimitUserScope or BetaSpendLimitOrganizationScope or BetaSpendLimitWorkspaceScope`

  What the limit applies to. Claude Enterprise organizations set `user` limits. Claude Console organizations set `organization` and `workspace` limits. Any other combination returns 400. Setting `organization` and `workspace` limits through the API is in an early access preview. To request access, contact your Anthropic account team.

  - `BetaSpendLimitUserScope object`

    Scope selecting a single member of the organization.

    - `type: "user"`

      Scope type. Always `user` for this scope.

      default: user

    - `user_id: string`

      Tagged ID of the member the spend limit applies to.

  - `BetaSpendLimitOrganizationScope object`

    - `type: "organization"`

      default: organization

  - `BetaSpendLimitWorkspaceScope object`

    Scope selecting one workspace of a Claude Console organization.

    - `type: "workspace"`

      Scope type. Always `workspace` for this scope.

      default: workspace

    - `workspace_id: string`

      Tagged ID of the workspace the spend limit applies to.

- `period: optional BetaSpendLimitPeriod`

  - `"daily"`

  - `"monthly"`

  - `"weekly"`

## Returns

- `BetaSpendLimit object`

  A configured spend limit: a cap on metered spend for one scope and period.

  - `type: "spend_limit"`

    Object type. Always `spend_limit`.

    default: spend_limit

  - `id: string`

    Unique tagged ID of the spend limit (`spl_...`).

  - `amount: string or null`

    Limit amount as a non-negative integer decimal string in the minor unit of `currency` (cents for USD): "50000" is $500.00. `null` means no numeric cap is configured at this scope — see the effective report for whether a limit applies.

  - `auto_raise: BetaSpendLimitAutoRaise or null`

    Read-only. The automatic raise on this limit, or `null` if it has none. Only a Claude Enterprise member's per-user limit can have one. The raise is set when the member's spend-limit increase request is approved automatically, and Anthropic reverts the limit some time after the raise's `expires_at`. Setting the limit to a different amount before the revert, through this API or in claude.ai, ends the raise for good: this field becomes `null` and the limit is not reverted, even if a later write sets the raised amount again. Setting the same amount leaves the raise in place, and the limit still reverts. A later period's automatic approval can start a new raise on the same limit.

    - `expires_at: string`

      RFC 3339 datetime at which the raise expires: the start of the limit's next period. The limit keeps the raised amount until Anthropic reverts it some time later, so this can be in the past.

      format: date-time

    - `reverts_to: BetaSpendLimitAutoRaiseRevertsTo`

      What the revert does: restore the member's earlier per-user amount, or remove this limit so an inherited one applies again.

      - `BetaSpendLimitAutoRaiseRevertsToAmount object`

        The member had a per-user limit before the raise. The revert restores
        this amount.

        - `type: "amount"`

          Always `amount` for this variant.

          default: amount

        - `amount: string`

          The per-user limit the member had before the raise, as a non-negative integer decimal string in the minor unit of the limit's `currency`.

      - `BetaSpendLimitAutoRaiseRevertsToInherited object`

        The member had no per-user limit for this period before the raise. The
        revert removes this limit, and any inherited limit applies again.

        - `type: "inherited"`

          Always `inherited` for this variant.

          default: inherited

    - `spend_limit_increase_request_id: string`

      Tagged ID (`slir_...`) of the spend-limit increase request whose automatic approval set this limit.

  - `created_at: string`

    RFC 3339 datetime at which the spend limit was created.

    format: date-time

  - `currency: string`

    ISO 4217 code of the organization's billing currency; the unit for `amount`.

  - `is_enabled: boolean`

    Read-only. `false` when extra usage is switched off for this organization (`organization` limit); `amount` is kept and applies again when it's switched back on. Always `true` for other limits.

  - `period: BetaSpendLimitPeriod`

    Length of the window the limit resets over. `amount` caps spend within each period.

    - `"daily"`

    - `"monthly"`

    - `"weekly"`

  - `scope: BetaSpendLimitUserScope or BetaSpendLimitSeatTierScope or BetaSpendLimitRBACGroupScope or 4 more`

    What the limit applies to. A tagged union on `type`; each variant carries the identifier for its scope.

    - `BetaSpendLimitUserScope object`

      Scope selecting a single member of the organization.

      - `type: "user"`

        Scope type. Always `user` for this scope.

        default: user

      - `user_id: string`

        Tagged ID of the member the spend limit applies to.

    - `BetaSpendLimitSeatTierScope object`

      - `type: "seat_tier"`

        default: seat_tier

      - `seat_tier: string`

    - `BetaSpendLimitRBACGroupScope object`

      - `type: "rbac_group"`

        default: rbac_group

      - `rbac_group_id: string`

    - `BetaSpendLimitOrganizationServiceScope object`

      - `type: "organization_service"`

        default: organization_service

      - `service: string`

    - `BetaSpendLimitOrganizationScope object`

      - `type: "organization"`

        default: organization

    - `BetaSpendLimitWorkspaceScope object`

      Scope selecting one workspace of a Claude Console organization.

      - `type: "workspace"`

        Scope type. Always `workspace` for this scope.

        default: workspace

      - `workspace_id: string`

        Tagged ID of the workspace the spend limit applies to.

    - `BetaSpendLimitUsageTierScope object`

      Scope of the monthly spend cap Anthropic sets for a Claude Console
      organization from its usage tier, or a higher cap Anthropic granted the
      organization. Read-only; its `created_at` and `updated_at` are the
      organization's creation time, so `amount` can change while `updated_at` stays
      the same.

      - `type: "usage_tier"`

        Scope type. Always `usage_tier` for this scope.

        default: usage_tier

  - `updated_at: string`

    RFC 3339 datetime at which the spend limit was last modified.

    format: date-time

## Errors

Any method can also return the general [HTTP errors](https://platform.claude.com/docs/en/api/errors?sdk=http).

Each code below is the value of `error.details.error_code` in the response body.

- `sandbox_egress_restricted` (HTTP status 403)

  The request came from a Claude sandbox with restricted network access, which is not allowed to make this request. Send it from outside the sandbox, or from a sandbox with unrestricted network access.

- `spend_limits_admin_api_writes_not_enabled` (HTTP status 403)

  The organization cannot retrieve, set or delete spend limits with an Admin API credential.

## Example

```bash
curl https://api.anthropic.com/v1/organizations/spend_limits \
    -H 'Content-Type: application/json' \
    -H 'anthropic-version: 2026-10-21' \
    -H "Authorization: Bearer $ANTHROPIC_API_KEY" \
    -d '{
          "amount": "50000",
          "scope": {
            "type": "user",
            "user_id": "user_01WxYzAbCdEfGhJkMnPqRsTu"
          },
          "period": "monthly"
        }'
```

### Response (200)

```json
{
  "id": "id",
  "amount": "50000",
  "auto_raise": {
    "expires_at": "2019-12-27T18:11:19.117Z",
    "reverts_to": {
      "amount": "50000",
      "type": "amount"
    },
    "spend_limit_increase_request_id": "spend_limit_increase_request_id"
  },
  "created_at": "2019-12-27T18:11:19.117Z",
  "currency": "USD",
  "is_enabled": true,
  "period": "daily",
  "scope": {
    "type": "user",
    "user_id": "user_01WxYzAbCdEfGhJkMnPqRsTu"
  },
  "type": "spend_limit",
  "updated_at": "2019-12-27T18:11:19.117Z"
}
```