---
title: Set Up Slack Channel
url: https://platform.claude.com/docs/en/api/beta/organization/claude_tag/slack_channels/create
---

# Set Up Slack Channel

**POST** `/v1/organizations/claude_tag/slack_channels`

Set a Slack channel up for Claude Tag and return it with its identifier. If the channel is already set up, whether in claude.ai, by Claude's first use in it or by an earlier request, the existing channel is returned, so the request can be repeated. `settings`, when sent, is applied as an update applies it. Before a channel is set up, Claude's Slack app confirms with Slack that the channel is in the workspace, is not archived and is visible to the app; a channel that fails the confirmation returns 404. Setting the channel up and applying `settings` are two steps: when the second is refused, the response is the refusal, the channel stays set up with every setting unset, and the error's `details.slack_channel_id` holds the channel's identifier.

## Headers

- `"anthropic-version": optional string`

  The version of the Claude API you want to use.

  Read more about versioning and our version history [here](https://platform.claude.com/docs/en/api/versioning?sdk=http).

- `"anthropic-beta": optional array of AnthropicBeta`

  This endpoint is in beta: requests must send `experimental-claude-tag-2026-10-21` in this header.

  - `string`

  - `"computer-use-2024-10-22"`

  - `"computer-use-2025-01-24"`

  - `"output-128k-2025-02-19"`

  - `"mcp-client-2025-04-04"`

  - `"mcp-client-2025-11-20"`

  - `"dev-full-thinking-2025-05-14"`

  - `"interleaved-thinking-2025-05-14"`

  - `"code-execution-2025-05-22"`

  - `"context-1m-2025-08-07"`

  - `"context-management-2025-06-27"`

  - `"model-context-window-exceeded-2025-08-26"`

  - `"fast-mode-2026-02-01"`

  - `"output-300k-2026-03-24"`

  - `"user-profiles-2026-03-24"`

  - `"user-profiles-2026-08-18"`

  - `"user-profiles-2026-09-04"`

  - `"advisor-tool-2026-03-01"`

  - `"managed-agents-2026-04-01"`

  - `"dreaming-2026-04-21"`

  - `"thinking-token-count-2026-05-13"`

  - `"server-side-fallback-2026-06-01"`

  - `"server-side-fallback-2026-07-01"`

  - `"fallback-credit-2026-06-01"`

  - `"fallback-credit-2026-07-01"`

  - `"agent-memory-2026-07-22"`

  - `"mid-conversation-tool-changes-2026-07-01"`

  - `"compact-2026-01-12"`

  - `"computer-use-2025-11-24"`

  - `"mcp-tunnels-2026-06-22"`

  - `"structured-outputs-2025-11-13"`

  - `"task-budgets-2026-03-13"`

  - `"thinking-display-updates-2026-08-18"`

  - `"mid-conversation-output-config-2026-07-01"`

  - `"thinking-binding-controls-2026-08-01"`

  - `"mid-conversation-system-clear-at-2026-08-21"`

  - `"compact-2026-09-04"`

  - `"inline-tools-2026-09-15"`

  - `"mcp-client-2026-09-15"`

  - `"ce-plugins-2026-09-01"`

  - `"spend-limit-reads-2026-09-26"`

  - `"telemetry-destinations-2026-08-11"`

  - `"webhooks-2026-10-07"`

  - `"admin-user-sign-out-2026-10-08"`

  - `"message-threads-2026-08-12"`

  - `"analytics-usage-cost-2026-08-24"`

  - `"experimental-claude-tag-2026-10-21"`

  - `"admin-ip-allowlist-2026-10-22"`

  - `"ce-claude-code-managed-settings-2026-10-06"`

  - `"ce-connectors-2026-09-16"`

  - `"ce-project-tags-2026-10-09"`

  - `"efs-2026-10-01"`

  - `"google-managed-data-controls-2026-09-01"`

  - `"mcp-client-2026-11-21"`

  - `"platform-efs-attestation-2026-11-05"`

  - `"resumption-2026-10-08"`

  - `"thinking-display-titles-2026-12-01"`

  - `"user-profiles-billing-2026-10-01"`

## Body parameters

- `slack: BetaClaudeTagSlackChannelIdentifiers`

  Slack's own identifiers for the channel to set up. The organization must own the workspace.

  - `channel_id: string`

    Slack's identifier for the channel, starting with `C` or `G`, such as `C0456EFGH`.

    minLength: 2, maxLength: 32

  - `workspace_id: string`

    Slack's identifier for the workspace the channel is in, starting with `T`, such as `T0123ABCD`.

    minLength: 2, maxLength: 32

- `settings: optional BetaClaudeTagSettingsCreate`

  Settings to store on the channel, applied as Update Slack Channel applies them.

  - `enabled: optional boolean or null`

    Whether Claude is on. `true` on a channel turns Claude on in it even when its workspace stores `false`. Null clears it.

  - `environment_id: optional string or null`

    The environment Claude's sessions run in: the identifier of an active environment of the organization, starting with `env_`, or of a self-hosted runner pool of the organization that every member may use, starting with `ccpool_`. Null clears it.

    minLength: 1, maxLength: 64

  - `guest_policy: optional BetaClaudeTagGuestPolicy or null`

    What Claude does in a channel while a Slack guest is in it. Null clears it.

    - `BetaClaudeTagGuestPolicyAllow object`

      Claude answers in the channel.

      - `type: "allow"`

    - `BetaClaudeTagGuestPolicyRestrict object`

      Claude does not answer in the channel.

      - `type: "restrict"`

    - `BetaClaudeTagGuestPolicyChannelOnly object`

      Claude answers with only the Bundles attached to the channel itself.

      - `type: "channel_only"`

  - `instructions: optional string or null`

    Instructions for Claude, up to 8,192 characters after leading and trailing white space is trimmed. Null or blank text clears them.

  - `model: optional string or null`

    The model Claude uses: the identifier of a model, or the name of a model line, that the organization is entitled to for Claude Tag. Null clears it.

    minLength: 1, maxLength: 128

  - `reply_mode: optional BetaClaudeTagReplyMode or null`

    How Claude takes part in the channel: `automatic`, `mention_only`, `always_awake` or `thread`. Only a channel takes one: an update of a workspace that sends a value is refused, and one that sends null changes nothing. Null never clears it: sent to a channel that stores none it changes nothing, and sent to a channel that stores one it is refused, because a stored reply mode can be changed but never cleared; a caller that wants Claude's default behavior sends `automatic`.

    - `BetaClaudeTagReplyModeAutomatic object`

      Claude reads along and joins in when it can help, and pauses on its own in quiet or busy channels.

      - `type: "automatic"`

    - `BetaClaudeTagReplyModeMentionOnly object`

      Claude replies only when it is @-mentioned.

      - `type: "mention_only"`

    - `BetaClaudeTagReplyModeAlwaysAwake object`

      Like `automatic`, but Claude never pauses on its own. Available where it is enabled for the channel.

      - `type: "always_awake"`

    - `BetaClaudeTagReplyModeThread object`

      Every new top-level message in the channel gets its own reply from Claude, in a thread under it. Available where it is enabled for the channel, and only once Claude has been used in the channel.

      - `type: "thread"`

## Returns

- `BetaClaudeTagSlackChannel object`

  A Slack channel set up for Claude Tag, with the settings it stores or, with `include_inherited`, the settings that apply in it.

  - `type: "slack_channel"`

  - `id: string`

    The channel's identifier. Starts with `slch_`. It does not change for as long as the channel is set up, with one exception: a channel that is not configured can get a new one. A channel that is removed and set up again also has a new one. The old one keeps returning 404; look the channel up by its Slack identifiers for the new one.

  - `created_at: string`

    Time the channel was set up, by whichever route. It does not change for as long as `id` does not.

    format: date-time

  - `settings: BetaClaudeTagSettings`

    What the channel itself stores or, with `include_inherited`, what applies in it. `sources` says which.

    - `enabled: boolean or null`

      Whether Claude is on. The nearest settings level that sets it decides.

    - `environment_id: string or null`

      The environment Claude's sessions run in, starting with `env_`, or the identifier of a self-hosted runner pool, starting with `ccpool_`. The nearest settings level that sets it decides.

    - `guest_policy: BetaClaudeTagGuestPolicy or null`

      What Claude does in a channel while a Slack guest is in it. The nearest settings level that sets it decides.

      - `BetaClaudeTagGuestPolicyAllow object`

        Claude answers in the channel.

        - `type: "allow"`

      - `BetaClaudeTagGuestPolicyRestrict object`

        Claude does not answer in the channel.

        - `type: "restrict"`

      - `BetaClaudeTagGuestPolicyChannelOnly object`

        Claude answers with only the Bundles attached to the channel itself.

        - `type: "channel_only"`

    - `instructions: string or null`

      Instructions for Claude. Instructions add up: the text of every settings level that sets it is joined, broadest first.

    - `model: string or null`

      The model Claude uses: a model identifier or the name of a model line. The nearest settings level that sets it decides. When none does, Claude uses the product's default model.

    - `reply_mode: BetaClaudeTagReplyMode or null`

      How Claude takes part in the channel. Only a channel stores one, and no settings level passes one on, so it is always null on a workspace. Null on a channel means the channel stores none yet: Claude then follows the reply mode chosen in Slack, if one was, else `automatic`. A stored reply mode can be changed but never cleared.

      - `BetaClaudeTagReplyModeAutomatic object`

        Claude reads along and joins in when it can help, and pauses on its own in quiet or busy channels.

        - `type: "automatic"`

      - `BetaClaudeTagReplyModeMentionOnly object`

        Claude replies only when it is @-mentioned.

        - `type: "mention_only"`

      - `BetaClaudeTagReplyModeAlwaysAwake object`

        Like `automatic`, but Claude never pauses on its own. Available where it is enabled for the channel.

        - `type: "always_awake"`

      - `BetaClaudeTagReplyModeThread object`

        Every new top-level message in the channel gets its own reply from Claude, in a thread under it. Available where it is enabled for the channel, and only once Claude has been used in the channel.

        - `type: "thread"`

  - `slack: BetaClaudeTagSlackChannelIdentifiers`

    Slack's own identifiers for the channel.

    - `channel_id: string`

      Slack's identifier for the channel, starting with `C` or `G`, such as `C0456EFGH`.

      minLength: 2, maxLength: 32

    - `workspace_id: string`

      Slack's identifier for the workspace the channel is in, starting with `T`, such as `T0123ABCD`.

      minLength: 2, maxLength: 32

  - `sources: BetaClaudeTagSettingSources`

    For each setting, the settings level its value in `settings` comes from.

    - `enabled: BetaClaudeTagSettingSource or null`

      The settings level `enabled` comes from.

      - `BetaClaudeTagSlackChannelSettingSource object`

        The value comes from the addressed Slack channel itself.

        - `type: "slack_channel"`

        - `slack_channel_id: string`

          The channel's identifier, starting with `slch_`.

      - `BetaClaudeTagSlackWorkspaceSettingSource object`

        The value comes from a Slack workspace of the organization.

        - `type: "slack_workspace"`

        - `slack_workspace_id: string`

          The workspace's identifier, starting with `slws_`.

      - `BetaClaudeTagSlackParentChannelSettingSource object`

        The value comes from the channel that a code channel was started from. A parent channel contributes `instructions` and `environment_id` only.

        - `type: "slack_parent_channel"`

        - `slack_channel_id: string`

          The parent channel's identifier, starting with `slch_`.

      - `BetaClaudeTagSlackDefaultSettingSource object`

        The value comes from the organization's Slack defaults, which have no identifier.

        - `type: "slack_default"`

      - `BetaClaudeTagDefaultSettingSource object`

        No settings level sets a value, and the built-in default applies.

        - `type: "default"`

      - `BetaClaudeTagSlackGridChannelSettingSource object`

        The value comes from the addressed channel as it is set up under another workspace of its Enterprise Grid: a channel shared across the Grid keeps one Slack channel identifier in every workspace that sees it.

        - `type: "slack_grid_channel"`

        - `slack: BetaClaudeTagSlackChannelIdentifiers`

          Slack's own identifiers for the channel under that other workspace.

    - `environment_id: BetaClaudeTagSettingSource or null`

      The settings level `environment_id` comes from.

    - `guest_policy: BetaClaudeTagSettingSource or null`

      The settings level `guest_policy` comes from.

    - `instructions: array of BetaClaudeTagSettingSource`

      Every settings level that contributes text to `instructions`, broadest first, in the order their text is joined. Empty when none does.

      - `BetaClaudeTagSlackChannelSettingSource object`

        The value comes from the addressed Slack channel itself.

      - `BetaClaudeTagSlackWorkspaceSettingSource object`

        The value comes from a Slack workspace of the organization.

      - `BetaClaudeTagSlackParentChannelSettingSource object`

        The value comes from the channel that a code channel was started from. A parent channel contributes `instructions` and `environment_id` only.

      - `BetaClaudeTagSlackDefaultSettingSource object`

        The value comes from the organization's Slack defaults, which have no identifier.

      - `BetaClaudeTagDefaultSettingSource object`

        No settings level sets a value, and the built-in default applies.

      - `BetaClaudeTagSlackGridChannelSettingSource object`

        The value comes from the addressed channel as it is set up under another workspace of its Enterprise Grid: a channel shared across the Grid keeps one Slack channel identifier in every workspace that sees it.

    - `model: BetaClaudeTagSettingSource or null`

      The settings level `model` comes from.

    - `reply_mode: BetaClaudeTagSettingSource or null`

      The settings level `reply_mode` comes from: the channel when it stores one. With `include_inherited=true` and no stored mode it is `default`.

  - `updated_at: string`

    Time Claude Tag's record of the channel last changed. It moves on every change to a setting, and can also move when something no response holds changes, so a later value says to read the channel again, not that a setting changed. Attaching or detaching a Bundle does not by itself move it.

    format: date-time

## Errors

Any method can also return the general [HTTP errors](https://platform.claude.com/docs/en/api/errors?sdk=http).

Each code below is the value of `error.details.error_code` in the response body.

- `slack_channel_set_up_settings_refused` (HTTP status 400)

  The request set the channel up, and `settings` was then refused. The channel stays set up with every setting unset.

- `api_key_scope_missing` (HTTP status 403)

  The API key lacks the scope the request needs: `read:claude_tag` for a read, `write:claude_tag` for a change.

- `claude_tag_writes_not_enabled` (HTTP status 403)

  Changes through the Claude Tag API are not enabled for the organization.

- `compliance_configuration_restricted` (HTTP status 403)

  The organization's compliance configuration does not let Claude Tag store anything new.

- `organization_level_scoped_api_key_required` (HTTP status 403)

  The credential is not a scoped API key that is bound at the organization level.

- `environment_not_found` (HTTP status 404)

  `settings.environment_id` names no Environment within the organization's reach.

- `slack_channel_set_up_environment_not_found` (HTTP status 404)

  `settings.environment_id` names no Environment within the organization's reach, and the request had set the channel up by then. The channel stays set up with every setting unset.

- `slack_channel_set_up_settings_conflict` (HTTP status 409)

  The request set the channel up, and something else then changed the channel or removed it. Nothing of `settings` was stored.

## Example

```bash
curl https://api.anthropic.com/v1/organizations/claude_tag/slack_channels \
    -H 'Content-Type: application/json' \
    -H 'anthropic-version: 2026-10-21' \
    -H 'anthropic-beta: experimental-claude-tag-2026-10-21' \
    -H "Authorization: Bearer $ANTHROPIC_API_KEY" \
    -d '{
          "slack": {
            "channel_id": "C0456EFGH",
            "workspace_id": "T0123ABCD"
          },
          "settings": {
            "enabled": true,
            "instructions": "Keep replies short."
          }
        }'
```

### Response (200)

```json
{
  "id": "id",
  "created_at": "2019-12-27T18:11:19.117Z",
  "settings": {
    "enabled": true,
    "environment_id": "environment_id",
    "guest_policy": {
      "type": "allow"
    },
    "instructions": "instructions",
    "model": "model",
    "reply_mode": {
      "type": "automatic"
    }
  },
  "slack": {
    "channel_id": "C0456EFGH",
    "workspace_id": "T0123ABCD"
  },
  "sources": {
    "enabled": {
      "slack_channel_id": "slack_channel_id",
      "type": "slack_channel"
    },
    "environment_id": {
      "slack_channel_id": "slack_channel_id",
      "type": "slack_channel"
    },
    "guest_policy": {
      "slack_channel_id": "slack_channel_id",
      "type": "slack_channel"
    },
    "instructions": [
      {
        "slack_channel_id": "slack_channel_id",
        "type": "slack_channel"
      }
    ],
    "model": {
      "slack_channel_id": "slack_channel_id",
      "type": "slack_channel"
    },
    "reply_mode": {
      "slack_channel_id": "slack_channel_id",
      "type": "slack_channel"
    }
  },
  "type": "slack_channel",
  "updated_at": "2019-12-27T18:11:19.117Z"
}
```