---
title: Set Workspace Rate Limits
url: https://platform.claude.com/docs/en/api/beta/organization/workspaces/rate_limits/update
---

# Set Workspace Rate Limits

**POST** `/v1/organizations/workspaces/{workspace_id}/rate_limits/{rate_limit_id}`

Set or clear rate-limit overrides for one rate-limit group in a workspace.

Only the limiter types named in `limits` change: an integer `value` sets
that type's override and `null` clears it. Types not named keep their
current value. A value above the organization's own limit is stored, but
the organization limit still applies, so the lower of the two is
enforced.

Returns the targeted group's entry with this request applied, in the shape
`GET /v1/organizations/workspaces/{workspace_id}/rate_limits` returns.
Changes take effect within about an hour.

## Path parameters

- `workspace_id: string`

  The ID of the workspace.

- `rate_limit_id: string`

  The `id` of the organization's rate-limit entry to set overrides for.

## Headers

- `"anthropic-version": optional string`

  The version of the Claude API you want to use.

  Read more about versioning and our version history [here](https://platform.claude.com/docs/en/api/versioning?sdk=http).

## Body parameters

- `limits: array of BetaWorkspaceRateLimitUpdateValue`

  Limits to set or clear. Unspecified limit types are unchanged.

  minItems: 1, maxItems: 16

  - `type: BetaWorkspaceRateLimitType`

    Rate limiter type. `input_tokens_per_minute` counts every input token, cache reads included. `input_tokens_per_minute_cache_aware` does not count cache reads, and on current models the organization's input-token limit usually has this type. A workspace limit of either type applies alongside the organization's limit, not in place of it. Because cache reads count toward an `input_tokens_per_minute` limit, it can reject requests that read mostly from the cache while the organization's limit still has room.

    - `"fast_itpmca"`

    - `"fast_otpm"`

    - `"input_tokens_per_minute"`

    - `"input_tokens_per_minute_cache_aware"`

    - `"output_tokens_per_minute"`

    - `"requests_per_minute"`

    - `"tokens_per_day"`

    - `"tokens_per_minute"`

    - `"tool_uses_per_second"`

  - `value: number or null`

    New limit value. Set to null to clear the workspace override and fall back to the organization limit.

    minimum: 0, maximum: 9007199254740991

## Returns

- `BetaWorkspaceRateLimit object`

  - `type: "workspace_rate_limit"`

    Object type. Always `workspace_rate_limit` for workspace rate-limit entries.

    default: workspace_rate_limit

  - `group: BetaOrganizationRateLimitModelGroup or BetaOrganizationRateLimitBatchGroup or BetaOrganizationRateLimitTokenCountGroup or 3 more`

    The rate-limit group this entry's limits apply to.

    - `BetaOrganizationRateLimitModelGroup object`

      - `type: "model_group"`

        Always `model_group`: a family of models.

        default: model_group

      - `id: string`

        Opaque identifier of the rate-limit group (for example, `rlg_01VPTCmyiu5ZLsWkcxYG2pY8`). It is the same in every organization and never changes, unlike the entry's own identifier, which differs per organization.

      - `display_name: string`

        Human-readable name of the model group (for example, `Claude Sonnet 4.x`). For display only; it may change.

    - `BetaOrganizationRateLimitBatchGroup object`

      - `type: "batch"`

        Always `batch`: the Message Batches API.

        default: batch

      - `id: string`

        Opaque identifier of the rate-limit group (for example, `rlg_01VPTCmyiu5ZLsWkcxYG2pY8`). It is the same in every organization and never changes, unlike the entry's own identifier, which differs per organization.

    - `BetaOrganizationRateLimitTokenCountGroup object`

      - `type: "token_count"`

        Always `token_count`: the Token Count API.

        default: token_count

      - `id: string`

        Opaque identifier of the rate-limit group (for example, `rlg_01VPTCmyiu5ZLsWkcxYG2pY8`). It is the same in every organization and never changes, unlike the entry's own identifier, which differs per organization.

    - `BetaOrganizationRateLimitFilesGroup object`

      - `type: "files"`

        Always `files`: the Files API.

        default: files

      - `id: string`

        Opaque identifier of the rate-limit group (for example, `rlg_01VPTCmyiu5ZLsWkcxYG2pY8`). It is the same in every organization and never changes, unlike the entry's own identifier, which differs per organization.

    - `BetaOrganizationRateLimitSkillsGroup object`

      - `type: "skills"`

        Always `skills`: the Skills API.

        default: skills

      - `id: string`

        Opaque identifier of the rate-limit group (for example, `rlg_01VPTCmyiu5ZLsWkcxYG2pY8`). It is the same in every organization and never changes, unlike the entry's own identifier, which differs per organization.

    - `BetaOrganizationRateLimitWebSearchGroup object`

      - `type: "web_search"`

        Always `web_search`: the Messages API web search tool.

        default: web_search

      - `id: string`

        Opaque identifier of the rate-limit group (for example, `rlg_01VPTCmyiu5ZLsWkcxYG2pY8`). It is the same in every organization and never changes, unlike the entry's own identifier, which differs per organization.

  - `limits: array of BetaWorkspaceRateLimitValue`

    The workspace's limiter values for this group. By default only the limiter types with a workspace-level override are listed. With `include_inherited` set to `true`, the limiter types the workspace inherits from the organization are listed too, each marked by `source`.

    - `type: string`

      The limiter type (for example, `requests_per_minute` or `input_tokens_per_minute_cache_aware`).

    - `org_limit: number or null`

      The organization-level value for the same limiter type, for reference. `null` when the organization has no limit configured for this limiter type.

    - `source: BetaWorkspaceRateLimitWorkspaceSource or BetaWorkspaceRateLimitOrganizationSource`

      Where `value` comes from. `organization` values are listed only when `include_inherited` is `true`, and then `value` equals `org_limit`.

      - `BetaWorkspaceRateLimitWorkspaceSource object`

        - `type: "workspace"`

          Always `workspace`: a workspace-level override is stored.

          default: workspace

      - `BetaWorkspaceRateLimitOrganizationSource object`

        - `type: "organization"`

          Always `organization`: no workspace-level override is stored, so the organization's value applies.

          default: organization

    - `value: number`

      The workspace's value for this limiter type: the workspace-level override when `source.type` is `workspace`, otherwise the organization's value.

  - `models: array of string or null`

    Model names this entry's limits apply to, including aliases. `null` when `group.type` is not `"model_group"`. The list covers the models this workspace has access to, so it can differ between workspaces.

  - `rate_limit_id: string`

    The `id` of the organization's RateLimit entry this entry applies to.

  - `workspace_id: string`

    ID of the Workspace this entry applies to.

## Errors

Any method can also return the general [HTTP errors](https://platform.claude.com/docs/en/api/errors?sdk=http).

Each code below is the value of `error.details.error_code` in the response body.

- `sandbox_egress_restricted` (HTTP status 403)

  The request came from a Claude sandbox with restricted network access, which is not allowed to make this request. Send it from outside the sandbox, or from a sandbox with unrestricted network access.

## Example

```bash
curl https://api.anthropic.com/v1/organizations/workspaces/$WORKSPACE_ID/rate_limits/$RATE_LIMIT_ID \
    -H 'Content-Type: application/json' \
    -H 'anthropic-version: 2026-10-21' \
    -H "Authorization: Bearer $ANTHROPIC_API_KEY" \
    -d '{
          "limits": [
            {
              "type": "fast_itpmca",
              "value": 0
            }
          ]
        }'
```

### Response (200)

```json
{
  "group": {
    "id": "id",
    "display_name": "display_name",
    "type": "model_group"
  },
  "limits": [
    {
      "org_limit": 0,
      "source": {
        "type": "workspace"
      },
      "type": "type",
      "value": 0
    }
  ],
  "models": [
    "string"
  ],
  "rate_limit_id": "rate_limit_id",
  "type": "workspace_rate_limit",
  "workspace_id": "workspace_id"
}
```

## Example (Claude Platform on AWS)

```bash
curl https://aws-external-anthropic.$AWS_REGION.api.aws/v1/organizations/workspaces/$WORKSPACE_ID/rate_limits/$RATE_LIMIT_ID \
    -H 'Content-Type: application/json' \
    -H 'anthropic-version: 2026-10-21' \
    --aws-sigv4 "aws:amz:$AWS_REGION:aws-external-anthropic" \
    --user "$AWS_ACCESS_KEY_ID:$AWS_SECRET_ACCESS_KEY" \
    -H "x-amz-security-token: $AWS_SESSION_TOKEN" \
    -H "anthropic-workspace-id: $ANTHROPIC_AWS_WORKSPACE_ID" \
    -d '{
          "limits": [
            {
              "type": "fast_itpmca",
              "value": 0
            }
          ]
        }'
```