---
title: Shares
url: https://platform.claude.com/docs/en/api/beta/organization/plugins/shares
---

# Shares

## List Plugin Shares

**GET** `/v1/organizations/plugins/{plugin_id}/shares`

List the shares the owner of a member-owned Plugin has given — to every member of
the organization, to an RBAC Group, or to one member — most recently granted first.

Shares are read-only in this API: members give and withdraw them in claude.ai. The
Plugin's `owner` gave each share listed. An organization-owned Plugin has installation
settings instead of shares, so this path returns 404 for one.

**Accepted credentials:** an Admin API key with the `read:plugins` or `read:org_audit` scope, or a Compliance Access Key with the `read:compliance_org_data` scope. That scope is accepted only while the Compliance API is enabled.

**Rate limit:** 300 requests per minute for the organization the key was created in (the parent organization, if the key has no organization of its own), shared by all Plugins API `GET` and validation requests.

The `anthropic-beta: ce-plugins-2026-09-01` header is accepted but not required. A request without it must send `anthropic-version`. The Plugins API is available to Claude Enterprise organizations only. It is not available to Claude Platform (Claude Console) organizations, or to organizations with HIPAA readiness enabled.

### Path parameters

- `plugin_id: string`

  ID of the Plugin (prefixed `plugin_`).

### Query parameters

- `limit: optional number`

  Number of items to return per page.

  Defaults to `20`. Ranges from `1` to `100`.

  default: 20, minimum: 1, maximum: 100

- `organization_id: optional string`

  For a `read:org_audit` or `read:compliance_org_data` key created for all of a parent organization's linked organizations: a child organization of that parent to read instead of the organization the key was created in, given as the organization's UUID or its `org_`-prefixed ID. A value that is neither returns a 400; an organization that is not a child of the key's parent, or where the Plugins API is not available, returns a 404. Any other key may pass only its own organization's ID here; another organization returns a 404. A key with no organization of its own must always pass `organization_id`.

- `page: optional string`

  Optionally set to the `next_page` token from the previous response.

  maxLength: 2048

- `target_type: optional "organization" or "organization_member" or "rbac_group"`

  Only shares with this kind of target: `organization` (every member), `rbac_group` (one RBAC Group), or `organization_member` (one member).

  - `"organization"`

  - `"organization_member"`

  - `"rbac_group"`

### Headers

- `"anthropic-version": optional string`

  The version of the Claude API you want to use.

  Read more about versioning and our version history [here](https://platform.claude.com/docs/en/api/versioning?sdk=http).

- `"anthropic-beta": optional array of AnthropicBeta`

  Optional header to specify the beta version(s) you want to use.

  - `string`

  - `"computer-use-2024-10-22"`

  - `"computer-use-2025-01-24"`

  - `"output-128k-2025-02-19"`

  - `"mcp-client-2025-04-04"`

  - `"mcp-client-2025-11-20"`

  - `"dev-full-thinking-2025-05-14"`

  - `"interleaved-thinking-2025-05-14"`

  - `"code-execution-2025-05-22"`

  - `"context-1m-2025-08-07"`

  - `"context-management-2025-06-27"`

  - `"model-context-window-exceeded-2025-08-26"`

  - `"fast-mode-2026-02-01"`

  - `"output-300k-2026-03-24"`

  - `"user-profiles-2026-03-24"`

  - `"user-profiles-2026-08-18"`

  - `"user-profiles-2026-09-04"`

  - `"advisor-tool-2026-03-01"`

  - `"managed-agents-2026-04-01"`

  - `"dreaming-2026-04-21"`

  - `"thinking-token-count-2026-05-13"`

  - `"server-side-fallback-2026-06-01"`

  - `"server-side-fallback-2026-07-01"`

  - `"fallback-credit-2026-06-01"`

  - `"fallback-credit-2026-07-01"`

  - `"agent-memory-2026-07-22"`

  - `"mid-conversation-tool-changes-2026-07-01"`

  - `"compact-2026-01-12"`

  - `"computer-use-2025-11-24"`

  - `"mcp-tunnels-2026-06-22"`

  - `"structured-outputs-2025-11-13"`

  - `"task-budgets-2026-03-13"`

  - `"thinking-display-updates-2026-08-18"`

  - `"mid-conversation-output-config-2026-07-01"`

  - `"thinking-binding-controls-2026-08-01"`

  - `"mid-conversation-system-clear-at-2026-08-21"`

  - `"compact-2026-09-04"`

  - `"inline-tools-2026-09-15"`

  - `"mcp-client-2026-09-15"`

  - `"ce-plugins-2026-09-01"`

  - `"spend-limit-reads-2026-09-26"`

  - `"telemetry-destinations-2026-08-11"`

  - `"webhooks-2026-10-07"`

  - `"admin-user-sign-out-2026-10-08"`

  - `"message-threads-2026-08-12"`

  - `"analytics-usage-cost-2026-08-24"`

  - `"experimental-claude-tag-2026-10-21"`

  - `"admin-ip-allowlist-2026-10-22"`

  - `"ce-claude-code-managed-settings-2026-10-06"`

  - `"ce-connectors-2026-09-16"`

  - `"ce-project-tags-2026-10-09"`

  - `"efs-2026-10-01"`

  - `"google-managed-data-controls-2026-09-01"`

  - `"mcp-client-2026-11-21"`

  - `"platform-efs-attestation-2026-11-05"`

  - `"resumption-2026-10-08"`

  - `"thinking-display-titles-2026-12-01"`

  - `"user-profiles-billing-2026-10-01"`

### Returns

- `data: array of BetaPluginShare`

  - `type: "plugin_share"`

    Always `plugin_share`.

    default: plugin_share

  - `granted_at: string`

    When the share was given; a share whose role is later changed in claude.ai is re-granted and carries the time of that change.

    format: date-time

  - `plugin_id: string`

    The Plugin's ID.

  - `target: BetaPluginShareTarget`

    Who the Plugin is shared with: `organization` (every member), `rbac_group` (one RBAC Group), or `organization_member` (one member).

    - `BetaPluginTargetOrganization object`

      - `type: "organization"`

        Every member of the organization.

        default: organization

    - `BetaPluginTargetRBACGroup object`

      - `type: "rbac_group"`

        An RBAC Group.

        default: rbac_group

      - `rbac_group_id: string`

        The RBAC Group's ID.

    - `BetaPluginTargetOrganizationMember object`

      - `type: "organization_member"`

        One member of the organization.

        default: organization_member

      - `user_id: string`

        The member's User ID.

- `next_page: string or null`

  Token to provide in as `page` in the subsequent request to retrieve the next page of data.

### Example

```bash
curl https://api.anthropic.com/v1/organizations/plugins/$PLUGIN_ID/shares \
    -H 'anthropic-version: 2026-10-21' \
    -H "Authorization: Bearer $ANTHROPIC_API_KEY"
```

#### Response (200)

```json
{
  "data": [
    {
      "granted_at": "2026-03-14T09:26:53.589793Z",
      "plugin_id": "plugin_01JyHfbRkZvD1gW7oTqXc3Ne",
      "target": {
        "type": "organization"
      },
      "type": "plugin_share"
    }
  ],
  "next_page": "page_MjAyNi0wOS0xNlQxNDowNTowOVo"
}
```

## Domain types

### Beta Plugin Share

- `BetaPluginShare object`

  One share the owner of a member-owned Plugin has given. Shares are
  read-only in this API and have no ID of their own. The Plugin's `owner` is
  the member who gave the share.

  - `type: "plugin_share"`

    Always `plugin_share`.

    default: plugin_share

  - `granted_at: string`

    When the share was given; a share whose role is later changed in claude.ai is re-granted and carries the time of that change.

    format: date-time

  - `plugin_id: string`

    The Plugin's ID.

  - `target: BetaPluginShareTarget`

    Who the Plugin is shared with: `organization` (every member), `rbac_group` (one RBAC Group), or `organization_member` (one member).

    - `BetaPluginTargetOrganization object`

      - `type: "organization"`

        Every member of the organization.

        default: organization

    - `BetaPluginTargetRBACGroup object`

      - `type: "rbac_group"`

        An RBAC Group.

        default: rbac_group

      - `rbac_group_id: string`

        The RBAC Group's ID.

    - `BetaPluginTargetOrganizationMember object`

      - `type: "organization_member"`

        One member of the organization.

        default: organization_member

      - `user_id: string`

        The member's User ID.