---
title: Sign Out User
url: https://platform.claude.com/docs/en/api/beta/organization/users/sign_out
---

# Sign Out User

**POST** `/v1/organizations/users/{user_id}/sign_out`

Sign a member out of Claude everywhere, without removing them from the organization. This ends their sign-in sessions and removes their trusted devices wherever they use Claude, including other organizations and individual plans. It also ends the OAuth tokens issued to them for this organization, so apps such as Claude Code must sign in again.

A token can take up to an hour to stop working, though it almost always stops at once. The member keeps their role and can sign in again right away. To keep them out, remove them from the organization or, if your organization uses single sign-on, block them in your identity provider. Signing out does not end API keys, OAuth tokens that were not issued for this organization, or the member's Claude Code cloud sessions and routines.

You cannot sign out the organization's primary owner or the person your API key or token acts for, and a request to sign out another owner, a member with owner permissions, or a membership admin may be refused. A refused request returns a `400` or `403` error that says why. If the request returns `503`, send it again to finish; anything already ended stays ended.

Every request must include the beta header `anthropic-beta: admin-user-sign-out-2026-10-08`. A request without it returns `400`. Sign-out is in beta for Claude Enterprise organizations. In an organization where it is not enabled, a request returns `400` with `error_code` `organization_not_enrolled_in_beta`. In a Claude Enterprise organization, an API key needs the `write:members` scope; a key without it gets `403`.

## Path parameters

- `user_id: string`

  ID of the User.

## Headers

- `"anthropic-version": optional string`

  The version of the Claude API you want to use.

  Read more about versioning and our version history [here](https://platform.claude.com/docs/en/api/versioning?sdk=http).

- `"anthropic-beta": array of AnthropicBeta`

  This endpoint is in beta: requests must send `admin-user-sign-out-2026-10-08` in this header.

  - `string`

  - `"computer-use-2024-10-22"`

  - `"computer-use-2025-01-24"`

  - `"output-128k-2025-02-19"`

  - `"mcp-client-2025-04-04"`

  - `"mcp-client-2025-11-20"`

  - `"dev-full-thinking-2025-05-14"`

  - `"interleaved-thinking-2025-05-14"`

  - `"code-execution-2025-05-22"`

  - `"context-1m-2025-08-07"`

  - `"context-management-2025-06-27"`

  - `"model-context-window-exceeded-2025-08-26"`

  - `"fast-mode-2026-02-01"`

  - `"output-300k-2026-03-24"`

  - `"user-profiles-2026-03-24"`

  - `"user-profiles-2026-08-18"`

  - `"user-profiles-2026-09-04"`

  - `"advisor-tool-2026-03-01"`

  - `"managed-agents-2026-04-01"`

  - `"dreaming-2026-04-21"`

  - `"thinking-token-count-2026-05-13"`

  - `"server-side-fallback-2026-06-01"`

  - `"server-side-fallback-2026-07-01"`

  - `"fallback-credit-2026-06-01"`

  - `"fallback-credit-2026-07-01"`

  - `"agent-memory-2026-07-22"`

  - `"mid-conversation-tool-changes-2026-07-01"`

  - `"compact-2026-01-12"`

  - `"computer-use-2025-11-24"`

  - `"mcp-tunnels-2026-06-22"`

  - `"structured-outputs-2025-11-13"`

  - `"task-budgets-2026-03-13"`

  - `"thinking-display-updates-2026-08-18"`

  - `"mid-conversation-output-config-2026-07-01"`

  - `"thinking-binding-controls-2026-08-01"`

  - `"mid-conversation-system-clear-at-2026-08-21"`

  - `"compact-2026-09-04"`

  - `"inline-tools-2026-09-15"`

  - `"mcp-client-2026-09-15"`

  - `"ce-plugins-2026-09-01"`

  - `"spend-limit-reads-2026-09-26"`

  - `"telemetry-destinations-2026-08-11"`

  - `"webhooks-2026-10-07"`

  - `"admin-user-sign-out-2026-10-08"`

  - `"message-threads-2026-08-12"`

  - `"analytics-usage-cost-2026-08-24"`

  - `"experimental-claude-tag-2026-10-21"`

  - `"admin-ip-allowlist-2026-10-22"`

  - `"ce-claude-code-managed-settings-2026-10-06"`

  - `"ce-connectors-2026-09-16"`

  - `"ce-project-tags-2026-10-09"`

  - `"efs-2026-10-01"`

  - `"google-managed-data-controls-2026-09-01"`

  - `"mcp-client-2026-11-21"`

  - `"platform-efs-attestation-2026-11-05"`

  - `"resumption-2026-10-08"`

  - `"thinking-display-titles-2026-12-01"`

  - `"user-profiles-billing-2026-10-01"`

## Returns

- `BetaOrganizationUser object`

  - `type: "user"`

    Object type.

    For Users, this is always `"user"`.

    default: user

  - `id: string`

    ID of the User.

  - `added_at: string`

    RFC 3339 datetime string indicating when the User joined the Organization.

    format: date-time

  - `email: string`

    Email of the User.

  - `name: string`

    Name of the User.

  - `role: BetaOrganizationRole`

    Organization role of the User.

    - `"admin"`

    - `"billing"`

    - `"claude_code_user"`

    - `"developer"`

    - `"managed"`

    - `"membership_admin"`

    - `"owner"`

    - `"primary_owner"`

    - `"user"`

## Errors

Any method can also return the general [HTTP errors](https://platform.claude.com/docs/en/api/errors?sdk=http).

Each code below is the value of `error.details.error_code` in the response body.

- `cannot_sign_out_primary_owner` (HTTP status 400)

  The member is the organization's primary owner, whom no API key or token can sign out.

- `cannot_sign_out_self` (HTTP status 400)

  The member is the user the API key or token belongs to.

- `organization_not_enrolled_in_beta` (HTTP status 400)

  The beta that the endpoint requires is not enabled for the organization. The message names the beta value.

- `cannot_sign_out_managed_member` (HTTP status 403)

  The member has the `managed` role, and this API key or token cannot sign them out. The error message says which keys and tokens can.

- `cannot_sign_out_membership_admin` (HTTP status 403)

  The member is a membership admin, and the person the API key or token belongs to is not allowed to sign out membership admins.

- `cannot_sign_out_owner` (HTTP status 403)

  The member is an owner or has owner permissions, and this API key or token cannot sign them out. In a Claude Enterprise organization, an API key with the `write:members` scope can.

- `cannot_sign_out_privileged_member` (HTTP status 403)

  This OAuth token cannot sign out a membership admin or a member whose roles grant owner, user management, or identity and access management.

- `sandbox_egress_restricted` (HTTP status 403)

  The request came from a Claude sandbox with restricted network access, which is not allowed to make this request. Send it from outside the sandbox, or from a sandbox with unrestricted network access.

## Example

```bash
curl https://api.anthropic.com/v1/organizations/users/$USER_ID/sign_out \
    -X POST \
    -H 'Content-Length: 0' \
    -H 'anthropic-version: 2026-10-21' \
    -H 'anthropic-beta: admin-user-sign-out-2026-10-08' \
    -H "Authorization: Bearer $ANTHROPIC_API_KEY"
```

### Response (200)

```json
{
  "id": "user_01WxYzAbCdEfGhJkMnPqRsTu",
  "added_at": "2024-10-30T23:58:27.427722Z",
  "email": "user@example.com",
  "name": "Jane Doe",
  "role": "admin",
  "type": "user"
}
```