---
title: Skills
url: https://platform.claude.com/docs/en/api/beta/skills
---

# Skills

## Create Skill

**POST** `/v1/skills`

Create Skill

### Headers

- `"anthropic-version": optional string`

  The version of the Claude API you want to use.

  Read more about versioning and our version history [here](https://platform.claude.com/docs/en/api/versioning?sdk=http).

- `"anthropic-beta": optional array of AnthropicBeta`

  Optional header to specify the beta version(s) you want to use.

  - `string`

  - `"computer-use-2024-10-22"`

  - `"computer-use-2025-01-24"`

  - `"output-128k-2025-02-19"`

  - `"mcp-client-2025-04-04"`

  - `"mcp-client-2025-11-20"`

  - `"dev-full-thinking-2025-05-14"`

  - `"interleaved-thinking-2025-05-14"`

  - `"code-execution-2025-05-22"`

  - `"context-1m-2025-08-07"`

  - `"context-management-2025-06-27"`

  - `"model-context-window-exceeded-2025-08-26"`

  - `"fast-mode-2026-02-01"`

  - `"output-300k-2026-03-24"`

  - `"user-profiles-2026-03-24"`

  - `"user-profiles-2026-08-18"`

  - `"user-profiles-2026-09-04"`

  - `"advisor-tool-2026-03-01"`

  - `"managed-agents-2026-04-01"`

  - `"dreaming-2026-04-21"`

  - `"thinking-token-count-2026-05-13"`

  - `"server-side-fallback-2026-06-01"`

  - `"server-side-fallback-2026-07-01"`

  - `"fallback-credit-2026-06-01"`

  - `"fallback-credit-2026-07-01"`

  - `"agent-memory-2026-07-22"`

  - `"mid-conversation-tool-changes-2026-07-01"`

  - `"compact-2026-01-12"`

  - `"computer-use-2025-11-24"`

  - `"mcp-tunnels-2026-06-22"`

  - `"structured-outputs-2025-11-13"`

  - `"task-budgets-2026-03-13"`

  - `"thinking-display-updates-2026-08-18"`

  - `"mid-conversation-output-config-2026-07-01"`

  - `"thinking-binding-controls-2026-08-01"`

  - `"mid-conversation-system-clear-at-2026-08-21"`

  - `"compact-2026-09-04"`

  - `"inline-tools-2026-09-15"`

  - `"mcp-client-2026-09-15"`

  - `"ce-plugins-2026-09-01"`

  - `"spend-limit-reads-2026-09-26"`

  - `"telemetry-destinations-2026-08-11"`

  - `"webhooks-2026-10-07"`

  - `"admin-user-sign-out-2026-10-08"`

  - `"message-threads-2026-08-12"`

  - `"analytics-usage-cost-2026-08-24"`

  - `"experimental-claude-tag-2026-10-21"`

  - `"admin-ip-allowlist-2026-10-22"`

  - `"ce-claude-code-managed-settings-2026-10-06"`

  - `"ce-connectors-2026-09-16"`

  - `"ce-project-tags-2026-10-09"`

  - `"efs-2026-10-01"`

  - `"google-managed-data-controls-2026-09-01"`

  - `"mcp-client-2026-11-21"`

  - `"platform-efs-attestation-2026-11-05"`

  - `"resumption-2026-10-08"`

  - `"thinking-display-titles-2026-12-01"`

  - `"user-profiles-billing-2026-10-01"`

- `"anthropic-workspace-id": optional string`

  Optional header to select the Workspace for this request. The value is a Workspace ID (for example, `wrkspc_011CZkZaBF1tNoB5wlCeusgy`).

  Only needed for credentials that can act on more than one Workspace. A credential that belongs to a specific Workspace may omit it; if sent, it must match that Workspace.

### Body parameters (form-data)

- `"files[]": array of file`

  Files to upload for the skill.

  All files must be in the same top-level directory and must include a SKILL.md file at the root of that directory.

- `display_name: optional string or null`

  Human-readable, single-line label for the Skill. Maximum 255 characters.
  Always set: derived from the SKILL.md frontmatter `name` when omitted at
  creation. Not unique.

### Returns

- `BetaSkill object`

  - `type: "skill"`

    Object type.

    For Skills, this is always `"skill"`.

    default: skill

  - `id: string`

    Unique identifier for the skill.

    The format and length of IDs may change over time.

  - `created_at: string`

    ISO 8601 timestamp of when the skill was created.

    format: date-time

  - `display_name: string`

    Human-readable, single-line label for the Skill. Maximum 255 characters.
    Always set: derived from the SKILL.md frontmatter `name` when omitted at
    creation. Not unique.

  - `latest_version_id: string`

    ID of the newest Skill Version — what `latest` references resolve to. Always set: a Skill holds at least one version.

  - `source: BetaSkillSource`

    Where the Skill comes from.

    Possible values:

    * `"custom"`: authored by the platform user; private to their workspace
    * `"anthropic"`: published by Anthropic; shared and read-only
    * `"anthropic_example"`: Anthropic-published sample Skill
    * `"plugin"`: resolved from an installed plugin

    - `type: "custom" or "anthropic" or "anthropic_example" or "plugin"`

      Where the Skill comes from.

      Possible values:

      * `"custom"`: authored by the platform user; private to their workspace
      * `"anthropic"`: published by Anthropic; shared and read-only
      * `"anthropic_example"`: Anthropic-published sample Skill
      * `"plugin"`: resolved from an installed plugin

      - `"custom"`

      - `"anthropic"`

      - `"anthropic_example"`

      - `"plugin"`

  - `updated_at: string`

    ISO 8601 timestamp of when the skill was last updated.

    format: date-time

### Errors

Any method can also return the general [HTTP errors](https://platform.claude.com/docs/en/api/errors?sdk=http).

Each code below is the value of `error.details.error_code` in the response body.

- `claude_code_key_creator_not_member` (HTTP status 400)

  The API key belongs to the Claude Code workspace, and the user who created it is no longer a member of the organization or of that workspace.

- `cmek_key_disabled` (HTTP status 400)

  The workspace's customer-managed encryption key is disabled or revoked. Re-enable the key, then retry.

- `cmek_key_network_blocked` (HTTP status 400)

  The key management service's network access controls blocked the request to the workspace's customer-managed encryption key. The key itself may be healthy.

- `organization_on_hold` (HTTP status 400)

  Anthropic has disabled the organization for trust and safety reasons. An organization disabled for any other reason, such as billing, does not get this code. `appeal_url`, when present, is where the organization can appeal.

- `storage_quota_exceeded` (HTTP status 400)

  The organization's file storage quota is exhausted. Delete files to free up space, then retry the upload.

- `cmek_context_unavailable` (HTTP status 503)

  The workspace's encryption settings could not be read, so the request was refused. Retry in a few minutes.

### Example

```bash
curl https://api.anthropic.com/v1/skills \
    -H 'Content-Type: multipart/form-data' \
    -H 'anthropic-version: 2026-10-21' \
    -H "Authorization: Bearer $ANTHROPIC_API_KEY" \
    -F 'files[]=@/path/to/file'
```

#### Response (200)

```json
{
  "id": "skill_01JAbcdefghijklmnopqrstuvw",
  "created_at": "2024-10-30T23:58:27.427722Z",
  "display_name": "display_name",
  "latest_version_id": "latest_version_id",
  "source": {
    "type": "custom"
  },
  "type": "skill",
  "updated_at": "2024-10-30T23:58:27.427722Z"
}
```

### Example (Claude Platform on AWS)

```bash
curl https://aws-external-anthropic.$AWS_REGION.api.aws/v1/skills \
    -H 'Content-Type: multipart/form-data' \
    -H 'anthropic-version: 2026-10-21' \
    -H "Authorization: Bearer $ANTHROPIC_AWS_API_KEY" \
    -H "anthropic-workspace-id: $ANTHROPIC_AWS_WORKSPACE_ID" \
    -F 'files[]=@/path/to/file'
```

### Example (Google Cloud, Anthropic managed)

```bash
curl https://claude.googleapis.com/v1/projects/$ANTHROPIC_GOOGLE_CLOUD_PROJECT/locations/global/workspaces/$ANTHROPIC_GOOGLE_CLOUD_WORKSPACE_ID/invoke/v1/skills \
    -H 'Content-Type: multipart/form-data' \
    -H 'anthropic-version: 2026-10-21' \
    -H "Authorization: Bearer $(gcloud auth application-default print-access-token)" \
    -F 'files[]=@/path/to/file'
```

### Example (Microsoft Foundry)

```bash
curl https://$ANTHROPIC_FOUNDRY_RESOURCE.services.ai.azure.com/anthropic/v1/skills \
    -H 'Content-Type: multipart/form-data' \
    -H 'anthropic-version: 2026-10-21' \
    -H "api-key: $ANTHROPIC_FOUNDRY_API_KEY" \
    -F 'files[]=@/path/to/file'
```

## List Skills

**GET** `/v1/skills`

List Skills

### Query parameters

- `limit: optional number`

  Number of results to return per page.

  Ranges from `1` to `1000`. Defaults to `20`.

  default: 20, minimum: 1, maximum: 1000

- `page: optional string`

  Pagination token for fetching a specific page of results.

  Pass the value from a previous response's `next_page` field to get the next page of results.

- `source: optional string`

  Filter skills by source.

  If provided, only skills from the specified source will be returned:

  * `"custom"`: only return user-created skills
  * `"anthropic"`: only return Anthropic-created skills

### Headers

- `"anthropic-version": optional string`

  The version of the Claude API you want to use.

  Read more about versioning and our version history [here](https://platform.claude.com/docs/en/api/versioning?sdk=http).

- `"anthropic-beta": optional array of AnthropicBeta`

  Optional header to specify the beta version(s) you want to use.

  - `string`

  - `"computer-use-2024-10-22"`

  - `"computer-use-2025-01-24"`

  - `"output-128k-2025-02-19"`

  - `"mcp-client-2025-04-04"`

  - `"mcp-client-2025-11-20"`

  - `"dev-full-thinking-2025-05-14"`

  - `"interleaved-thinking-2025-05-14"`

  - `"code-execution-2025-05-22"`

  - `"context-1m-2025-08-07"`

  - `"context-management-2025-06-27"`

  - `"model-context-window-exceeded-2025-08-26"`

  - `"fast-mode-2026-02-01"`

  - `"output-300k-2026-03-24"`

  - `"user-profiles-2026-03-24"`

  - `"user-profiles-2026-08-18"`

  - `"user-profiles-2026-09-04"`

  - `"advisor-tool-2026-03-01"`

  - `"managed-agents-2026-04-01"`

  - `"dreaming-2026-04-21"`

  - `"thinking-token-count-2026-05-13"`

  - `"server-side-fallback-2026-06-01"`

  - `"server-side-fallback-2026-07-01"`

  - `"fallback-credit-2026-06-01"`

  - `"fallback-credit-2026-07-01"`

  - `"agent-memory-2026-07-22"`

  - `"mid-conversation-tool-changes-2026-07-01"`

  - `"compact-2026-01-12"`

  - `"computer-use-2025-11-24"`

  - `"mcp-tunnels-2026-06-22"`

  - `"structured-outputs-2025-11-13"`

  - `"task-budgets-2026-03-13"`

  - `"thinking-display-updates-2026-08-18"`

  - `"mid-conversation-output-config-2026-07-01"`

  - `"thinking-binding-controls-2026-08-01"`

  - `"mid-conversation-system-clear-at-2026-08-21"`

  - `"compact-2026-09-04"`

  - `"inline-tools-2026-09-15"`

  - `"mcp-client-2026-09-15"`

  - `"ce-plugins-2026-09-01"`

  - `"spend-limit-reads-2026-09-26"`

  - `"telemetry-destinations-2026-08-11"`

  - `"webhooks-2026-10-07"`

  - `"admin-user-sign-out-2026-10-08"`

  - `"message-threads-2026-08-12"`

  - `"analytics-usage-cost-2026-08-24"`

  - `"experimental-claude-tag-2026-10-21"`

  - `"admin-ip-allowlist-2026-10-22"`

  - `"ce-claude-code-managed-settings-2026-10-06"`

  - `"ce-connectors-2026-09-16"`

  - `"ce-project-tags-2026-10-09"`

  - `"efs-2026-10-01"`

  - `"google-managed-data-controls-2026-09-01"`

  - `"mcp-client-2026-11-21"`

  - `"platform-efs-attestation-2026-11-05"`

  - `"resumption-2026-10-08"`

  - `"thinking-display-titles-2026-12-01"`

  - `"user-profiles-billing-2026-10-01"`

- `"anthropic-workspace-id": optional string`

  Optional header to select the Workspace for this request. The value is a Workspace ID (for example, `wrkspc_011CZkZaBF1tNoB5wlCeusgy`).

  Only needed for credentials that can act on more than one Workspace. A credential that belongs to a specific Workspace may omit it; if sent, it must match that Workspace.

### Returns

- `data: array of BetaSkill`

  List of skills.

  - `type: "skill"`

    Object type.

    For Skills, this is always `"skill"`.

    default: skill

  - `id: string`

    Unique identifier for the skill.

    The format and length of IDs may change over time.

  - `created_at: string`

    ISO 8601 timestamp of when the skill was created.

    format: date-time

  - `display_name: string`

    Human-readable, single-line label for the Skill. Maximum 255 characters.
    Always set: derived from the SKILL.md frontmatter `name` when omitted at
    creation. Not unique.

  - `latest_version_id: string`

    ID of the newest Skill Version — what `latest` references resolve to. Always set: a Skill holds at least one version.

  - `source: BetaSkillSource`

    Where the Skill comes from.

    Possible values:

    * `"custom"`: authored by the platform user; private to their workspace
    * `"anthropic"`: published by Anthropic; shared and read-only
    * `"anthropic_example"`: Anthropic-published sample Skill
    * `"plugin"`: resolved from an installed plugin

    - `type: "custom" or "anthropic" or "anthropic_example" or "plugin"`

      Where the Skill comes from.

      Possible values:

      * `"custom"`: authored by the platform user; private to their workspace
      * `"anthropic"`: published by Anthropic; shared and read-only
      * `"anthropic_example"`: Anthropic-published sample Skill
      * `"plugin"`: resolved from an installed plugin

      - `"custom"`

      - `"anthropic"`

      - `"anthropic_example"`

      - `"plugin"`

  - `updated_at: string`

    ISO 8601 timestamp of when the skill was last updated.

    format: date-time

- `next_page: string or null`

  Token for fetching the next page of results.

  If `null`, there are no more results available. Pass this value to the `page` parameter in the next request to get the next page.

### Errors

Any method can also return the general [HTTP errors](https://platform.claude.com/docs/en/api/errors?sdk=http).

Each code below is the value of `error.details.error_code` in the response body.

- `claude_code_key_creator_not_member` (HTTP status 400)

  The API key belongs to the Claude Code workspace, and the user who created it is no longer a member of the organization or of that workspace.

- `organization_on_hold` (HTTP status 400)

  Anthropic has disabled the organization for trust and safety reasons. An organization disabled for any other reason, such as billing, does not get this code. `appeal_url`, when present, is where the organization can appeal.

### Example

```bash
curl https://api.anthropic.com/v1/skills \
    -H 'anthropic-version: 2026-10-21' \
    -H "Authorization: Bearer $ANTHROPIC_API_KEY"
```

#### Response (200)

```json
{
  "data": [
    {
      "id": "skill_01JAbcdefghijklmnopqrstuvw",
      "created_at": "2024-10-30T23:58:27.427722Z",
      "display_name": "display_name",
      "latest_version_id": "latest_version_id",
      "source": {
        "type": "custom"
      },
      "type": "skill",
      "updated_at": "2024-10-30T23:58:27.427722Z"
    }
  ],
  "next_page": "next_page"
}
```

### Example (Claude Platform on AWS)

```bash
curl https://aws-external-anthropic.$AWS_REGION.api.aws/v1/skills \
    -H 'anthropic-version: 2026-10-21' \
    --aws-sigv4 "aws:amz:$AWS_REGION:aws-external-anthropic" \
    --user "$AWS_ACCESS_KEY_ID:$AWS_SECRET_ACCESS_KEY" \
    -H "x-amz-security-token: $AWS_SESSION_TOKEN" \
    -H "anthropic-workspace-id: $ANTHROPIC_AWS_WORKSPACE_ID"
```

### Example (Google Cloud, Anthropic managed)

```bash
curl https://claude.googleapis.com/v1/projects/$ANTHROPIC_GOOGLE_CLOUD_PROJECT/locations/global/workspaces/$ANTHROPIC_GOOGLE_CLOUD_WORKSPACE_ID/invoke/v1/skills \
    -H 'anthropic-version: 2026-10-21' \
    -H "Authorization: Bearer $(gcloud auth application-default print-access-token)"
```

### Example (Microsoft Foundry)

```bash
curl https://$ANTHROPIC_FOUNDRY_RESOURCE.services.ai.azure.com/anthropic/v1/skills \
    -H 'anthropic-version: 2026-10-21' \
    -H "api-key: $ANTHROPIC_FOUNDRY_API_KEY"
```

## Get Skill

**GET** `/v1/skills/{skill_id}`

Get Skill

### Path parameters

- `skill_id: string`

  Unique identifier for the skill.

  The format and length of IDs may change over time.

### Headers

- `"anthropic-version": optional string`

  The version of the Claude API you want to use.

  Read more about versioning and our version history [here](https://platform.claude.com/docs/en/api/versioning?sdk=http).

- `"anthropic-beta": optional array of AnthropicBeta`

  Optional header to specify the beta version(s) you want to use.

  - `string`

  - `"computer-use-2024-10-22"`

  - `"computer-use-2025-01-24"`

  - `"output-128k-2025-02-19"`

  - `"mcp-client-2025-04-04"`

  - `"mcp-client-2025-11-20"`

  - `"dev-full-thinking-2025-05-14"`

  - `"interleaved-thinking-2025-05-14"`

  - `"code-execution-2025-05-22"`

  - `"context-1m-2025-08-07"`

  - `"context-management-2025-06-27"`

  - `"model-context-window-exceeded-2025-08-26"`

  - `"fast-mode-2026-02-01"`

  - `"output-300k-2026-03-24"`

  - `"user-profiles-2026-03-24"`

  - `"user-profiles-2026-08-18"`

  - `"user-profiles-2026-09-04"`

  - `"advisor-tool-2026-03-01"`

  - `"managed-agents-2026-04-01"`

  - `"dreaming-2026-04-21"`

  - `"thinking-token-count-2026-05-13"`

  - `"server-side-fallback-2026-06-01"`

  - `"server-side-fallback-2026-07-01"`

  - `"fallback-credit-2026-06-01"`

  - `"fallback-credit-2026-07-01"`

  - `"agent-memory-2026-07-22"`

  - `"mid-conversation-tool-changes-2026-07-01"`

  - `"compact-2026-01-12"`

  - `"computer-use-2025-11-24"`

  - `"mcp-tunnels-2026-06-22"`

  - `"structured-outputs-2025-11-13"`

  - `"task-budgets-2026-03-13"`

  - `"thinking-display-updates-2026-08-18"`

  - `"mid-conversation-output-config-2026-07-01"`

  - `"thinking-binding-controls-2026-08-01"`

  - `"mid-conversation-system-clear-at-2026-08-21"`

  - `"compact-2026-09-04"`

  - `"inline-tools-2026-09-15"`

  - `"mcp-client-2026-09-15"`

  - `"ce-plugins-2026-09-01"`

  - `"spend-limit-reads-2026-09-26"`

  - `"telemetry-destinations-2026-08-11"`

  - `"webhooks-2026-10-07"`

  - `"admin-user-sign-out-2026-10-08"`

  - `"message-threads-2026-08-12"`

  - `"analytics-usage-cost-2026-08-24"`

  - `"experimental-claude-tag-2026-10-21"`

  - `"admin-ip-allowlist-2026-10-22"`

  - `"ce-claude-code-managed-settings-2026-10-06"`

  - `"ce-connectors-2026-09-16"`

  - `"ce-project-tags-2026-10-09"`

  - `"efs-2026-10-01"`

  - `"google-managed-data-controls-2026-09-01"`

  - `"mcp-client-2026-11-21"`

  - `"platform-efs-attestation-2026-11-05"`

  - `"resumption-2026-10-08"`

  - `"thinking-display-titles-2026-12-01"`

  - `"user-profiles-billing-2026-10-01"`

- `"anthropic-workspace-id": optional string`

  Optional header to select the Workspace for this request. The value is a Workspace ID (for example, `wrkspc_011CZkZaBF1tNoB5wlCeusgy`).

  Only needed for credentials that can act on more than one Workspace. A credential that belongs to a specific Workspace may omit it; if sent, it must match that Workspace.

### Returns

- `BetaSkill object`

  - `type: "skill"`

    Object type.

    For Skills, this is always `"skill"`.

    default: skill

  - `id: string`

    Unique identifier for the skill.

    The format and length of IDs may change over time.

  - `created_at: string`

    ISO 8601 timestamp of when the skill was created.

    format: date-time

  - `display_name: string`

    Human-readable, single-line label for the Skill. Maximum 255 characters.
    Always set: derived from the SKILL.md frontmatter `name` when omitted at
    creation. Not unique.

  - `latest_version_id: string`

    ID of the newest Skill Version — what `latest` references resolve to. Always set: a Skill holds at least one version.

  - `source: BetaSkillSource`

    Where the Skill comes from.

    Possible values:

    * `"custom"`: authored by the platform user; private to their workspace
    * `"anthropic"`: published by Anthropic; shared and read-only
    * `"anthropic_example"`: Anthropic-published sample Skill
    * `"plugin"`: resolved from an installed plugin

    - `type: "custom" or "anthropic" or "anthropic_example" or "plugin"`

      Where the Skill comes from.

      Possible values:

      * `"custom"`: authored by the platform user; private to their workspace
      * `"anthropic"`: published by Anthropic; shared and read-only
      * `"anthropic_example"`: Anthropic-published sample Skill
      * `"plugin"`: resolved from an installed plugin

      - `"custom"`

      - `"anthropic"`

      - `"anthropic_example"`

      - `"plugin"`

  - `updated_at: string`

    ISO 8601 timestamp of when the skill was last updated.

    format: date-time

### Errors

Any method can also return the general [HTTP errors](https://platform.claude.com/docs/en/api/errors?sdk=http).

Each code below is the value of `error.details.error_code` in the response body.

- `claude_code_key_creator_not_member` (HTTP status 400)

  The API key belongs to the Claude Code workspace, and the user who created it is no longer a member of the organization or of that workspace.

- `organization_on_hold` (HTTP status 400)

  Anthropic has disabled the organization for trust and safety reasons. An organization disabled for any other reason, such as billing, does not get this code. `appeal_url`, when present, is where the organization can appeal.

### Example

```bash
curl https://api.anthropic.com/v1/skills/$SKILL_ID \
    -H 'anthropic-version: 2026-10-21' \
    -H "Authorization: Bearer $ANTHROPIC_API_KEY"
```

#### Response (200)

```json
{
  "id": "skill_01JAbcdefghijklmnopqrstuvw",
  "created_at": "2024-10-30T23:58:27.427722Z",
  "display_name": "display_name",
  "latest_version_id": "latest_version_id",
  "source": {
    "type": "custom"
  },
  "type": "skill",
  "updated_at": "2024-10-30T23:58:27.427722Z"
}
```

### Example (Claude Platform on AWS)

```bash
curl https://aws-external-anthropic.$AWS_REGION.api.aws/v1/skills/$SKILL_ID \
    -H 'anthropic-version: 2026-10-21' \
    --aws-sigv4 "aws:amz:$AWS_REGION:aws-external-anthropic" \
    --user "$AWS_ACCESS_KEY_ID:$AWS_SECRET_ACCESS_KEY" \
    -H "x-amz-security-token: $AWS_SESSION_TOKEN" \
    -H "anthropic-workspace-id: $ANTHROPIC_AWS_WORKSPACE_ID"
```

### Example (Google Cloud, Anthropic managed)

```bash
curl https://claude.googleapis.com/v1/projects/$ANTHROPIC_GOOGLE_CLOUD_PROJECT/locations/global/workspaces/$ANTHROPIC_GOOGLE_CLOUD_WORKSPACE_ID/invoke/v1/skills/$SKILL_ID \
    -H 'anthropic-version: 2026-10-21' \
    -H "Authorization: Bearer $(gcloud auth application-default print-access-token)"
```

### Example (Microsoft Foundry)

```bash
curl https://$ANTHROPIC_FOUNDRY_RESOURCE.services.ai.azure.com/anthropic/v1/skills/$SKILL_ID \
    -H 'anthropic-version: 2026-10-21' \
    -H "api-key: $ANTHROPIC_FOUNDRY_API_KEY"
```

## Delete Skill

**DELETE** `/v1/skills/{skill_id}`

Delete Skill

### Path parameters

- `skill_id: string`

  Unique identifier for the skill.

  The format and length of IDs may change over time.

### Headers

- `"anthropic-version": optional string`

  The version of the Claude API you want to use.

  Read more about versioning and our version history [here](https://platform.claude.com/docs/en/api/versioning?sdk=http).

- `"anthropic-beta": optional array of AnthropicBeta`

  Optional header to specify the beta version(s) you want to use.

  - `string`

  - `"computer-use-2024-10-22"`

  - `"computer-use-2025-01-24"`

  - `"output-128k-2025-02-19"`

  - `"mcp-client-2025-04-04"`

  - `"mcp-client-2025-11-20"`

  - `"dev-full-thinking-2025-05-14"`

  - `"interleaved-thinking-2025-05-14"`

  - `"code-execution-2025-05-22"`

  - `"context-1m-2025-08-07"`

  - `"context-management-2025-06-27"`

  - `"model-context-window-exceeded-2025-08-26"`

  - `"fast-mode-2026-02-01"`

  - `"output-300k-2026-03-24"`

  - `"user-profiles-2026-03-24"`

  - `"user-profiles-2026-08-18"`

  - `"user-profiles-2026-09-04"`

  - `"advisor-tool-2026-03-01"`

  - `"managed-agents-2026-04-01"`

  - `"dreaming-2026-04-21"`

  - `"thinking-token-count-2026-05-13"`

  - `"server-side-fallback-2026-06-01"`

  - `"server-side-fallback-2026-07-01"`

  - `"fallback-credit-2026-06-01"`

  - `"fallback-credit-2026-07-01"`

  - `"agent-memory-2026-07-22"`

  - `"mid-conversation-tool-changes-2026-07-01"`

  - `"compact-2026-01-12"`

  - `"computer-use-2025-11-24"`

  - `"mcp-tunnels-2026-06-22"`

  - `"structured-outputs-2025-11-13"`

  - `"task-budgets-2026-03-13"`

  - `"thinking-display-updates-2026-08-18"`

  - `"mid-conversation-output-config-2026-07-01"`

  - `"thinking-binding-controls-2026-08-01"`

  - `"mid-conversation-system-clear-at-2026-08-21"`

  - `"compact-2026-09-04"`

  - `"inline-tools-2026-09-15"`

  - `"mcp-client-2026-09-15"`

  - `"ce-plugins-2026-09-01"`

  - `"spend-limit-reads-2026-09-26"`

  - `"telemetry-destinations-2026-08-11"`

  - `"webhooks-2026-10-07"`

  - `"admin-user-sign-out-2026-10-08"`

  - `"message-threads-2026-08-12"`

  - `"analytics-usage-cost-2026-08-24"`

  - `"experimental-claude-tag-2026-10-21"`

  - `"admin-ip-allowlist-2026-10-22"`

  - `"ce-claude-code-managed-settings-2026-10-06"`

  - `"ce-connectors-2026-09-16"`

  - `"ce-project-tags-2026-10-09"`

  - `"efs-2026-10-01"`

  - `"google-managed-data-controls-2026-09-01"`

  - `"mcp-client-2026-11-21"`

  - `"platform-efs-attestation-2026-11-05"`

  - `"resumption-2026-10-08"`

  - `"thinking-display-titles-2026-12-01"`

  - `"user-profiles-billing-2026-10-01"`

- `"anthropic-workspace-id": optional string`

  Optional header to select the Workspace for this request. The value is a Workspace ID (for example, `wrkspc_011CZkZaBF1tNoB5wlCeusgy`).

  Only needed for credentials that can act on more than one Workspace. A credential that belongs to a specific Workspace may omit it; if sent, it must match that Workspace.

### Returns

- `BetaDeletedSkill object`

  - `type: "skill_deleted"`

    Deleted object type.

    For Skills, this is always `"skill_deleted"`.

    default: skill_deleted

  - `skill_id: string`

    ID of the deleted Skill.

  - `id: string`

    **Deprecated**: Use `skill_id` instead; `id` always has the same value.

    Unique identifier for the skill.

    The format and length of IDs may change over time.

### Errors

Any method can also return the general [HTTP errors](https://platform.claude.com/docs/en/api/errors?sdk=http).

Each code below is the value of `error.details.error_code` in the response body.

- `claude_code_key_creator_not_member` (HTTP status 400)

  The API key belongs to the Claude Code workspace, and the user who created it is no longer a member of the organization or of that workspace.

- `organization_on_hold` (HTTP status 400)

  Anthropic has disabled the organization for trust and safety reasons. An organization disabled for any other reason, such as billing, does not get this code. `appeal_url`, when present, is where the organization can appeal.

### Example

```bash
curl https://api.anthropic.com/v1/skills/$SKILL_ID \
    -X DELETE \
    -H 'anthropic-version: 2026-10-21' \
    -H "Authorization: Bearer $ANTHROPIC_API_KEY"
```

#### Response (200)

```json
{
  "id": "skill_01JAbcdefghijklmnopqrstuvw",
  "skill_id": "skill_01JAbcdefghijklmnopqrstuvw",
  "type": "skill_deleted"
}
```

### Example (Claude Platform on AWS)

```bash
curl https://aws-external-anthropic.$AWS_REGION.api.aws/v1/skills/$SKILL_ID \
    -X DELETE \
    -H 'anthropic-version: 2026-10-21' \
    --aws-sigv4 "aws:amz:$AWS_REGION:aws-external-anthropic" \
    --user "$AWS_ACCESS_KEY_ID:$AWS_SECRET_ACCESS_KEY" \
    -H "x-amz-security-token: $AWS_SESSION_TOKEN" \
    -H "anthropic-workspace-id: $ANTHROPIC_AWS_WORKSPACE_ID"
```

### Example (Google Cloud, Anthropic managed)

```bash
curl https://claude.googleapis.com/v1/projects/$ANTHROPIC_GOOGLE_CLOUD_PROJECT/locations/global/workspaces/$ANTHROPIC_GOOGLE_CLOUD_WORKSPACE_ID/invoke/v1/skills/$SKILL_ID \
    -X DELETE \
    -H 'anthropic-version: 2026-10-21' \
    -H "Authorization: Bearer $(gcloud auth application-default print-access-token)"
```

### Example (Microsoft Foundry)

```bash
curl https://$ANTHROPIC_FOUNDRY_RESOURCE.services.ai.azure.com/anthropic/v1/skills/$SKILL_ID \
    -X DELETE \
    -H 'anthropic-version: 2026-10-21' \
    -H "api-key: $ANTHROPIC_FOUNDRY_API_KEY"
```

## Domain types

### Beta Deleted Skill

- `BetaDeletedSkill object`

  - `type: "skill_deleted"`

    Deleted object type.

    For Skills, this is always `"skill_deleted"`.

    default: skill_deleted

  - `skill_id: string`

    ID of the deleted Skill.

  - `id: string`

    **Deprecated**: Use `skill_id` instead; `id` always has the same value.

    Unique identifier for the skill.

    The format and length of IDs may change over time.

### Beta Skill

- `BetaSkill object`

  - `type: "skill"`

    Object type.

    For Skills, this is always `"skill"`.

    default: skill

  - `id: string`

    Unique identifier for the skill.

    The format and length of IDs may change over time.

  - `created_at: string`

    ISO 8601 timestamp of when the skill was created.

    format: date-time

  - `display_name: string`

    Human-readable, single-line label for the Skill. Maximum 255 characters.
    Always set: derived from the SKILL.md frontmatter `name` when omitted at
    creation. Not unique.

  - `latest_version_id: string`

    ID of the newest Skill Version — what `latest` references resolve to. Always set: a Skill holds at least one version.

  - `source: BetaSkillSource`

    Where the Skill comes from.

    Possible values:

    * `"custom"`: authored by the platform user; private to their workspace
    * `"anthropic"`: published by Anthropic; shared and read-only
    * `"anthropic_example"`: Anthropic-published sample Skill
    * `"plugin"`: resolved from an installed plugin

    - `type: "custom" or "anthropic" or "anthropic_example" or "plugin"`

      Where the Skill comes from.

      Possible values:

      * `"custom"`: authored by the platform user; private to their workspace
      * `"anthropic"`: published by Anthropic; shared and read-only
      * `"anthropic_example"`: Anthropic-published sample Skill
      * `"plugin"`: resolved from an installed plugin

      - `"custom"`

      - `"anthropic"`

      - `"anthropic_example"`

      - `"plugin"`

  - `updated_at: string`

    ISO 8601 timestamp of when the skill was last updated.

    format: date-time

### Beta Skill Source

- `BetaSkillSource object`

  - `type: "custom" or "anthropic" or "anthropic_example" or "plugin"`

    Where the Skill comes from.

    Possible values:

    * `"custom"`: authored by the platform user; private to their workspace
    * `"anthropic"`: published by Anthropic; shared and read-only
    * `"anthropic_example"`: Anthropic-published sample Skill
    * `"plugin"`: resolved from an installed plugin

    - `"custom"`

    - `"anthropic"`

    - `"anthropic_example"`

    - `"plugin"`

## Skills › Versions

### Create Skill Version

**POST** `/v1/skills/{skill_id}/versions`

Create Skill Version

#### Path parameters

- `skill_id: string`

  Unique identifier for the skill.

  The format and length of IDs may change over time.

#### Headers

- `"anthropic-version": optional string`

  The version of the Claude API you want to use.

  Read more about versioning and our version history [here](https://platform.claude.com/docs/en/api/versioning?sdk=http).

- `"anthropic-beta": optional array of AnthropicBeta`

  Optional header to specify the beta version(s) you want to use.

  - `string`

  - `"computer-use-2024-10-22"`

  - `"computer-use-2025-01-24"`

  - `"output-128k-2025-02-19"`

  - `"mcp-client-2025-04-04"`

  - `"mcp-client-2025-11-20"`

  - `"dev-full-thinking-2025-05-14"`

  - `"interleaved-thinking-2025-05-14"`

  - `"code-execution-2025-05-22"`

  - `"context-1m-2025-08-07"`

  - `"context-management-2025-06-27"`

  - `"model-context-window-exceeded-2025-08-26"`

  - `"fast-mode-2026-02-01"`

  - `"output-300k-2026-03-24"`

  - `"user-profiles-2026-03-24"`

  - `"user-profiles-2026-08-18"`

  - `"user-profiles-2026-09-04"`

  - `"advisor-tool-2026-03-01"`

  - `"managed-agents-2026-04-01"`

  - `"dreaming-2026-04-21"`

  - `"thinking-token-count-2026-05-13"`

  - `"server-side-fallback-2026-06-01"`

  - `"server-side-fallback-2026-07-01"`

  - `"fallback-credit-2026-06-01"`

  - `"fallback-credit-2026-07-01"`

  - `"agent-memory-2026-07-22"`

  - `"mid-conversation-tool-changes-2026-07-01"`

  - `"compact-2026-01-12"`

  - `"computer-use-2025-11-24"`

  - `"mcp-tunnels-2026-06-22"`

  - `"structured-outputs-2025-11-13"`

  - `"task-budgets-2026-03-13"`

  - `"thinking-display-updates-2026-08-18"`

  - `"mid-conversation-output-config-2026-07-01"`

  - `"thinking-binding-controls-2026-08-01"`

  - `"mid-conversation-system-clear-at-2026-08-21"`

  - `"compact-2026-09-04"`

  - `"inline-tools-2026-09-15"`

  - `"mcp-client-2026-09-15"`

  - `"ce-plugins-2026-09-01"`

  - `"spend-limit-reads-2026-09-26"`

  - `"telemetry-destinations-2026-08-11"`

  - `"webhooks-2026-10-07"`

  - `"admin-user-sign-out-2026-10-08"`

  - `"message-threads-2026-08-12"`

  - `"analytics-usage-cost-2026-08-24"`

  - `"experimental-claude-tag-2026-10-21"`

  - `"admin-ip-allowlist-2026-10-22"`

  - `"ce-claude-code-managed-settings-2026-10-06"`

  - `"ce-connectors-2026-09-16"`

  - `"ce-project-tags-2026-10-09"`

  - `"efs-2026-10-01"`

  - `"google-managed-data-controls-2026-09-01"`

  - `"mcp-client-2026-11-21"`

  - `"platform-efs-attestation-2026-11-05"`

  - `"resumption-2026-10-08"`

  - `"thinking-display-titles-2026-12-01"`

  - `"user-profiles-billing-2026-10-01"`

- `"anthropic-workspace-id": optional string`

  Optional header to select the Workspace for this request. The value is a Workspace ID (for example, `wrkspc_011CZkZaBF1tNoB5wlCeusgy`).

  Only needed for credentials that can act on more than one Workspace. A credential that belongs to a specific Workspace may omit it; if sent, it must match that Workspace.

#### Body parameters (form-data)

- `"files[]": array of file`

  Files to upload for the skill.

  All files must be in the same top-level directory and must include a SKILL.md file at the root of that directory.

#### Returns

- `BetaSkillVersion object`

  - `type: "skill_version"`

    Object type.

    For Skill Versions, this is always `"skill_version"`.

    default: skill_version

  - `id: string`

    Unique identifier for this Skill Version. The id addresses the version in
    paths and pins it in references.

  - `created_at: string`

    ISO 8601 timestamp of when the skill was created.

    format: date-time

  - `description: string`

    Description of the skill version.

    This is extracted from the SKILL.md file in the skill upload.

  - `name: string`

    The Skill's immutable kebab-case slug, set at creation from the first
    upload's SKILL.md frontmatter `name` (or its enclosing directory). Every
    later upload must resolve to the same value. Also the top-level directory
    of the Skill's mounted files and the base name of a downloaded archive.

  - `skill_id: string`

    Unique identifier for the skill.

    The format and length of IDs may change over time.

#### Errors

Any method can also return the general [HTTP errors](https://platform.claude.com/docs/en/api/errors?sdk=http).

Each code below is the value of `error.details.error_code` in the response body.

- `claude_code_key_creator_not_member` (HTTP status 400)

  The API key belongs to the Claude Code workspace, and the user who created it is no longer a member of the organization or of that workspace.

- `cmek_key_disabled` (HTTP status 400)

  The workspace's customer-managed encryption key is disabled or revoked. Re-enable the key, then retry.

- `cmek_key_network_blocked` (HTTP status 400)

  The key management service's network access controls blocked the request to the workspace's customer-managed encryption key. The key itself may be healthy.

- `organization_on_hold` (HTTP status 400)

  Anthropic has disabled the organization for trust and safety reasons. An organization disabled for any other reason, such as billing, does not get this code. `appeal_url`, when present, is where the organization can appeal.

- `storage_quota_exceeded` (HTTP status 400)

  The organization's file storage quota is exhausted. Delete files to free up space, then retry the upload.

- `cmek_context_unavailable` (HTTP status 503)

  The workspace's encryption settings could not be read, so the request was refused. Retry in a few minutes.

#### Example

```bash
curl https://api.anthropic.com/v1/skills/$SKILL_ID/versions \
    -H 'Content-Type: multipart/form-data' \
    -H 'anthropic-version: 2026-10-21' \
    -H "Authorization: Bearer $ANTHROPIC_API_KEY" \
    -F 'files[]=@/path/to/file'
```

##### Response (200)

```json
{
  "id": "id",
  "created_at": "2024-10-30T23:58:27.427722Z",
  "description": "description",
  "name": "name",
  "skill_id": "skill_01JAbcdefghijklmnopqrstuvw",
  "type": "skill_version"
}
```

#### Example (Claude Platform on AWS)

```bash
curl https://aws-external-anthropic.$AWS_REGION.api.aws/v1/skills/$SKILL_ID/versions \
    -H 'Content-Type: multipart/form-data' \
    -H 'anthropic-version: 2026-10-21' \
    -H "Authorization: Bearer $ANTHROPIC_AWS_API_KEY" \
    -H "anthropic-workspace-id: $ANTHROPIC_AWS_WORKSPACE_ID" \
    -F 'files[]=@/path/to/file'
```

#### Example (Google Cloud, Anthropic managed)

```bash
curl https://claude.googleapis.com/v1/projects/$ANTHROPIC_GOOGLE_CLOUD_PROJECT/locations/global/workspaces/$ANTHROPIC_GOOGLE_CLOUD_WORKSPACE_ID/invoke/v1/skills/$SKILL_ID/versions \
    -H 'Content-Type: multipart/form-data' \
    -H 'anthropic-version: 2026-10-21' \
    -H "Authorization: Bearer $(gcloud auth application-default print-access-token)" \
    -F 'files[]=@/path/to/file'
```

#### Example (Microsoft Foundry)

```bash
curl https://$ANTHROPIC_FOUNDRY_RESOURCE.services.ai.azure.com/anthropic/v1/skills/$SKILL_ID/versions \
    -H 'Content-Type: multipart/form-data' \
    -H 'anthropic-version: 2026-10-21' \
    -H "api-key: $ANTHROPIC_FOUNDRY_API_KEY" \
    -F 'files[]=@/path/to/file'
```

### List Skill Versions

**GET** `/v1/skills/{skill_id}/versions`

List Skill Versions

#### Path parameters

- `skill_id: string`

  Unique identifier for the skill.

  The format and length of IDs may change over time.

#### Query parameters

- `limit: optional number`

  Number of results to return per page.

  Ranges from `1` to `1000`. Defaults to `20`.

  default: 20, minimum: 1, maximum: 1000

- `page: optional string`

  Optionally set to the `next_page` token from the previous response.

#### Headers

- `"anthropic-version": optional string`

  The version of the Claude API you want to use.

  Read more about versioning and our version history [here](https://platform.claude.com/docs/en/api/versioning?sdk=http).

- `"anthropic-beta": optional array of AnthropicBeta`

  Optional header to specify the beta version(s) you want to use.

  - `string`

  - `"computer-use-2024-10-22"`

  - `"computer-use-2025-01-24"`

  - `"output-128k-2025-02-19"`

  - `"mcp-client-2025-04-04"`

  - `"mcp-client-2025-11-20"`

  - `"dev-full-thinking-2025-05-14"`

  - `"interleaved-thinking-2025-05-14"`

  - `"code-execution-2025-05-22"`

  - `"context-1m-2025-08-07"`

  - `"context-management-2025-06-27"`

  - `"model-context-window-exceeded-2025-08-26"`

  - `"fast-mode-2026-02-01"`

  - `"output-300k-2026-03-24"`

  - `"user-profiles-2026-03-24"`

  - `"user-profiles-2026-08-18"`

  - `"user-profiles-2026-09-04"`

  - `"advisor-tool-2026-03-01"`

  - `"managed-agents-2026-04-01"`

  - `"dreaming-2026-04-21"`

  - `"thinking-token-count-2026-05-13"`

  - `"server-side-fallback-2026-06-01"`

  - `"server-side-fallback-2026-07-01"`

  - `"fallback-credit-2026-06-01"`

  - `"fallback-credit-2026-07-01"`

  - `"agent-memory-2026-07-22"`

  - `"mid-conversation-tool-changes-2026-07-01"`

  - `"compact-2026-01-12"`

  - `"computer-use-2025-11-24"`

  - `"mcp-tunnels-2026-06-22"`

  - `"structured-outputs-2025-11-13"`

  - `"task-budgets-2026-03-13"`

  - `"thinking-display-updates-2026-08-18"`

  - `"mid-conversation-output-config-2026-07-01"`

  - `"thinking-binding-controls-2026-08-01"`

  - `"mid-conversation-system-clear-at-2026-08-21"`

  - `"compact-2026-09-04"`

  - `"inline-tools-2026-09-15"`

  - `"mcp-client-2026-09-15"`

  - `"ce-plugins-2026-09-01"`

  - `"spend-limit-reads-2026-09-26"`

  - `"telemetry-destinations-2026-08-11"`

  - `"webhooks-2026-10-07"`

  - `"admin-user-sign-out-2026-10-08"`

  - `"message-threads-2026-08-12"`

  - `"analytics-usage-cost-2026-08-24"`

  - `"experimental-claude-tag-2026-10-21"`

  - `"admin-ip-allowlist-2026-10-22"`

  - `"ce-claude-code-managed-settings-2026-10-06"`

  - `"ce-connectors-2026-09-16"`

  - `"ce-project-tags-2026-10-09"`

  - `"efs-2026-10-01"`

  - `"google-managed-data-controls-2026-09-01"`

  - `"mcp-client-2026-11-21"`

  - `"platform-efs-attestation-2026-11-05"`

  - `"resumption-2026-10-08"`

  - `"thinking-display-titles-2026-12-01"`

  - `"user-profiles-billing-2026-10-01"`

- `"anthropic-workspace-id": optional string`

  Optional header to select the Workspace for this request. The value is a Workspace ID (for example, `wrkspc_011CZkZaBF1tNoB5wlCeusgy`).

  Only needed for credentials that can act on more than one Workspace. A credential that belongs to a specific Workspace may omit it; if sent, it must match that Workspace.

#### Returns

- `data: array of BetaSkillVersion`

  List of skills.

  - `type: "skill_version"`

    Object type.

    For Skill Versions, this is always `"skill_version"`.

    default: skill_version

  - `id: string`

    Unique identifier for this Skill Version. The id addresses the version in
    paths and pins it in references.

  - `created_at: string`

    ISO 8601 timestamp of when the skill was created.

    format: date-time

  - `description: string`

    Description of the skill version.

    This is extracted from the SKILL.md file in the skill upload.

  - `name: string`

    The Skill's immutable kebab-case slug, set at creation from the first
    upload's SKILL.md frontmatter `name` (or its enclosing directory). Every
    later upload must resolve to the same value. Also the top-level directory
    of the Skill's mounted files and the base name of a downloaded archive.

  - `skill_id: string`

    Unique identifier for the skill.

    The format and length of IDs may change over time.

- `next_page: string or null`

  Token for fetching the next page of results.

  If `null`, there are no more results available. Pass this value to the `page` parameter in the next request to get the next page.

#### Errors

Any method can also return the general [HTTP errors](https://platform.claude.com/docs/en/api/errors?sdk=http).

Each code below is the value of `error.details.error_code` in the response body.

- `claude_code_key_creator_not_member` (HTTP status 400)

  The API key belongs to the Claude Code workspace, and the user who created it is no longer a member of the organization or of that workspace.

- `organization_on_hold` (HTTP status 400)

  Anthropic has disabled the organization for trust and safety reasons. An organization disabled for any other reason, such as billing, does not get this code. `appeal_url`, when present, is where the organization can appeal.

#### Example

```bash
curl https://api.anthropic.com/v1/skills/$SKILL_ID/versions \
    -H 'anthropic-version: 2026-10-21' \
    -H "Authorization: Bearer $ANTHROPIC_API_KEY"
```

##### Response (200)

```json
{
  "data": [
    {
      "id": "id",
      "created_at": "2024-10-30T23:58:27.427722Z",
      "description": "description",
      "name": "name",
      "skill_id": "skill_01JAbcdefghijklmnopqrstuvw",
      "type": "skill_version"
    }
  ],
  "next_page": "next_page"
}
```

#### Example (Claude Platform on AWS)

```bash
curl https://aws-external-anthropic.$AWS_REGION.api.aws/v1/skills/$SKILL_ID/versions \
    -H 'anthropic-version: 2026-10-21' \
    --aws-sigv4 "aws:amz:$AWS_REGION:aws-external-anthropic" \
    --user "$AWS_ACCESS_KEY_ID:$AWS_SECRET_ACCESS_KEY" \
    -H "x-amz-security-token: $AWS_SESSION_TOKEN" \
    -H "anthropic-workspace-id: $ANTHROPIC_AWS_WORKSPACE_ID"
```

#### Example (Google Cloud, Anthropic managed)

```bash
curl https://claude.googleapis.com/v1/projects/$ANTHROPIC_GOOGLE_CLOUD_PROJECT/locations/global/workspaces/$ANTHROPIC_GOOGLE_CLOUD_WORKSPACE_ID/invoke/v1/skills/$SKILL_ID/versions \
    -H 'anthropic-version: 2026-10-21' \
    -H "Authorization: Bearer $(gcloud auth application-default print-access-token)"
```

#### Example (Microsoft Foundry)

```bash
curl https://$ANTHROPIC_FOUNDRY_RESOURCE.services.ai.azure.com/anthropic/v1/skills/$SKILL_ID/versions \
    -H 'anthropic-version: 2026-10-21' \
    -H "api-key: $ANTHROPIC_FOUNDRY_API_KEY"
```

### Download Skill Version Content

**GET** `/v1/skills/{skill_id}/versions/{version}/content`

Download a skill version's content as a zip archive.

#### Path parameters

- `skill_id: string`

  Unique identifier for the skill.

  The format and length of IDs may change over time.

- `version: string`

  Identifies the skill version by its version ID.

  Requests carrying the `skills-2025-10-02` beta header address versions by their Unix epoch timestamp instead (e.g., "1759178010641129").

#### Headers

- `"anthropic-version": optional string`

  The version of the Claude API you want to use.

  Read more about versioning and our version history [here](https://platform.claude.com/docs/en/api/versioning?sdk=http).

- `"anthropic-beta": optional array of AnthropicBeta`

  Optional header to specify the beta version(s) you want to use.

  - `string`

  - `"computer-use-2024-10-22"`

  - `"computer-use-2025-01-24"`

  - `"output-128k-2025-02-19"`

  - `"mcp-client-2025-04-04"`

  - `"mcp-client-2025-11-20"`

  - `"dev-full-thinking-2025-05-14"`

  - `"interleaved-thinking-2025-05-14"`

  - `"code-execution-2025-05-22"`

  - `"context-1m-2025-08-07"`

  - `"context-management-2025-06-27"`

  - `"model-context-window-exceeded-2025-08-26"`

  - `"fast-mode-2026-02-01"`

  - `"output-300k-2026-03-24"`

  - `"user-profiles-2026-03-24"`

  - `"user-profiles-2026-08-18"`

  - `"user-profiles-2026-09-04"`

  - `"advisor-tool-2026-03-01"`

  - `"managed-agents-2026-04-01"`

  - `"dreaming-2026-04-21"`

  - `"thinking-token-count-2026-05-13"`

  - `"server-side-fallback-2026-06-01"`

  - `"server-side-fallback-2026-07-01"`

  - `"fallback-credit-2026-06-01"`

  - `"fallback-credit-2026-07-01"`

  - `"agent-memory-2026-07-22"`

  - `"mid-conversation-tool-changes-2026-07-01"`

  - `"compact-2026-01-12"`

  - `"computer-use-2025-11-24"`

  - `"mcp-tunnels-2026-06-22"`

  - `"structured-outputs-2025-11-13"`

  - `"task-budgets-2026-03-13"`

  - `"thinking-display-updates-2026-08-18"`

  - `"mid-conversation-output-config-2026-07-01"`

  - `"thinking-binding-controls-2026-08-01"`

  - `"mid-conversation-system-clear-at-2026-08-21"`

  - `"compact-2026-09-04"`

  - `"inline-tools-2026-09-15"`

  - `"mcp-client-2026-09-15"`

  - `"ce-plugins-2026-09-01"`

  - `"spend-limit-reads-2026-09-26"`

  - `"telemetry-destinations-2026-08-11"`

  - `"webhooks-2026-10-07"`

  - `"admin-user-sign-out-2026-10-08"`

  - `"message-threads-2026-08-12"`

  - `"analytics-usage-cost-2026-08-24"`

  - `"experimental-claude-tag-2026-10-21"`

  - `"admin-ip-allowlist-2026-10-22"`

  - `"ce-claude-code-managed-settings-2026-10-06"`

  - `"ce-connectors-2026-09-16"`

  - `"ce-project-tags-2026-10-09"`

  - `"efs-2026-10-01"`

  - `"google-managed-data-controls-2026-09-01"`

  - `"mcp-client-2026-11-21"`

  - `"platform-efs-attestation-2026-11-05"`

  - `"resumption-2026-10-08"`

  - `"thinking-display-titles-2026-12-01"`

  - `"user-profiles-billing-2026-10-01"`

- `"anthropic-workspace-id": optional string`

  Optional header to select the Workspace for this request. The value is a Workspace ID (for example, `wrkspc_011CZkZaBF1tNoB5wlCeusgy`).

  Only needed for credentials that can act on more than one Workspace. A credential that belongs to a specific Workspace may omit it; if sent, it must match that Workspace.

#### Example

```bash
curl https://api.anthropic.com/v1/skills/$SKILL_ID/versions/$VERSION/content \
    -H 'anthropic-version: 2026-10-21' \
    -H "Authorization: Bearer $ANTHROPIC_API_KEY"
```

#### Example (Claude Platform on AWS)

```bash
curl https://aws-external-anthropic.$AWS_REGION.api.aws/v1/skills/$SKILL_ID/versions/$VERSION/content \
    -H 'anthropic-version: 2026-10-21' \
    --aws-sigv4 "aws:amz:$AWS_REGION:aws-external-anthropic" \
    --user "$AWS_ACCESS_KEY_ID:$AWS_SECRET_ACCESS_KEY" \
    -H "x-amz-security-token: $AWS_SESSION_TOKEN" \
    -H "anthropic-workspace-id: $ANTHROPIC_AWS_WORKSPACE_ID"
```

#### Example (Google Cloud, Anthropic managed)

```bash
curl https://claude.googleapis.com/v1/projects/$ANTHROPIC_GOOGLE_CLOUD_PROJECT/locations/global/workspaces/$ANTHROPIC_GOOGLE_CLOUD_WORKSPACE_ID/invoke/v1/skills/$SKILL_ID/versions/$VERSION/content \
    -H 'anthropic-version: 2026-10-21' \
    -H "Authorization: Bearer $(gcloud auth application-default print-access-token)"
```

#### Example (Microsoft Foundry)

```bash
curl https://$ANTHROPIC_FOUNDRY_RESOURCE.services.ai.azure.com/anthropic/v1/skills/$SKILL_ID/versions/$VERSION/content \
    -H 'anthropic-version: 2026-10-21' \
    -H "api-key: $ANTHROPIC_FOUNDRY_API_KEY"
```

### Get Skill Version

**GET** `/v1/skills/{skill_id}/versions/{version}`

Get Skill Version

#### Path parameters

- `skill_id: string`

  Unique identifier for the skill.

  The format and length of IDs may change over time.

- `version: string`

  Identifies the skill version: a version ID, or the literal `latest` for the skill's most recent version.

  Requests carrying the `skills-2025-10-02` beta header address versions by their Unix epoch timestamp instead (e.g., "1759178010641129").

#### Headers

- `"anthropic-version": optional string`

  The version of the Claude API you want to use.

  Read more about versioning and our version history [here](https://platform.claude.com/docs/en/api/versioning?sdk=http).

- `"anthropic-beta": optional array of AnthropicBeta`

  Optional header to specify the beta version(s) you want to use.

  - `string`

  - `"computer-use-2024-10-22"`

  - `"computer-use-2025-01-24"`

  - `"output-128k-2025-02-19"`

  - `"mcp-client-2025-04-04"`

  - `"mcp-client-2025-11-20"`

  - `"dev-full-thinking-2025-05-14"`

  - `"interleaved-thinking-2025-05-14"`

  - `"code-execution-2025-05-22"`

  - `"context-1m-2025-08-07"`

  - `"context-management-2025-06-27"`

  - `"model-context-window-exceeded-2025-08-26"`

  - `"fast-mode-2026-02-01"`

  - `"output-300k-2026-03-24"`

  - `"user-profiles-2026-03-24"`

  - `"user-profiles-2026-08-18"`

  - `"user-profiles-2026-09-04"`

  - `"advisor-tool-2026-03-01"`

  - `"managed-agents-2026-04-01"`

  - `"dreaming-2026-04-21"`

  - `"thinking-token-count-2026-05-13"`

  - `"server-side-fallback-2026-06-01"`

  - `"server-side-fallback-2026-07-01"`

  - `"fallback-credit-2026-06-01"`

  - `"fallback-credit-2026-07-01"`

  - `"agent-memory-2026-07-22"`

  - `"mid-conversation-tool-changes-2026-07-01"`

  - `"compact-2026-01-12"`

  - `"computer-use-2025-11-24"`

  - `"mcp-tunnels-2026-06-22"`

  - `"structured-outputs-2025-11-13"`

  - `"task-budgets-2026-03-13"`

  - `"thinking-display-updates-2026-08-18"`

  - `"mid-conversation-output-config-2026-07-01"`

  - `"thinking-binding-controls-2026-08-01"`

  - `"mid-conversation-system-clear-at-2026-08-21"`

  - `"compact-2026-09-04"`

  - `"inline-tools-2026-09-15"`

  - `"mcp-client-2026-09-15"`

  - `"ce-plugins-2026-09-01"`

  - `"spend-limit-reads-2026-09-26"`

  - `"telemetry-destinations-2026-08-11"`

  - `"webhooks-2026-10-07"`

  - `"admin-user-sign-out-2026-10-08"`

  - `"message-threads-2026-08-12"`

  - `"analytics-usage-cost-2026-08-24"`

  - `"experimental-claude-tag-2026-10-21"`

  - `"admin-ip-allowlist-2026-10-22"`

  - `"ce-claude-code-managed-settings-2026-10-06"`

  - `"ce-connectors-2026-09-16"`

  - `"ce-project-tags-2026-10-09"`

  - `"efs-2026-10-01"`

  - `"google-managed-data-controls-2026-09-01"`

  - `"mcp-client-2026-11-21"`

  - `"platform-efs-attestation-2026-11-05"`

  - `"resumption-2026-10-08"`

  - `"thinking-display-titles-2026-12-01"`

  - `"user-profiles-billing-2026-10-01"`

- `"anthropic-workspace-id": optional string`

  Optional header to select the Workspace for this request. The value is a Workspace ID (for example, `wrkspc_011CZkZaBF1tNoB5wlCeusgy`).

  Only needed for credentials that can act on more than one Workspace. A credential that belongs to a specific Workspace may omit it; if sent, it must match that Workspace.

#### Returns

- `BetaSkillVersion object`

  - `type: "skill_version"`

    Object type.

    For Skill Versions, this is always `"skill_version"`.

    default: skill_version

  - `id: string`

    Unique identifier for this Skill Version. The id addresses the version in
    paths and pins it in references.

  - `created_at: string`

    ISO 8601 timestamp of when the skill was created.

    format: date-time

  - `description: string`

    Description of the skill version.

    This is extracted from the SKILL.md file in the skill upload.

  - `name: string`

    The Skill's immutable kebab-case slug, set at creation from the first
    upload's SKILL.md frontmatter `name` (or its enclosing directory). Every
    later upload must resolve to the same value. Also the top-level directory
    of the Skill's mounted files and the base name of a downloaded archive.

  - `skill_id: string`

    Unique identifier for the skill.

    The format and length of IDs may change over time.

#### Errors

Any method can also return the general [HTTP errors](https://platform.claude.com/docs/en/api/errors?sdk=http).

Each code below is the value of `error.details.error_code` in the response body.

- `claude_code_key_creator_not_member` (HTTP status 400)

  The API key belongs to the Claude Code workspace, and the user who created it is no longer a member of the organization or of that workspace.

- `organization_on_hold` (HTTP status 400)

  Anthropic has disabled the organization for trust and safety reasons. An organization disabled for any other reason, such as billing, does not get this code. `appeal_url`, when present, is where the organization can appeal.

#### Example

```bash
curl https://api.anthropic.com/v1/skills/$SKILL_ID/versions/$VERSION \
    -H 'anthropic-version: 2026-10-21' \
    -H "Authorization: Bearer $ANTHROPIC_API_KEY"
```

##### Response (200)

```json
{
  "id": "id",
  "created_at": "2024-10-30T23:58:27.427722Z",
  "description": "description",
  "name": "name",
  "skill_id": "skill_01JAbcdefghijklmnopqrstuvw",
  "type": "skill_version"
}
```

#### Example (Claude Platform on AWS)

```bash
curl https://aws-external-anthropic.$AWS_REGION.api.aws/v1/skills/$SKILL_ID/versions/$VERSION \
    -H 'anthropic-version: 2026-10-21' \
    --aws-sigv4 "aws:amz:$AWS_REGION:aws-external-anthropic" \
    --user "$AWS_ACCESS_KEY_ID:$AWS_SECRET_ACCESS_KEY" \
    -H "x-amz-security-token: $AWS_SESSION_TOKEN" \
    -H "anthropic-workspace-id: $ANTHROPIC_AWS_WORKSPACE_ID"
```

#### Example (Google Cloud, Anthropic managed)

```bash
curl https://claude.googleapis.com/v1/projects/$ANTHROPIC_GOOGLE_CLOUD_PROJECT/locations/global/workspaces/$ANTHROPIC_GOOGLE_CLOUD_WORKSPACE_ID/invoke/v1/skills/$SKILL_ID/versions/$VERSION \
    -H 'anthropic-version: 2026-10-21' \
    -H "Authorization: Bearer $(gcloud auth application-default print-access-token)"
```

#### Example (Microsoft Foundry)

```bash
curl https://$ANTHROPIC_FOUNDRY_RESOURCE.services.ai.azure.com/anthropic/v1/skills/$SKILL_ID/versions/$VERSION \
    -H 'anthropic-version: 2026-10-21' \
    -H "api-key: $ANTHROPIC_FOUNDRY_API_KEY"
```

### Delete Skill Version

**DELETE** `/v1/skills/{skill_id}/versions/{version}`

Delete Skill Version

#### Path parameters

- `skill_id: string`

  Unique identifier for the skill.

  The format and length of IDs may change over time.

- `version: string`

  Identifies the skill version by its version ID.

  Requests carrying the `skills-2025-10-02` beta header address versions by their Unix epoch timestamp instead (e.g., "1759178010641129").

#### Headers

- `"anthropic-version": optional string`

  The version of the Claude API you want to use.

  Read more about versioning and our version history [here](https://platform.claude.com/docs/en/api/versioning?sdk=http).

- `"anthropic-beta": optional array of AnthropicBeta`

  Optional header to specify the beta version(s) you want to use.

  - `string`

  - `"computer-use-2024-10-22"`

  - `"computer-use-2025-01-24"`

  - `"output-128k-2025-02-19"`

  - `"mcp-client-2025-04-04"`

  - `"mcp-client-2025-11-20"`

  - `"dev-full-thinking-2025-05-14"`

  - `"interleaved-thinking-2025-05-14"`

  - `"code-execution-2025-05-22"`

  - `"context-1m-2025-08-07"`

  - `"context-management-2025-06-27"`

  - `"model-context-window-exceeded-2025-08-26"`

  - `"fast-mode-2026-02-01"`

  - `"output-300k-2026-03-24"`

  - `"user-profiles-2026-03-24"`

  - `"user-profiles-2026-08-18"`

  - `"user-profiles-2026-09-04"`

  - `"advisor-tool-2026-03-01"`

  - `"managed-agents-2026-04-01"`

  - `"dreaming-2026-04-21"`

  - `"thinking-token-count-2026-05-13"`

  - `"server-side-fallback-2026-06-01"`

  - `"server-side-fallback-2026-07-01"`

  - `"fallback-credit-2026-06-01"`

  - `"fallback-credit-2026-07-01"`

  - `"agent-memory-2026-07-22"`

  - `"mid-conversation-tool-changes-2026-07-01"`

  - `"compact-2026-01-12"`

  - `"computer-use-2025-11-24"`

  - `"mcp-tunnels-2026-06-22"`

  - `"structured-outputs-2025-11-13"`

  - `"task-budgets-2026-03-13"`

  - `"thinking-display-updates-2026-08-18"`

  - `"mid-conversation-output-config-2026-07-01"`

  - `"thinking-binding-controls-2026-08-01"`

  - `"mid-conversation-system-clear-at-2026-08-21"`

  - `"compact-2026-09-04"`

  - `"inline-tools-2026-09-15"`

  - `"mcp-client-2026-09-15"`

  - `"ce-plugins-2026-09-01"`

  - `"spend-limit-reads-2026-09-26"`

  - `"telemetry-destinations-2026-08-11"`

  - `"webhooks-2026-10-07"`

  - `"admin-user-sign-out-2026-10-08"`

  - `"message-threads-2026-08-12"`

  - `"analytics-usage-cost-2026-08-24"`

  - `"experimental-claude-tag-2026-10-21"`

  - `"admin-ip-allowlist-2026-10-22"`

  - `"ce-claude-code-managed-settings-2026-10-06"`

  - `"ce-connectors-2026-09-16"`

  - `"ce-project-tags-2026-10-09"`

  - `"efs-2026-10-01"`

  - `"google-managed-data-controls-2026-09-01"`

  - `"mcp-client-2026-11-21"`

  - `"platform-efs-attestation-2026-11-05"`

  - `"resumption-2026-10-08"`

  - `"thinking-display-titles-2026-12-01"`

  - `"user-profiles-billing-2026-10-01"`

- `"anthropic-workspace-id": optional string`

  Optional header to select the Workspace for this request. The value is a Workspace ID (for example, `wrkspc_011CZkZaBF1tNoB5wlCeusgy`).

  Only needed for credentials that can act on more than one Workspace. A credential that belongs to a specific Workspace may omit it; if sent, it must match that Workspace.

#### Returns

- `BetaDeletedSkillVersion object`

  - `type: "skill_version_deleted"`

    Deleted object type.

    For Skill Versions, this is always `"skill_version_deleted"`.

    default: skill_version_deleted

  - `skill_version_id: string`

    ID of the deleted Skill Version.

  - `id: string`

    **Deprecated**: Use `skill_version_id` instead; `id` always has the same value.

    Unique identifier for this Skill Version. The id addresses the version in
    paths and pins it in references.

#### Errors

Any method can also return the general [HTTP errors](https://platform.claude.com/docs/en/api/errors?sdk=http).

Each code below is the value of `error.details.error_code` in the response body.

- `claude_code_key_creator_not_member` (HTTP status 400)

  The API key belongs to the Claude Code workspace, and the user who created it is no longer a member of the organization or of that workspace.

- `organization_on_hold` (HTTP status 400)

  Anthropic has disabled the organization for trust and safety reasons. An organization disabled for any other reason, such as billing, does not get this code. `appeal_url`, when present, is where the organization can appeal.

#### Example

```bash
curl https://api.anthropic.com/v1/skills/$SKILL_ID/versions/$VERSION \
    -X DELETE \
    -H 'anthropic-version: 2026-10-21' \
    -H "Authorization: Bearer $ANTHROPIC_API_KEY"
```

##### Response (200)

```json
{
  "id": "id",
  "skill_version_id": "skill_version_id",
  "type": "skill_version_deleted"
}
```

#### Example (Claude Platform on AWS)

```bash
curl https://aws-external-anthropic.$AWS_REGION.api.aws/v1/skills/$SKILL_ID/versions/$VERSION \
    -X DELETE \
    -H 'anthropic-version: 2026-10-21' \
    --aws-sigv4 "aws:amz:$AWS_REGION:aws-external-anthropic" \
    --user "$AWS_ACCESS_KEY_ID:$AWS_SECRET_ACCESS_KEY" \
    -H "x-amz-security-token: $AWS_SESSION_TOKEN" \
    -H "anthropic-workspace-id: $ANTHROPIC_AWS_WORKSPACE_ID"
```

#### Example (Google Cloud, Anthropic managed)

```bash
curl https://claude.googleapis.com/v1/projects/$ANTHROPIC_GOOGLE_CLOUD_PROJECT/locations/global/workspaces/$ANTHROPIC_GOOGLE_CLOUD_WORKSPACE_ID/invoke/v1/skills/$SKILL_ID/versions/$VERSION \
    -X DELETE \
    -H 'anthropic-version: 2026-10-21' \
    -H "Authorization: Bearer $(gcloud auth application-default print-access-token)"
```

#### Example (Microsoft Foundry)

```bash
curl https://$ANTHROPIC_FOUNDRY_RESOURCE.services.ai.azure.com/anthropic/v1/skills/$SKILL_ID/versions/$VERSION \
    -X DELETE \
    -H 'anthropic-version: 2026-10-21' \
    -H "api-key: $ANTHROPIC_FOUNDRY_API_KEY"
```