---
title: Skills
url: https://platform.claude.com/docs/en/api/beta/organization/analytics/skills
---

# Skills

## Get Skill Usage

**GET** `/v1/organizations/analytics/skills`

Get per-skill usage for a given day, with cursor-based pagination.

Returns skill usage metrics for the organization, sorted by skill name.
Use `group_by[]` to break usage out per member, per RBAC group, or per
product surface, and `filter[]` to scope results; the parameter
descriptions list the supported dimensions. Available to organizations
on a Claude Enterprise plan. Requires an API key with the
`read:analytics` scope.

### Query parameters

- `date: optional string`

  UTC date in YYYY-MM-DD format. The day to get skill usage for. Data is typically available with a 1-day lag (varies by query; the error for a too-recent date names the latest available day) and may be revised by a few percent over the following days. No earlier than 2026-01-01.

  format: date

- `ending_date: optional string`

  UTC date in YYYY-MM-DD format. End of the date range (exclusive); only valid with `starting_date`. Data is typically available with a 1-day lag (varies by query; the error for a too-recent date names the latest available day), so this can be at most today — which is also the default when omitted, resolved once when the first page is served and reused for the rest of the pagination sequence. At most 366 days after `starting_date`.

  format: date

- `"filter[]": optional array of string`

  Filters as `dimension:value`, e.g. `filter[]=rbac_group_id:{id}`. Repeat the param for OR within a dimension and across dimensions for AND. Supported dimensions on this endpoint: `product`, `rbac_group_id`, `share_status`, `skill_name`, `user_id`. Value forms: `product` is one of `chat_cowork_unified`, `chat`, `claude_code`, `cowork`, or `office_agent`; `rbac_group_id` takes the tagged id (`rbac_group_...`, as emitted in responses and by the spend-limits API) or a bare group UUID, and matches users who held the group at any point during each covered UTC day (time-of-usage attribution); `share_status` is one of `organization`, `private`, or `public`; `skill_name` matches case-insensitively; `user_id` takes a tagged user id (`user_...`), as emitted in responses. An unsupported dimension returns 400. At most 100 entries. `chat_cowork_unified` is accepted as a `product` value only where Chat and Cowork unified is available.

  maxItems: 100

- `"group_by[]": optional array of BetaAnalyticsSkillGroupBy`

  Dimensions to break results out by (e.g. `group_by[]=user_id`). Supported on this endpoint: `product`, `rbac_group_id`, `user_id`. Grouped rows carry the requested dimension values as additional fields and paginate like ungrouped responses via `next_page`; an unsupported dimension returns 400. `rbac_group_id` attributes a user to every group they held at any point during each covered UTC day, so grouped rows are not an exclusive partition and can sum above org-level totals. At most 100 entries.

  maxItems: 100

  - `"product"`

  - `"rbac_group_id"`

  - `"user_id"`

- `limit: optional number`

  Number of results per page (1-1000, default 100).

  minimum: 1, maximum: 1000

- `order: optional BetaAnalyticsOrder`

  Sort direction: `asc` or `desc`. Defaults to `asc` for the endpoint's sort column and to `desc` when `order_by` names a metric (a top-N ranking). Applies to `order_by`, or to the endpoint's default sort field when `order_by` is omitted.

  - `"asc"`

  - `"desc"`

- `order_by: optional string`

  Sort field. Supported on this endpoint: `skill_name`, `attributed_list_price`, `distinct_user_count`, `estimated_overage_spend`, `invocation_count`. An unsupported value returns 400. The default is `skill_name`. Sending it, or `order` without `order_by`, returns 400 if the request also has `group_by[]` or a filter on `product`, `rbac_group_id`, or `user_id`.

- `page: optional string`

  Opaque cursor from a previous response's `next_page` field.

- `starting_date: optional string`

  UTC date in YYYY-MM-DD format. Start of a date range (inclusive). Enables rollup mode: one row per entity aggregated over the whole range — addable counters are summed across days, and a distinct count is never summed where summing could double-count (a field's range value is recomputed exactly over the window, approximate with typical error under 2%, null, or — for the creation-event counts, whose per-day values cannot overlap — a per-day sum that is itself exact; each field's own description says which). Use either `date` or `starting_date`, not both. Data is typically available with a 1-day lag (varies by query; the error for a too-recent date names the latest available day) and may be revised by a few percent over the following days. No earlier than 2026-01-01.

  format: date

### Headers

- `"anthropic-version": optional string`

  The version of the Claude API you want to use.

  Read more about versioning and our version history [here](https://platform.claude.com/docs/en/api/versioning?sdk=http).

### Returns

- `data: array of BetaAnalyticsSkillActivity`

  - `attributed_list_price: string or null`

    List-price (rate-card) value of the member requests attributed to this skill, as a decimal string in the minor unit of `currency` (cents for USD), from Claude Code, Cowork, and Office Agent request-level attribution — the value of requests that involved the skill, not the skill's incremental cost. Unlike `estimated_overage_spend` this reflects usage value regardless of how it was funded — seat-covered usage counts — but it is undiscounted and does not tie to billed spend or the organization's spend reporting. claude.ai chat usage carries no request-level attribution and contributes nothing: the field is null on `chat` product rows and on `office_agent` product cuts dated before 2026-06-18 (the Office Agent attribution data-start), and on ungrouped rows it covers the Claude Code + Cowork + Office Agent share only (null when no attributable usage exists). Also null under the same conditions as `estimated_overage_spend` (spend reporting not enabled for this organization, `office_agent` product cuts before the 2026-06-18 data-start). "0" means attributable usage existed but none was attributed to this skill. Addable across days: date-range rollup mode returns the window's sum. On `group_by[]` and `filter[]` shapes both amounts can total below the ungrouped value for the same skill over the same date or range: spend attributed to a member–skill pair with no counted usage on that day is excluded from those cuts.

  - `chat_metrics: BetaAnalyticsSkillChatMetrics`

    Claude.ai activity metrics for a single skill on a given day.

    - `distinct_conversation_skill_used_count: number or null`

      Number of distinct conversations in which the skill was used. A skill counts as used only when it is explicitly activated — the model (or the user, via the skill's slash command) invokes it, reading its instructions into context as part of that activation. Skills that are merely installed or listed as available, or whose content reaches the context without an activation (preloaded, hook-injected, or read as a plain file), are not counted. Approximate (typical error <2%) in date-range mode. Null on aggregated rows where a distinct count cannot be computed.

  - `claude_code_metrics: BetaAnalyticsSkillClaudeCodeMetrics`

    Claude Code activity metrics for a single skill on a given day.

    - `distinct_session_skill_used_count: number or null`

      Number of distinct Claude Code sessions in which the skill was used. A skill counts as used only when it is explicitly activated — the model (or the user, via the skill's slash command) invokes it, reading its instructions into context as part of that activation. Skills that are merely installed or listed as available, or whose content reaches the context without an activation (preloaded, hook-injected, or read as a plain file), are not counted. Approximate (typical error <2%) in date-range mode. Null on aggregated rows where a distinct count cannot be computed.

  - `cowork_metrics: BetaAnalyticsSkillCoworkMetrics`

    Cowork activity metrics for a single skill on a given day.

    - `distinct_session_skill_used_count: number or null`

      Number of distinct Cowork sessions in which the skill was used. A skill counts as used only when it is explicitly activated — the model (or the user, via the skill's slash command) invokes it, reading its instructions into context as part of that activation. Skills that are merely installed or listed as available, or whose content reaches the context without an activation (preloaded, hook-injected, or read as a plain file), are not counted. Approximate (typical error <2%) in date-range mode. Null on aggregated rows where a distinct count cannot be computed.

  - `currency: string or null`

    Currency for this row's monetary fields (`estimated_overage_spend` and `attributed_list_price`), as an uppercase ISO-4217 code. Always "USD" when either amount is populated; null whenever both amounts are null.

  - `distinct_user_count: number`

    Number of distinct users who used the skill on the requested day, or, in date-range mode, over the requested window — recomputed as an exact distinct count over the window, never a sum of per-day values. A skill counts as used only when it is explicitly activated — the model (or the user, via the skill's slash command) invokes it, reading its instructions into context as part of that activation. Skills that are merely installed or listed as available, or whose content reaches the context without an activation (preloaded, hook-injected, or read as a plain file), are not counted.

  - `enable_count: number or null`

    Distinct accounts that enabled this skill on the requested day (claude.ai only — the skill analog of plugin `install_count`). The count is org-wide: null when enable reporting is not enabled for this organization, or when the request scopes to `user_id` / `rbac_group_id` / `product` via `group_by[]` or `filter[]` (an org-wide count would be misleading on per-cut rows). A distinct count, not an event count: summing across days double-counts members who enable the skill on more than one day, so it is also null in date-range rollup mode (`starting_date`/`ending_date`).

  - `estimated_overage_spend: string or null`

    Estimated overage spend attributed to this skill, as a decimal string in the minor unit of `currency` (cents for USD; "1250" is $12.50, fractional cents possible) — an allocation of each member's daily post-discount, pre-credit metered overage spend (the same cost basis as the organization's spend reporting and the Cost & Usage API, so per-skill figures are directly comparable; spend with no skill attribution — including any member-day without skill invocations — is not represented, so skill rows sum to at most those totals) across the skills the member used. Overage only: usage covered by included seat allowances bills nothing and allocates $0 here — see `attributed_list_price` for the funding-independent usage-value companion. Claude Code, Cowork, and Office Agent spend use request-level skill attribution; claude.ai chat spend is approximated proportionally to skill-invoking messages. An estimate, not a billing number — and the cost of the requests/messages that involved the skill, not the skill's incremental cost (the same request would still have cost something without the skill active). "0" means no overage spend was attributed; null when spend reporting is not enabled for this organization, on `office_agent` product cuts dated before 2026-06-18 (the Office Agent attribution data-start). Addable across days: date-range rollup mode (`starting_date`/`ending_date`) returns the window's sum. With `group_by[]=user_id` each row carries the user's own attributed spend. On `group_by[]` and `filter[]` shapes both amounts can total below the ungrouped value for the same skill over the same date or range: spend attributed to a member–skill pair with no counted usage on that day is excluded from those cuts.

  - `invocation_count: number or null`

    Total number of times this skill was invoked on the requested day (the skill analog of plugin `invocation_count`). Unlike `distinct_user_count` — which answers '\# of users' — this is the true '# of uses'. A skill counts as used only when it is explicitly activated — the model (or the user, via the skill's slash command) invokes it, reading its instructions into context as part of that activation. Skills that are merely installed or listed as available, or whose content reaches the context without an activation (preloaded, hook-injected, or read as a plain file), are not counted. Null when invocation reporting is not enabled for this organization. Sum across a date range for total uses in the window — date-range rollup mode (`starting_date`/`ending_date`) returns this sum directly.

  - `office_metrics: BetaAnalyticsSkillOfficeMetrics`

    Office Agent activity metrics for a single skill on a given day, broken out by Office product.

    - `excel: BetaAnalyticsSkillOfficeProductMetrics`

      Office Agent activity metrics for a single skill on a given day within one Office product.

      - `distinct_session_skill_used_count: number or null`

        Number of distinct Office Agent sessions in which the skill was used. A skill counts as used only when it is explicitly activated — the model (or the user, via the skill's slash command) invokes it, reading its instructions into context as part of that activation. Skills that are merely installed or listed as available, or whose content reaches the context without an activation (preloaded, hook-injected, or read as a plain file), are not counted. Approximate (typical error <2%) in date-range mode. Null on aggregated rows where a distinct count cannot be computed.

    - `outlook: BetaAnalyticsSkillOfficeProductMetrics`

      Office Agent activity metrics for a single skill on a given day within one Office product.

    - `powerpoint: BetaAnalyticsSkillOfficeProductMetrics`

      Office Agent activity metrics for a single skill on a given day within one Office product.

    - `word: BetaAnalyticsSkillOfficeProductMetrics`

      Office Agent activity metrics for a single skill on a given day within one Office product.

  - `plugin_id: string or null`

    ID of the plugin that the skill came from, as the Plugins API returns it. Null if that isn't known, and for Anthropic's plugins.

  - `share_status: "organization" or "private" or "public" or null`

    Skill share status (claude.ai only): one of `private`, `organization`, or `public`. Null for skills used only in Claude Code or Office (no per-skill share-status concept) and when share-status reporting is not yet available for the organization. Filterable via `filter[]=share_status:{value}`.

    - `"organization"`

    - `"private"`

    - `"public"`

  - `skill_display_name: string or null`

    Human-readable display name for rows whose `skill_name` is an opaque skill id (user/organization skill types and plugin-delivered skills, whose user-defined names usage reports generally withhold). Organization-shared skills and skills delivered by the organization's own plugins (its plugin marketplaces and its library) resolve; plugin skill names are shown without their 'plugin:' prefix. The literal 'unknown' bucket row gets a fixed 'Unknown skill' label. For a member's own skill (private or personal-plugin) it is null, except when the skill's owner used it from Claude Code or Cowork in the requested period: then it shows the name that client reported at the time. Apart from that, the names of members' own skills are not disclosed to analytics-key holders. Also null for Anthropic-provided plugin skills (not resolved), for an organization skill or plugin whose name can no longer be found (for example, one since deleted), when `skill_name` is already a display name, or when display-name resolution is not enabled for this organization.

  - `skill_name: string`

    Name of the skill

  - `chat_cowork_unified_metrics: optional BetaAnalyticsSkillChatCoworkUnifiedMetrics or null`

    Skill use recorded while members had Chat and Cowork unified (Cowork's features inside claude.ai chat) turned on, split into chat conversations and Cowork sessions. A count is null in date-range mode where it cannot be computed. Omitted from the response where Chat and Cowork unified is not available.

    - `chat: BetaAnalyticsSkillChatCoworkUnifiedChatMetrics`

      A skill's use in chat conversations recorded while members had
      Chat and Cowork unified turned on.

      - `distinct_conversation_skill_used_count: number or null`

        Same measure as `chat_metrics.distinct_conversation_skill_used_count`, for activity recorded while members had Chat and Cowork unified turned on. Approximate (typical error <2%) in date-range mode. Null on aggregated rows where a distinct count cannot be computed.

    - `sessions: BetaAnalyticsSkillChatCoworkUnifiedSessionsMetrics`

      A skill's use in Cowork sessions recorded while members had Chat
      and Cowork unified turned on.

      - `distinct_session_skill_used_count: number or null`

        Same measure as `cowork_metrics.distinct_session_skill_used_count`, for activity recorded while members had Chat and Cowork unified turned on. Approximate (typical error <2%) in date-range mode. Null on aggregated rows where a distinct count cannot be computed.

  - `product: optional string or null`

    Product that produced this row's activity: one of `chat`, `claude_code`, `cowork`, `office_agent`, or `chat_cowork_unified` (Chat and Cowork unified). These are the canonical Cost & Usage product names; an `office_agent` row's per-surface breakdown is in its `office_metrics`. On `/plugins` only `cowork`, `claude_code` and `chat_cowork_unified` occur (the only surfaces with plugin attribution); on `/artifacts` only `chat`, `claude_code`, `cowork` and `chat_cowork_unified` occur (the surfaces that create artifacts); `/apps/chat/projects` does not support the product dimension (a `product` entry in `group_by[]` or `filter[]` there is rejected). Present only when the request grouped by `product`.

  - `rbac_group_id: optional string or null`

    Tagged RBAC group identifier (`rbac_group_...`), matching the spend-limits API spelling. Present only when the request grouped by `rbac_group_id`.

  - `rbac_group_name: optional string or null`

    Resolved RBAC group display name, alongside `rbac_group_id` when name resolution is available. Null if the group has been deleted or its name could not be resolved; `rbac_group_id` remains the stable key.

  - `user_id: optional string or null`

    Tagged user identifier (e.g. `user_...`). Present only when the request grouped by `user_id`.

- `next_page: string or null`

  Opaque cursor for the next page, or null if no more results

### Example

```bash
curl https://api.anthropic.com/v1/organizations/analytics/skills \
    -H 'anthropic-version: 2026-10-21' \
    -H "Authorization: Bearer $ANTHROPIC_API_KEY"
```

#### Response (200)

```json
{
  "data": [
    {
      "attributed_list_price": "attributed_list_price",
      "chat_metrics": {
        "distinct_conversation_skill_used_count": 0
      },
      "claude_code_metrics": {
        "distinct_session_skill_used_count": 0
      },
      "cowork_metrics": {
        "distinct_session_skill_used_count": 0
      },
      "currency": "currency",
      "distinct_user_count": 0,
      "enable_count": 0,
      "estimated_overage_spend": "estimated_overage_spend",
      "invocation_count": 0,
      "office_metrics": {
        "excel": {
          "distinct_session_skill_used_count": 0
        },
        "outlook": {
          "distinct_session_skill_used_count": 0
        },
        "powerpoint": {
          "distinct_session_skill_used_count": 0
        },
        "word": {
          "distinct_session_skill_used_count": 0
        }
      },
      "plugin_id": "plugin_id",
      "share_status": "organization",
      "skill_display_name": "skill_display_name",
      "skill_name": "skill_name",
      "chat_cowork_unified_metrics": {
        "chat": {
          "distinct_conversation_skill_used_count": 0
        },
        "sessions": {
          "distinct_session_skill_used_count": 0
        }
      },
      "product": "product",
      "rbac_group_id": "rbac_group_id",
      "rbac_group_name": "rbac_group_name",
      "user_id": "user_id"
    }
  ],
  "next_page": "next_page"
}
```