---
title: Slack Channels
url: https://platform.claude.com/docs/en/api/beta/organization/claude_tag/slack_channels
---

# Slack Channels

## Set Up Slack Channel

**POST** `/v1/organizations/claude_tag/slack_channels`

Set a Slack channel up for Claude Tag and return it with its identifier. If the channel is already set up, whether in claude.ai, by Claude's first use in it or by an earlier request, the existing channel is returned, so the request can be repeated. `settings`, when sent, is applied as an update applies it. Before a channel is set up, Claude's Slack app confirms with Slack that the channel is in the workspace, is not archived and is visible to the app; a channel that fails the confirmation returns 404. Setting the channel up and applying `settings` are two steps: when the second is refused, the response is the refusal, the channel stays set up with every setting unset, and the error's `details.slack_channel_id` holds the channel's identifier.

### Headers

- `"anthropic-version": optional string`

  The version of the Claude API you want to use.

  Read more about versioning and our version history [here](https://platform.claude.com/docs/en/api/versioning?sdk=http).

- `"anthropic-beta": optional array of AnthropicBeta`

  This endpoint is in beta: requests must send `experimental-claude-tag-2026-10-21` in this header.

  - `string`

  - `"computer-use-2024-10-22"`

  - `"computer-use-2025-01-24"`

  - `"output-128k-2025-02-19"`

  - `"mcp-client-2025-04-04"`

  - `"mcp-client-2025-11-20"`

  - `"dev-full-thinking-2025-05-14"`

  - `"interleaved-thinking-2025-05-14"`

  - `"code-execution-2025-05-22"`

  - `"context-1m-2025-08-07"`

  - `"context-management-2025-06-27"`

  - `"model-context-window-exceeded-2025-08-26"`

  - `"fast-mode-2026-02-01"`

  - `"output-300k-2026-03-24"`

  - `"user-profiles-2026-03-24"`

  - `"user-profiles-2026-08-18"`

  - `"user-profiles-2026-09-04"`

  - `"advisor-tool-2026-03-01"`

  - `"managed-agents-2026-04-01"`

  - `"dreaming-2026-04-21"`

  - `"thinking-token-count-2026-05-13"`

  - `"server-side-fallback-2026-06-01"`

  - `"server-side-fallback-2026-07-01"`

  - `"fallback-credit-2026-06-01"`

  - `"fallback-credit-2026-07-01"`

  - `"agent-memory-2026-07-22"`

  - `"mid-conversation-tool-changes-2026-07-01"`

  - `"compact-2026-01-12"`

  - `"computer-use-2025-11-24"`

  - `"mcp-tunnels-2026-06-22"`

  - `"structured-outputs-2025-11-13"`

  - `"task-budgets-2026-03-13"`

  - `"thinking-display-updates-2026-08-18"`

  - `"mid-conversation-output-config-2026-07-01"`

  - `"thinking-binding-controls-2026-08-01"`

  - `"mid-conversation-system-clear-at-2026-08-21"`

  - `"compact-2026-09-04"`

  - `"inline-tools-2026-09-15"`

  - `"mcp-client-2026-09-15"`

  - `"ce-plugins-2026-09-01"`

  - `"spend-limit-reads-2026-09-26"`

  - `"telemetry-destinations-2026-08-11"`

  - `"webhooks-2026-10-07"`

  - `"admin-user-sign-out-2026-10-08"`

  - `"message-threads-2026-08-12"`

  - `"analytics-usage-cost-2026-08-24"`

  - `"experimental-claude-tag-2026-10-21"`

  - `"admin-ip-allowlist-2026-10-22"`

  - `"ce-claude-code-managed-settings-2026-10-06"`

  - `"ce-connectors-2026-09-16"`

  - `"ce-project-tags-2026-10-09"`

  - `"efs-2026-10-01"`

  - `"google-managed-data-controls-2026-09-01"`

  - `"mcp-client-2026-11-21"`

  - `"platform-efs-attestation-2026-11-05"`

  - `"resumption-2026-10-08"`

  - `"thinking-display-titles-2026-12-01"`

  - `"user-profiles-billing-2026-10-01"`

### Body parameters

- `slack: BetaClaudeTagSlackChannelIdentifiers`

  Slack's own identifiers for the channel to set up. The organization must own the workspace.

  - `channel_id: string`

    Slack's identifier for the channel, starting with `C` or `G`, such as `C0456EFGH`.

    minLength: 2, maxLength: 32

  - `workspace_id: string`

    Slack's identifier for the workspace the channel is in, starting with `T`, such as `T0123ABCD`.

    minLength: 2, maxLength: 32

- `settings: optional BetaClaudeTagSettingsCreate`

  Settings to store on the channel, applied as Update Slack Channel applies them.

  - `enabled: optional boolean or null`

    Whether Claude is on. `true` on a channel turns Claude on in it even when its workspace stores `false`. Null clears it.

  - `environment_id: optional string or null`

    The environment Claude's sessions run in: the identifier of an active environment of the organization, starting with `env_`, or of a self-hosted runner pool of the organization that every member may use, starting with `ccpool_`. Null clears it.

    minLength: 1, maxLength: 64

  - `guest_policy: optional BetaClaudeTagGuestPolicy or null`

    What Claude does in a channel while a Slack guest is in it. Null clears it.

    - `BetaClaudeTagGuestPolicyAllow object`

      Claude answers in the channel.

      - `type: "allow"`

    - `BetaClaudeTagGuestPolicyRestrict object`

      Claude does not answer in the channel.

      - `type: "restrict"`

    - `BetaClaudeTagGuestPolicyChannelOnly object`

      Claude answers with only the Bundles attached to the channel itself.

      - `type: "channel_only"`

  - `instructions: optional string or null`

    Instructions for Claude, up to 8,192 characters after leading and trailing white space is trimmed. Null or blank text clears them.

  - `model: optional string or null`

    The model Claude uses: the identifier of a model, or the name of a model line, that the organization is entitled to for Claude Tag. Null clears it.

    minLength: 1, maxLength: 128

  - `reply_mode: optional BetaClaudeTagReplyMode or null`

    How Claude takes part in the channel: `automatic`, `mention_only`, `always_awake` or `thread`. Only a channel takes one: an update of a workspace that sends a value is refused, and one that sends null changes nothing. Null never clears it: sent to a channel that stores none it changes nothing, and sent to a channel that stores one it is refused, because a stored reply mode can be changed but never cleared; a caller that wants Claude's default behavior sends `automatic`.

    - `BetaClaudeTagReplyModeAutomatic object`

      Claude reads along and joins in when it can help, and pauses on its own in quiet or busy channels.

      - `type: "automatic"`

    - `BetaClaudeTagReplyModeMentionOnly object`

      Claude replies only when it is @-mentioned.

      - `type: "mention_only"`

    - `BetaClaudeTagReplyModeAlwaysAwake object`

      Like `automatic`, but Claude never pauses on its own. Available where it is enabled for the channel.

      - `type: "always_awake"`

    - `BetaClaudeTagReplyModeThread object`

      Every new top-level message in the channel gets its own reply from Claude, in a thread under it. Available where it is enabled for the channel, and only once Claude has been used in the channel.

      - `type: "thread"`

### Returns

- `BetaClaudeTagSlackChannel object`

  A Slack channel set up for Claude Tag, with the settings it stores or, with `include_inherited`, the settings that apply in it.

  - `type: "slack_channel"`

  - `id: string`

    The channel's identifier. Starts with `slch_`. It does not change for as long as the channel is set up, with one exception: a channel that is not configured can get a new one. A channel that is removed and set up again also has a new one. The old one keeps returning 404; look the channel up by its Slack identifiers for the new one.

  - `created_at: string`

    Time the channel was set up, by whichever route. It does not change for as long as `id` does not.

    format: date-time

  - `settings: BetaClaudeTagSettings`

    What the channel itself stores or, with `include_inherited`, what applies in it. `sources` says which.

    - `enabled: boolean or null`

      Whether Claude is on. The nearest settings level that sets it decides.

    - `environment_id: string or null`

      The environment Claude's sessions run in, starting with `env_`, or the identifier of a self-hosted runner pool, starting with `ccpool_`. The nearest settings level that sets it decides.

    - `guest_policy: BetaClaudeTagGuestPolicy or null`

      What Claude does in a channel while a Slack guest is in it. The nearest settings level that sets it decides.

      - `BetaClaudeTagGuestPolicyAllow object`

        Claude answers in the channel.

        - `type: "allow"`

      - `BetaClaudeTagGuestPolicyRestrict object`

        Claude does not answer in the channel.

        - `type: "restrict"`

      - `BetaClaudeTagGuestPolicyChannelOnly object`

        Claude answers with only the Bundles attached to the channel itself.

        - `type: "channel_only"`

    - `instructions: string or null`

      Instructions for Claude. Instructions add up: the text of every settings level that sets it is joined, broadest first.

    - `model: string or null`

      The model Claude uses: a model identifier or the name of a model line. The nearest settings level that sets it decides. When none does, Claude uses the product's default model.

    - `reply_mode: BetaClaudeTagReplyMode or null`

      How Claude takes part in the channel. Only a channel stores one, and no settings level passes one on, so it is always null on a workspace. Null on a channel means the channel stores none yet: Claude then follows the reply mode chosen in Slack, if one was, else `automatic`. A stored reply mode can be changed but never cleared.

      - `BetaClaudeTagReplyModeAutomatic object`

        Claude reads along and joins in when it can help, and pauses on its own in quiet or busy channels.

        - `type: "automatic"`

      - `BetaClaudeTagReplyModeMentionOnly object`

        Claude replies only when it is @-mentioned.

        - `type: "mention_only"`

      - `BetaClaudeTagReplyModeAlwaysAwake object`

        Like `automatic`, but Claude never pauses on its own. Available where it is enabled for the channel.

        - `type: "always_awake"`

      - `BetaClaudeTagReplyModeThread object`

        Every new top-level message in the channel gets its own reply from Claude, in a thread under it. Available where it is enabled for the channel, and only once Claude has been used in the channel.

        - `type: "thread"`

  - `slack: BetaClaudeTagSlackChannelIdentifiers`

    Slack's own identifiers for the channel.

    - `channel_id: string`

      Slack's identifier for the channel, starting with `C` or `G`, such as `C0456EFGH`.

      minLength: 2, maxLength: 32

    - `workspace_id: string`

      Slack's identifier for the workspace the channel is in, starting with `T`, such as `T0123ABCD`.

      minLength: 2, maxLength: 32

  - `sources: BetaClaudeTagSettingSources`

    For each setting, the settings level its value in `settings` comes from.

    - `enabled: BetaClaudeTagSettingSource or null`

      The settings level `enabled` comes from.

      - `BetaClaudeTagSlackChannelSettingSource object`

        The value comes from the addressed Slack channel itself.

        - `type: "slack_channel"`

        - `slack_channel_id: string`

          The channel's identifier, starting with `slch_`.

      - `BetaClaudeTagSlackWorkspaceSettingSource object`

        The value comes from a Slack workspace of the organization.

        - `type: "slack_workspace"`

        - `slack_workspace_id: string`

          The workspace's identifier, starting with `slws_`.

      - `BetaClaudeTagSlackParentChannelSettingSource object`

        The value comes from the channel that a code channel was started from. A parent channel contributes `instructions` and `environment_id` only.

        - `type: "slack_parent_channel"`

        - `slack_channel_id: string`

          The parent channel's identifier, starting with `slch_`.

      - `BetaClaudeTagSlackDefaultSettingSource object`

        The value comes from the organization's Slack defaults, which have no identifier.

        - `type: "slack_default"`

      - `BetaClaudeTagDefaultSettingSource object`

        No settings level sets a value, and the built-in default applies.

        - `type: "default"`

      - `BetaClaudeTagSlackGridChannelSettingSource object`

        The value comes from the addressed channel as it is set up under another workspace of its Enterprise Grid: a channel shared across the Grid keeps one Slack channel identifier in every workspace that sees it.

        - `type: "slack_grid_channel"`

        - `slack: BetaClaudeTagSlackChannelIdentifiers`

          Slack's own identifiers for the channel under that other workspace.

    - `environment_id: BetaClaudeTagSettingSource or null`

      The settings level `environment_id` comes from.

    - `guest_policy: BetaClaudeTagSettingSource or null`

      The settings level `guest_policy` comes from.

    - `instructions: array of BetaClaudeTagSettingSource`

      Every settings level that contributes text to `instructions`, broadest first, in the order their text is joined. Empty when none does.

      - `BetaClaudeTagSlackChannelSettingSource object`

        The value comes from the addressed Slack channel itself.

      - `BetaClaudeTagSlackWorkspaceSettingSource object`

        The value comes from a Slack workspace of the organization.

      - `BetaClaudeTagSlackParentChannelSettingSource object`

        The value comes from the channel that a code channel was started from. A parent channel contributes `instructions` and `environment_id` only.

      - `BetaClaudeTagSlackDefaultSettingSource object`

        The value comes from the organization's Slack defaults, which have no identifier.

      - `BetaClaudeTagDefaultSettingSource object`

        No settings level sets a value, and the built-in default applies.

      - `BetaClaudeTagSlackGridChannelSettingSource object`

        The value comes from the addressed channel as it is set up under another workspace of its Enterprise Grid: a channel shared across the Grid keeps one Slack channel identifier in every workspace that sees it.

    - `model: BetaClaudeTagSettingSource or null`

      The settings level `model` comes from.

    - `reply_mode: BetaClaudeTagSettingSource or null`

      The settings level `reply_mode` comes from: the channel when it stores one. With `include_inherited=true` and no stored mode it is `default`.

  - `updated_at: string`

    Time Claude Tag's record of the channel last changed. It moves on every change to a setting, and can also move when something no response holds changes, so a later value says to read the channel again, not that a setting changed. Attaching or detaching a Bundle does not by itself move it.

    format: date-time

### Errors

Any method can also return the general [HTTP errors](https://platform.claude.com/docs/en/api/errors?sdk=http).

Each code below is the value of `error.details.error_code` in the response body.

- `slack_channel_set_up_settings_refused` (HTTP status 400)

  The request set the channel up, and `settings` was then refused. The channel stays set up with every setting unset.

- `api_key_scope_missing` (HTTP status 403)

  The API key lacks the scope the request needs: `read:claude_tag` for a read, `write:claude_tag` for a change.

- `claude_tag_writes_not_enabled` (HTTP status 403)

  Changes through the Claude Tag API are not enabled for the organization.

- `compliance_configuration_restricted` (HTTP status 403)

  The organization's compliance configuration does not let Claude Tag store anything new.

- `organization_level_scoped_api_key_required` (HTTP status 403)

  The credential is not a scoped API key that is bound at the organization level.

- `environment_not_found` (HTTP status 404)

  `settings.environment_id` names no Environment within the organization's reach.

- `slack_channel_set_up_environment_not_found` (HTTP status 404)

  `settings.environment_id` names no Environment within the organization's reach, and the request had set the channel up by then. The channel stays set up with every setting unset.

- `slack_channel_set_up_settings_conflict` (HTTP status 409)

  The request set the channel up, and something else then changed the channel or removed it. Nothing of `settings` was stored.

### Example

```bash
curl https://api.anthropic.com/v1/organizations/claude_tag/slack_channels \
    -H 'Content-Type: application/json' \
    -H 'anthropic-version: 2026-10-21' \
    -H 'anthropic-beta: experimental-claude-tag-2026-10-21' \
    -H "Authorization: Bearer $ANTHROPIC_API_KEY" \
    -d '{
          "slack": {
            "channel_id": "C0456EFGH",
            "workspace_id": "T0123ABCD"
          },
          "settings": {
            "enabled": true,
            "instructions": "Keep replies short."
          }
        }'
```

#### Response (200)

```json
{
  "id": "id",
  "created_at": "2019-12-27T18:11:19.117Z",
  "settings": {
    "enabled": true,
    "environment_id": "environment_id",
    "guest_policy": {
      "type": "allow"
    },
    "instructions": "instructions",
    "model": "model",
    "reply_mode": {
      "type": "automatic"
    }
  },
  "slack": {
    "channel_id": "C0456EFGH",
    "workspace_id": "T0123ABCD"
  },
  "sources": {
    "enabled": {
      "slack_channel_id": "slack_channel_id",
      "type": "slack_channel"
    },
    "environment_id": {
      "slack_channel_id": "slack_channel_id",
      "type": "slack_channel"
    },
    "guest_policy": {
      "slack_channel_id": "slack_channel_id",
      "type": "slack_channel"
    },
    "instructions": [
      {
        "slack_channel_id": "slack_channel_id",
        "type": "slack_channel"
      }
    ],
    "model": {
      "slack_channel_id": "slack_channel_id",
      "type": "slack_channel"
    },
    "reply_mode": {
      "slack_channel_id": "slack_channel_id",
      "type": "slack_channel"
    }
  },
  "type": "slack_channel",
  "updated_at": "2019-12-27T18:11:19.117Z"
}
```

## List Slack Channels

**GET** `/v1/organizations/claude_tag/slack_channels`

List the set-up Slack channels of one Slack workspace, newest first by `created_at`. A channel that is not set up is not listed: Slack holds the full list of a workspace's channels. Pass `slack_channel_id` as well to look one channel up by its Slack identifiers: `data` then holds that channel, or is empty when it is not set up, and `limit` and `page` are ignored. A workspace that the organization owns only through a Slack Enterprise Grid returns 404 until it is set up. With `include_inherited=true` each channel's `settings` holds what applies in it, and the request fails with 503 rather than resolve against a settings level that could not be read. A `page` cursor resumes only a request with the same `include_inherited`.

### Query parameters

- `slack_workspace_id: string`

  The Slack workspace whose channels to list: Slack's identifier for it, as in the channel object's `slack.workspace_id`, not the workspace object's `id`.

- `include_inherited: optional boolean`

  When `true`, `settings` holds what applies in each channel once the settings levels above it are taken into account, and every member of `sources` names the level a value comes from. When `false` or left out, `settings` holds what each channel itself stores.

- `limit: optional number`

  Number of items to return per page, between 1 and 100. Defaults to 20.

  format: int32, maximum: 100

- `page: optional string`

  Opaque cursor from a previous response's `next_page`.

- `slack_channel_id: optional string`

  Slack's identifier for one channel of that workspace, as in the channel object's `slack.channel_id`. It is not the channel object's `id`. With it `data` holds that channel alone, or nothing when the channel is not set up.

### Headers

- `"anthropic-version": optional string`

  The version of the Claude API you want to use.

  Read more about versioning and our version history [here](https://platform.claude.com/docs/en/api/versioning?sdk=http).

- `"anthropic-beta": optional array of AnthropicBeta`

  This endpoint is in beta: requests must send `experimental-claude-tag-2026-10-21` in this header.

  - `string`

  - `"computer-use-2024-10-22"`

  - `"computer-use-2025-01-24"`

  - `"output-128k-2025-02-19"`

  - `"mcp-client-2025-04-04"`

  - `"mcp-client-2025-11-20"`

  - `"dev-full-thinking-2025-05-14"`

  - `"interleaved-thinking-2025-05-14"`

  - `"code-execution-2025-05-22"`

  - `"context-1m-2025-08-07"`

  - `"context-management-2025-06-27"`

  - `"model-context-window-exceeded-2025-08-26"`

  - `"fast-mode-2026-02-01"`

  - `"output-300k-2026-03-24"`

  - `"user-profiles-2026-03-24"`

  - `"user-profiles-2026-08-18"`

  - `"user-profiles-2026-09-04"`

  - `"advisor-tool-2026-03-01"`

  - `"managed-agents-2026-04-01"`

  - `"dreaming-2026-04-21"`

  - `"thinking-token-count-2026-05-13"`

  - `"server-side-fallback-2026-06-01"`

  - `"server-side-fallback-2026-07-01"`

  - `"fallback-credit-2026-06-01"`

  - `"fallback-credit-2026-07-01"`

  - `"agent-memory-2026-07-22"`

  - `"mid-conversation-tool-changes-2026-07-01"`

  - `"compact-2026-01-12"`

  - `"computer-use-2025-11-24"`

  - `"mcp-tunnels-2026-06-22"`

  - `"structured-outputs-2025-11-13"`

  - `"task-budgets-2026-03-13"`

  - `"thinking-display-updates-2026-08-18"`

  - `"mid-conversation-output-config-2026-07-01"`

  - `"thinking-binding-controls-2026-08-01"`

  - `"mid-conversation-system-clear-at-2026-08-21"`

  - `"compact-2026-09-04"`

  - `"inline-tools-2026-09-15"`

  - `"mcp-client-2026-09-15"`

  - `"ce-plugins-2026-09-01"`

  - `"spend-limit-reads-2026-09-26"`

  - `"telemetry-destinations-2026-08-11"`

  - `"webhooks-2026-10-07"`

  - `"admin-user-sign-out-2026-10-08"`

  - `"message-threads-2026-08-12"`

  - `"analytics-usage-cost-2026-08-24"`

  - `"experimental-claude-tag-2026-10-21"`

  - `"admin-ip-allowlist-2026-10-22"`

  - `"ce-claude-code-managed-settings-2026-10-06"`

  - `"ce-connectors-2026-09-16"`

  - `"ce-project-tags-2026-10-09"`

  - `"efs-2026-10-01"`

  - `"google-managed-data-controls-2026-09-01"`

  - `"mcp-client-2026-11-21"`

  - `"platform-efs-attestation-2026-11-05"`

  - `"resumption-2026-10-08"`

  - `"thinking-display-titles-2026-12-01"`

  - `"user-profiles-billing-2026-10-01"`

### Returns

- `data: array of BetaClaudeTagSlackChannel`

  Channels on this page, newest first.

  - `type: "slack_channel"`

  - `id: string`

    The channel's identifier. Starts with `slch_`. It does not change for as long as the channel is set up, with one exception: a channel that is not configured can get a new one. A channel that is removed and set up again also has a new one. The old one keeps returning 404; look the channel up by its Slack identifiers for the new one.

  - `created_at: string`

    Time the channel was set up, by whichever route. It does not change for as long as `id` does not.

    format: date-time

  - `settings: BetaClaudeTagSettings`

    What the channel itself stores or, with `include_inherited`, what applies in it. `sources` says which.

    - `enabled: boolean or null`

      Whether Claude is on. The nearest settings level that sets it decides.

    - `environment_id: string or null`

      The environment Claude's sessions run in, starting with `env_`, or the identifier of a self-hosted runner pool, starting with `ccpool_`. The nearest settings level that sets it decides.

    - `guest_policy: BetaClaudeTagGuestPolicy or null`

      What Claude does in a channel while a Slack guest is in it. The nearest settings level that sets it decides.

      - `BetaClaudeTagGuestPolicyAllow object`

        Claude answers in the channel.

        - `type: "allow"`

      - `BetaClaudeTagGuestPolicyRestrict object`

        Claude does not answer in the channel.

        - `type: "restrict"`

      - `BetaClaudeTagGuestPolicyChannelOnly object`

        Claude answers with only the Bundles attached to the channel itself.

        - `type: "channel_only"`

    - `instructions: string or null`

      Instructions for Claude. Instructions add up: the text of every settings level that sets it is joined, broadest first.

    - `model: string or null`

      The model Claude uses: a model identifier or the name of a model line. The nearest settings level that sets it decides. When none does, Claude uses the product's default model.

    - `reply_mode: BetaClaudeTagReplyMode or null`

      How Claude takes part in the channel. Only a channel stores one, and no settings level passes one on, so it is always null on a workspace. Null on a channel means the channel stores none yet: Claude then follows the reply mode chosen in Slack, if one was, else `automatic`. A stored reply mode can be changed but never cleared.

      - `BetaClaudeTagReplyModeAutomatic object`

        Claude reads along and joins in when it can help, and pauses on its own in quiet or busy channels.

        - `type: "automatic"`

      - `BetaClaudeTagReplyModeMentionOnly object`

        Claude replies only when it is @-mentioned.

        - `type: "mention_only"`

      - `BetaClaudeTagReplyModeAlwaysAwake object`

        Like `automatic`, but Claude never pauses on its own. Available where it is enabled for the channel.

        - `type: "always_awake"`

      - `BetaClaudeTagReplyModeThread object`

        Every new top-level message in the channel gets its own reply from Claude, in a thread under it. Available where it is enabled for the channel, and only once Claude has been used in the channel.

        - `type: "thread"`

  - `slack: BetaClaudeTagSlackChannelIdentifiers`

    Slack's own identifiers for the channel.

    - `channel_id: string`

      Slack's identifier for the channel, starting with `C` or `G`, such as `C0456EFGH`.

      minLength: 2, maxLength: 32

    - `workspace_id: string`

      Slack's identifier for the workspace the channel is in, starting with `T`, such as `T0123ABCD`.

      minLength: 2, maxLength: 32

  - `sources: BetaClaudeTagSettingSources`

    For each setting, the settings level its value in `settings` comes from.

    - `enabled: BetaClaudeTagSettingSource or null`

      The settings level `enabled` comes from.

      - `BetaClaudeTagSlackChannelSettingSource object`

        The value comes from the addressed Slack channel itself.

        - `type: "slack_channel"`

        - `slack_channel_id: string`

          The channel's identifier, starting with `slch_`.

      - `BetaClaudeTagSlackWorkspaceSettingSource object`

        The value comes from a Slack workspace of the organization.

        - `type: "slack_workspace"`

        - `slack_workspace_id: string`

          The workspace's identifier, starting with `slws_`.

      - `BetaClaudeTagSlackParentChannelSettingSource object`

        The value comes from the channel that a code channel was started from. A parent channel contributes `instructions` and `environment_id` only.

        - `type: "slack_parent_channel"`

        - `slack_channel_id: string`

          The parent channel's identifier, starting with `slch_`.

      - `BetaClaudeTagSlackDefaultSettingSource object`

        The value comes from the organization's Slack defaults, which have no identifier.

        - `type: "slack_default"`

      - `BetaClaudeTagDefaultSettingSource object`

        No settings level sets a value, and the built-in default applies.

        - `type: "default"`

      - `BetaClaudeTagSlackGridChannelSettingSource object`

        The value comes from the addressed channel as it is set up under another workspace of its Enterprise Grid: a channel shared across the Grid keeps one Slack channel identifier in every workspace that sees it.

        - `type: "slack_grid_channel"`

        - `slack: BetaClaudeTagSlackChannelIdentifiers`

          Slack's own identifiers for the channel under that other workspace.

    - `environment_id: BetaClaudeTagSettingSource or null`

      The settings level `environment_id` comes from.

    - `guest_policy: BetaClaudeTagSettingSource or null`

      The settings level `guest_policy` comes from.

    - `instructions: array of BetaClaudeTagSettingSource`

      Every settings level that contributes text to `instructions`, broadest first, in the order their text is joined. Empty when none does.

      - `BetaClaudeTagSlackChannelSettingSource object`

        The value comes from the addressed Slack channel itself.

      - `BetaClaudeTagSlackWorkspaceSettingSource object`

        The value comes from a Slack workspace of the organization.

      - `BetaClaudeTagSlackParentChannelSettingSource object`

        The value comes from the channel that a code channel was started from. A parent channel contributes `instructions` and `environment_id` only.

      - `BetaClaudeTagSlackDefaultSettingSource object`

        The value comes from the organization's Slack defaults, which have no identifier.

      - `BetaClaudeTagDefaultSettingSource object`

        No settings level sets a value, and the built-in default applies.

      - `BetaClaudeTagSlackGridChannelSettingSource object`

        The value comes from the addressed channel as it is set up under another workspace of its Enterprise Grid: a channel shared across the Grid keeps one Slack channel identifier in every workspace that sees it.

    - `model: BetaClaudeTagSettingSource or null`

      The settings level `model` comes from.

    - `reply_mode: BetaClaudeTagSettingSource or null`

      The settings level `reply_mode` comes from: the channel when it stores one. With `include_inherited=true` and no stored mode it is `default`.

  - `updated_at: string`

    Time Claude Tag's record of the channel last changed. It moves on every change to a setting, and can also move when something no response holds changes, so a later value says to read the channel again, not that a setting changed. Attaching or detaching a Bundle does not by itself move it.

    format: date-time

- `next_page: string or null`

  Cursor for the next page. Null on the last page.

### Errors

Any method can also return the general [HTTP errors](https://platform.claude.com/docs/en/api/errors?sdk=http).

Each code below is the value of `error.details.error_code` in the response body.

- `api_key_scope_missing` (HTTP status 403)

  The API key lacks the scope the request needs: `read:claude_tag` for a read, `write:claude_tag` for a change.

- `claude_tag_writes_not_enabled` (HTTP status 403)

  Changes through the Claude Tag API are not enabled for the organization.

- `compliance_configuration_restricted` (HTTP status 403)

  The organization's compliance configuration does not let Claude Tag store anything new.

- `organization_level_scoped_api_key_required` (HTTP status 403)

  The credential is not a scoped API key that is bound at the organization level.

### Example

```bash
curl -G https://api.anthropic.com/v1/organizations/claude_tag/slack_channels \
    -H 'anthropic-version: 2026-10-21' \
    -H 'anthropic-beta: experimental-claude-tag-2026-10-21' \
    -H "Authorization: Bearer $ANTHROPIC_API_KEY" \
    -d 'slack_workspace_id=slack_workspace_id'
```

#### Response (200)

```json
{
  "data": [
    {
      "id": "id",
      "created_at": "2019-12-27T18:11:19.117Z",
      "settings": {
        "enabled": true,
        "environment_id": "environment_id",
        "guest_policy": {
          "type": "allow"
        },
        "instructions": "instructions",
        "model": "model",
        "reply_mode": {
          "type": "automatic"
        }
      },
      "slack": {
        "channel_id": "C0456EFGH",
        "workspace_id": "T0123ABCD"
      },
      "sources": {
        "enabled": {
          "slack_channel_id": "slack_channel_id",
          "type": "slack_channel"
        },
        "environment_id": {
          "slack_channel_id": "slack_channel_id",
          "type": "slack_channel"
        },
        "guest_policy": {
          "slack_channel_id": "slack_channel_id",
          "type": "slack_channel"
        },
        "instructions": [
          {
            "slack_channel_id": "slack_channel_id",
            "type": "slack_channel"
          }
        ],
        "model": {
          "slack_channel_id": "slack_channel_id",
          "type": "slack_channel"
        },
        "reply_mode": {
          "slack_channel_id": "slack_channel_id",
          "type": "slack_channel"
        }
      },
      "type": "slack_channel",
      "updated_at": "2019-12-27T18:11:19.117Z"
    }
  ],
  "next_page": "next_page"
}
```

## Get Slack Channel

**GET** `/v1/organizations/claude_tag/slack_channels/{id}`

Get one Slack channel and its settings. By default `settings` holds what the channel itself stores: a setting that is null there is not set on the channel and is inherited. With `include_inherited=true`, `settings` holds what applies in the channel once the settings levels above it are taken into account, and the request fails with 503 rather than resolve against a settings level that could not be read. Either way `sources` names the settings level each value comes from, so a caller tells the channel's own value from an inherited one by its source, not by whether it is null.

### Path parameters

- `id: string`

  The channel's identifier, starting with `slch_`.

### Query parameters

- `include_inherited: optional boolean`

  When `true`, `settings` holds what applies in the channel once the settings levels above it are taken into account, and every member of `sources` names the level a value comes from. When `false` or left out, `settings` holds what the channel itself stores.

### Headers

- `"anthropic-version": optional string`

  The version of the Claude API you want to use.

  Read more about versioning and our version history [here](https://platform.claude.com/docs/en/api/versioning?sdk=http).

- `"anthropic-beta": optional array of AnthropicBeta`

  This endpoint is in beta: requests must send `experimental-claude-tag-2026-10-21` in this header.

  - `string`

  - `"computer-use-2024-10-22"`

  - `"computer-use-2025-01-24"`

  - `"output-128k-2025-02-19"`

  - `"mcp-client-2025-04-04"`

  - `"mcp-client-2025-11-20"`

  - `"dev-full-thinking-2025-05-14"`

  - `"interleaved-thinking-2025-05-14"`

  - `"code-execution-2025-05-22"`

  - `"context-1m-2025-08-07"`

  - `"context-management-2025-06-27"`

  - `"model-context-window-exceeded-2025-08-26"`

  - `"fast-mode-2026-02-01"`

  - `"output-300k-2026-03-24"`

  - `"user-profiles-2026-03-24"`

  - `"user-profiles-2026-08-18"`

  - `"user-profiles-2026-09-04"`

  - `"advisor-tool-2026-03-01"`

  - `"managed-agents-2026-04-01"`

  - `"dreaming-2026-04-21"`

  - `"thinking-token-count-2026-05-13"`

  - `"server-side-fallback-2026-06-01"`

  - `"server-side-fallback-2026-07-01"`

  - `"fallback-credit-2026-06-01"`

  - `"fallback-credit-2026-07-01"`

  - `"agent-memory-2026-07-22"`

  - `"mid-conversation-tool-changes-2026-07-01"`

  - `"compact-2026-01-12"`

  - `"computer-use-2025-11-24"`

  - `"mcp-tunnels-2026-06-22"`

  - `"structured-outputs-2025-11-13"`

  - `"task-budgets-2026-03-13"`

  - `"thinking-display-updates-2026-08-18"`

  - `"mid-conversation-output-config-2026-07-01"`

  - `"thinking-binding-controls-2026-08-01"`

  - `"mid-conversation-system-clear-at-2026-08-21"`

  - `"compact-2026-09-04"`

  - `"inline-tools-2026-09-15"`

  - `"mcp-client-2026-09-15"`

  - `"ce-plugins-2026-09-01"`

  - `"spend-limit-reads-2026-09-26"`

  - `"telemetry-destinations-2026-08-11"`

  - `"webhooks-2026-10-07"`

  - `"admin-user-sign-out-2026-10-08"`

  - `"message-threads-2026-08-12"`

  - `"analytics-usage-cost-2026-08-24"`

  - `"experimental-claude-tag-2026-10-21"`

  - `"admin-ip-allowlist-2026-10-22"`

  - `"ce-claude-code-managed-settings-2026-10-06"`

  - `"ce-connectors-2026-09-16"`

  - `"ce-project-tags-2026-10-09"`

  - `"efs-2026-10-01"`

  - `"google-managed-data-controls-2026-09-01"`

  - `"mcp-client-2026-11-21"`

  - `"platform-efs-attestation-2026-11-05"`

  - `"resumption-2026-10-08"`

  - `"thinking-display-titles-2026-12-01"`

  - `"user-profiles-billing-2026-10-01"`

### Returns

- `BetaClaudeTagSlackChannel object`

  A Slack channel set up for Claude Tag, with the settings it stores or, with `include_inherited`, the settings that apply in it.

  - `type: "slack_channel"`

  - `id: string`

    The channel's identifier. Starts with `slch_`. It does not change for as long as the channel is set up, with one exception: a channel that is not configured can get a new one. A channel that is removed and set up again also has a new one. The old one keeps returning 404; look the channel up by its Slack identifiers for the new one.

  - `created_at: string`

    Time the channel was set up, by whichever route. It does not change for as long as `id` does not.

    format: date-time

  - `settings: BetaClaudeTagSettings`

    What the channel itself stores or, with `include_inherited`, what applies in it. `sources` says which.

    - `enabled: boolean or null`

      Whether Claude is on. The nearest settings level that sets it decides.

    - `environment_id: string or null`

      The environment Claude's sessions run in, starting with `env_`, or the identifier of a self-hosted runner pool, starting with `ccpool_`. The nearest settings level that sets it decides.

    - `guest_policy: BetaClaudeTagGuestPolicy or null`

      What Claude does in a channel while a Slack guest is in it. The nearest settings level that sets it decides.

      - `BetaClaudeTagGuestPolicyAllow object`

        Claude answers in the channel.

        - `type: "allow"`

      - `BetaClaudeTagGuestPolicyRestrict object`

        Claude does not answer in the channel.

        - `type: "restrict"`

      - `BetaClaudeTagGuestPolicyChannelOnly object`

        Claude answers with only the Bundles attached to the channel itself.

        - `type: "channel_only"`

    - `instructions: string or null`

      Instructions for Claude. Instructions add up: the text of every settings level that sets it is joined, broadest first.

    - `model: string or null`

      The model Claude uses: a model identifier or the name of a model line. The nearest settings level that sets it decides. When none does, Claude uses the product's default model.

    - `reply_mode: BetaClaudeTagReplyMode or null`

      How Claude takes part in the channel. Only a channel stores one, and no settings level passes one on, so it is always null on a workspace. Null on a channel means the channel stores none yet: Claude then follows the reply mode chosen in Slack, if one was, else `automatic`. A stored reply mode can be changed but never cleared.

      - `BetaClaudeTagReplyModeAutomatic object`

        Claude reads along and joins in when it can help, and pauses on its own in quiet or busy channels.

        - `type: "automatic"`

      - `BetaClaudeTagReplyModeMentionOnly object`

        Claude replies only when it is @-mentioned.

        - `type: "mention_only"`

      - `BetaClaudeTagReplyModeAlwaysAwake object`

        Like `automatic`, but Claude never pauses on its own. Available where it is enabled for the channel.

        - `type: "always_awake"`

      - `BetaClaudeTagReplyModeThread object`

        Every new top-level message in the channel gets its own reply from Claude, in a thread under it. Available where it is enabled for the channel, and only once Claude has been used in the channel.

        - `type: "thread"`

  - `slack: BetaClaudeTagSlackChannelIdentifiers`

    Slack's own identifiers for the channel.

    - `channel_id: string`

      Slack's identifier for the channel, starting with `C` or `G`, such as `C0456EFGH`.

      minLength: 2, maxLength: 32

    - `workspace_id: string`

      Slack's identifier for the workspace the channel is in, starting with `T`, such as `T0123ABCD`.

      minLength: 2, maxLength: 32

  - `sources: BetaClaudeTagSettingSources`

    For each setting, the settings level its value in `settings` comes from.

    - `enabled: BetaClaudeTagSettingSource or null`

      The settings level `enabled` comes from.

      - `BetaClaudeTagSlackChannelSettingSource object`

        The value comes from the addressed Slack channel itself.

        - `type: "slack_channel"`

        - `slack_channel_id: string`

          The channel's identifier, starting with `slch_`.

      - `BetaClaudeTagSlackWorkspaceSettingSource object`

        The value comes from a Slack workspace of the organization.

        - `type: "slack_workspace"`

        - `slack_workspace_id: string`

          The workspace's identifier, starting with `slws_`.

      - `BetaClaudeTagSlackParentChannelSettingSource object`

        The value comes from the channel that a code channel was started from. A parent channel contributes `instructions` and `environment_id` only.

        - `type: "slack_parent_channel"`

        - `slack_channel_id: string`

          The parent channel's identifier, starting with `slch_`.

      - `BetaClaudeTagSlackDefaultSettingSource object`

        The value comes from the organization's Slack defaults, which have no identifier.

        - `type: "slack_default"`

      - `BetaClaudeTagDefaultSettingSource object`

        No settings level sets a value, and the built-in default applies.

        - `type: "default"`

      - `BetaClaudeTagSlackGridChannelSettingSource object`

        The value comes from the addressed channel as it is set up under another workspace of its Enterprise Grid: a channel shared across the Grid keeps one Slack channel identifier in every workspace that sees it.

        - `type: "slack_grid_channel"`

        - `slack: BetaClaudeTagSlackChannelIdentifiers`

          Slack's own identifiers for the channel under that other workspace.

    - `environment_id: BetaClaudeTagSettingSource or null`

      The settings level `environment_id` comes from.

    - `guest_policy: BetaClaudeTagSettingSource or null`

      The settings level `guest_policy` comes from.

    - `instructions: array of BetaClaudeTagSettingSource`

      Every settings level that contributes text to `instructions`, broadest first, in the order their text is joined. Empty when none does.

      - `BetaClaudeTagSlackChannelSettingSource object`

        The value comes from the addressed Slack channel itself.

      - `BetaClaudeTagSlackWorkspaceSettingSource object`

        The value comes from a Slack workspace of the organization.

      - `BetaClaudeTagSlackParentChannelSettingSource object`

        The value comes from the channel that a code channel was started from. A parent channel contributes `instructions` and `environment_id` only.

      - `BetaClaudeTagSlackDefaultSettingSource object`

        The value comes from the organization's Slack defaults, which have no identifier.

      - `BetaClaudeTagDefaultSettingSource object`

        No settings level sets a value, and the built-in default applies.

      - `BetaClaudeTagSlackGridChannelSettingSource object`

        The value comes from the addressed channel as it is set up under another workspace of its Enterprise Grid: a channel shared across the Grid keeps one Slack channel identifier in every workspace that sees it.

    - `model: BetaClaudeTagSettingSource or null`

      The settings level `model` comes from.

    - `reply_mode: BetaClaudeTagSettingSource or null`

      The settings level `reply_mode` comes from: the channel when it stores one. With `include_inherited=true` and no stored mode it is `default`.

  - `updated_at: string`

    Time Claude Tag's record of the channel last changed. It moves on every change to a setting, and can also move when something no response holds changes, so a later value says to read the channel again, not that a setting changed. Attaching or detaching a Bundle does not by itself move it.

    format: date-time

### Errors

Any method can also return the general [HTTP errors](https://platform.claude.com/docs/en/api/errors?sdk=http).

Each code below is the value of `error.details.error_code` in the response body.

- `api_key_scope_missing` (HTTP status 403)

  The API key lacks the scope the request needs: `read:claude_tag` for a read, `write:claude_tag` for a change.

- `claude_tag_writes_not_enabled` (HTTP status 403)

  Changes through the Claude Tag API are not enabled for the organization.

- `compliance_configuration_restricted` (HTTP status 403)

  The organization's compliance configuration does not let Claude Tag store anything new.

- `organization_level_scoped_api_key_required` (HTTP status 403)

  The credential is not a scoped API key that is bound at the organization level.

### Example

```bash
curl https://api.anthropic.com/v1/organizations/claude_tag/slack_channels/$ID \
    -H 'anthropic-version: 2026-10-21' \
    -H 'anthropic-beta: experimental-claude-tag-2026-10-21' \
    -H "Authorization: Bearer $ANTHROPIC_API_KEY"
```

#### Response (200)

```json
{
  "id": "id",
  "created_at": "2019-12-27T18:11:19.117Z",
  "settings": {
    "enabled": true,
    "environment_id": "environment_id",
    "guest_policy": {
      "type": "allow"
    },
    "instructions": "instructions",
    "model": "model",
    "reply_mode": {
      "type": "automatic"
    }
  },
  "slack": {
    "channel_id": "C0456EFGH",
    "workspace_id": "T0123ABCD"
  },
  "sources": {
    "enabled": {
      "slack_channel_id": "slack_channel_id",
      "type": "slack_channel"
    },
    "environment_id": {
      "slack_channel_id": "slack_channel_id",
      "type": "slack_channel"
    },
    "guest_policy": {
      "slack_channel_id": "slack_channel_id",
      "type": "slack_channel"
    },
    "instructions": [
      {
        "slack_channel_id": "slack_channel_id",
        "type": "slack_channel"
      }
    ],
    "model": {
      "slack_channel_id": "slack_channel_id",
      "type": "slack_channel"
    },
    "reply_mode": {
      "slack_channel_id": "slack_channel_id",
      "type": "slack_channel"
    }
  },
  "type": "slack_channel",
  "updated_at": "2019-12-27T18:11:19.117Z"
}
```

## Update Slack Channel

**POST** `/v1/organizations/claude_tag/slack_channels/{id}`

Change the settings a Slack channel stores. The update is partial: a setting left out is unchanged, and a setting sent as null is cleared, so the channel inherits it. If any value is refused, no setting in the request is stored. A group direct message takes no settings and returns 400.

### Path parameters

- `id: string`

  The channel's identifier, starting with `slch_`.

### Headers

- `"anthropic-version": optional string`

  The version of the Claude API you want to use.

  Read more about versioning and our version history [here](https://platform.claude.com/docs/en/api/versioning?sdk=http).

- `"anthropic-beta": optional array of AnthropicBeta`

  This endpoint is in beta: requests must send `experimental-claude-tag-2026-10-21` in this header.

  - `string`

  - `"computer-use-2024-10-22"`

  - `"computer-use-2025-01-24"`

  - `"output-128k-2025-02-19"`

  - `"mcp-client-2025-04-04"`

  - `"mcp-client-2025-11-20"`

  - `"dev-full-thinking-2025-05-14"`

  - `"interleaved-thinking-2025-05-14"`

  - `"code-execution-2025-05-22"`

  - `"context-1m-2025-08-07"`

  - `"context-management-2025-06-27"`

  - `"model-context-window-exceeded-2025-08-26"`

  - `"fast-mode-2026-02-01"`

  - `"output-300k-2026-03-24"`

  - `"user-profiles-2026-03-24"`

  - `"user-profiles-2026-08-18"`

  - `"user-profiles-2026-09-04"`

  - `"advisor-tool-2026-03-01"`

  - `"managed-agents-2026-04-01"`

  - `"dreaming-2026-04-21"`

  - `"thinking-token-count-2026-05-13"`

  - `"server-side-fallback-2026-06-01"`

  - `"server-side-fallback-2026-07-01"`

  - `"fallback-credit-2026-06-01"`

  - `"fallback-credit-2026-07-01"`

  - `"agent-memory-2026-07-22"`

  - `"mid-conversation-tool-changes-2026-07-01"`

  - `"compact-2026-01-12"`

  - `"computer-use-2025-11-24"`

  - `"mcp-tunnels-2026-06-22"`

  - `"structured-outputs-2025-11-13"`

  - `"task-budgets-2026-03-13"`

  - `"thinking-display-updates-2026-08-18"`

  - `"mid-conversation-output-config-2026-07-01"`

  - `"thinking-binding-controls-2026-08-01"`

  - `"mid-conversation-system-clear-at-2026-08-21"`

  - `"compact-2026-09-04"`

  - `"inline-tools-2026-09-15"`

  - `"mcp-client-2026-09-15"`

  - `"ce-plugins-2026-09-01"`

  - `"spend-limit-reads-2026-09-26"`

  - `"telemetry-destinations-2026-08-11"`

  - `"webhooks-2026-10-07"`

  - `"admin-user-sign-out-2026-10-08"`

  - `"message-threads-2026-08-12"`

  - `"analytics-usage-cost-2026-08-24"`

  - `"experimental-claude-tag-2026-10-21"`

  - `"admin-ip-allowlist-2026-10-22"`

  - `"ce-claude-code-managed-settings-2026-10-06"`

  - `"ce-connectors-2026-09-16"`

  - `"ce-project-tags-2026-10-09"`

  - `"efs-2026-10-01"`

  - `"google-managed-data-controls-2026-09-01"`

  - `"mcp-client-2026-11-21"`

  - `"platform-efs-attestation-2026-11-05"`

  - `"resumption-2026-10-08"`

  - `"thinking-display-titles-2026-12-01"`

  - `"user-profiles-billing-2026-10-01"`

### Body parameters

- `settings: BetaClaudeTagSettingsUpdate`

  The settings to change.

  - `enabled: optional boolean or null`

    Whether Claude is on. `true` on a channel turns Claude on in it even when its workspace stores `false`. Null clears it.

  - `environment_id: optional string or null`

    The environment Claude's sessions run in: the identifier of an active environment of the organization, starting with `env_`, or of a self-hosted runner pool of the organization that every member may use, starting with `ccpool_`. Null clears it.

    minLength: 1, maxLength: 64

  - `guest_policy: optional BetaClaudeTagGuestPolicy or null`

    What Claude does in a channel while a Slack guest is in it. Null clears it.

    - `BetaClaudeTagGuestPolicyAllow object`

      Claude answers in the channel.

      - `type: "allow"`

    - `BetaClaudeTagGuestPolicyRestrict object`

      Claude does not answer in the channel.

      - `type: "restrict"`

    - `BetaClaudeTagGuestPolicyChannelOnly object`

      Claude answers with only the Bundles attached to the channel itself.

      - `type: "channel_only"`

  - `instructions: optional string or null`

    Instructions for Claude, up to 8,192 characters after leading and trailing white space is trimmed. Null or blank text clears them.

  - `model: optional string or null`

    The model Claude uses: the identifier of a model, or the name of a model line, that the organization is entitled to for Claude Tag. Null clears it.

    minLength: 1, maxLength: 128

  - `reply_mode: optional BetaClaudeTagReplyMode or null`

    How Claude takes part in the channel: `automatic`, `mention_only`, `always_awake` or `thread`. Only a channel takes one: an update of a workspace that sends a value is refused, and one that sends null changes nothing. Null never clears it: sent to a channel that stores none it changes nothing, and sent to a channel that stores one it is refused, because a stored reply mode can be changed but never cleared; a caller that wants Claude's default behavior sends `automatic`.

    - `BetaClaudeTagReplyModeAutomatic object`

      Claude reads along and joins in when it can help, and pauses on its own in quiet or busy channels.

      - `type: "automatic"`

    - `BetaClaudeTagReplyModeMentionOnly object`

      Claude replies only when it is @-mentioned.

      - `type: "mention_only"`

    - `BetaClaudeTagReplyModeAlwaysAwake object`

      Like `automatic`, but Claude never pauses on its own. Available where it is enabled for the channel.

      - `type: "always_awake"`

    - `BetaClaudeTagReplyModeThread object`

      Every new top-level message in the channel gets its own reply from Claude, in a thread under it. Available where it is enabled for the channel, and only once Claude has been used in the channel.

      - `type: "thread"`

### Returns

- `BetaClaudeTagSlackChannel object`

  A Slack channel set up for Claude Tag, with the settings it stores or, with `include_inherited`, the settings that apply in it.

  - `type: "slack_channel"`

  - `id: string`

    The channel's identifier. Starts with `slch_`. It does not change for as long as the channel is set up, with one exception: a channel that is not configured can get a new one. A channel that is removed and set up again also has a new one. The old one keeps returning 404; look the channel up by its Slack identifiers for the new one.

  - `created_at: string`

    Time the channel was set up, by whichever route. It does not change for as long as `id` does not.

    format: date-time

  - `settings: BetaClaudeTagSettings`

    What the channel itself stores or, with `include_inherited`, what applies in it. `sources` says which.

    - `enabled: boolean or null`

      Whether Claude is on. The nearest settings level that sets it decides.

    - `environment_id: string or null`

      The environment Claude's sessions run in, starting with `env_`, or the identifier of a self-hosted runner pool, starting with `ccpool_`. The nearest settings level that sets it decides.

    - `guest_policy: BetaClaudeTagGuestPolicy or null`

      What Claude does in a channel while a Slack guest is in it. The nearest settings level that sets it decides.

      - `BetaClaudeTagGuestPolicyAllow object`

        Claude answers in the channel.

        - `type: "allow"`

      - `BetaClaudeTagGuestPolicyRestrict object`

        Claude does not answer in the channel.

        - `type: "restrict"`

      - `BetaClaudeTagGuestPolicyChannelOnly object`

        Claude answers with only the Bundles attached to the channel itself.

        - `type: "channel_only"`

    - `instructions: string or null`

      Instructions for Claude. Instructions add up: the text of every settings level that sets it is joined, broadest first.

    - `model: string or null`

      The model Claude uses: a model identifier or the name of a model line. The nearest settings level that sets it decides. When none does, Claude uses the product's default model.

    - `reply_mode: BetaClaudeTagReplyMode or null`

      How Claude takes part in the channel. Only a channel stores one, and no settings level passes one on, so it is always null on a workspace. Null on a channel means the channel stores none yet: Claude then follows the reply mode chosen in Slack, if one was, else `automatic`. A stored reply mode can be changed but never cleared.

      - `BetaClaudeTagReplyModeAutomatic object`

        Claude reads along and joins in when it can help, and pauses on its own in quiet or busy channels.

        - `type: "automatic"`

      - `BetaClaudeTagReplyModeMentionOnly object`

        Claude replies only when it is @-mentioned.

        - `type: "mention_only"`

      - `BetaClaudeTagReplyModeAlwaysAwake object`

        Like `automatic`, but Claude never pauses on its own. Available where it is enabled for the channel.

        - `type: "always_awake"`

      - `BetaClaudeTagReplyModeThread object`

        Every new top-level message in the channel gets its own reply from Claude, in a thread under it. Available where it is enabled for the channel, and only once Claude has been used in the channel.

        - `type: "thread"`

  - `slack: BetaClaudeTagSlackChannelIdentifiers`

    Slack's own identifiers for the channel.

    - `channel_id: string`

      Slack's identifier for the channel, starting with `C` or `G`, such as `C0456EFGH`.

      minLength: 2, maxLength: 32

    - `workspace_id: string`

      Slack's identifier for the workspace the channel is in, starting with `T`, such as `T0123ABCD`.

      minLength: 2, maxLength: 32

  - `sources: BetaClaudeTagSettingSources`

    For each setting, the settings level its value in `settings` comes from.

    - `enabled: BetaClaudeTagSettingSource or null`

      The settings level `enabled` comes from.

      - `BetaClaudeTagSlackChannelSettingSource object`

        The value comes from the addressed Slack channel itself.

        - `type: "slack_channel"`

        - `slack_channel_id: string`

          The channel's identifier, starting with `slch_`.

      - `BetaClaudeTagSlackWorkspaceSettingSource object`

        The value comes from a Slack workspace of the organization.

        - `type: "slack_workspace"`

        - `slack_workspace_id: string`

          The workspace's identifier, starting with `slws_`.

      - `BetaClaudeTagSlackParentChannelSettingSource object`

        The value comes from the channel that a code channel was started from. A parent channel contributes `instructions` and `environment_id` only.

        - `type: "slack_parent_channel"`

        - `slack_channel_id: string`

          The parent channel's identifier, starting with `slch_`.

      - `BetaClaudeTagSlackDefaultSettingSource object`

        The value comes from the organization's Slack defaults, which have no identifier.

        - `type: "slack_default"`

      - `BetaClaudeTagDefaultSettingSource object`

        No settings level sets a value, and the built-in default applies.

        - `type: "default"`

      - `BetaClaudeTagSlackGridChannelSettingSource object`

        The value comes from the addressed channel as it is set up under another workspace of its Enterprise Grid: a channel shared across the Grid keeps one Slack channel identifier in every workspace that sees it.

        - `type: "slack_grid_channel"`

        - `slack: BetaClaudeTagSlackChannelIdentifiers`

          Slack's own identifiers for the channel under that other workspace.

    - `environment_id: BetaClaudeTagSettingSource or null`

      The settings level `environment_id` comes from.

    - `guest_policy: BetaClaudeTagSettingSource or null`

      The settings level `guest_policy` comes from.

    - `instructions: array of BetaClaudeTagSettingSource`

      Every settings level that contributes text to `instructions`, broadest first, in the order their text is joined. Empty when none does.

      - `BetaClaudeTagSlackChannelSettingSource object`

        The value comes from the addressed Slack channel itself.

      - `BetaClaudeTagSlackWorkspaceSettingSource object`

        The value comes from a Slack workspace of the organization.

      - `BetaClaudeTagSlackParentChannelSettingSource object`

        The value comes from the channel that a code channel was started from. A parent channel contributes `instructions` and `environment_id` only.

      - `BetaClaudeTagSlackDefaultSettingSource object`

        The value comes from the organization's Slack defaults, which have no identifier.

      - `BetaClaudeTagDefaultSettingSource object`

        No settings level sets a value, and the built-in default applies.

      - `BetaClaudeTagSlackGridChannelSettingSource object`

        The value comes from the addressed channel as it is set up under another workspace of its Enterprise Grid: a channel shared across the Grid keeps one Slack channel identifier in every workspace that sees it.

    - `model: BetaClaudeTagSettingSource or null`

      The settings level `model` comes from.

    - `reply_mode: BetaClaudeTagSettingSource or null`

      The settings level `reply_mode` comes from: the channel when it stores one. With `include_inherited=true` and no stored mode it is `default`.

  - `updated_at: string`

    Time Claude Tag's record of the channel last changed. It moves on every change to a setting, and can also move when something no response holds changes, so a later value says to read the channel again, not that a setting changed. Attaching or detaching a Bundle does not by itself move it.

    format: date-time

### Errors

Any method can also return the general [HTTP errors](https://platform.claude.com/docs/en/api/errors?sdk=http).

Each code below is the value of `error.details.error_code` in the response body.

- `api_key_scope_missing` (HTTP status 403)

  The API key lacks the scope the request needs: `read:claude_tag` for a read, `write:claude_tag` for a change.

- `claude_tag_writes_not_enabled` (HTTP status 403)

  Changes through the Claude Tag API are not enabled for the organization.

- `compliance_configuration_restricted` (HTTP status 403)

  The organization's compliance configuration does not let Claude Tag store anything new.

- `organization_level_scoped_api_key_required` (HTTP status 403)

  The credential is not a scoped API key that is bound at the organization level.

- `environment_not_found` (HTTP status 404)

  `settings.environment_id` names no Environment within the organization's reach.

- `slack_channel_set_up_environment_not_found` (HTTP status 404)

  `settings.environment_id` names no Environment within the organization's reach, and the request had set the channel up by then. The channel stays set up with every setting unset.

- `slack_channel_set_up_settings_conflict` (HTTP status 409)

  The request set the channel up, and something else then changed the channel or removed it. Nothing of `settings` was stored.

### Example

```bash
curl https://api.anthropic.com/v1/organizations/claude_tag/slack_channels/$ID \
    -H 'Content-Type: application/json' \
    -H 'anthropic-version: 2026-10-21' \
    -H 'anthropic-beta: experimental-claude-tag-2026-10-21' \
    -H "Authorization: Bearer $ANTHROPIC_API_KEY" \
    -d '{
          "settings": {}
        }'
```

#### Response (200)

```json
{
  "id": "id",
  "created_at": "2019-12-27T18:11:19.117Z",
  "settings": {
    "enabled": true,
    "environment_id": "environment_id",
    "guest_policy": {
      "type": "allow"
    },
    "instructions": "instructions",
    "model": "model",
    "reply_mode": {
      "type": "automatic"
    }
  },
  "slack": {
    "channel_id": "C0456EFGH",
    "workspace_id": "T0123ABCD"
  },
  "sources": {
    "enabled": {
      "slack_channel_id": "slack_channel_id",
      "type": "slack_channel"
    },
    "environment_id": {
      "slack_channel_id": "slack_channel_id",
      "type": "slack_channel"
    },
    "guest_policy": {
      "slack_channel_id": "slack_channel_id",
      "type": "slack_channel"
    },
    "instructions": [
      {
        "slack_channel_id": "slack_channel_id",
        "type": "slack_channel"
      }
    ],
    "model": {
      "slack_channel_id": "slack_channel_id",
      "type": "slack_channel"
    },
    "reply_mode": {
      "slack_channel_id": "slack_channel_id",
      "type": "slack_channel"
    }
  },
  "type": "slack_channel",
  "updated_at": "2019-12-27T18:11:19.117Z"
}
```

## Remove Slack Channel

**DELETE** `/v1/organizations/claude_tag/slack_channels/{id}`

Remove a Slack channel from Claude Tag. This deletes the channel's stored settings and its Bundle Targets at once, and then, in the background, the channel's sessions and their transcripts, its memory, its routines and the artifacts published from it. None of it can be restored. The channel in Slack and its messages are unchanged. The request is refused with 400 and `error.details.error_code` `slack_channel_enabled` while `enabled` resolves to `true` for the channel, as a read with `include_inherited=true` returns it: set `enabled` to `false` on the channel first. This guards against removing a channel in use by mistake; it is not a way to keep Claude out, because the removal deletes the channel's own `enabled: false` with its other settings, after which the channel inherits again and Claude's next use of it can set it up anew with a new identifier. The identifier returns 404 as soon as the request returns, so a repeated removal returns 404. A group direct message returns 400, and so does a channel that holds configuration this API does not manage.

### Path parameters

- `id: string`

  The channel's identifier, starting with `slch_`.

### Headers

- `"anthropic-version": optional string`

  The version of the Claude API you want to use.

  Read more about versioning and our version history [here](https://platform.claude.com/docs/en/api/versioning?sdk=http).

- `"anthropic-beta": optional array of AnthropicBeta`

  This endpoint is in beta: requests must send `experimental-claude-tag-2026-10-21` in this header.

  - `string`

  - `"computer-use-2024-10-22"`

  - `"computer-use-2025-01-24"`

  - `"output-128k-2025-02-19"`

  - `"mcp-client-2025-04-04"`

  - `"mcp-client-2025-11-20"`

  - `"dev-full-thinking-2025-05-14"`

  - `"interleaved-thinking-2025-05-14"`

  - `"code-execution-2025-05-22"`

  - `"context-1m-2025-08-07"`

  - `"context-management-2025-06-27"`

  - `"model-context-window-exceeded-2025-08-26"`

  - `"fast-mode-2026-02-01"`

  - `"output-300k-2026-03-24"`

  - `"user-profiles-2026-03-24"`

  - `"user-profiles-2026-08-18"`

  - `"user-profiles-2026-09-04"`

  - `"advisor-tool-2026-03-01"`

  - `"managed-agents-2026-04-01"`

  - `"dreaming-2026-04-21"`

  - `"thinking-token-count-2026-05-13"`

  - `"server-side-fallback-2026-06-01"`

  - `"server-side-fallback-2026-07-01"`

  - `"fallback-credit-2026-06-01"`

  - `"fallback-credit-2026-07-01"`

  - `"agent-memory-2026-07-22"`

  - `"mid-conversation-tool-changes-2026-07-01"`

  - `"compact-2026-01-12"`

  - `"computer-use-2025-11-24"`

  - `"mcp-tunnels-2026-06-22"`

  - `"structured-outputs-2025-11-13"`

  - `"task-budgets-2026-03-13"`

  - `"thinking-display-updates-2026-08-18"`

  - `"mid-conversation-output-config-2026-07-01"`

  - `"thinking-binding-controls-2026-08-01"`

  - `"mid-conversation-system-clear-at-2026-08-21"`

  - `"compact-2026-09-04"`

  - `"inline-tools-2026-09-15"`

  - `"mcp-client-2026-09-15"`

  - `"ce-plugins-2026-09-01"`

  - `"spend-limit-reads-2026-09-26"`

  - `"telemetry-destinations-2026-08-11"`

  - `"webhooks-2026-10-07"`

  - `"admin-user-sign-out-2026-10-08"`

  - `"message-threads-2026-08-12"`

  - `"analytics-usage-cost-2026-08-24"`

  - `"experimental-claude-tag-2026-10-21"`

  - `"admin-ip-allowlist-2026-10-22"`

  - `"ce-claude-code-managed-settings-2026-10-06"`

  - `"ce-connectors-2026-09-16"`

  - `"ce-project-tags-2026-10-09"`

  - `"efs-2026-10-01"`

  - `"google-managed-data-controls-2026-09-01"`

  - `"mcp-client-2026-11-21"`

  - `"platform-efs-attestation-2026-11-05"`

  - `"resumption-2026-10-08"`

  - `"thinking-display-titles-2026-12-01"`

  - `"user-profiles-billing-2026-10-01"`

### Returns

- `BetaClaudeTagDeletedSlackChannel object`

  Confirms that a Slack channel was removed from Claude Tag.

  - `type: "slack_channel_deleted"`

  - `slack_channel_id: string`

    The removed channel's identifier, starting with `slch_`.

  - `id: string`

    **Deprecated**: Use `slack_channel_id` instead. It always has the same value as `id`.

    The removed channel's identifier.

### Errors

Any method can also return the general [HTTP errors](https://platform.claude.com/docs/en/api/errors?sdk=http).

Each code below is the value of `error.details.error_code` in the response body.

- `api_key_scope_missing` (HTTP status 403)

  The API key lacks the scope the request needs: `read:claude_tag` for a read, `write:claude_tag` for a change.

- `claude_tag_writes_not_enabled` (HTTP status 403)

  Changes through the Claude Tag API are not enabled for the organization.

- `compliance_configuration_restricted` (HTTP status 403)

  The organization's compliance configuration does not let Claude Tag store anything new.

- `organization_level_scoped_api_key_required` (HTTP status 403)

  The credential is not a scoped API key that is bound at the organization level.

- `slack_channel_set_up_settings_conflict` (HTTP status 409)

  The request set the channel up, and something else then changed the channel or removed it. Nothing of `settings` was stored.

### Example

```bash
curl https://api.anthropic.com/v1/organizations/claude_tag/slack_channels/$ID \
    -X DELETE \
    -H 'anthropic-version: 2026-10-21' \
    -H 'anthropic-beta: experimental-claude-tag-2026-10-21' \
    -H "Authorization: Bearer $ANTHROPIC_API_KEY"
```

#### Response (200)

```json
{
  "id": "id",
  "slack_channel_id": "slack_channel_id",
  "type": "slack_channel_deleted"
}
```

## Domain types

### Beta Claude Tag Deleted Slack Channel

- `BetaClaudeTagDeletedSlackChannel object`

  Confirms that a Slack channel was removed from Claude Tag.

  - `type: "slack_channel_deleted"`

  - `slack_channel_id: string`

    The removed channel's identifier, starting with `slch_`.

  - `id: string`

    **Deprecated**: Use `slack_channel_id` instead. It always has the same value as `id`.

    The removed channel's identifier.

### Beta Claude Tag Slack Channel

- `BetaClaudeTagSlackChannel object`

  A Slack channel set up for Claude Tag, with the settings it stores or, with `include_inherited`, the settings that apply in it.

  - `type: "slack_channel"`

  - `id: string`

    The channel's identifier. Starts with `slch_`. It does not change for as long as the channel is set up, with one exception: a channel that is not configured can get a new one. A channel that is removed and set up again also has a new one. The old one keeps returning 404; look the channel up by its Slack identifiers for the new one.

  - `created_at: string`

    Time the channel was set up, by whichever route. It does not change for as long as `id` does not.

    format: date-time

  - `settings: BetaClaudeTagSettings`

    What the channel itself stores or, with `include_inherited`, what applies in it. `sources` says which.

    - `enabled: boolean or null`

      Whether Claude is on. The nearest settings level that sets it decides.

    - `environment_id: string or null`

      The environment Claude's sessions run in, starting with `env_`, or the identifier of a self-hosted runner pool, starting with `ccpool_`. The nearest settings level that sets it decides.

    - `guest_policy: BetaClaudeTagGuestPolicy or null`

      What Claude does in a channel while a Slack guest is in it. The nearest settings level that sets it decides.

      - `BetaClaudeTagGuestPolicyAllow object`

        Claude answers in the channel.

        - `type: "allow"`

      - `BetaClaudeTagGuestPolicyRestrict object`

        Claude does not answer in the channel.

        - `type: "restrict"`

      - `BetaClaudeTagGuestPolicyChannelOnly object`

        Claude answers with only the Bundles attached to the channel itself.

        - `type: "channel_only"`

    - `instructions: string or null`

      Instructions for Claude. Instructions add up: the text of every settings level that sets it is joined, broadest first.

    - `model: string or null`

      The model Claude uses: a model identifier or the name of a model line. The nearest settings level that sets it decides. When none does, Claude uses the product's default model.

    - `reply_mode: BetaClaudeTagReplyMode or null`

      How Claude takes part in the channel. Only a channel stores one, and no settings level passes one on, so it is always null on a workspace. Null on a channel means the channel stores none yet: Claude then follows the reply mode chosen in Slack, if one was, else `automatic`. A stored reply mode can be changed but never cleared.

      - `BetaClaudeTagReplyModeAutomatic object`

        Claude reads along and joins in when it can help, and pauses on its own in quiet or busy channels.

        - `type: "automatic"`

      - `BetaClaudeTagReplyModeMentionOnly object`

        Claude replies only when it is @-mentioned.

        - `type: "mention_only"`

      - `BetaClaudeTagReplyModeAlwaysAwake object`

        Like `automatic`, but Claude never pauses on its own. Available where it is enabled for the channel.

        - `type: "always_awake"`

      - `BetaClaudeTagReplyModeThread object`

        Every new top-level message in the channel gets its own reply from Claude, in a thread under it. Available where it is enabled for the channel, and only once Claude has been used in the channel.

        - `type: "thread"`

  - `slack: BetaClaudeTagSlackChannelIdentifiers`

    Slack's own identifiers for the channel.

    - `channel_id: string`

      Slack's identifier for the channel, starting with `C` or `G`, such as `C0456EFGH`.

      minLength: 2, maxLength: 32

    - `workspace_id: string`

      Slack's identifier for the workspace the channel is in, starting with `T`, such as `T0123ABCD`.

      minLength: 2, maxLength: 32

  - `sources: BetaClaudeTagSettingSources`

    For each setting, the settings level its value in `settings` comes from.

    - `enabled: BetaClaudeTagSettingSource or null`

      The settings level `enabled` comes from.

      - `BetaClaudeTagSlackChannelSettingSource object`

        The value comes from the addressed Slack channel itself.

        - `type: "slack_channel"`

        - `slack_channel_id: string`

          The channel's identifier, starting with `slch_`.

      - `BetaClaudeTagSlackWorkspaceSettingSource object`

        The value comes from a Slack workspace of the organization.

        - `type: "slack_workspace"`

        - `slack_workspace_id: string`

          The workspace's identifier, starting with `slws_`.

      - `BetaClaudeTagSlackParentChannelSettingSource object`

        The value comes from the channel that a code channel was started from. A parent channel contributes `instructions` and `environment_id` only.

        - `type: "slack_parent_channel"`

        - `slack_channel_id: string`

          The parent channel's identifier, starting with `slch_`.

      - `BetaClaudeTagSlackDefaultSettingSource object`

        The value comes from the organization's Slack defaults, which have no identifier.

        - `type: "slack_default"`

      - `BetaClaudeTagDefaultSettingSource object`

        No settings level sets a value, and the built-in default applies.

        - `type: "default"`

      - `BetaClaudeTagSlackGridChannelSettingSource object`

        The value comes from the addressed channel as it is set up under another workspace of its Enterprise Grid: a channel shared across the Grid keeps one Slack channel identifier in every workspace that sees it.

        - `type: "slack_grid_channel"`

        - `slack: BetaClaudeTagSlackChannelIdentifiers`

          Slack's own identifiers for the channel under that other workspace.

    - `environment_id: BetaClaudeTagSettingSource or null`

      The settings level `environment_id` comes from.

    - `guest_policy: BetaClaudeTagSettingSource or null`

      The settings level `guest_policy` comes from.

    - `instructions: array of BetaClaudeTagSettingSource`

      Every settings level that contributes text to `instructions`, broadest first, in the order their text is joined. Empty when none does.

      - `BetaClaudeTagSlackChannelSettingSource object`

        The value comes from the addressed Slack channel itself.

      - `BetaClaudeTagSlackWorkspaceSettingSource object`

        The value comes from a Slack workspace of the organization.

      - `BetaClaudeTagSlackParentChannelSettingSource object`

        The value comes from the channel that a code channel was started from. A parent channel contributes `instructions` and `environment_id` only.

      - `BetaClaudeTagSlackDefaultSettingSource object`

        The value comes from the organization's Slack defaults, which have no identifier.

      - `BetaClaudeTagDefaultSettingSource object`

        No settings level sets a value, and the built-in default applies.

      - `BetaClaudeTagSlackGridChannelSettingSource object`

        The value comes from the addressed channel as it is set up under another workspace of its Enterprise Grid: a channel shared across the Grid keeps one Slack channel identifier in every workspace that sees it.

    - `model: BetaClaudeTagSettingSource or null`

      The settings level `model` comes from.

    - `reply_mode: BetaClaudeTagSettingSource or null`

      The settings level `reply_mode` comes from: the channel when it stores one. With `include_inherited=true` and no stored mode it is `default`.

  - `updated_at: string`

    Time Claude Tag's record of the channel last changed. It moves on every change to a setting, and can also move when something no response holds changes, so a later value says to read the channel again, not that a setting changed. Attaching or detaching a Bundle does not by itself move it.

    format: date-time