---
title: Slack Workspaces
url: https://platform.claude.com/docs/en/api/beta/organization/claude_tag/slack_workspaces
---

# Slack Workspaces

## List Slack Workspaces

**GET** `/v1/organizations/claude_tag/slack_workspaces`

List the set-up Slack workspaces the organization owns, newest first by `created_at`. Pass `slack_workspace_id` to look one workspace up by its Slack identifier: `data` then holds that workspace, or is empty when it is not set up. A workspace of a Slack Enterprise Grid the organization has connected returns 404 until it is set up. With `include_inherited=true` each workspace's `settings` holds what applies in it, and the request fails with 503 rather than resolve against a settings level that could not be read. A `page` cursor resumes only a request with the same `include_inherited`.

### Query parameters

- `include_inherited: optional boolean`

  When `true`, `settings` holds what applies in each workspace once the organization's Slack defaults are taken into account, and every member of `sources` names the level a value comes from. When `false` or left out, `settings` holds what each workspace itself stores.

- `limit: optional number`

  Number of items to return per page, between 1 and 100. Defaults to 20.

  format: int32, maximum: 100

- `page: optional string`

  Opaque cursor from a previous response's `next_page`.

- `slack_workspace_id: optional string`

  Slack's identifier for one workspace, as in the workspace object's `slack.workspace_id`, not its `id`. With it `data` holds that workspace alone, or nothing when it is not set up.

### Headers

- `"anthropic-version": optional string`

  The version of the Claude API you want to use.

  Read more about versioning and our version history [here](https://platform.claude.com/docs/en/api/versioning?sdk=http).

- `"anthropic-beta": optional array of AnthropicBeta`

  This endpoint is in beta: requests must send `experimental-claude-tag-2026-10-21` in this header.

  - `string`

  - `"computer-use-2024-10-22"`

  - `"computer-use-2025-01-24"`

  - `"output-128k-2025-02-19"`

  - `"mcp-client-2025-04-04"`

  - `"mcp-client-2025-11-20"`

  - `"dev-full-thinking-2025-05-14"`

  - `"interleaved-thinking-2025-05-14"`

  - `"code-execution-2025-05-22"`

  - `"context-1m-2025-08-07"`

  - `"context-management-2025-06-27"`

  - `"model-context-window-exceeded-2025-08-26"`

  - `"fast-mode-2026-02-01"`

  - `"output-300k-2026-03-24"`

  - `"user-profiles-2026-03-24"`

  - `"user-profiles-2026-08-18"`

  - `"user-profiles-2026-09-04"`

  - `"advisor-tool-2026-03-01"`

  - `"managed-agents-2026-04-01"`

  - `"dreaming-2026-04-21"`

  - `"thinking-token-count-2026-05-13"`

  - `"server-side-fallback-2026-06-01"`

  - `"server-side-fallback-2026-07-01"`

  - `"fallback-credit-2026-06-01"`

  - `"fallback-credit-2026-07-01"`

  - `"agent-memory-2026-07-22"`

  - `"mid-conversation-tool-changes-2026-07-01"`

  - `"compact-2026-01-12"`

  - `"computer-use-2025-11-24"`

  - `"mcp-tunnels-2026-06-22"`

  - `"structured-outputs-2025-11-13"`

  - `"task-budgets-2026-03-13"`

  - `"thinking-display-updates-2026-08-18"`

  - `"mid-conversation-output-config-2026-07-01"`

  - `"thinking-binding-controls-2026-08-01"`

  - `"mid-conversation-system-clear-at-2026-08-21"`

  - `"compact-2026-09-04"`

  - `"inline-tools-2026-09-15"`

  - `"mcp-client-2026-09-15"`

  - `"ce-plugins-2026-09-01"`

  - `"spend-limit-reads-2026-09-26"`

  - `"telemetry-destinations-2026-08-11"`

  - `"webhooks-2026-10-07"`

  - `"admin-user-sign-out-2026-10-08"`

  - `"message-threads-2026-08-12"`

  - `"analytics-usage-cost-2026-08-24"`

  - `"experimental-claude-tag-2026-10-21"`

  - `"admin-ip-allowlist-2026-10-22"`

  - `"ce-claude-code-managed-settings-2026-10-06"`

  - `"ce-connectors-2026-09-16"`

  - `"ce-project-tags-2026-10-09"`

  - `"efs-2026-10-01"`

  - `"google-managed-data-controls-2026-09-01"`

  - `"mcp-client-2026-11-21"`

  - `"platform-efs-attestation-2026-11-05"`

  - `"resumption-2026-10-08"`

  - `"thinking-display-titles-2026-12-01"`

  - `"user-profiles-billing-2026-10-01"`

### Returns

- `data: array of BetaClaudeTagSlackWorkspace`

  Workspaces on this page, newest first.

  - `type: "slack_workspace"`

  - `id: string`

    The workspace's identifier. Starts with `slws_`. It does not change for as long as the workspace is set up. A workspace that is removed and set up again has a new one, and the old one keeps returning 404; look the workspace up by its Slack identifier for the new one.

  - `created_at: string`

    Time the workspace was set up, by whichever route. It does not change for as long as `id` does not.

    format: date-time

  - `settings: BetaClaudeTagSettings`

    What the workspace itself stores or, with `include_inherited`, what applies in it. `sources` says which.

    - `enabled: boolean or null`

      Whether Claude is on. The nearest settings level that sets it decides.

    - `environment_id: string or null`

      The environment Claude's sessions run in, starting with `env_`, or the identifier of a self-hosted runner pool, starting with `ccpool_`. The nearest settings level that sets it decides.

    - `guest_policy: BetaClaudeTagGuestPolicy or null`

      What Claude does in a channel while a Slack guest is in it. The nearest settings level that sets it decides.

      - `BetaClaudeTagGuestPolicyAllow object`

        Claude answers in the channel.

        - `type: "allow"`

      - `BetaClaudeTagGuestPolicyRestrict object`

        Claude does not answer in the channel.

        - `type: "restrict"`

      - `BetaClaudeTagGuestPolicyChannelOnly object`

        Claude answers with only the Bundles attached to the channel itself.

        - `type: "channel_only"`

    - `instructions: string or null`

      Instructions for Claude. Instructions add up: the text of every settings level that sets it is joined, broadest first.

    - `model: string or null`

      The model Claude uses: a model identifier or the name of a model line. The nearest settings level that sets it decides. When none does, Claude uses the product's default model.

    - `reply_mode: BetaClaudeTagReplyMode or null`

      How Claude takes part in the channel. Only a channel stores one, and no settings level passes one on, so it is always null on a workspace. Null on a channel means the channel stores none yet: Claude then follows the reply mode chosen in Slack, if one was, else `automatic`. A stored reply mode can be changed but never cleared.

      - `BetaClaudeTagReplyModeAutomatic object`

        Claude reads along and joins in when it can help, and pauses on its own in quiet or busy channels.

        - `type: "automatic"`

      - `BetaClaudeTagReplyModeMentionOnly object`

        Claude replies only when it is @-mentioned.

        - `type: "mention_only"`

      - `BetaClaudeTagReplyModeAlwaysAwake object`

        Like `automatic`, but Claude never pauses on its own. Available where it is enabled for the channel.

        - `type: "always_awake"`

      - `BetaClaudeTagReplyModeThread object`

        Every new top-level message in the channel gets its own reply from Claude, in a thread under it. Available where it is enabled for the channel, and only once Claude has been used in the channel.

        - `type: "thread"`

  - `slack: BetaClaudeTagSlackWorkspaceIdentifiers`

    Slack's own identifier for the workspace.

    - `workspace_id: string`

      Slack's identifier for the workspace, starting with `T`, such as `T0123ABCD`.

  - `sources: BetaClaudeTagSettingSources`

    For each setting, the settings level its value in `settings` comes from.

    - `enabled: BetaClaudeTagSettingSource or null`

      The settings level `enabled` comes from.

      - `BetaClaudeTagSlackChannelSettingSource object`

        The value comes from the addressed Slack channel itself.

        - `type: "slack_channel"`

        - `slack_channel_id: string`

          The channel's identifier, starting with `slch_`.

      - `BetaClaudeTagSlackWorkspaceSettingSource object`

        The value comes from a Slack workspace of the organization.

        - `type: "slack_workspace"`

        - `slack_workspace_id: string`

          The workspace's identifier, starting with `slws_`.

      - `BetaClaudeTagSlackParentChannelSettingSource object`

        The value comes from the channel that a code channel was started from. A parent channel contributes `instructions` and `environment_id` only.

        - `type: "slack_parent_channel"`

        - `slack_channel_id: string`

          The parent channel's identifier, starting with `slch_`.

      - `BetaClaudeTagSlackDefaultSettingSource object`

        The value comes from the organization's Slack defaults, which have no identifier.

        - `type: "slack_default"`

      - `BetaClaudeTagDefaultSettingSource object`

        No settings level sets a value, and the built-in default applies.

        - `type: "default"`

      - `BetaClaudeTagSlackGridChannelSettingSource object`

        The value comes from the addressed channel as it is set up under another workspace of its Enterprise Grid: a channel shared across the Grid keeps one Slack channel identifier in every workspace that sees it.

        - `type: "slack_grid_channel"`

        - `slack: BetaClaudeTagSlackChannelIdentifiers`

          Slack's own identifiers for the channel under that other workspace.

          - `channel_id: string`

            Slack's identifier for the channel, starting with `C` or `G`, such as `C0456EFGH`.

            minLength: 2, maxLength: 32

          - `workspace_id: string`

            Slack's identifier for the workspace the channel is in, starting with `T`, such as `T0123ABCD`.

            minLength: 2, maxLength: 32

    - `environment_id: BetaClaudeTagSettingSource or null`

      The settings level `environment_id` comes from.

    - `guest_policy: BetaClaudeTagSettingSource or null`

      The settings level `guest_policy` comes from.

    - `instructions: array of BetaClaudeTagSettingSource`

      Every settings level that contributes text to `instructions`, broadest first, in the order their text is joined. Empty when none does.

      - `BetaClaudeTagSlackChannelSettingSource object`

        The value comes from the addressed Slack channel itself.

      - `BetaClaudeTagSlackWorkspaceSettingSource object`

        The value comes from a Slack workspace of the organization.

      - `BetaClaudeTagSlackParentChannelSettingSource object`

        The value comes from the channel that a code channel was started from. A parent channel contributes `instructions` and `environment_id` only.

      - `BetaClaudeTagSlackDefaultSettingSource object`

        The value comes from the organization's Slack defaults, which have no identifier.

      - `BetaClaudeTagDefaultSettingSource object`

        No settings level sets a value, and the built-in default applies.

      - `BetaClaudeTagSlackGridChannelSettingSource object`

        The value comes from the addressed channel as it is set up under another workspace of its Enterprise Grid: a channel shared across the Grid keeps one Slack channel identifier in every workspace that sees it.

    - `model: BetaClaudeTagSettingSource or null`

      The settings level `model` comes from.

    - `reply_mode: BetaClaudeTagSettingSource or null`

      The settings level `reply_mode` comes from: the channel when it stores one. With `include_inherited=true` and no stored mode it is `default`.

  - `updated_at: string`

    Time Claude Tag's record of the workspace last changed. It moves on every change to a setting, and can also move when something no response holds changes, so a later value says to read the workspace again, not that a setting changed. Attaching or detaching a Bundle does not by itself move it.

    format: date-time

- `next_page: string or null`

  Cursor for the next page. Null on the last page.

### Errors

Any method can also return the general [HTTP errors](https://platform.claude.com/docs/en/api/errors?sdk=http).

Each code below is the value of `error.details.error_code` in the response body.

- `api_key_scope_missing` (HTTP status 403)

  The API key lacks the scope the request needs: `read:claude_tag` for a read, `write:claude_tag` for a change.

- `claude_tag_writes_not_enabled` (HTTP status 403)

  Changes through the Claude Tag API are not enabled for the organization.

- `compliance_configuration_restricted` (HTTP status 403)

  The organization's compliance configuration does not let Claude Tag store anything new.

- `organization_level_scoped_api_key_required` (HTTP status 403)

  The credential is not a scoped API key that is bound at the organization level.

### Example

```bash
curl https://api.anthropic.com/v1/organizations/claude_tag/slack_workspaces \
    -H 'anthropic-version: 2026-10-21' \
    -H 'anthropic-beta: experimental-claude-tag-2026-10-21' \
    -H "Authorization: Bearer $ANTHROPIC_API_KEY"
```

#### Response (200)

```json
{
  "data": [
    {
      "id": "id",
      "created_at": "2019-12-27T18:11:19.117Z",
      "settings": {
        "enabled": true,
        "environment_id": "environment_id",
        "guest_policy": {
          "type": "allow"
        },
        "instructions": "instructions",
        "model": "model",
        "reply_mode": {
          "type": "automatic"
        }
      },
      "slack": {
        "workspace_id": "workspace_id"
      },
      "sources": {
        "enabled": {
          "slack_channel_id": "slack_channel_id",
          "type": "slack_channel"
        },
        "environment_id": {
          "slack_channel_id": "slack_channel_id",
          "type": "slack_channel"
        },
        "guest_policy": {
          "slack_channel_id": "slack_channel_id",
          "type": "slack_channel"
        },
        "instructions": [
          {
            "slack_channel_id": "slack_channel_id",
            "type": "slack_channel"
          }
        ],
        "model": {
          "slack_channel_id": "slack_channel_id",
          "type": "slack_channel"
        },
        "reply_mode": {
          "slack_channel_id": "slack_channel_id",
          "type": "slack_channel"
        }
      },
      "type": "slack_workspace",
      "updated_at": "2019-12-27T18:11:19.117Z"
    }
  ],
  "next_page": "next_page"
}
```

## Get Slack Workspace

**GET** `/v1/organizations/claude_tag/slack_workspaces/{id}`

Get one Slack workspace and its settings. By default `settings` holds what the workspace itself stores: a setting that is null there is not set on the workspace and is inherited. With `include_inherited=true`, `settings` holds what applies in the workspace once the organization's Slack defaults are taken into account, and the request fails with 503 rather than resolve against a settings level that could not be read. Either way `sources` names the settings level each value comes from.

### Path parameters

- `id: string`

  The workspace's identifier, starting with `slws_`.

### Query parameters

- `include_inherited: optional boolean`

  When `true`, `settings` holds what applies in the workspace once the organization's Slack defaults are taken into account, and every member of `sources` names the level a value comes from. When `false` or left out, `settings` holds what the workspace itself stores.

### Headers

- `"anthropic-version": optional string`

  The version of the Claude API you want to use.

  Read more about versioning and our version history [here](https://platform.claude.com/docs/en/api/versioning?sdk=http).

- `"anthropic-beta": optional array of AnthropicBeta`

  This endpoint is in beta: requests must send `experimental-claude-tag-2026-10-21` in this header.

  - `string`

  - `"computer-use-2024-10-22"`

  - `"computer-use-2025-01-24"`

  - `"output-128k-2025-02-19"`

  - `"mcp-client-2025-04-04"`

  - `"mcp-client-2025-11-20"`

  - `"dev-full-thinking-2025-05-14"`

  - `"interleaved-thinking-2025-05-14"`

  - `"code-execution-2025-05-22"`

  - `"context-1m-2025-08-07"`

  - `"context-management-2025-06-27"`

  - `"model-context-window-exceeded-2025-08-26"`

  - `"fast-mode-2026-02-01"`

  - `"output-300k-2026-03-24"`

  - `"user-profiles-2026-03-24"`

  - `"user-profiles-2026-08-18"`

  - `"user-profiles-2026-09-04"`

  - `"advisor-tool-2026-03-01"`

  - `"managed-agents-2026-04-01"`

  - `"dreaming-2026-04-21"`

  - `"thinking-token-count-2026-05-13"`

  - `"server-side-fallback-2026-06-01"`

  - `"server-side-fallback-2026-07-01"`

  - `"fallback-credit-2026-06-01"`

  - `"fallback-credit-2026-07-01"`

  - `"agent-memory-2026-07-22"`

  - `"mid-conversation-tool-changes-2026-07-01"`

  - `"compact-2026-01-12"`

  - `"computer-use-2025-11-24"`

  - `"mcp-tunnels-2026-06-22"`

  - `"structured-outputs-2025-11-13"`

  - `"task-budgets-2026-03-13"`

  - `"thinking-display-updates-2026-08-18"`

  - `"mid-conversation-output-config-2026-07-01"`

  - `"thinking-binding-controls-2026-08-01"`

  - `"mid-conversation-system-clear-at-2026-08-21"`

  - `"compact-2026-09-04"`

  - `"inline-tools-2026-09-15"`

  - `"mcp-client-2026-09-15"`

  - `"ce-plugins-2026-09-01"`

  - `"spend-limit-reads-2026-09-26"`

  - `"telemetry-destinations-2026-08-11"`

  - `"webhooks-2026-10-07"`

  - `"admin-user-sign-out-2026-10-08"`

  - `"message-threads-2026-08-12"`

  - `"analytics-usage-cost-2026-08-24"`

  - `"experimental-claude-tag-2026-10-21"`

  - `"admin-ip-allowlist-2026-10-22"`

  - `"ce-claude-code-managed-settings-2026-10-06"`

  - `"ce-connectors-2026-09-16"`

  - `"ce-project-tags-2026-10-09"`

  - `"efs-2026-10-01"`

  - `"google-managed-data-controls-2026-09-01"`

  - `"mcp-client-2026-11-21"`

  - `"platform-efs-attestation-2026-11-05"`

  - `"resumption-2026-10-08"`

  - `"thinking-display-titles-2026-12-01"`

  - `"user-profiles-billing-2026-10-01"`

### Returns

- `BetaClaudeTagSlackWorkspace object`

  A Slack workspace the organization has connected, itself or through its Slack Enterprise Grid, with the settings it stores or, with `include_inherited`, the settings that apply in it.

  - `type: "slack_workspace"`

  - `id: string`

    The workspace's identifier. Starts with `slws_`. It does not change for as long as the workspace is set up. A workspace that is removed and set up again has a new one, and the old one keeps returning 404; look the workspace up by its Slack identifier for the new one.

  - `created_at: string`

    Time the workspace was set up, by whichever route. It does not change for as long as `id` does not.

    format: date-time

  - `settings: BetaClaudeTagSettings`

    What the workspace itself stores or, with `include_inherited`, what applies in it. `sources` says which.

    - `enabled: boolean or null`

      Whether Claude is on. The nearest settings level that sets it decides.

    - `environment_id: string or null`

      The environment Claude's sessions run in, starting with `env_`, or the identifier of a self-hosted runner pool, starting with `ccpool_`. The nearest settings level that sets it decides.

    - `guest_policy: BetaClaudeTagGuestPolicy or null`

      What Claude does in a channel while a Slack guest is in it. The nearest settings level that sets it decides.

      - `BetaClaudeTagGuestPolicyAllow object`

        Claude answers in the channel.

        - `type: "allow"`

      - `BetaClaudeTagGuestPolicyRestrict object`

        Claude does not answer in the channel.

        - `type: "restrict"`

      - `BetaClaudeTagGuestPolicyChannelOnly object`

        Claude answers with only the Bundles attached to the channel itself.

        - `type: "channel_only"`

    - `instructions: string or null`

      Instructions for Claude. Instructions add up: the text of every settings level that sets it is joined, broadest first.

    - `model: string or null`

      The model Claude uses: a model identifier or the name of a model line. The nearest settings level that sets it decides. When none does, Claude uses the product's default model.

    - `reply_mode: BetaClaudeTagReplyMode or null`

      How Claude takes part in the channel. Only a channel stores one, and no settings level passes one on, so it is always null on a workspace. Null on a channel means the channel stores none yet: Claude then follows the reply mode chosen in Slack, if one was, else `automatic`. A stored reply mode can be changed but never cleared.

      - `BetaClaudeTagReplyModeAutomatic object`

        Claude reads along and joins in when it can help, and pauses on its own in quiet or busy channels.

        - `type: "automatic"`

      - `BetaClaudeTagReplyModeMentionOnly object`

        Claude replies only when it is @-mentioned.

        - `type: "mention_only"`

      - `BetaClaudeTagReplyModeAlwaysAwake object`

        Like `automatic`, but Claude never pauses on its own. Available where it is enabled for the channel.

        - `type: "always_awake"`

      - `BetaClaudeTagReplyModeThread object`

        Every new top-level message in the channel gets its own reply from Claude, in a thread under it. Available where it is enabled for the channel, and only once Claude has been used in the channel.

        - `type: "thread"`

  - `slack: BetaClaudeTagSlackWorkspaceIdentifiers`

    Slack's own identifier for the workspace.

    - `workspace_id: string`

      Slack's identifier for the workspace, starting with `T`, such as `T0123ABCD`.

  - `sources: BetaClaudeTagSettingSources`

    For each setting, the settings level its value in `settings` comes from.

    - `enabled: BetaClaudeTagSettingSource or null`

      The settings level `enabled` comes from.

      - `BetaClaudeTagSlackChannelSettingSource object`

        The value comes from the addressed Slack channel itself.

        - `type: "slack_channel"`

        - `slack_channel_id: string`

          The channel's identifier, starting with `slch_`.

      - `BetaClaudeTagSlackWorkspaceSettingSource object`

        The value comes from a Slack workspace of the organization.

        - `type: "slack_workspace"`

        - `slack_workspace_id: string`

          The workspace's identifier, starting with `slws_`.

      - `BetaClaudeTagSlackParentChannelSettingSource object`

        The value comes from the channel that a code channel was started from. A parent channel contributes `instructions` and `environment_id` only.

        - `type: "slack_parent_channel"`

        - `slack_channel_id: string`

          The parent channel's identifier, starting with `slch_`.

      - `BetaClaudeTagSlackDefaultSettingSource object`

        The value comes from the organization's Slack defaults, which have no identifier.

        - `type: "slack_default"`

      - `BetaClaudeTagDefaultSettingSource object`

        No settings level sets a value, and the built-in default applies.

        - `type: "default"`

      - `BetaClaudeTagSlackGridChannelSettingSource object`

        The value comes from the addressed channel as it is set up under another workspace of its Enterprise Grid: a channel shared across the Grid keeps one Slack channel identifier in every workspace that sees it.

        - `type: "slack_grid_channel"`

        - `slack: BetaClaudeTagSlackChannelIdentifiers`

          Slack's own identifiers for the channel under that other workspace.

          - `channel_id: string`

            Slack's identifier for the channel, starting with `C` or `G`, such as `C0456EFGH`.

            minLength: 2, maxLength: 32

          - `workspace_id: string`

            Slack's identifier for the workspace the channel is in, starting with `T`, such as `T0123ABCD`.

            minLength: 2, maxLength: 32

    - `environment_id: BetaClaudeTagSettingSource or null`

      The settings level `environment_id` comes from.

    - `guest_policy: BetaClaudeTagSettingSource or null`

      The settings level `guest_policy` comes from.

    - `instructions: array of BetaClaudeTagSettingSource`

      Every settings level that contributes text to `instructions`, broadest first, in the order their text is joined. Empty when none does.

      - `BetaClaudeTagSlackChannelSettingSource object`

        The value comes from the addressed Slack channel itself.

      - `BetaClaudeTagSlackWorkspaceSettingSource object`

        The value comes from a Slack workspace of the organization.

      - `BetaClaudeTagSlackParentChannelSettingSource object`

        The value comes from the channel that a code channel was started from. A parent channel contributes `instructions` and `environment_id` only.

      - `BetaClaudeTagSlackDefaultSettingSource object`

        The value comes from the organization's Slack defaults, which have no identifier.

      - `BetaClaudeTagDefaultSettingSource object`

        No settings level sets a value, and the built-in default applies.

      - `BetaClaudeTagSlackGridChannelSettingSource object`

        The value comes from the addressed channel as it is set up under another workspace of its Enterprise Grid: a channel shared across the Grid keeps one Slack channel identifier in every workspace that sees it.

    - `model: BetaClaudeTagSettingSource or null`

      The settings level `model` comes from.

    - `reply_mode: BetaClaudeTagSettingSource or null`

      The settings level `reply_mode` comes from: the channel when it stores one. With `include_inherited=true` and no stored mode it is `default`.

  - `updated_at: string`

    Time Claude Tag's record of the workspace last changed. It moves on every change to a setting, and can also move when something no response holds changes, so a later value says to read the workspace again, not that a setting changed. Attaching or detaching a Bundle does not by itself move it.

    format: date-time

### Errors

Any method can also return the general [HTTP errors](https://platform.claude.com/docs/en/api/errors?sdk=http).

Each code below is the value of `error.details.error_code` in the response body.

- `api_key_scope_missing` (HTTP status 403)

  The API key lacks the scope the request needs: `read:claude_tag` for a read, `write:claude_tag` for a change.

- `claude_tag_writes_not_enabled` (HTTP status 403)

  Changes through the Claude Tag API are not enabled for the organization.

- `compliance_configuration_restricted` (HTTP status 403)

  The organization's compliance configuration does not let Claude Tag store anything new.

- `organization_level_scoped_api_key_required` (HTTP status 403)

  The credential is not a scoped API key that is bound at the organization level.

### Example

```bash
curl https://api.anthropic.com/v1/organizations/claude_tag/slack_workspaces/$ID \
    -H 'anthropic-version: 2026-10-21' \
    -H 'anthropic-beta: experimental-claude-tag-2026-10-21' \
    -H "Authorization: Bearer $ANTHROPIC_API_KEY"
```

#### Response (200)

```json
{
  "id": "id",
  "created_at": "2019-12-27T18:11:19.117Z",
  "settings": {
    "enabled": true,
    "environment_id": "environment_id",
    "guest_policy": {
      "type": "allow"
    },
    "instructions": "instructions",
    "model": "model",
    "reply_mode": {
      "type": "automatic"
    }
  },
  "slack": {
    "workspace_id": "workspace_id"
  },
  "sources": {
    "enabled": {
      "slack_channel_id": "slack_channel_id",
      "type": "slack_channel"
    },
    "environment_id": {
      "slack_channel_id": "slack_channel_id",
      "type": "slack_channel"
    },
    "guest_policy": {
      "slack_channel_id": "slack_channel_id",
      "type": "slack_channel"
    },
    "instructions": [
      {
        "slack_channel_id": "slack_channel_id",
        "type": "slack_channel"
      }
    ],
    "model": {
      "slack_channel_id": "slack_channel_id",
      "type": "slack_channel"
    },
    "reply_mode": {
      "slack_channel_id": "slack_channel_id",
      "type": "slack_channel"
    }
  },
  "type": "slack_workspace",
  "updated_at": "2019-12-27T18:11:19.117Z"
}
```

## Update Slack Workspace

**POST** `/v1/organizations/claude_tag/slack_workspaces/{id}`

Change the settings a Slack workspace stores. The update is partial: a setting left out is unchanged, and a setting sent as null is cleared, so the workspace inherits it. If any value is refused, no setting in the request is stored.

### Path parameters

- `id: string`

  The workspace's identifier, starting with `slws_`.

### Headers

- `"anthropic-version": optional string`

  The version of the Claude API you want to use.

  Read more about versioning and our version history [here](https://platform.claude.com/docs/en/api/versioning?sdk=http).

- `"anthropic-beta": optional array of AnthropicBeta`

  This endpoint is in beta: requests must send `experimental-claude-tag-2026-10-21` in this header.

  - `string`

  - `"computer-use-2024-10-22"`

  - `"computer-use-2025-01-24"`

  - `"output-128k-2025-02-19"`

  - `"mcp-client-2025-04-04"`

  - `"mcp-client-2025-11-20"`

  - `"dev-full-thinking-2025-05-14"`

  - `"interleaved-thinking-2025-05-14"`

  - `"code-execution-2025-05-22"`

  - `"context-1m-2025-08-07"`

  - `"context-management-2025-06-27"`

  - `"model-context-window-exceeded-2025-08-26"`

  - `"fast-mode-2026-02-01"`

  - `"output-300k-2026-03-24"`

  - `"user-profiles-2026-03-24"`

  - `"user-profiles-2026-08-18"`

  - `"user-profiles-2026-09-04"`

  - `"advisor-tool-2026-03-01"`

  - `"managed-agents-2026-04-01"`

  - `"dreaming-2026-04-21"`

  - `"thinking-token-count-2026-05-13"`

  - `"server-side-fallback-2026-06-01"`

  - `"server-side-fallback-2026-07-01"`

  - `"fallback-credit-2026-06-01"`

  - `"fallback-credit-2026-07-01"`

  - `"agent-memory-2026-07-22"`

  - `"mid-conversation-tool-changes-2026-07-01"`

  - `"compact-2026-01-12"`

  - `"computer-use-2025-11-24"`

  - `"mcp-tunnels-2026-06-22"`

  - `"structured-outputs-2025-11-13"`

  - `"task-budgets-2026-03-13"`

  - `"thinking-display-updates-2026-08-18"`

  - `"mid-conversation-output-config-2026-07-01"`

  - `"thinking-binding-controls-2026-08-01"`

  - `"mid-conversation-system-clear-at-2026-08-21"`

  - `"compact-2026-09-04"`

  - `"inline-tools-2026-09-15"`

  - `"mcp-client-2026-09-15"`

  - `"ce-plugins-2026-09-01"`

  - `"spend-limit-reads-2026-09-26"`

  - `"telemetry-destinations-2026-08-11"`

  - `"webhooks-2026-10-07"`

  - `"admin-user-sign-out-2026-10-08"`

  - `"message-threads-2026-08-12"`

  - `"analytics-usage-cost-2026-08-24"`

  - `"experimental-claude-tag-2026-10-21"`

  - `"admin-ip-allowlist-2026-10-22"`

  - `"ce-claude-code-managed-settings-2026-10-06"`

  - `"ce-connectors-2026-09-16"`

  - `"ce-project-tags-2026-10-09"`

  - `"efs-2026-10-01"`

  - `"google-managed-data-controls-2026-09-01"`

  - `"mcp-client-2026-11-21"`

  - `"platform-efs-attestation-2026-11-05"`

  - `"resumption-2026-10-08"`

  - `"thinking-display-titles-2026-12-01"`

  - `"user-profiles-billing-2026-10-01"`

### Body parameters

- `settings: BetaClaudeTagSettingsUpdate`

  The settings to change.

  - `enabled: optional boolean or null`

    Whether Claude is on. `true` on a channel turns Claude on in it even when its workspace stores `false`. Null clears it.

  - `environment_id: optional string or null`

    The environment Claude's sessions run in: the identifier of an active environment of the organization, starting with `env_`, or of a self-hosted runner pool of the organization that every member may use, starting with `ccpool_`. Null clears it.

    minLength: 1, maxLength: 64

  - `guest_policy: optional BetaClaudeTagGuestPolicy or null`

    What Claude does in a channel while a Slack guest is in it. Null clears it.

    - `BetaClaudeTagGuestPolicyAllow object`

      Claude answers in the channel.

      - `type: "allow"`

    - `BetaClaudeTagGuestPolicyRestrict object`

      Claude does not answer in the channel.

      - `type: "restrict"`

    - `BetaClaudeTagGuestPolicyChannelOnly object`

      Claude answers with only the Bundles attached to the channel itself.

      - `type: "channel_only"`

  - `instructions: optional string or null`

    Instructions for Claude, up to 8,192 characters after leading and trailing white space is trimmed. Null or blank text clears them.

  - `model: optional string or null`

    The model Claude uses: the identifier of a model, or the name of a model line, that the organization is entitled to for Claude Tag. Null clears it.

    minLength: 1, maxLength: 128

  - `reply_mode: optional BetaClaudeTagReplyMode or null`

    How Claude takes part in the channel: `automatic`, `mention_only`, `always_awake` or `thread`. Only a channel takes one: an update of a workspace that sends a value is refused, and one that sends null changes nothing. Null never clears it: sent to a channel that stores none it changes nothing, and sent to a channel that stores one it is refused, because a stored reply mode can be changed but never cleared; a caller that wants Claude's default behavior sends `automatic`.

    - `BetaClaudeTagReplyModeAutomatic object`

      Claude reads along and joins in when it can help, and pauses on its own in quiet or busy channels.

      - `type: "automatic"`

    - `BetaClaudeTagReplyModeMentionOnly object`

      Claude replies only when it is @-mentioned.

      - `type: "mention_only"`

    - `BetaClaudeTagReplyModeAlwaysAwake object`

      Like `automatic`, but Claude never pauses on its own. Available where it is enabled for the channel.

      - `type: "always_awake"`

    - `BetaClaudeTagReplyModeThread object`

      Every new top-level message in the channel gets its own reply from Claude, in a thread under it. Available where it is enabled for the channel, and only once Claude has been used in the channel.

      - `type: "thread"`

### Returns

- `BetaClaudeTagSlackWorkspace object`

  A Slack workspace the organization has connected, itself or through its Slack Enterprise Grid, with the settings it stores or, with `include_inherited`, the settings that apply in it.

  - `type: "slack_workspace"`

  - `id: string`

    The workspace's identifier. Starts with `slws_`. It does not change for as long as the workspace is set up. A workspace that is removed and set up again has a new one, and the old one keeps returning 404; look the workspace up by its Slack identifier for the new one.

  - `created_at: string`

    Time the workspace was set up, by whichever route. It does not change for as long as `id` does not.

    format: date-time

  - `settings: BetaClaudeTagSettings`

    What the workspace itself stores or, with `include_inherited`, what applies in it. `sources` says which.

    - `enabled: boolean or null`

      Whether Claude is on. The nearest settings level that sets it decides.

    - `environment_id: string or null`

      The environment Claude's sessions run in, starting with `env_`, or the identifier of a self-hosted runner pool, starting with `ccpool_`. The nearest settings level that sets it decides.

    - `guest_policy: BetaClaudeTagGuestPolicy or null`

      What Claude does in a channel while a Slack guest is in it. The nearest settings level that sets it decides.

      - `BetaClaudeTagGuestPolicyAllow object`

        Claude answers in the channel.

        - `type: "allow"`

      - `BetaClaudeTagGuestPolicyRestrict object`

        Claude does not answer in the channel.

        - `type: "restrict"`

      - `BetaClaudeTagGuestPolicyChannelOnly object`

        Claude answers with only the Bundles attached to the channel itself.

        - `type: "channel_only"`

    - `instructions: string or null`

      Instructions for Claude. Instructions add up: the text of every settings level that sets it is joined, broadest first.

    - `model: string or null`

      The model Claude uses: a model identifier or the name of a model line. The nearest settings level that sets it decides. When none does, Claude uses the product's default model.

    - `reply_mode: BetaClaudeTagReplyMode or null`

      How Claude takes part in the channel. Only a channel stores one, and no settings level passes one on, so it is always null on a workspace. Null on a channel means the channel stores none yet: Claude then follows the reply mode chosen in Slack, if one was, else `automatic`. A stored reply mode can be changed but never cleared.

      - `BetaClaudeTagReplyModeAutomatic object`

        Claude reads along and joins in when it can help, and pauses on its own in quiet or busy channels.

        - `type: "automatic"`

      - `BetaClaudeTagReplyModeMentionOnly object`

        Claude replies only when it is @-mentioned.

        - `type: "mention_only"`

      - `BetaClaudeTagReplyModeAlwaysAwake object`

        Like `automatic`, but Claude never pauses on its own. Available where it is enabled for the channel.

        - `type: "always_awake"`

      - `BetaClaudeTagReplyModeThread object`

        Every new top-level message in the channel gets its own reply from Claude, in a thread under it. Available where it is enabled for the channel, and only once Claude has been used in the channel.

        - `type: "thread"`

  - `slack: BetaClaudeTagSlackWorkspaceIdentifiers`

    Slack's own identifier for the workspace.

    - `workspace_id: string`

      Slack's identifier for the workspace, starting with `T`, such as `T0123ABCD`.

  - `sources: BetaClaudeTagSettingSources`

    For each setting, the settings level its value in `settings` comes from.

    - `enabled: BetaClaudeTagSettingSource or null`

      The settings level `enabled` comes from.

      - `BetaClaudeTagSlackChannelSettingSource object`

        The value comes from the addressed Slack channel itself.

        - `type: "slack_channel"`

        - `slack_channel_id: string`

          The channel's identifier, starting with `slch_`.

      - `BetaClaudeTagSlackWorkspaceSettingSource object`

        The value comes from a Slack workspace of the organization.

        - `type: "slack_workspace"`

        - `slack_workspace_id: string`

          The workspace's identifier, starting with `slws_`.

      - `BetaClaudeTagSlackParentChannelSettingSource object`

        The value comes from the channel that a code channel was started from. A parent channel contributes `instructions` and `environment_id` only.

        - `type: "slack_parent_channel"`

        - `slack_channel_id: string`

          The parent channel's identifier, starting with `slch_`.

      - `BetaClaudeTagSlackDefaultSettingSource object`

        The value comes from the organization's Slack defaults, which have no identifier.

        - `type: "slack_default"`

      - `BetaClaudeTagDefaultSettingSource object`

        No settings level sets a value, and the built-in default applies.

        - `type: "default"`

      - `BetaClaudeTagSlackGridChannelSettingSource object`

        The value comes from the addressed channel as it is set up under another workspace of its Enterprise Grid: a channel shared across the Grid keeps one Slack channel identifier in every workspace that sees it.

        - `type: "slack_grid_channel"`

        - `slack: BetaClaudeTagSlackChannelIdentifiers`

          Slack's own identifiers for the channel under that other workspace.

          - `channel_id: string`

            Slack's identifier for the channel, starting with `C` or `G`, such as `C0456EFGH`.

            minLength: 2, maxLength: 32

          - `workspace_id: string`

            Slack's identifier for the workspace the channel is in, starting with `T`, such as `T0123ABCD`.

            minLength: 2, maxLength: 32

    - `environment_id: BetaClaudeTagSettingSource or null`

      The settings level `environment_id` comes from.

    - `guest_policy: BetaClaudeTagSettingSource or null`

      The settings level `guest_policy` comes from.

    - `instructions: array of BetaClaudeTagSettingSource`

      Every settings level that contributes text to `instructions`, broadest first, in the order their text is joined. Empty when none does.

      - `BetaClaudeTagSlackChannelSettingSource object`

        The value comes from the addressed Slack channel itself.

      - `BetaClaudeTagSlackWorkspaceSettingSource object`

        The value comes from a Slack workspace of the organization.

      - `BetaClaudeTagSlackParentChannelSettingSource object`

        The value comes from the channel that a code channel was started from. A parent channel contributes `instructions` and `environment_id` only.

      - `BetaClaudeTagSlackDefaultSettingSource object`

        The value comes from the organization's Slack defaults, which have no identifier.

      - `BetaClaudeTagDefaultSettingSource object`

        No settings level sets a value, and the built-in default applies.

      - `BetaClaudeTagSlackGridChannelSettingSource object`

        The value comes from the addressed channel as it is set up under another workspace of its Enterprise Grid: a channel shared across the Grid keeps one Slack channel identifier in every workspace that sees it.

    - `model: BetaClaudeTagSettingSource or null`

      The settings level `model` comes from.

    - `reply_mode: BetaClaudeTagSettingSource or null`

      The settings level `reply_mode` comes from: the channel when it stores one. With `include_inherited=true` and no stored mode it is `default`.

  - `updated_at: string`

    Time Claude Tag's record of the workspace last changed. It moves on every change to a setting, and can also move when something no response holds changes, so a later value says to read the workspace again, not that a setting changed. Attaching or detaching a Bundle does not by itself move it.

    format: date-time

### Errors

Any method can also return the general [HTTP errors](https://platform.claude.com/docs/en/api/errors?sdk=http).

Each code below is the value of `error.details.error_code` in the response body.

- `api_key_scope_missing` (HTTP status 403)

  The API key lacks the scope the request needs: `read:claude_tag` for a read, `write:claude_tag` for a change.

- `claude_tag_writes_not_enabled` (HTTP status 403)

  Changes through the Claude Tag API are not enabled for the organization.

- `compliance_configuration_restricted` (HTTP status 403)

  The organization's compliance configuration does not let Claude Tag store anything new.

- `organization_level_scoped_api_key_required` (HTTP status 403)

  The credential is not a scoped API key that is bound at the organization level.

- `environment_not_found` (HTTP status 404)

  `settings.environment_id` names no Environment within the organization's reach.

- `slack_channel_set_up_environment_not_found` (HTTP status 404)

  `settings.environment_id` names no Environment within the organization's reach, and the request had set the channel up by then. The channel stays set up with every setting unset.

- `slack_channel_set_up_settings_conflict` (HTTP status 409)

  The request set the channel up, and something else then changed the channel or removed it. Nothing of `settings` was stored.

### Example

```bash
curl https://api.anthropic.com/v1/organizations/claude_tag/slack_workspaces/$ID \
    -H 'Content-Type: application/json' \
    -H 'anthropic-version: 2026-10-21' \
    -H 'anthropic-beta: experimental-claude-tag-2026-10-21' \
    -H "Authorization: Bearer $ANTHROPIC_API_KEY" \
    -d '{
          "settings": {
            "enabled": true,
            "instructions": "Keep replies short."
          }
        }'
```

#### Response (200)

```json
{
  "id": "id",
  "created_at": "2019-12-27T18:11:19.117Z",
  "settings": {
    "enabled": true,
    "environment_id": "environment_id",
    "guest_policy": {
      "type": "allow"
    },
    "instructions": "instructions",
    "model": "model",
    "reply_mode": {
      "type": "automatic"
    }
  },
  "slack": {
    "workspace_id": "workspace_id"
  },
  "sources": {
    "enabled": {
      "slack_channel_id": "slack_channel_id",
      "type": "slack_channel"
    },
    "environment_id": {
      "slack_channel_id": "slack_channel_id",
      "type": "slack_channel"
    },
    "guest_policy": {
      "slack_channel_id": "slack_channel_id",
      "type": "slack_channel"
    },
    "instructions": [
      {
        "slack_channel_id": "slack_channel_id",
        "type": "slack_channel"
      }
    ],
    "model": {
      "slack_channel_id": "slack_channel_id",
      "type": "slack_channel"
    },
    "reply_mode": {
      "slack_channel_id": "slack_channel_id",
      "type": "slack_channel"
    }
  },
  "type": "slack_workspace",
  "updated_at": "2019-12-27T18:11:19.117Z"
}
```

## Domain types

### Beta Claude Tag Slack Workspace

- `BetaClaudeTagSlackWorkspace object`

  A Slack workspace the organization has connected, itself or through its Slack Enterprise Grid, with the settings it stores or, with `include_inherited`, the settings that apply in it.

  - `type: "slack_workspace"`

  - `id: string`

    The workspace's identifier. Starts with `slws_`. It does not change for as long as the workspace is set up. A workspace that is removed and set up again has a new one, and the old one keeps returning 404; look the workspace up by its Slack identifier for the new one.

  - `created_at: string`

    Time the workspace was set up, by whichever route. It does not change for as long as `id` does not.

    format: date-time

  - `settings: BetaClaudeTagSettings`

    What the workspace itself stores or, with `include_inherited`, what applies in it. `sources` says which.

    - `enabled: boolean or null`

      Whether Claude is on. The nearest settings level that sets it decides.

    - `environment_id: string or null`

      The environment Claude's sessions run in, starting with `env_`, or the identifier of a self-hosted runner pool, starting with `ccpool_`. The nearest settings level that sets it decides.

    - `guest_policy: BetaClaudeTagGuestPolicy or null`

      What Claude does in a channel while a Slack guest is in it. The nearest settings level that sets it decides.

      - `BetaClaudeTagGuestPolicyAllow object`

        Claude answers in the channel.

        - `type: "allow"`

      - `BetaClaudeTagGuestPolicyRestrict object`

        Claude does not answer in the channel.

        - `type: "restrict"`

      - `BetaClaudeTagGuestPolicyChannelOnly object`

        Claude answers with only the Bundles attached to the channel itself.

        - `type: "channel_only"`

    - `instructions: string or null`

      Instructions for Claude. Instructions add up: the text of every settings level that sets it is joined, broadest first.

    - `model: string or null`

      The model Claude uses: a model identifier or the name of a model line. The nearest settings level that sets it decides. When none does, Claude uses the product's default model.

    - `reply_mode: BetaClaudeTagReplyMode or null`

      How Claude takes part in the channel. Only a channel stores one, and no settings level passes one on, so it is always null on a workspace. Null on a channel means the channel stores none yet: Claude then follows the reply mode chosen in Slack, if one was, else `automatic`. A stored reply mode can be changed but never cleared.

      - `BetaClaudeTagReplyModeAutomatic object`

        Claude reads along and joins in when it can help, and pauses on its own in quiet or busy channels.

        - `type: "automatic"`

      - `BetaClaudeTagReplyModeMentionOnly object`

        Claude replies only when it is @-mentioned.

        - `type: "mention_only"`

      - `BetaClaudeTagReplyModeAlwaysAwake object`

        Like `automatic`, but Claude never pauses on its own. Available where it is enabled for the channel.

        - `type: "always_awake"`

      - `BetaClaudeTagReplyModeThread object`

        Every new top-level message in the channel gets its own reply from Claude, in a thread under it. Available where it is enabled for the channel, and only once Claude has been used in the channel.

        - `type: "thread"`

  - `slack: BetaClaudeTagSlackWorkspaceIdentifiers`

    Slack's own identifier for the workspace.

    - `workspace_id: string`

      Slack's identifier for the workspace, starting with `T`, such as `T0123ABCD`.

  - `sources: BetaClaudeTagSettingSources`

    For each setting, the settings level its value in `settings` comes from.

    - `enabled: BetaClaudeTagSettingSource or null`

      The settings level `enabled` comes from.

      - `BetaClaudeTagSlackChannelSettingSource object`

        The value comes from the addressed Slack channel itself.

        - `type: "slack_channel"`

        - `slack_channel_id: string`

          The channel's identifier, starting with `slch_`.

      - `BetaClaudeTagSlackWorkspaceSettingSource object`

        The value comes from a Slack workspace of the organization.

        - `type: "slack_workspace"`

        - `slack_workspace_id: string`

          The workspace's identifier, starting with `slws_`.

      - `BetaClaudeTagSlackParentChannelSettingSource object`

        The value comes from the channel that a code channel was started from. A parent channel contributes `instructions` and `environment_id` only.

        - `type: "slack_parent_channel"`

        - `slack_channel_id: string`

          The parent channel's identifier, starting with `slch_`.

      - `BetaClaudeTagSlackDefaultSettingSource object`

        The value comes from the organization's Slack defaults, which have no identifier.

        - `type: "slack_default"`

      - `BetaClaudeTagDefaultSettingSource object`

        No settings level sets a value, and the built-in default applies.

        - `type: "default"`

      - `BetaClaudeTagSlackGridChannelSettingSource object`

        The value comes from the addressed channel as it is set up under another workspace of its Enterprise Grid: a channel shared across the Grid keeps one Slack channel identifier in every workspace that sees it.

        - `type: "slack_grid_channel"`

        - `slack: BetaClaudeTagSlackChannelIdentifiers`

          Slack's own identifiers for the channel under that other workspace.

          - `channel_id: string`

            Slack's identifier for the channel, starting with `C` or `G`, such as `C0456EFGH`.

            minLength: 2, maxLength: 32

          - `workspace_id: string`

            Slack's identifier for the workspace the channel is in, starting with `T`, such as `T0123ABCD`.

            minLength: 2, maxLength: 32

    - `environment_id: BetaClaudeTagSettingSource or null`

      The settings level `environment_id` comes from.

    - `guest_policy: BetaClaudeTagSettingSource or null`

      The settings level `guest_policy` comes from.

    - `instructions: array of BetaClaudeTagSettingSource`

      Every settings level that contributes text to `instructions`, broadest first, in the order their text is joined. Empty when none does.

      - `BetaClaudeTagSlackChannelSettingSource object`

        The value comes from the addressed Slack channel itself.

      - `BetaClaudeTagSlackWorkspaceSettingSource object`

        The value comes from a Slack workspace of the organization.

      - `BetaClaudeTagSlackParentChannelSettingSource object`

        The value comes from the channel that a code channel was started from. A parent channel contributes `instructions` and `environment_id` only.

      - `BetaClaudeTagSlackDefaultSettingSource object`

        The value comes from the organization's Slack defaults, which have no identifier.

      - `BetaClaudeTagDefaultSettingSource object`

        No settings level sets a value, and the built-in default applies.

      - `BetaClaudeTagSlackGridChannelSettingSource object`

        The value comes from the addressed channel as it is set up under another workspace of its Enterprise Grid: a channel shared across the Grid keeps one Slack channel identifier in every workspace that sees it.

    - `model: BetaClaudeTagSettingSource or null`

      The settings level `model` comes from.

    - `reply_mode: BetaClaudeTagSettingSource or null`

      The settings level `reply_mode` comes from: the channel when it stores one. With `include_inherited=true` and no stored mode it is `default`.

  - `updated_at: string`

    Time Claude Tag's record of the workspace last changed. It moves on every change to a setting, and can also move when something no response holds changes, so a later value says to read the workspace again, not that a setting changed. Attaching or detaching a Bundle does not by itself move it.

    format: date-time