---
title: Spend Limits
url: https://platform.claude.com/docs/en/api/beta/organization/spend_limits
---

# Spend Limits

## Set Spend Limit

**POST** `/v1/organizations/spend_limits`

Set a spend limit.

Upsert keyed on (scope, period): setting a limit that already exists
overwrites it in place. A Claude Enterprise organization sets `user`
limits. Its seat-tier, group, and organization-level defaults are configured
in claude.ai. A Claude Console organization sets `organization` and
`workspace` limits, which are monthly and always carry an amount. Setting those
limits is in an early access preview. To request access, contact your
Anthropic account team.

### Headers

- `"anthropic-version": optional string`

  The version of the Claude API you want to use.

  Read more about versioning and our version history [here](https://platform.claude.com/docs/en/api/versioning?sdk=http).

- `"anthropic-beta": optional array of AnthropicBeta`

  Optional header to specify the beta version(s) you want to use.

  - `string`

  - `"computer-use-2024-10-22"`

  - `"computer-use-2025-01-24"`

  - `"output-128k-2025-02-19"`

  - `"mcp-client-2025-04-04"`

  - `"mcp-client-2025-11-20"`

  - `"dev-full-thinking-2025-05-14"`

  - `"interleaved-thinking-2025-05-14"`

  - `"code-execution-2025-05-22"`

  - `"context-1m-2025-08-07"`

  - `"context-management-2025-06-27"`

  - `"model-context-window-exceeded-2025-08-26"`

  - `"fast-mode-2026-02-01"`

  - `"output-300k-2026-03-24"`

  - `"user-profiles-2026-03-24"`

  - `"user-profiles-2026-08-18"`

  - `"user-profiles-2026-09-04"`

  - `"advisor-tool-2026-03-01"`

  - `"managed-agents-2026-04-01"`

  - `"dreaming-2026-04-21"`

  - `"thinking-token-count-2026-05-13"`

  - `"server-side-fallback-2026-06-01"`

  - `"server-side-fallback-2026-07-01"`

  - `"fallback-credit-2026-06-01"`

  - `"fallback-credit-2026-07-01"`

  - `"agent-memory-2026-07-22"`

  - `"mid-conversation-tool-changes-2026-07-01"`

  - `"compact-2026-01-12"`

  - `"computer-use-2025-11-24"`

  - `"mcp-tunnels-2026-06-22"`

  - `"structured-outputs-2025-11-13"`

  - `"task-budgets-2026-03-13"`

  - `"thinking-display-updates-2026-08-18"`

  - `"mid-conversation-output-config-2026-07-01"`

  - `"thinking-binding-controls-2026-08-01"`

  - `"mid-conversation-system-clear-at-2026-08-21"`

  - `"compact-2026-09-04"`

  - `"inline-tools-2026-09-15"`

  - `"mcp-client-2026-09-15"`

  - `"ce-plugins-2026-09-01"`

  - `"spend-limit-reads-2026-09-26"`

  - `"telemetry-destinations-2026-08-11"`

  - `"webhooks-2026-10-07"`

  - `"admin-user-sign-out-2026-10-08"`

  - `"message-threads-2026-08-12"`

  - `"analytics-usage-cost-2026-08-24"`

  - `"experimental-claude-tag-2026-10-21"`

  - `"admin-ip-allowlist-2026-10-22"`

  - `"ce-claude-code-managed-settings-2026-10-06"`

  - `"ce-connectors-2026-09-16"`

  - `"ce-project-tags-2026-10-09"`

  - `"efs-2026-10-01"`

  - `"google-managed-data-controls-2026-09-01"`

  - `"mcp-client-2026-11-21"`

  - `"platform-efs-attestation-2026-11-05"`

  - `"resumption-2026-10-08"`

  - `"thinking-display-titles-2026-12-01"`

  - `"user-profiles-billing-2026-10-01"`

### Body parameters

- `amount: string or null`

  Limit amount as a non-negative integer decimal string in the minor unit of the organization's billing currency (cents for USD): "50000" is $500.00. `null` sets an explicit no-limit override for this scope and `period` only — each period resolves independently, so caps for other periods still apply.

- `scope: BetaSpendLimitUserScope or BetaSpendLimitOrganizationScope or BetaSpendLimitWorkspaceScope`

  What the limit applies to. Claude Enterprise organizations set `user` limits. Claude Console organizations set `organization` and `workspace` limits. Any other combination returns 400. Setting `organization` and `workspace` limits through the API is in an early access preview. To request access, contact your Anthropic account team.

  - `BetaSpendLimitUserScope object`

    Scope selecting a single member of the organization.

    - `type: "user"`

      Scope type. Always `user` for this scope.

      default: user

    - `user_id: string`

      Tagged ID of the member the spend limit applies to.

  - `BetaSpendLimitOrganizationScope object`

    - `type: "organization"`

      default: organization

  - `BetaSpendLimitWorkspaceScope object`

    Scope selecting one workspace of a Claude Console organization.

    - `type: "workspace"`

      Scope type. Always `workspace` for this scope.

      default: workspace

    - `workspace_id: string`

      Tagged ID of the workspace the spend limit applies to.

- `period: optional BetaSpendLimitPeriod`

  - `"daily"`

  - `"monthly"`

  - `"weekly"`

### Returns

- `BetaSpendLimit object`

  A configured spend limit: a cap on metered spend for one scope and period.

  - `type: "spend_limit"`

    Object type. Always `spend_limit`.

    default: spend_limit

  - `id: string`

    Unique tagged ID of the spend limit (`spl_...`).

  - `amount: string or null`

    Limit amount as a non-negative integer decimal string in the minor unit of `currency` (cents for USD): "50000" is $500.00. `null` means no numeric cap is configured at this scope — see the effective report for whether a limit applies.

  - `auto_raise: BetaSpendLimitAutoRaise or null`

    Read-only. The automatic raise on this limit, or `null` if it has none. Only a Claude Enterprise member's per-user limit can have one. The raise is set when the member's spend-limit increase request is approved automatically, and Anthropic reverts the limit some time after the raise's `expires_at`. Setting the limit to a different amount before the revert, through this API or in claude.ai, ends the raise for good: this field becomes `null` and the limit is not reverted, even if a later write sets the raised amount again. Setting the same amount leaves the raise in place, and the limit still reverts. A later period's automatic approval can start a new raise on the same limit.

    - `expires_at: string`

      RFC 3339 datetime at which the raise expires: the start of the limit's next period. The limit keeps the raised amount until Anthropic reverts it some time later, so this can be in the past.

      format: date-time

    - `reverts_to: BetaSpendLimitAutoRaiseRevertsTo`

      What the revert does: restore the member's earlier per-user amount, or remove this limit so an inherited one applies again.

      - `BetaSpendLimitAutoRaiseRevertsToAmount object`

        The member had a per-user limit before the raise. The revert restores
        this amount.

        - `type: "amount"`

          Always `amount` for this variant.

          default: amount

        - `amount: string`

          The per-user limit the member had before the raise, as a non-negative integer decimal string in the minor unit of the limit's `currency`.

      - `BetaSpendLimitAutoRaiseRevertsToInherited object`

        The member had no per-user limit for this period before the raise. The
        revert removes this limit, and any inherited limit applies again.

        - `type: "inherited"`

          Always `inherited` for this variant.

          default: inherited

    - `spend_limit_increase_request_id: string`

      Tagged ID (`slir_...`) of the spend-limit increase request whose automatic approval set this limit.

  - `created_at: string`

    RFC 3339 datetime at which the spend limit was created.

    format: date-time

  - `currency: string`

    ISO 4217 code of the organization's billing currency; the unit for `amount`.

  - `is_enabled: boolean`

    Read-only. `false` when extra usage is switched off for this organization (`organization` limit); `amount` is kept and applies again when it's switched back on. Always `true` for other limits.

  - `period: BetaSpendLimitPeriod`

    Length of the window the limit resets over. `amount` caps spend within each period.

    - `"daily"`

    - `"monthly"`

    - `"weekly"`

  - `scope: BetaSpendLimitUserScope or BetaSpendLimitSeatTierScope or BetaSpendLimitRBACGroupScope or 4 more`

    What the limit applies to. A tagged union on `type`; each variant carries the identifier for its scope.

    - `BetaSpendLimitUserScope object`

      Scope selecting a single member of the organization.

      - `type: "user"`

        Scope type. Always `user` for this scope.

        default: user

      - `user_id: string`

        Tagged ID of the member the spend limit applies to.

    - `BetaSpendLimitSeatTierScope object`

      - `type: "seat_tier"`

        default: seat_tier

      - `seat_tier: string`

    - `BetaSpendLimitRBACGroupScope object`

      - `type: "rbac_group"`

        default: rbac_group

      - `rbac_group_id: string`

    - `BetaSpendLimitOrganizationServiceScope object`

      - `type: "organization_service"`

        default: organization_service

      - `service: string`

    - `BetaSpendLimitOrganizationScope object`

      - `type: "organization"`

        default: organization

    - `BetaSpendLimitWorkspaceScope object`

      Scope selecting one workspace of a Claude Console organization.

      - `type: "workspace"`

        Scope type. Always `workspace` for this scope.

        default: workspace

      - `workspace_id: string`

        Tagged ID of the workspace the spend limit applies to.

    - `BetaSpendLimitUsageTierScope object`

      Scope of the monthly spend cap Anthropic sets for a Claude Console
      organization from its usage tier, or a higher cap Anthropic granted the
      organization. Read-only; its `created_at` and `updated_at` are the
      organization's creation time, so `amount` can change while `updated_at` stays
      the same.

      - `type: "usage_tier"`

        Scope type. Always `usage_tier` for this scope.

        default: usage_tier

  - `updated_at: string`

    RFC 3339 datetime at which the spend limit was last modified.

    format: date-time

### Errors

Any method can also return the general [HTTP errors](https://platform.claude.com/docs/en/api/errors?sdk=http).

Each code below is the value of `error.details.error_code` in the response body.

- `sandbox_egress_restricted` (HTTP status 403)

  The request came from a Claude sandbox with restricted network access, which is not allowed to make this request. Send it from outside the sandbox, or from a sandbox with unrestricted network access.

- `spend_limits_admin_api_writes_not_enabled` (HTTP status 403)

  The organization cannot retrieve, set or delete spend limits with an Admin API credential.

### Example

```bash
curl https://api.anthropic.com/v1/organizations/spend_limits \
    -H 'Content-Type: application/json' \
    -H 'anthropic-version: 2026-10-21' \
    -H "Authorization: Bearer $ANTHROPIC_API_KEY" \
    -d '{
          "amount": "50000",
          "scope": {
            "type": "user",
            "user_id": "user_01WxYzAbCdEfGhJkMnPqRsTu"
          },
          "period": "monthly"
        }'
```

#### Response (200)

```json
{
  "id": "id",
  "amount": "50000",
  "auto_raise": {
    "expires_at": "2019-12-27T18:11:19.117Z",
    "reverts_to": {
      "amount": "50000",
      "type": "amount"
    },
    "spend_limit_increase_request_id": "spend_limit_increase_request_id"
  },
  "created_at": "2019-12-27T18:11:19.117Z",
  "currency": "USD",
  "is_enabled": true,
  "period": "daily",
  "scope": {
    "type": "user",
    "user_id": "user_01WxYzAbCdEfGhJkMnPqRsTu"
  },
  "type": "spend_limit",
  "updated_at": "2019-12-27T18:11:19.117Z"
}
```

## Get Spend Limit

**GET** `/v1/organizations/spend_limits/{spend_limit_id}`

Retrieve a spend limit by ID.

### Path parameters

- `spend_limit_id: string`

  ID of the Spend Limit.

### Headers

- `"anthropic-version": optional string`

  The version of the Claude API you want to use.

  Read more about versioning and our version history [here](https://platform.claude.com/docs/en/api/versioning?sdk=http).

### Returns

- `BetaSpendLimit object`

  A configured spend limit: a cap on metered spend for one scope and period.

  - `type: "spend_limit"`

    Object type. Always `spend_limit`.

    default: spend_limit

  - `id: string`

    Unique tagged ID of the spend limit (`spl_...`).

  - `amount: string or null`

    Limit amount as a non-negative integer decimal string in the minor unit of `currency` (cents for USD): "50000" is $500.00. `null` means no numeric cap is configured at this scope — see the effective report for whether a limit applies.

  - `auto_raise: BetaSpendLimitAutoRaise or null`

    Read-only. The automatic raise on this limit, or `null` if it has none. Only a Claude Enterprise member's per-user limit can have one. The raise is set when the member's spend-limit increase request is approved automatically, and Anthropic reverts the limit some time after the raise's `expires_at`. Setting the limit to a different amount before the revert, through this API or in claude.ai, ends the raise for good: this field becomes `null` and the limit is not reverted, even if a later write sets the raised amount again. Setting the same amount leaves the raise in place, and the limit still reverts. A later period's automatic approval can start a new raise on the same limit.

    - `expires_at: string`

      RFC 3339 datetime at which the raise expires: the start of the limit's next period. The limit keeps the raised amount until Anthropic reverts it some time later, so this can be in the past.

      format: date-time

    - `reverts_to: BetaSpendLimitAutoRaiseRevertsTo`

      What the revert does: restore the member's earlier per-user amount, or remove this limit so an inherited one applies again.

      - `BetaSpendLimitAutoRaiseRevertsToAmount object`

        The member had a per-user limit before the raise. The revert restores
        this amount.

        - `type: "amount"`

          Always `amount` for this variant.

          default: amount

        - `amount: string`

          The per-user limit the member had before the raise, as a non-negative integer decimal string in the minor unit of the limit's `currency`.

      - `BetaSpendLimitAutoRaiseRevertsToInherited object`

        The member had no per-user limit for this period before the raise. The
        revert removes this limit, and any inherited limit applies again.

        - `type: "inherited"`

          Always `inherited` for this variant.

          default: inherited

    - `spend_limit_increase_request_id: string`

      Tagged ID (`slir_...`) of the spend-limit increase request whose automatic approval set this limit.

  - `created_at: string`

    RFC 3339 datetime at which the spend limit was created.

    format: date-time

  - `currency: string`

    ISO 4217 code of the organization's billing currency; the unit for `amount`.

  - `is_enabled: boolean`

    Read-only. `false` when extra usage is switched off for this organization (`organization` limit); `amount` is kept and applies again when it's switched back on. Always `true` for other limits.

  - `period: BetaSpendLimitPeriod`

    Length of the window the limit resets over. `amount` caps spend within each period.

    - `"daily"`

    - `"monthly"`

    - `"weekly"`

  - `scope: BetaSpendLimitUserScope or BetaSpendLimitSeatTierScope or BetaSpendLimitRBACGroupScope or 4 more`

    What the limit applies to. A tagged union on `type`; each variant carries the identifier for its scope.

    - `BetaSpendLimitUserScope object`

      Scope selecting a single member of the organization.

      - `type: "user"`

        Scope type. Always `user` for this scope.

        default: user

      - `user_id: string`

        Tagged ID of the member the spend limit applies to.

    - `BetaSpendLimitSeatTierScope object`

      - `type: "seat_tier"`

        default: seat_tier

      - `seat_tier: string`

    - `BetaSpendLimitRBACGroupScope object`

      - `type: "rbac_group"`

        default: rbac_group

      - `rbac_group_id: string`

    - `BetaSpendLimitOrganizationServiceScope object`

      - `type: "organization_service"`

        default: organization_service

      - `service: string`

    - `BetaSpendLimitOrganizationScope object`

      - `type: "organization"`

        default: organization

    - `BetaSpendLimitWorkspaceScope object`

      Scope selecting one workspace of a Claude Console organization.

      - `type: "workspace"`

        Scope type. Always `workspace` for this scope.

        default: workspace

      - `workspace_id: string`

        Tagged ID of the workspace the spend limit applies to.

    - `BetaSpendLimitUsageTierScope object`

      Scope of the monthly spend cap Anthropic sets for a Claude Console
      organization from its usage tier, or a higher cap Anthropic granted the
      organization. Read-only; its `created_at` and `updated_at` are the
      organization's creation time, so `amount` can change while `updated_at` stays
      the same.

      - `type: "usage_tier"`

        Scope type. Always `usage_tier` for this scope.

        default: usage_tier

  - `updated_at: string`

    RFC 3339 datetime at which the spend limit was last modified.

    format: date-time

### Errors

Any method can also return the general [HTTP errors](https://platform.claude.com/docs/en/api/errors?sdk=http).

Each code below is the value of `error.details.error_code` in the response body.

- `spend_limits_admin_api_writes_not_enabled` (HTTP status 403)

  The organization cannot retrieve, set or delete spend limits with an Admin API credential.

### Example

```bash
curl https://api.anthropic.com/v1/organizations/spend_limits/$SPEND_LIMIT_ID \
    -H 'anthropic-version: 2026-10-21' \
    -H "Authorization: Bearer $ANTHROPIC_API_KEY"
```

#### Response (200)

```json
{
  "id": "id",
  "amount": "50000",
  "auto_raise": {
    "expires_at": "2019-12-27T18:11:19.117Z",
    "reverts_to": {
      "amount": "50000",
      "type": "amount"
    },
    "spend_limit_increase_request_id": "spend_limit_increase_request_id"
  },
  "created_at": "2019-12-27T18:11:19.117Z",
  "currency": "USD",
  "is_enabled": true,
  "period": "daily",
  "scope": {
    "type": "user",
    "user_id": "user_01WxYzAbCdEfGhJkMnPqRsTu"
  },
  "type": "spend_limit",
  "updated_at": "2019-12-27T18:11:19.117Z"
}
```

## Delete Spend Limit

**DELETE** `/v1/organizations/spend_limits/{spend_limit_id}`

Delete a spend limit.

For a Claude Enterprise organization, this deletes a per-user override, and
the member falls back to any inherited spend limit at that period. Its
seat-tier, group, and organization-level rows cannot be deleted via this
endpoint. A Claude Console organization deletes its organization and
workspace limits, but not its `usage_tier` limit. Deleting organization and
workspace limits through the API is in an early access preview.

### Path parameters

- `spend_limit_id: string`

  ID of the Spend Limit.

### Headers

- `"anthropic-version": optional string`

  The version of the Claude API you want to use.

  Read more about versioning and our version history [here](https://platform.claude.com/docs/en/api/versioning?sdk=http).

### Returns

- `type: "spend_limit_deleted"`

  default: spend_limit_deleted

- `spend_limit_id: string`

  ID of the deleted spend limit.

- `id: string`

  **Deprecated**: Use `spend_limit_id` instead; `id` always has the same value.

### Errors

Any method can also return the general [HTTP errors](https://platform.claude.com/docs/en/api/errors?sdk=http).

Each code below is the value of `error.details.error_code` in the response body.

- `sandbox_egress_restricted` (HTTP status 403)

  The request came from a Claude sandbox with restricted network access, which is not allowed to make this request. Send it from outside the sandbox, or from a sandbox with unrestricted network access.

- `spend_limits_admin_api_writes_not_enabled` (HTTP status 403)

  The organization cannot retrieve, set or delete spend limits with an Admin API credential.

### Example

```bash
curl https://api.anthropic.com/v1/organizations/spend_limits/$SPEND_LIMIT_ID \
    -X DELETE \
    -H 'anthropic-version: 2026-10-21' \
    -H "Authorization: Bearer $ANTHROPIC_API_KEY"
```

#### Response (200)

```json
{
  "id": "id",
  "spend_limit_id": "spend_limit_id",
  "type": "spend_limit_deleted"
}
```

## List Spend Limits

**GET** `/v1/organizations/spend_limits`

List the organization's spend limits.

A Claude Console organization's limits, including any read-only `usage_tier`
limit, come newest first. Listing them is in an early access preview. To
request access, contact your Anthropic account team. A Claude Enterprise
organization's limits are grouped by scope type, in the order `organization`,
`seat_tier`, `rbac_group`, `organization_service`, `user`; within a type they
come in a fixed order that is not creation order.

### Query parameters

- `limit: optional number`

  Maximum number of limits per page. Defaults to `20`.

  default: 20, minimum: 1, maximum: 1000

- `page: optional string`

  Opaque cursor from a previous response's `next_page` field.

- `"scope_type[]": optional array of "organization" or "organization_service" or "rbac_group" or 4 more`

  Return only limits with these scope types. Omit for all. A scope type that doesn't apply to the organization gets a 400 error.

  maxItems: 100

  - `"organization"`

  - `"organization_service"`

  - `"rbac_group"`

  - `"seat_tier"`

  - `"usage_tier"`

  - `"user"`

  - `"workspace"`

- `workspace_id: optional string`

  Return only the limits whose `scope.workspace_id` is this workspace (`wrkspc_...`). Claude Console organizations only; other organizations get a 400 error.

### Headers

- `"anthropic-version": optional string`

  The version of the Claude API you want to use.

  Read more about versioning and our version history [here](https://platform.claude.com/docs/en/api/versioning?sdk=http).

- `"anthropic-beta": array of AnthropicBeta`

  This endpoint is in beta: requests must send `spend-limit-reads-2026-09-26` in this header.

  - `string`

  - `"computer-use-2024-10-22"`

  - `"computer-use-2025-01-24"`

  - `"output-128k-2025-02-19"`

  - `"mcp-client-2025-04-04"`

  - `"mcp-client-2025-11-20"`

  - `"dev-full-thinking-2025-05-14"`

  - `"interleaved-thinking-2025-05-14"`

  - `"code-execution-2025-05-22"`

  - `"context-1m-2025-08-07"`

  - `"context-management-2025-06-27"`

  - `"model-context-window-exceeded-2025-08-26"`

  - `"fast-mode-2026-02-01"`

  - `"output-300k-2026-03-24"`

  - `"user-profiles-2026-03-24"`

  - `"user-profiles-2026-08-18"`

  - `"user-profiles-2026-09-04"`

  - `"advisor-tool-2026-03-01"`

  - `"managed-agents-2026-04-01"`

  - `"dreaming-2026-04-21"`

  - `"thinking-token-count-2026-05-13"`

  - `"server-side-fallback-2026-06-01"`

  - `"server-side-fallback-2026-07-01"`

  - `"fallback-credit-2026-06-01"`

  - `"fallback-credit-2026-07-01"`

  - `"agent-memory-2026-07-22"`

  - `"mid-conversation-tool-changes-2026-07-01"`

  - `"compact-2026-01-12"`

  - `"computer-use-2025-11-24"`

  - `"mcp-tunnels-2026-06-22"`

  - `"structured-outputs-2025-11-13"`

  - `"task-budgets-2026-03-13"`

  - `"thinking-display-updates-2026-08-18"`

  - `"mid-conversation-output-config-2026-07-01"`

  - `"thinking-binding-controls-2026-08-01"`

  - `"mid-conversation-system-clear-at-2026-08-21"`

  - `"compact-2026-09-04"`

  - `"inline-tools-2026-09-15"`

  - `"mcp-client-2026-09-15"`

  - `"ce-plugins-2026-09-01"`

  - `"spend-limit-reads-2026-09-26"`

  - `"telemetry-destinations-2026-08-11"`

  - `"webhooks-2026-10-07"`

  - `"admin-user-sign-out-2026-10-08"`

  - `"message-threads-2026-08-12"`

  - `"analytics-usage-cost-2026-08-24"`

  - `"experimental-claude-tag-2026-10-21"`

  - `"admin-ip-allowlist-2026-10-22"`

  - `"ce-claude-code-managed-settings-2026-10-06"`

  - `"ce-connectors-2026-09-16"`

  - `"ce-project-tags-2026-10-09"`

  - `"efs-2026-10-01"`

  - `"google-managed-data-controls-2026-09-01"`

  - `"mcp-client-2026-11-21"`

  - `"platform-efs-attestation-2026-11-05"`

  - `"resumption-2026-10-08"`

  - `"thinking-display-titles-2026-12-01"`

  - `"user-profiles-billing-2026-10-01"`

### Returns

- `data: array of BetaSpendLimit`

  - `type: "spend_limit"`

    Object type. Always `spend_limit`.

    default: spend_limit

  - `id: string`

    Unique tagged ID of the spend limit (`spl_...`).

  - `amount: string or null`

    Limit amount as a non-negative integer decimal string in the minor unit of `currency` (cents for USD): "50000" is $500.00. `null` means no numeric cap is configured at this scope — see the effective report for whether a limit applies.

  - `auto_raise: BetaSpendLimitAutoRaise or null`

    Read-only. The automatic raise on this limit, or `null` if it has none. Only a Claude Enterprise member's per-user limit can have one. The raise is set when the member's spend-limit increase request is approved automatically, and Anthropic reverts the limit some time after the raise's `expires_at`. Setting the limit to a different amount before the revert, through this API or in claude.ai, ends the raise for good: this field becomes `null` and the limit is not reverted, even if a later write sets the raised amount again. Setting the same amount leaves the raise in place, and the limit still reverts. A later period's automatic approval can start a new raise on the same limit.

    - `expires_at: string`

      RFC 3339 datetime at which the raise expires: the start of the limit's next period. The limit keeps the raised amount until Anthropic reverts it some time later, so this can be in the past.

      format: date-time

    - `reverts_to: BetaSpendLimitAutoRaiseRevertsTo`

      What the revert does: restore the member's earlier per-user amount, or remove this limit so an inherited one applies again.

      - `BetaSpendLimitAutoRaiseRevertsToAmount object`

        The member had a per-user limit before the raise. The revert restores
        this amount.

        - `type: "amount"`

          Always `amount` for this variant.

          default: amount

        - `amount: string`

          The per-user limit the member had before the raise, as a non-negative integer decimal string in the minor unit of the limit's `currency`.

      - `BetaSpendLimitAutoRaiseRevertsToInherited object`

        The member had no per-user limit for this period before the raise. The
        revert removes this limit, and any inherited limit applies again.

        - `type: "inherited"`

          Always `inherited` for this variant.

          default: inherited

    - `spend_limit_increase_request_id: string`

      Tagged ID (`slir_...`) of the spend-limit increase request whose automatic approval set this limit.

  - `created_at: string`

    RFC 3339 datetime at which the spend limit was created.

    format: date-time

  - `currency: string`

    ISO 4217 code of the organization's billing currency; the unit for `amount`.

  - `is_enabled: boolean`

    Read-only. `false` when extra usage is switched off for this organization (`organization` limit); `amount` is kept and applies again when it's switched back on. Always `true` for other limits.

  - `period: BetaSpendLimitPeriod`

    Length of the window the limit resets over. `amount` caps spend within each period.

    - `"daily"`

    - `"monthly"`

    - `"weekly"`

  - `scope: BetaSpendLimitUserScope or BetaSpendLimitSeatTierScope or BetaSpendLimitRBACGroupScope or 4 more`

    What the limit applies to. A tagged union on `type`; each variant carries the identifier for its scope.

    - `BetaSpendLimitUserScope object`

      Scope selecting a single member of the organization.

      - `type: "user"`

        Scope type. Always `user` for this scope.

        default: user

      - `user_id: string`

        Tagged ID of the member the spend limit applies to.

    - `BetaSpendLimitSeatTierScope object`

      - `type: "seat_tier"`

        default: seat_tier

      - `seat_tier: string`

    - `BetaSpendLimitRBACGroupScope object`

      - `type: "rbac_group"`

        default: rbac_group

      - `rbac_group_id: string`

    - `BetaSpendLimitOrganizationServiceScope object`

      - `type: "organization_service"`

        default: organization_service

      - `service: string`

    - `BetaSpendLimitOrganizationScope object`

      - `type: "organization"`

        default: organization

    - `BetaSpendLimitWorkspaceScope object`

      Scope selecting one workspace of a Claude Console organization.

      - `type: "workspace"`

        Scope type. Always `workspace` for this scope.

        default: workspace

      - `workspace_id: string`

        Tagged ID of the workspace the spend limit applies to.

    - `BetaSpendLimitUsageTierScope object`

      Scope of the monthly spend cap Anthropic sets for a Claude Console
      organization from its usage tier, or a higher cap Anthropic granted the
      organization. Read-only; its `created_at` and `updated_at` are the
      organization's creation time, so `amount` can change while `updated_at` stays
      the same.

      - `type: "usage_tier"`

        Scope type. Always `usage_tier` for this scope.

        default: usage_tier

  - `updated_at: string`

    RFC 3339 datetime at which the spend limit was last modified.

    format: date-time

- `next_page: string or null`

### Errors

Any method can also return the general [HTTP errors](https://platform.claude.com/docs/en/api/errors?sdk=http).

Each code below is the value of `error.details.error_code` in the response body.

- `organization_type_not_supported` (HTTP status 400)

  The endpoint does not support the organization's type. Each endpoint's description says which organization types it supports.

### Example

```bash
curl https://api.anthropic.com/v1/organizations/spend_limits \
    -H 'anthropic-version: 2026-10-21' \
    -H 'anthropic-beta: spend-limit-reads-2026-09-26' \
    -H "Authorization: Bearer $ANTHROPIC_API_KEY"
```

#### Response (200)

```json
{
  "data": [
    {
      "id": "id",
      "amount": "50000",
      "auto_raise": {
        "expires_at": "2019-12-27T18:11:19.117Z",
        "reverts_to": {
          "amount": "50000",
          "type": "amount"
        },
        "spend_limit_increase_request_id": "spend_limit_increase_request_id"
      },
      "created_at": "2019-12-27T18:11:19.117Z",
      "currency": "USD",
      "is_enabled": true,
      "period": "daily",
      "scope": {
        "type": "user",
        "user_id": "user_01WxYzAbCdEfGhJkMnPqRsTu"
      },
      "type": "spend_limit",
      "updated_at": "2019-12-27T18:11:19.117Z"
    }
  ],
  "next_page": "next_page"
}
```

## Domain types

### Beta Spend Limit

- `BetaSpendLimit object`

  A configured spend limit: a cap on metered spend for one scope and period.

  - `type: "spend_limit"`

    Object type. Always `spend_limit`.

    default: spend_limit

  - `id: string`

    Unique tagged ID of the spend limit (`spl_...`).

  - `amount: string or null`

    Limit amount as a non-negative integer decimal string in the minor unit of `currency` (cents for USD): "50000" is $500.00. `null` means no numeric cap is configured at this scope — see the effective report for whether a limit applies.

  - `auto_raise: BetaSpendLimitAutoRaise or null`

    Read-only. The automatic raise on this limit, or `null` if it has none. Only a Claude Enterprise member's per-user limit can have one. The raise is set when the member's spend-limit increase request is approved automatically, and Anthropic reverts the limit some time after the raise's `expires_at`. Setting the limit to a different amount before the revert, through this API or in claude.ai, ends the raise for good: this field becomes `null` and the limit is not reverted, even if a later write sets the raised amount again. Setting the same amount leaves the raise in place, and the limit still reverts. A later period's automatic approval can start a new raise on the same limit.

    - `expires_at: string`

      RFC 3339 datetime at which the raise expires: the start of the limit's next period. The limit keeps the raised amount until Anthropic reverts it some time later, so this can be in the past.

      format: date-time

    - `reverts_to: BetaSpendLimitAutoRaiseRevertsTo`

      What the revert does: restore the member's earlier per-user amount, or remove this limit so an inherited one applies again.

      - `BetaSpendLimitAutoRaiseRevertsToAmount object`

        The member had a per-user limit before the raise. The revert restores
        this amount.

        - `type: "amount"`

          Always `amount` for this variant.

          default: amount

        - `amount: string`

          The per-user limit the member had before the raise, as a non-negative integer decimal string in the minor unit of the limit's `currency`.

      - `BetaSpendLimitAutoRaiseRevertsToInherited object`

        The member had no per-user limit for this period before the raise. The
        revert removes this limit, and any inherited limit applies again.

        - `type: "inherited"`

          Always `inherited` for this variant.

          default: inherited

    - `spend_limit_increase_request_id: string`

      Tagged ID (`slir_...`) of the spend-limit increase request whose automatic approval set this limit.

  - `created_at: string`

    RFC 3339 datetime at which the spend limit was created.

    format: date-time

  - `currency: string`

    ISO 4217 code of the organization's billing currency; the unit for `amount`.

  - `is_enabled: boolean`

    Read-only. `false` when extra usage is switched off for this organization (`organization` limit); `amount` is kept and applies again when it's switched back on. Always `true` for other limits.

  - `period: BetaSpendLimitPeriod`

    Length of the window the limit resets over. `amount` caps spend within each period.

    - `"daily"`

    - `"monthly"`

    - `"weekly"`

  - `scope: BetaSpendLimitUserScope or BetaSpendLimitSeatTierScope or BetaSpendLimitRBACGroupScope or 4 more`

    What the limit applies to. A tagged union on `type`; each variant carries the identifier for its scope.

    - `BetaSpendLimitUserScope object`

      Scope selecting a single member of the organization.

      - `type: "user"`

        Scope type. Always `user` for this scope.

        default: user

      - `user_id: string`

        Tagged ID of the member the spend limit applies to.

    - `BetaSpendLimitSeatTierScope object`

      - `type: "seat_tier"`

        default: seat_tier

      - `seat_tier: string`

    - `BetaSpendLimitRBACGroupScope object`

      - `type: "rbac_group"`

        default: rbac_group

      - `rbac_group_id: string`

    - `BetaSpendLimitOrganizationServiceScope object`

      - `type: "organization_service"`

        default: organization_service

      - `service: string`

    - `BetaSpendLimitOrganizationScope object`

      - `type: "organization"`

        default: organization

    - `BetaSpendLimitWorkspaceScope object`

      Scope selecting one workspace of a Claude Console organization.

      - `type: "workspace"`

        Scope type. Always `workspace` for this scope.

        default: workspace

      - `workspace_id: string`

        Tagged ID of the workspace the spend limit applies to.

    - `BetaSpendLimitUsageTierScope object`

      Scope of the monthly spend cap Anthropic sets for a Claude Console
      organization from its usage tier, or a higher cap Anthropic granted the
      organization. Read-only; its `created_at` and `updated_at` are the
      organization's creation time, so `amount` can change while `updated_at` stays
      the same.

      - `type: "usage_tier"`

        Scope type. Always `usage_tier` for this scope.

        default: usage_tier

  - `updated_at: string`

    RFC 3339 datetime at which the spend limit was last modified.

    format: date-time

### Beta Spend Limit Auto Raise

- `BetaSpendLimitAutoRaise object`

  An automatic raise on a per-user limit, set when a member's spend-limit
  increase request was approved automatically. Anthropic reverts the limit
  some time after `expires_at`, unless it is set to a different amount
  first.

  - `expires_at: string`

    RFC 3339 datetime at which the raise expires: the start of the limit's next period. The limit keeps the raised amount until Anthropic reverts it some time later, so this can be in the past.

    format: date-time

  - `reverts_to: BetaSpendLimitAutoRaiseRevertsTo`

    What the revert does: restore the member's earlier per-user amount, or remove this limit so an inherited one applies again.

    - `BetaSpendLimitAutoRaiseRevertsToAmount object`

      The member had a per-user limit before the raise. The revert restores
      this amount.

      - `type: "amount"`

        Always `amount` for this variant.

        default: amount

      - `amount: string`

        The per-user limit the member had before the raise, as a non-negative integer decimal string in the minor unit of the limit's `currency`.

    - `BetaSpendLimitAutoRaiseRevertsToInherited object`

      The member had no per-user limit for this period before the raise. The
      revert removes this limit, and any inherited limit applies again.

      - `type: "inherited"`

        Always `inherited` for this variant.

        default: inherited

  - `spend_limit_increase_request_id: string`

    Tagged ID (`slir_...`) of the spend-limit increase request whose automatic approval set this limit.

### Beta Spend Limit Auto Raise Reverts To

- `BetaSpendLimitAutoRaiseRevertsTo = BetaSpendLimitAutoRaiseRevertsToAmount or BetaSpendLimitAutoRaiseRevertsToInherited`

  What the revert does: restore the member's earlier per-user amount, or remove this limit so an inherited one applies again.

  - `BetaSpendLimitAutoRaiseRevertsToAmount object`

    The member had a per-user limit before the raise. The revert restores
    this amount.

    - `type: "amount"`

      Always `amount` for this variant.

      default: amount

    - `amount: string`

      The per-user limit the member had before the raise, as a non-negative integer decimal string in the minor unit of the limit's `currency`.

  - `BetaSpendLimitAutoRaiseRevertsToInherited object`

    The member had no per-user limit for this period before the raise. The
    revert removes this limit, and any inherited limit applies again.

    - `type: "inherited"`

      Always `inherited` for this variant.

      default: inherited

### Beta Spend Limit Auto Raise Reverts To Amount

- `BetaSpendLimitAutoRaiseRevertsToAmount object`

  The member had a per-user limit before the raise. The revert restores
  this amount.

  - `type: "amount"`

    Always `amount` for this variant.

    default: amount

  - `amount: string`

    The per-user limit the member had before the raise, as a non-negative integer decimal string in the minor unit of the limit's `currency`.

### Beta Spend Limit Auto Raise Reverts To Inherited

- `BetaSpendLimitAutoRaiseRevertsToInherited object`

  The member had no per-user limit for this period before the raise. The
  revert removes this limit, and any inherited limit applies again.

  - `type: "inherited"`

    Always `inherited` for this variant.

    default: inherited

### Beta Spend Limit Organization Scope

- `BetaSpendLimitOrganizationScope object`

  - `type: "organization"`

    default: organization

### Beta Spend Limit Organization Service Scope

- `BetaSpendLimitOrganizationServiceScope object`

  - `type: "organization_service"`

    default: organization_service

  - `service: string`

### Beta Spend Limit Period

- `BetaSpendLimitPeriod = "daily" or "monthly" or "weekly"`

  - `"daily"`

  - `"monthly"`

  - `"weekly"`

### Beta Spend Limit RBAC Group Scope

- `BetaSpendLimitRBACGroupScope object`

  - `type: "rbac_group"`

    default: rbac_group

  - `rbac_group_id: string`

### Beta Spend Limit Scoped API Key Actor

- `BetaSpendLimitScopedAPIKeyActor object`

  A scoped Admin API key acting on behalf of the organization.

  - `type: "scoped_api_key_actor"`

    default: scoped_api_key_actor

  - `scoped_api_key_id: string`

### Beta Spend Limit Seat Tier Scope

- `BetaSpendLimitSeatTierScope object`

  - `type: "seat_tier"`

    default: seat_tier

  - `seat_tier: string`

### Beta Spend Limit Usage Tier Scope

- `BetaSpendLimitUsageTierScope object`

  Scope of the monthly spend cap Anthropic sets for a Claude Console
  organization from its usage tier, or a higher cap Anthropic granted the
  organization. Read-only; its `created_at` and `updated_at` are the
  organization's creation time, so `amount` can change while `updated_at` stays
  the same.

  - `type: "usage_tier"`

    Scope type. Always `usage_tier` for this scope.

    default: usage_tier

### Beta Spend Limit User Actor

- `BetaSpendLimitUserActor object`

  A user within the organization. `name` and `email_address` are
  null when the underlying account is unavailable or has been deleted;
  `deleted` is true only for deleted accounts.

  - `type: "user_actor"`

    Actor type. Always `user_actor`.

    default: user_actor

  - `deleted: boolean`

    True only when the underlying account has been deleted.

    default: false

  - `email_address: string or null`

    The user's email address. Null when the account is unavailable or has been deleted.

  - `name: string or null`

    The user's current display name. Null when the account is unavailable, has been deleted, or has no name set.

  - `user_id: string`

    Tagged ID of the user.

### Beta Spend Limit User Scope

- `BetaSpendLimitUserScope object`

  Scope selecting a single member of the organization.

  - `type: "user"`

    Scope type. Always `user` for this scope.

    default: user

  - `user_id: string`

    Tagged ID of the member the spend limit applies to.

### Beta Spend Limit Workspace Scope

- `BetaSpendLimitWorkspaceScope object`

  Scope selecting one workspace of a Claude Console organization.

  - `type: "workspace"`

    Scope type. Always `workspace` for this scope.

    default: workspace

  - `workspace_id: string`

    Tagged ID of the workspace the spend limit applies to.

### Beta Spend Limits Admin API Writes Not Enabled Error Details

- `BetaSpendLimitsAdminAPIWritesNotEnabledErrorDetails object`

  - `error_code: "spend_limits_admin_api_writes_not_enabled"`

### Beta Spend Summary

- `BetaSpendSummary object`

  Per-member effective-limit report row (`GET /spend_limits/effective`).

  - `actor: BetaSpendLimitUserActor or BetaSpendLimitScopedAPIKeyActor`

    - `BetaSpendLimitUserActor object`

      A user within the organization. `name` and `email_address` are
      null when the underlying account is unavailable or has been deleted;
      `deleted` is true only for deleted accounts.

      - `type: "user_actor"`

        Actor type. Always `user_actor`.

        default: user_actor

      - `deleted: boolean`

        True only when the underlying account has been deleted.

        default: false

      - `email_address: string or null`

        The user's email address. Null when the account is unavailable or has been deleted.

      - `name: string or null`

        The user's current display name. Null when the account is unavailable, has been deleted, or has no name set.

      - `user_id: string`

        Tagged ID of the user.

    - `BetaSpendLimitScopedAPIKeyActor object`

      A scoped Admin API key acting on behalf of the organization.

      - `type: "scoped_api_key_actor"`

        default: scoped_api_key_actor

      - `scoped_api_key_id: string`

  - `amount: string or null`

    Effective limit amount as a non-negative integer decimal string in the minor unit of `currency` (cents for USD). `null` means no limit applies for this row's `period` — each period resolves independently, so another period may still cap this member.

  - `auto_raise: BetaSpendLimitAutoRaise or null`

    The `auto_raise` of the limit that `spend_limit_id` identifies: `null` unless `source` is the member's own per-user limit (type `user`) and that limit has an automatic raise.

    - `expires_at: string`

      RFC 3339 datetime at which the raise expires: the start of the limit's next period. The limit keeps the raised amount until Anthropic reverts it some time later, so this can be in the past.

      format: date-time

    - `reverts_to: BetaSpendLimitAutoRaiseRevertsTo`

      What the revert does: restore the member's earlier per-user amount, or remove this limit so an inherited one applies again.

      - `BetaSpendLimitAutoRaiseRevertsToAmount object`

        The member had a per-user limit before the raise. The revert restores
        this amount.

        - `type: "amount"`

          Always `amount` for this variant.

          default: amount

        - `amount: string`

          The per-user limit the member had before the raise, as a non-negative integer decimal string in the minor unit of the limit's `currency`.

      - `BetaSpendLimitAutoRaiseRevertsToInherited object`

        The member had no per-user limit for this period before the raise. The
        revert removes this limit, and any inherited limit applies again.

        - `type: "inherited"`

          Always `inherited` for this variant.

          default: inherited

    - `spend_limit_increase_request_id: string`

      Tagged ID (`slir_...`) of the spend-limit increase request whose automatic approval set this limit.

  - `currency: string`

    ISO 4217 code of the organization's billing currency; the unit for `amount` and `period_to_date_spend`.

  - `period: BetaSpendLimitPeriod`

    Period this row's effective limit and spend are reported for.

    - `"daily"`

    - `"monthly"`

    - `"weekly"`

  - `period_to_date_spend: string`

    The member's spend so far in the current period, as a non-negative decimal string in the minor unit of `currency` (cents for USD). May carry fractional minor units up to three decimal places (e.g. `"12050.5"`) — metered usage is not rounded to whole cents. Reads as `"0"` when the spend reading is temporarily unavailable.

  - `scope: BetaSpendLimitUserScope or BetaSpendLimitSeatTierScope or BetaSpendLimitRBACGroupScope or 4 more`

    - `BetaSpendLimitUserScope object`

      Scope selecting a single member of the organization.

      - `type: "user"`

        Scope type. Always `user` for this scope.

        default: user

      - `user_id: string`

        Tagged ID of the member the spend limit applies to.

    - `BetaSpendLimitSeatTierScope object`

      - `type: "seat_tier"`

        default: seat_tier

      - `seat_tier: string`

    - `BetaSpendLimitRBACGroupScope object`

      - `type: "rbac_group"`

        default: rbac_group

      - `rbac_group_id: string`

    - `BetaSpendLimitOrganizationServiceScope object`

      - `type: "organization_service"`

        default: organization_service

      - `service: string`

    - `BetaSpendLimitOrganizationScope object`

      - `type: "organization"`

        default: organization

    - `BetaSpendLimitWorkspaceScope object`

      Scope selecting one workspace of a Claude Console organization.

      - `type: "workspace"`

        Scope type. Always `workspace` for this scope.

        default: workspace

      - `workspace_id: string`

        Tagged ID of the workspace the spend limit applies to.

    - `BetaSpendLimitUsageTierScope object`

      Scope of the monthly spend cap Anthropic sets for a Claude Console
      organization from its usage tier, or a higher cap Anthropic granted the
      organization. Read-only; its `created_at` and `updated_at` are the
      organization's creation time, so `amount` can change while `updated_at` stays
      the same.

      - `type: "usage_tier"`

        Scope type. Always `usage_tier` for this scope.

        default: usage_tier

  - `source: BetaSpendLimitUserScope or BetaSpendLimitSeatTierScope or BetaSpendLimitRBACGroupScope or 4 more`

    - `BetaSpendLimitUserScope object`

      Scope selecting a single member of the organization.

    - `BetaSpendLimitSeatTierScope object`

    - `BetaSpendLimitRBACGroupScope object`

    - `BetaSpendLimitOrganizationServiceScope object`

    - `BetaSpendLimitOrganizationScope object`

    - `BetaSpendLimitWorkspaceScope object`

      Scope selecting one workspace of a Claude Console organization.

    - `BetaSpendLimitUsageTierScope object`

      Scope of the monthly spend cap Anthropic sets for a Claude Console
      organization from its usage tier, or a higher cap Anthropic granted the
      organization. Read-only; its `created_at` and `updated_at` are the
      organization's creation time, so `amount` can change while `updated_at` stays
      the same.

  - `spend_limit_id: string`

### Spend Limit Delete Response

- `SpendLimitDeleteResponse object`

  - `type: "spend_limit_deleted"`

    default: spend_limit_deleted

  - `spend_limit_id: string`

    ID of the deleted spend limit.

  - `id: string`

    **Deprecated**: Use `spend_limit_id` instead; `id` always has the same value.

## Errors

### spend_limits_admin_api_writes_not_enabled

HTTP status 403

- `error_code: "spend_limits_admin_api_writes_not_enabled"`

  The organization cannot retrieve, set or delete spend limits with an Admin API credential.

  - `details: BetaSpendLimitsAdminAPIWritesNotEnabledErrorDetails`

    - `error_code: "spend_limits_admin_api_writes_not_enabled"`

## Spend Limits › Effective

### List Effective Spend Limits

**GET** `/v1/organizations/spend_limits/effective`

List each member's effective spend limit and period-to-date spend.

Returns one row per (member, period) the member resolves a spend limit
for, with the `source` scope the spend limit was inherited from.
Paginates by member, so a member's periods never split across pages.
Supported for Claude Enterprise organizations only, not for Claude Console
organizations.

#### Query parameters

- `limit: optional number`

  Maximum number of members per page. A member's period rows never split across pages, so a page may carry more rows than this. Defaults to `20`.

  default: 20, minimum: 1, maximum: 1000

- `page: optional string`

  Opaque cursor from a previous response's `next_page` field.

- `"period[]": optional array of BetaSpendLimitPeriod`

  Restrict the report to these limit periods. Omit to return one row per period each member resolves a spend limit for.

  maxItems: 3

  - `"daily"`

  - `"monthly"`

  - `"weekly"`

- `"user_ids[]": optional array of string`

  Restrict the report to these members, by tagged user ID (`user_...`). At most 100 entries.

  maxItems: 100

#### Headers

- `"anthropic-version": optional string`

  The version of the Claude API you want to use.

  Read more about versioning and our version history [here](https://platform.claude.com/docs/en/api/versioning?sdk=http).

#### Returns

- `data: array of BetaSpendSummary`

  - `actor: BetaSpendLimitUserActor or BetaSpendLimitScopedAPIKeyActor`

    - `BetaSpendLimitUserActor object`

      A user within the organization. `name` and `email_address` are
      null when the underlying account is unavailable or has been deleted;
      `deleted` is true only for deleted accounts.

      - `type: "user_actor"`

        Actor type. Always `user_actor`.

        default: user_actor

      - `deleted: boolean`

        True only when the underlying account has been deleted.

        default: false

      - `email_address: string or null`

        The user's email address. Null when the account is unavailable or has been deleted.

      - `name: string or null`

        The user's current display name. Null when the account is unavailable, has been deleted, or has no name set.

      - `user_id: string`

        Tagged ID of the user.

    - `BetaSpendLimitScopedAPIKeyActor object`

      A scoped Admin API key acting on behalf of the organization.

      - `type: "scoped_api_key_actor"`

        default: scoped_api_key_actor

      - `scoped_api_key_id: string`

  - `amount: string or null`

    Effective limit amount as a non-negative integer decimal string in the minor unit of `currency` (cents for USD). `null` means no limit applies for this row's `period` — each period resolves independently, so another period may still cap this member.

  - `auto_raise: BetaSpendLimitAutoRaise or null`

    The `auto_raise` of the limit that `spend_limit_id` identifies: `null` unless `source` is the member's own per-user limit (type `user`) and that limit has an automatic raise.

    - `expires_at: string`

      RFC 3339 datetime at which the raise expires: the start of the limit's next period. The limit keeps the raised amount until Anthropic reverts it some time later, so this can be in the past.

      format: date-time

    - `reverts_to: BetaSpendLimitAutoRaiseRevertsTo`

      What the revert does: restore the member's earlier per-user amount, or remove this limit so an inherited one applies again.

      - `BetaSpendLimitAutoRaiseRevertsToAmount object`

        The member had a per-user limit before the raise. The revert restores
        this amount.

        - `type: "amount"`

          Always `amount` for this variant.

          default: amount

        - `amount: string`

          The per-user limit the member had before the raise, as a non-negative integer decimal string in the minor unit of the limit's `currency`.

      - `BetaSpendLimitAutoRaiseRevertsToInherited object`

        The member had no per-user limit for this period before the raise. The
        revert removes this limit, and any inherited limit applies again.

        - `type: "inherited"`

          Always `inherited` for this variant.

          default: inherited

    - `spend_limit_increase_request_id: string`

      Tagged ID (`slir_...`) of the spend-limit increase request whose automatic approval set this limit.

  - `currency: string`

    ISO 4217 code of the organization's billing currency; the unit for `amount` and `period_to_date_spend`.

  - `period: BetaSpendLimitPeriod`

    Period this row's effective limit and spend are reported for.

    - `"daily"`

    - `"monthly"`

    - `"weekly"`

  - `period_to_date_spend: string`

    The member's spend so far in the current period, as a non-negative decimal string in the minor unit of `currency` (cents for USD). May carry fractional minor units up to three decimal places (e.g. `"12050.5"`) — metered usage is not rounded to whole cents. Reads as `"0"` when the spend reading is temporarily unavailable.

  - `scope: BetaSpendLimitUserScope or BetaSpendLimitSeatTierScope or BetaSpendLimitRBACGroupScope or 4 more`

    - `BetaSpendLimitUserScope object`

      Scope selecting a single member of the organization.

      - `type: "user"`

        Scope type. Always `user` for this scope.

        default: user

      - `user_id: string`

        Tagged ID of the member the spend limit applies to.

    - `BetaSpendLimitSeatTierScope object`

      - `type: "seat_tier"`

        default: seat_tier

      - `seat_tier: string`

    - `BetaSpendLimitRBACGroupScope object`

      - `type: "rbac_group"`

        default: rbac_group

      - `rbac_group_id: string`

    - `BetaSpendLimitOrganizationServiceScope object`

      - `type: "organization_service"`

        default: organization_service

      - `service: string`

    - `BetaSpendLimitOrganizationScope object`

      - `type: "organization"`

        default: organization

    - `BetaSpendLimitWorkspaceScope object`

      Scope selecting one workspace of a Claude Console organization.

      - `type: "workspace"`

        Scope type. Always `workspace` for this scope.

        default: workspace

      - `workspace_id: string`

        Tagged ID of the workspace the spend limit applies to.

    - `BetaSpendLimitUsageTierScope object`

      Scope of the monthly spend cap Anthropic sets for a Claude Console
      organization from its usage tier, or a higher cap Anthropic granted the
      organization. Read-only; its `created_at` and `updated_at` are the
      organization's creation time, so `amount` can change while `updated_at` stays
      the same.

      - `type: "usage_tier"`

        Scope type. Always `usage_tier` for this scope.

        default: usage_tier

  - `source: BetaSpendLimitUserScope or BetaSpendLimitSeatTierScope or BetaSpendLimitRBACGroupScope or 4 more`

    - `BetaSpendLimitUserScope object`

      Scope selecting a single member of the organization.

    - `BetaSpendLimitSeatTierScope object`

    - `BetaSpendLimitRBACGroupScope object`

    - `BetaSpendLimitOrganizationServiceScope object`

    - `BetaSpendLimitOrganizationScope object`

    - `BetaSpendLimitWorkspaceScope object`

      Scope selecting one workspace of a Claude Console organization.

    - `BetaSpendLimitUsageTierScope object`

      Scope of the monthly spend cap Anthropic sets for a Claude Console
      organization from its usage tier, or a higher cap Anthropic granted the
      organization. Read-only; its `created_at` and `updated_at` are the
      organization's creation time, so `amount` can change while `updated_at` stays
      the same.

  - `spend_limit_id: string`

- `next_page: string or null`

#### Errors

Any method can also return the general [HTTP errors](https://platform.claude.com/docs/en/api/errors?sdk=http).

Each code below is the value of `error.details.error_code` in the response body.

- `organization_type_not_supported` (HTTP status 400)

  The endpoint does not support the organization's type. Each endpoint's description says which organization types it supports.

#### Example

```bash
curl https://api.anthropic.com/v1/organizations/spend_limits/effective \
    -H 'anthropic-version: 2026-10-21' \
    -H "Authorization: Bearer $ANTHROPIC_API_KEY"
```

##### Response (200)

```json
{
  "data": [
    {
      "actor": {
        "deleted": true,
        "email_address": "email_address",
        "name": "name",
        "type": "user_actor",
        "user_id": "user_01WxYzAbCdEfGhJkMnPqRsTu"
      },
      "amount": "50000",
      "auto_raise": {
        "expires_at": "2019-12-27T18:11:19.117Z",
        "reverts_to": {
          "amount": "50000",
          "type": "amount"
        },
        "spend_limit_increase_request_id": "spend_limit_increase_request_id"
      },
      "currency": "USD",
      "period": "daily",
      "period_to_date_spend": "12050.5",
      "scope": {
        "type": "user",
        "user_id": "user_01WxYzAbCdEfGhJkMnPqRsTu"
      },
      "source": {
        "type": "user",
        "user_id": "user_01WxYzAbCdEfGhJkMnPqRsTu"
      },
      "spend_limit_id": "spend_limit_id"
    }
  ],
  "next_page": "next_page"
}
```

## Spend Limits › Increase Requests

### List Spend Limit Increase Requests

**GET** `/v1/organizations/spend_limit_increase_requests`

List spend limit increase requests, most recent first.

Pending requests include a live `spend_summary` for the requester.
Requests whose requester is no longer a member are excluded.

#### Query parameters

- `"actor_ids[]": optional array of string`

  Filter by requester, as `user_...` tagged IDs.

- `limit: optional number`

  default: 20, minimum: 1, maximum: 1000

- `page: optional string`

  Opaque cursor from a previous response's `next_page`.

- `"status[]": optional array of BetaSpendLimitIncreaseRequestStatus`

  Filter by status. Omit to return all.

  - `"approved"`

  - `"denied"`

  - `"pending"`

#### Headers

- `"anthropic-version": optional string`

  The version of the Claude API you want to use.

  Read more about versioning and our version history [here](https://platform.claude.com/docs/en/api/versioning?sdk=http).

#### Returns

- `data: array of BetaSpendLimitIncreaseRequest`

  - `type: "spend_limit_increase_request"`

    default: spend_limit_increase_request

  - `id: string`

  - `actor: BetaSpendLimitIncreaseRequestActor`

    Who submitted the increase request.

    - `BetaSpendLimitUserActor object`

      A user within the organization. `name` and `email_address` are
      null when the underlying account is unavailable or has been deleted;
      `deleted` is true only for deleted accounts.

      - `type: "user_actor"`

        Actor type. Always `user_actor`.

        default: user_actor

      - `deleted: boolean`

        True only when the underlying account has been deleted.

        default: false

      - `email_address: string or null`

        The user's email address. Null when the account is unavailable or has been deleted.

      - `name: string or null`

        The user's current display name. Null when the account is unavailable, has been deleted, or has no name set.

      - `user_id: string`

        Tagged ID of the user.

    - `BetaSpendLimitScopedAPIKeyActor object`

      A scoped Admin API key acting on behalf of the organization.

      - `type: "scoped_api_key_actor"`

        default: scoped_api_key_actor

      - `scoped_api_key_id: string`

  - `created_at: string`

    format: date-time

  - `period: BetaSpendLimitPeriod`

    - `"daily"`

    - `"monthly"`

    - `"weekly"`

  - `resolution: BetaSpendLimitIncreaseRequestResolution or null`

    How the request was resolved, or `null` while it is pending.

    - `BetaSpendLimitIncreaseRequestDecisionResolution object`

      The request was resolved in some way other than automatic approval: an
      approve or deny call to this API, an admin's action in claude.ai, or an
      action by Anthropic.

      - `type: "decision"`

        Always `decision` for this variant.

        default: decision

    - `BetaSpendLimitIncreaseRequestAutoApprovalResolution object`

      The request was approved automatically under the organization's
      auto-approval setting. The member's per-user limit for the request's
      `period` was raised by a fixed amount for the rest of that period. While
      the raise is in place, that limit's `auto_raise` field says when it
      expires.

      - `type: "auto_approval"`

        Always `auto_approval` for this variant.

        default: auto_approval

      - `amount: string`

        The per-user limit the approval set, as a non-negative integer decimal string in the minor unit of `currency`.

      - `currency: string`

        ISO 4217 code of the currency of `amount` and `increase_amount`.

      - `increase_amount: string`

        What the approval added to the limit that stopped the member, as a non-negative integer decimal string in the minor unit of `currency`.

  - `resolved_at: string or null`

    format: date-time

  - `resolved_by: BetaSpendLimitIncreaseRequestResolvedBy or null`

    Who approved or denied the increase request.

    - `BetaSpendLimitUserActor object`

      A user within the organization. `name` and `email_address` are
      null when the underlying account is unavailable or has been deleted;
      `deleted` is true only for deleted accounts.

    - `BetaSpendLimitScopedAPIKeyActor object`

      A scoped Admin API key acting on behalf of the organization.

  - `spend_summary: BetaSpendSummary or null`

    Per-member effective-limit report row (`GET /spend_limits/effective`).

    - `actor: BetaSpendLimitUserActor or BetaSpendLimitScopedAPIKeyActor`

      - `BetaSpendLimitUserActor object`

        A user within the organization. `name` and `email_address` are
        null when the underlying account is unavailable or has been deleted;
        `deleted` is true only for deleted accounts.

      - `BetaSpendLimitScopedAPIKeyActor object`

        A scoped Admin API key acting on behalf of the organization.

    - `amount: string or null`

      Effective limit amount as a non-negative integer decimal string in the minor unit of `currency` (cents for USD). `null` means no limit applies for this row's `period` — each period resolves independently, so another period may still cap this member.

    - `auto_raise: BetaSpendLimitAutoRaise or null`

      The `auto_raise` of the limit that `spend_limit_id` identifies: `null` unless `source` is the member's own per-user limit (type `user`) and that limit has an automatic raise.

      - `expires_at: string`

        RFC 3339 datetime at which the raise expires: the start of the limit's next period. The limit keeps the raised amount until Anthropic reverts it some time later, so this can be in the past.

        format: date-time

      - `reverts_to: BetaSpendLimitAutoRaiseRevertsTo`

        What the revert does: restore the member's earlier per-user amount, or remove this limit so an inherited one applies again.

        - `BetaSpendLimitAutoRaiseRevertsToAmount object`

          The member had a per-user limit before the raise. The revert restores
          this amount.

          - `type: "amount"`

            Always `amount` for this variant.

            default: amount

          - `amount: string`

            The per-user limit the member had before the raise, as a non-negative integer decimal string in the minor unit of the limit's `currency`.

        - `BetaSpendLimitAutoRaiseRevertsToInherited object`

          The member had no per-user limit for this period before the raise. The
          revert removes this limit, and any inherited limit applies again.

          - `type: "inherited"`

            Always `inherited` for this variant.

            default: inherited

      - `spend_limit_increase_request_id: string`

        Tagged ID (`slir_...`) of the spend-limit increase request whose automatic approval set this limit.

    - `currency: string`

      ISO 4217 code of the organization's billing currency; the unit for `amount` and `period_to_date_spend`.

    - `period: BetaSpendLimitPeriod`

      Period this row's effective limit and spend are reported for.

    - `period_to_date_spend: string`

      The member's spend so far in the current period, as a non-negative decimal string in the minor unit of `currency` (cents for USD). May carry fractional minor units up to three decimal places (e.g. `"12050.5"`) — metered usage is not rounded to whole cents. Reads as `"0"` when the spend reading is temporarily unavailable.

    - `scope: BetaSpendLimitUserScope or BetaSpendLimitSeatTierScope or BetaSpendLimitRBACGroupScope or 4 more`

      - `BetaSpendLimitUserScope object`

        Scope selecting a single member of the organization.

        - `type: "user"`

          Scope type. Always `user` for this scope.

          default: user

        - `user_id: string`

          Tagged ID of the member the spend limit applies to.

      - `BetaSpendLimitSeatTierScope object`

        - `type: "seat_tier"`

          default: seat_tier

        - `seat_tier: string`

      - `BetaSpendLimitRBACGroupScope object`

        - `type: "rbac_group"`

          default: rbac_group

        - `rbac_group_id: string`

      - `BetaSpendLimitOrganizationServiceScope object`

        - `type: "organization_service"`

          default: organization_service

        - `service: string`

      - `BetaSpendLimitOrganizationScope object`

        - `type: "organization"`

          default: organization

      - `BetaSpendLimitWorkspaceScope object`

        Scope selecting one workspace of a Claude Console organization.

        - `type: "workspace"`

          Scope type. Always `workspace` for this scope.

          default: workspace

        - `workspace_id: string`

          Tagged ID of the workspace the spend limit applies to.

      - `BetaSpendLimitUsageTierScope object`

        Scope of the monthly spend cap Anthropic sets for a Claude Console
        organization from its usage tier, or a higher cap Anthropic granted the
        organization. Read-only; its `created_at` and `updated_at` are the
        organization's creation time, so `amount` can change while `updated_at` stays
        the same.

        - `type: "usage_tier"`

          Scope type. Always `usage_tier` for this scope.

          default: usage_tier

    - `source: BetaSpendLimitUserScope or BetaSpendLimitSeatTierScope or BetaSpendLimitRBACGroupScope or 4 more`

      - `BetaSpendLimitUserScope object`

        Scope selecting a single member of the organization.

      - `BetaSpendLimitSeatTierScope object`

      - `BetaSpendLimitRBACGroupScope object`

      - `BetaSpendLimitOrganizationServiceScope object`

      - `BetaSpendLimitOrganizationScope object`

      - `BetaSpendLimitWorkspaceScope object`

        Scope selecting one workspace of a Claude Console organization.

      - `BetaSpendLimitUsageTierScope object`

        Scope of the monthly spend cap Anthropic sets for a Claude Console
        organization from its usage tier, or a higher cap Anthropic granted the
        organization. Read-only; its `created_at` and `updated_at` are the
        organization's creation time, so `amount` can change while `updated_at` stays
        the same.

    - `spend_limit_id: string`

  - `status: BetaSpendLimitIncreaseRequestStatus`

    - `"approved"`

    - `"denied"`

    - `"pending"`

- `next_page: string or null`

#### Example

```bash
curl https://api.anthropic.com/v1/organizations/spend_limit_increase_requests \
    -H 'anthropic-version: 2026-10-21' \
    -H "Authorization: Bearer $ANTHROPIC_API_KEY"
```

##### Response (200)

```json
{
  "data": [
    {
      "id": "id",
      "actor": {
        "deleted": true,
        "email_address": "email_address",
        "name": "name",
        "type": "user_actor",
        "user_id": "user_01WxYzAbCdEfGhJkMnPqRsTu"
      },
      "created_at": "2019-12-27T18:11:19.117Z",
      "period": "daily",
      "resolution": {
        "type": "decision"
      },
      "resolved_at": "2019-12-27T18:11:19.117Z",
      "resolved_by": {
        "deleted": true,
        "email_address": "email_address",
        "name": "name",
        "type": "user_actor",
        "user_id": "user_01WxYzAbCdEfGhJkMnPqRsTu"
      },
      "spend_summary": {
        "actor": {
          "deleted": true,
          "email_address": "email_address",
          "name": "name",
          "type": "user_actor",
          "user_id": "user_01WxYzAbCdEfGhJkMnPqRsTu"
        },
        "amount": "50000",
        "auto_raise": {
          "expires_at": "2019-12-27T18:11:19.117Z",
          "reverts_to": {
            "amount": "50000",
            "type": "amount"
          },
          "spend_limit_increase_request_id": "spend_limit_increase_request_id"
        },
        "currency": "USD",
        "period": "daily",
        "period_to_date_spend": "12050.5",
        "scope": {
          "type": "user",
          "user_id": "user_01WxYzAbCdEfGhJkMnPqRsTu"
        },
        "source": {
          "type": "user",
          "user_id": "user_01WxYzAbCdEfGhJkMnPqRsTu"
        },
        "spend_limit_id": "spend_limit_id"
      },
      "status": "approved",
      "type": "spend_limit_increase_request"
    }
  ],
  "next_page": "next_page"
}
```

### Get Spend Limit Increase Request

**GET** `/v1/organizations/spend_limit_increase_requests/{spend_limit_increase_request_id}`

Retrieve a spend limit increase request.

While `pending`, the response includes a live `spend_summary` for the
requester at the request's period.

#### Path parameters

- `spend_limit_increase_request_id: string`

  ID of the spend limit increase request.

#### Headers

- `"anthropic-version": optional string`

  The version of the Claude API you want to use.

  Read more about versioning and our version history [here](https://platform.claude.com/docs/en/api/versioning?sdk=http).

#### Returns

- `BetaSpendLimitIncreaseRequest object`

  - `type: "spend_limit_increase_request"`

    default: spend_limit_increase_request

  - `id: string`

  - `actor: BetaSpendLimitIncreaseRequestActor`

    Who submitted the increase request.

    - `BetaSpendLimitUserActor object`

      A user within the organization. `name` and `email_address` are
      null when the underlying account is unavailable or has been deleted;
      `deleted` is true only for deleted accounts.

      - `type: "user_actor"`

        Actor type. Always `user_actor`.

        default: user_actor

      - `deleted: boolean`

        True only when the underlying account has been deleted.

        default: false

      - `email_address: string or null`

        The user's email address. Null when the account is unavailable or has been deleted.

      - `name: string or null`

        The user's current display name. Null when the account is unavailable, has been deleted, or has no name set.

      - `user_id: string`

        Tagged ID of the user.

    - `BetaSpendLimitScopedAPIKeyActor object`

      A scoped Admin API key acting on behalf of the organization.

      - `type: "scoped_api_key_actor"`

        default: scoped_api_key_actor

      - `scoped_api_key_id: string`

  - `created_at: string`

    format: date-time

  - `period: BetaSpendLimitPeriod`

    - `"daily"`

    - `"monthly"`

    - `"weekly"`

  - `resolution: BetaSpendLimitIncreaseRequestResolution or null`

    How the request was resolved, or `null` while it is pending.

    - `BetaSpendLimitIncreaseRequestDecisionResolution object`

      The request was resolved in some way other than automatic approval: an
      approve or deny call to this API, an admin's action in claude.ai, or an
      action by Anthropic.

      - `type: "decision"`

        Always `decision` for this variant.

        default: decision

    - `BetaSpendLimitIncreaseRequestAutoApprovalResolution object`

      The request was approved automatically under the organization's
      auto-approval setting. The member's per-user limit for the request's
      `period` was raised by a fixed amount for the rest of that period. While
      the raise is in place, that limit's `auto_raise` field says when it
      expires.

      - `type: "auto_approval"`

        Always `auto_approval` for this variant.

        default: auto_approval

      - `amount: string`

        The per-user limit the approval set, as a non-negative integer decimal string in the minor unit of `currency`.

      - `currency: string`

        ISO 4217 code of the currency of `amount` and `increase_amount`.

      - `increase_amount: string`

        What the approval added to the limit that stopped the member, as a non-negative integer decimal string in the minor unit of `currency`.

  - `resolved_at: string or null`

    format: date-time

  - `resolved_by: BetaSpendLimitIncreaseRequestResolvedBy or null`

    Who approved or denied the increase request.

    - `BetaSpendLimitUserActor object`

      A user within the organization. `name` and `email_address` are
      null when the underlying account is unavailable or has been deleted;
      `deleted` is true only for deleted accounts.

    - `BetaSpendLimitScopedAPIKeyActor object`

      A scoped Admin API key acting on behalf of the organization.

  - `spend_summary: BetaSpendSummary or null`

    Per-member effective-limit report row (`GET /spend_limits/effective`).

    - `actor: BetaSpendLimitUserActor or BetaSpendLimitScopedAPIKeyActor`

      - `BetaSpendLimitUserActor object`

        A user within the organization. `name` and `email_address` are
        null when the underlying account is unavailable or has been deleted;
        `deleted` is true only for deleted accounts.

      - `BetaSpendLimitScopedAPIKeyActor object`

        A scoped Admin API key acting on behalf of the organization.

    - `amount: string or null`

      Effective limit amount as a non-negative integer decimal string in the minor unit of `currency` (cents for USD). `null` means no limit applies for this row's `period` — each period resolves independently, so another period may still cap this member.

    - `auto_raise: BetaSpendLimitAutoRaise or null`

      The `auto_raise` of the limit that `spend_limit_id` identifies: `null` unless `source` is the member's own per-user limit (type `user`) and that limit has an automatic raise.

      - `expires_at: string`

        RFC 3339 datetime at which the raise expires: the start of the limit's next period. The limit keeps the raised amount until Anthropic reverts it some time later, so this can be in the past.

        format: date-time

      - `reverts_to: BetaSpendLimitAutoRaiseRevertsTo`

        What the revert does: restore the member's earlier per-user amount, or remove this limit so an inherited one applies again.

        - `BetaSpendLimitAutoRaiseRevertsToAmount object`

          The member had a per-user limit before the raise. The revert restores
          this amount.

          - `type: "amount"`

            Always `amount` for this variant.

            default: amount

          - `amount: string`

            The per-user limit the member had before the raise, as a non-negative integer decimal string in the minor unit of the limit's `currency`.

        - `BetaSpendLimitAutoRaiseRevertsToInherited object`

          The member had no per-user limit for this period before the raise. The
          revert removes this limit, and any inherited limit applies again.

          - `type: "inherited"`

            Always `inherited` for this variant.

            default: inherited

      - `spend_limit_increase_request_id: string`

        Tagged ID (`slir_...`) of the spend-limit increase request whose automatic approval set this limit.

    - `currency: string`

      ISO 4217 code of the organization's billing currency; the unit for `amount` and `period_to_date_spend`.

    - `period: BetaSpendLimitPeriod`

      Period this row's effective limit and spend are reported for.

    - `period_to_date_spend: string`

      The member's spend so far in the current period, as a non-negative decimal string in the minor unit of `currency` (cents for USD). May carry fractional minor units up to three decimal places (e.g. `"12050.5"`) — metered usage is not rounded to whole cents. Reads as `"0"` when the spend reading is temporarily unavailable.

    - `scope: BetaSpendLimitUserScope or BetaSpendLimitSeatTierScope or BetaSpendLimitRBACGroupScope or 4 more`

      - `BetaSpendLimitUserScope object`

        Scope selecting a single member of the organization.

        - `type: "user"`

          Scope type. Always `user` for this scope.

          default: user

        - `user_id: string`

          Tagged ID of the member the spend limit applies to.

      - `BetaSpendLimitSeatTierScope object`

        - `type: "seat_tier"`

          default: seat_tier

        - `seat_tier: string`

      - `BetaSpendLimitRBACGroupScope object`

        - `type: "rbac_group"`

          default: rbac_group

        - `rbac_group_id: string`

      - `BetaSpendLimitOrganizationServiceScope object`

        - `type: "organization_service"`

          default: organization_service

        - `service: string`

      - `BetaSpendLimitOrganizationScope object`

        - `type: "organization"`

          default: organization

      - `BetaSpendLimitWorkspaceScope object`

        Scope selecting one workspace of a Claude Console organization.

        - `type: "workspace"`

          Scope type. Always `workspace` for this scope.

          default: workspace

        - `workspace_id: string`

          Tagged ID of the workspace the spend limit applies to.

      - `BetaSpendLimitUsageTierScope object`

        Scope of the monthly spend cap Anthropic sets for a Claude Console
        organization from its usage tier, or a higher cap Anthropic granted the
        organization. Read-only; its `created_at` and `updated_at` are the
        organization's creation time, so `amount` can change while `updated_at` stays
        the same.

        - `type: "usage_tier"`

          Scope type. Always `usage_tier` for this scope.

          default: usage_tier

    - `source: BetaSpendLimitUserScope or BetaSpendLimitSeatTierScope or BetaSpendLimitRBACGroupScope or 4 more`

      - `BetaSpendLimitUserScope object`

        Scope selecting a single member of the organization.

      - `BetaSpendLimitSeatTierScope object`

      - `BetaSpendLimitRBACGroupScope object`

      - `BetaSpendLimitOrganizationServiceScope object`

      - `BetaSpendLimitOrganizationScope object`

      - `BetaSpendLimitWorkspaceScope object`

        Scope selecting one workspace of a Claude Console organization.

      - `BetaSpendLimitUsageTierScope object`

        Scope of the monthly spend cap Anthropic sets for a Claude Console
        organization from its usage tier, or a higher cap Anthropic granted the
        organization. Read-only; its `created_at` and `updated_at` are the
        organization's creation time, so `amount` can change while `updated_at` stays
        the same.

    - `spend_limit_id: string`

  - `status: BetaSpendLimitIncreaseRequestStatus`

    - `"approved"`

    - `"denied"`

    - `"pending"`

#### Example

```bash
curl https://api.anthropic.com/v1/organizations/spend_limit_increase_requests/$SPEND_LIMIT_INCREASE_REQUEST_ID \
    -H 'anthropic-version: 2026-10-21' \
    -H "Authorization: Bearer $ANTHROPIC_API_KEY"
```

##### Response (200)

```json
{
  "id": "id",
  "actor": {
    "deleted": true,
    "email_address": "email_address",
    "name": "name",
    "type": "user_actor",
    "user_id": "user_01WxYzAbCdEfGhJkMnPqRsTu"
  },
  "created_at": "2019-12-27T18:11:19.117Z",
  "period": "daily",
  "resolution": {
    "type": "decision"
  },
  "resolved_at": "2019-12-27T18:11:19.117Z",
  "resolved_by": {
    "deleted": true,
    "email_address": "email_address",
    "name": "name",
    "type": "user_actor",
    "user_id": "user_01WxYzAbCdEfGhJkMnPqRsTu"
  },
  "spend_summary": {
    "actor": {
      "deleted": true,
      "email_address": "email_address",
      "name": "name",
      "type": "user_actor",
      "user_id": "user_01WxYzAbCdEfGhJkMnPqRsTu"
    },
    "amount": "50000",
    "auto_raise": {
      "expires_at": "2019-12-27T18:11:19.117Z",
      "reverts_to": {
        "amount": "50000",
        "type": "amount"
      },
      "spend_limit_increase_request_id": "spend_limit_increase_request_id"
    },
    "currency": "USD",
    "period": "daily",
    "period_to_date_spend": "12050.5",
    "scope": {
      "type": "user",
      "user_id": "user_01WxYzAbCdEfGhJkMnPqRsTu"
    },
    "source": {
      "type": "user",
      "user_id": "user_01WxYzAbCdEfGhJkMnPqRsTu"
    },
    "spend_limit_id": "spend_limit_id"
  },
  "status": "approved",
  "type": "spend_limit_increase_request"
}
```

### Approve Spend Limit Increase Request

**POST** `/v1/organizations/spend_limit_increase_requests/{spend_limit_increase_request_id}/approve`

Approve a pending spend limit increase request.

Writes a per-user spend limit at `amount` for the requester and
transitions the request to `approved`. `period` defaults to the period
the member was blocked on. Anthropic emails the requester unless
`suppress_notification` is set.

#### Path parameters

- `spend_limit_increase_request_id: string`

  ID of the spend limit increase request.

#### Headers

- `"anthropic-version": optional string`

  The version of the Claude API you want to use.

  Read more about versioning and our version history [here](https://platform.claude.com/docs/en/api/versioning?sdk=http).

#### Body parameters

- `amount: string`

  New per-user spend limit as a non-negative integer decimal string (minor units).

- `period: optional BetaSpendLimitPeriod or null`

  - `"daily"`

  - `"monthly"`

  - `"weekly"`

- `suppress_notification: optional boolean`

#### Returns

- `type: "spend_limit_increase_request"`

  default: spend_limit_increase_request

- `id: string`

- `actor: BetaSpendLimitIncreaseRequestActor`

  Who submitted the increase request.

  - `BetaSpendLimitUserActor object`

    A user within the organization. `name` and `email_address` are
    null when the underlying account is unavailable or has been deleted;
    `deleted` is true only for deleted accounts.

    - `type: "user_actor"`

      Actor type. Always `user_actor`.

      default: user_actor

    - `deleted: boolean`

      True only when the underlying account has been deleted.

      default: false

    - `email_address: string or null`

      The user's email address. Null when the account is unavailable or has been deleted.

    - `name: string or null`

      The user's current display name. Null when the account is unavailable, has been deleted, or has no name set.

    - `user_id: string`

      Tagged ID of the user.

  - `BetaSpendLimitScopedAPIKeyActor object`

    A scoped Admin API key acting on behalf of the organization.

    - `type: "scoped_api_key_actor"`

      default: scoped_api_key_actor

    - `scoped_api_key_id: string`

- `created_at: string`

  format: date-time

- `period: BetaSpendLimitPeriod`

  - `"daily"`

  - `"monthly"`

  - `"weekly"`

- `resolution: BetaSpendLimitIncreaseRequestResolution or null`

  How the request was resolved, or `null` while it is pending.

  - `BetaSpendLimitIncreaseRequestDecisionResolution object`

    The request was resolved in some way other than automatic approval: an
    approve or deny call to this API, an admin's action in claude.ai, or an
    action by Anthropic.

    - `type: "decision"`

      Always `decision` for this variant.

      default: decision

  - `BetaSpendLimitIncreaseRequestAutoApprovalResolution object`

    The request was approved automatically under the organization's
    auto-approval setting. The member's per-user limit for the request's
    `period` was raised by a fixed amount for the rest of that period. While
    the raise is in place, that limit's `auto_raise` field says when it
    expires.

    - `type: "auto_approval"`

      Always `auto_approval` for this variant.

      default: auto_approval

    - `amount: string`

      The per-user limit the approval set, as a non-negative integer decimal string in the minor unit of `currency`.

    - `currency: string`

      ISO 4217 code of the currency of `amount` and `increase_amount`.

    - `increase_amount: string`

      What the approval added to the limit that stopped the member, as a non-negative integer decimal string in the minor unit of `currency`.

- `resolved_at: string or null`

  format: date-time

- `resolved_by: BetaSpendLimitIncreaseRequestResolvedBy or null`

  Who approved or denied the increase request.

  - `BetaSpendLimitUserActor object`

    A user within the organization. `name` and `email_address` are
    null when the underlying account is unavailable or has been deleted;
    `deleted` is true only for deleted accounts.

  - `BetaSpendLimitScopedAPIKeyActor object`

    A scoped Admin API key acting on behalf of the organization.

- `spend_limit: BetaSpendLimit or null`

  A configured spend limit: a cap on metered spend for one scope and period.

  - `type: "spend_limit"`

    Object type. Always `spend_limit`.

    default: spend_limit

  - `id: string`

    Unique tagged ID of the spend limit (`spl_...`).

  - `amount: string or null`

    Limit amount as a non-negative integer decimal string in the minor unit of `currency` (cents for USD): "50000" is $500.00. `null` means no numeric cap is configured at this scope — see the effective report for whether a limit applies.

  - `auto_raise: BetaSpendLimitAutoRaise or null`

    Read-only. The automatic raise on this limit, or `null` if it has none. Only a Claude Enterprise member's per-user limit can have one. The raise is set when the member's spend-limit increase request is approved automatically, and Anthropic reverts the limit some time after the raise's `expires_at`. Setting the limit to a different amount before the revert, through this API or in claude.ai, ends the raise for good: this field becomes `null` and the limit is not reverted, even if a later write sets the raised amount again. Setting the same amount leaves the raise in place, and the limit still reverts. A later period's automatic approval can start a new raise on the same limit.

    - `expires_at: string`

      RFC 3339 datetime at which the raise expires: the start of the limit's next period. The limit keeps the raised amount until Anthropic reverts it some time later, so this can be in the past.

      format: date-time

    - `reverts_to: BetaSpendLimitAutoRaiseRevertsTo`

      What the revert does: restore the member's earlier per-user amount, or remove this limit so an inherited one applies again.

      - `BetaSpendLimitAutoRaiseRevertsToAmount object`

        The member had a per-user limit before the raise. The revert restores
        this amount.

        - `type: "amount"`

          Always `amount` for this variant.

          default: amount

        - `amount: string`

          The per-user limit the member had before the raise, as a non-negative integer decimal string in the minor unit of the limit's `currency`.

      - `BetaSpendLimitAutoRaiseRevertsToInherited object`

        The member had no per-user limit for this period before the raise. The
        revert removes this limit, and any inherited limit applies again.

        - `type: "inherited"`

          Always `inherited` for this variant.

          default: inherited

    - `spend_limit_increase_request_id: string`

      Tagged ID (`slir_...`) of the spend-limit increase request whose automatic approval set this limit.

  - `created_at: string`

    RFC 3339 datetime at which the spend limit was created.

    format: date-time

  - `currency: string`

    ISO 4217 code of the organization's billing currency; the unit for `amount`.

  - `is_enabled: boolean`

    Read-only. `false` when extra usage is switched off for this organization (`organization` limit); `amount` is kept and applies again when it's switched back on. Always `true` for other limits.

  - `period: BetaSpendLimitPeriod`

    Length of the window the limit resets over. `amount` caps spend within each period.

  - `scope: BetaSpendLimitUserScope or BetaSpendLimitSeatTierScope or BetaSpendLimitRBACGroupScope or 4 more`

    What the limit applies to. A tagged union on `type`; each variant carries the identifier for its scope.

    - `BetaSpendLimitUserScope object`

      Scope selecting a single member of the organization.

      - `type: "user"`

        Scope type. Always `user` for this scope.

        default: user

      - `user_id: string`

        Tagged ID of the member the spend limit applies to.

    - `BetaSpendLimitSeatTierScope object`

      - `type: "seat_tier"`

        default: seat_tier

      - `seat_tier: string`

    - `BetaSpendLimitRBACGroupScope object`

      - `type: "rbac_group"`

        default: rbac_group

      - `rbac_group_id: string`

    - `BetaSpendLimitOrganizationServiceScope object`

      - `type: "organization_service"`

        default: organization_service

      - `service: string`

    - `BetaSpendLimitOrganizationScope object`

      - `type: "organization"`

        default: organization

    - `BetaSpendLimitWorkspaceScope object`

      Scope selecting one workspace of a Claude Console organization.

      - `type: "workspace"`

        Scope type. Always `workspace` for this scope.

        default: workspace

      - `workspace_id: string`

        Tagged ID of the workspace the spend limit applies to.

    - `BetaSpendLimitUsageTierScope object`

      Scope of the monthly spend cap Anthropic sets for a Claude Console
      organization from its usage tier, or a higher cap Anthropic granted the
      organization. Read-only; its `created_at` and `updated_at` are the
      organization's creation time, so `amount` can change while `updated_at` stays
      the same.

      - `type: "usage_tier"`

        Scope type. Always `usage_tier` for this scope.

        default: usage_tier

  - `updated_at: string`

    RFC 3339 datetime at which the spend limit was last modified.

    format: date-time

- `spend_summary: BetaSpendSummary or null`

  Per-member effective-limit report row (`GET /spend_limits/effective`).

  - `actor: BetaSpendLimitUserActor or BetaSpendLimitScopedAPIKeyActor`

    - `BetaSpendLimitUserActor object`

      A user within the organization. `name` and `email_address` are
      null when the underlying account is unavailable or has been deleted;
      `deleted` is true only for deleted accounts.

    - `BetaSpendLimitScopedAPIKeyActor object`

      A scoped Admin API key acting on behalf of the organization.

  - `amount: string or null`

    Effective limit amount as a non-negative integer decimal string in the minor unit of `currency` (cents for USD). `null` means no limit applies for this row's `period` — each period resolves independently, so another period may still cap this member.

  - `auto_raise: BetaSpendLimitAutoRaise or null`

    The `auto_raise` of the limit that `spend_limit_id` identifies: `null` unless `source` is the member's own per-user limit (type `user`) and that limit has an automatic raise.

  - `currency: string`

    ISO 4217 code of the organization's billing currency; the unit for `amount` and `period_to_date_spend`.

  - `period: BetaSpendLimitPeriod`

    Period this row's effective limit and spend are reported for.

  - `period_to_date_spend: string`

    The member's spend so far in the current period, as a non-negative decimal string in the minor unit of `currency` (cents for USD). May carry fractional minor units up to three decimal places (e.g. `"12050.5"`) — metered usage is not rounded to whole cents. Reads as `"0"` when the spend reading is temporarily unavailable.

  - `scope: BetaSpendLimitUserScope or BetaSpendLimitSeatTierScope or BetaSpendLimitRBACGroupScope or 4 more`

    - `BetaSpendLimitUserScope object`

      Scope selecting a single member of the organization.

    - `BetaSpendLimitSeatTierScope object`

    - `BetaSpendLimitRBACGroupScope object`

    - `BetaSpendLimitOrganizationServiceScope object`

    - `BetaSpendLimitOrganizationScope object`

    - `BetaSpendLimitWorkspaceScope object`

      Scope selecting one workspace of a Claude Console organization.

    - `BetaSpendLimitUsageTierScope object`

      Scope of the monthly spend cap Anthropic sets for a Claude Console
      organization from its usage tier, or a higher cap Anthropic granted the
      organization. Read-only; its `created_at` and `updated_at` are the
      organization's creation time, so `amount` can change while `updated_at` stays
      the same.

  - `source: BetaSpendLimitUserScope or BetaSpendLimitSeatTierScope or BetaSpendLimitRBACGroupScope or 4 more`

    - `BetaSpendLimitUserScope object`

      Scope selecting a single member of the organization.

    - `BetaSpendLimitSeatTierScope object`

    - `BetaSpendLimitRBACGroupScope object`

    - `BetaSpendLimitOrganizationServiceScope object`

    - `BetaSpendLimitOrganizationScope object`

    - `BetaSpendLimitWorkspaceScope object`

      Scope selecting one workspace of a Claude Console organization.

    - `BetaSpendLimitUsageTierScope object`

      Scope of the monthly spend cap Anthropic sets for a Claude Console
      organization from its usage tier, or a higher cap Anthropic granted the
      organization. Read-only; its `created_at` and `updated_at` are the
      organization's creation time, so `amount` can change while `updated_at` stays
      the same.

  - `spend_limit_id: string`

- `status: BetaSpendLimitIncreaseRequestStatus`

  - `"approved"`

  - `"denied"`

  - `"pending"`

#### Errors

Any method can also return the general [HTTP errors](https://platform.claude.com/docs/en/api/errors?sdk=http).

Each code below is the value of `error.details.error_code` in the response body.

- `sandbox_egress_restricted` (HTTP status 403)

  The request came from a Claude sandbox with restricted network access, which is not allowed to make this request. Send it from outside the sandbox, or from a sandbox with unrestricted network access.

#### Example

```bash
curl https://api.anthropic.com/v1/organizations/spend_limit_increase_requests/$SPEND_LIMIT_INCREASE_REQUEST_ID/approve \
    -H 'Content-Type: application/json' \
    -H 'anthropic-version: 2026-10-21' \
    -H "Authorization: Bearer $ANTHROPIC_API_KEY" \
    -d '{
          "amount": "50000",
          "period": "monthly"
        }'
```

##### Response (200)

```json
{
  "id": "id",
  "actor": {
    "deleted": true,
    "email_address": "email_address",
    "name": "name",
    "type": "user_actor",
    "user_id": "user_01WxYzAbCdEfGhJkMnPqRsTu"
  },
  "created_at": "2019-12-27T18:11:19.117Z",
  "period": "daily",
  "resolution": {
    "type": "decision"
  },
  "resolved_at": "2019-12-27T18:11:19.117Z",
  "resolved_by": {
    "deleted": true,
    "email_address": "email_address",
    "name": "name",
    "type": "user_actor",
    "user_id": "user_01WxYzAbCdEfGhJkMnPqRsTu"
  },
  "spend_limit": {
    "id": "id",
    "amount": "50000",
    "auto_raise": {
      "expires_at": "2019-12-27T18:11:19.117Z",
      "reverts_to": {
        "amount": "50000",
        "type": "amount"
      },
      "spend_limit_increase_request_id": "spend_limit_increase_request_id"
    },
    "created_at": "2019-12-27T18:11:19.117Z",
    "currency": "USD",
    "is_enabled": true,
    "period": "daily",
    "scope": {
      "type": "user",
      "user_id": "user_01WxYzAbCdEfGhJkMnPqRsTu"
    },
    "type": "spend_limit",
    "updated_at": "2019-12-27T18:11:19.117Z"
  },
  "spend_summary": {
    "actor": {
      "deleted": true,
      "email_address": "email_address",
      "name": "name",
      "type": "user_actor",
      "user_id": "user_01WxYzAbCdEfGhJkMnPqRsTu"
    },
    "amount": "50000",
    "auto_raise": {
      "expires_at": "2019-12-27T18:11:19.117Z",
      "reverts_to": {
        "amount": "50000",
        "type": "amount"
      },
      "spend_limit_increase_request_id": "spend_limit_increase_request_id"
    },
    "currency": "USD",
    "period": "daily",
    "period_to_date_spend": "12050.5",
    "scope": {
      "type": "user",
      "user_id": "user_01WxYzAbCdEfGhJkMnPqRsTu"
    },
    "source": {
      "type": "user",
      "user_id": "user_01WxYzAbCdEfGhJkMnPqRsTu"
    },
    "spend_limit_id": "spend_limit_id"
  },
  "status": "approved",
  "type": "spend_limit_increase_request"
}
```

### Deny Spend Limit Increase Request

**POST** `/v1/organizations/spend_limit_increase_requests/{spend_limit_increase_request_id}/deny`

Deny a pending spend limit increase request.

Idempotent on `denied`; denying an already-`approved` request returns
400. Anthropic emails the requester unless `suppress_notification` is set.

#### Path parameters

- `spend_limit_increase_request_id: string`

  ID of the spend limit increase request.

#### Headers

- `"anthropic-version": optional string`

  The version of the Claude API you want to use.

  Read more about versioning and our version history [here](https://platform.claude.com/docs/en/api/versioning?sdk=http).

#### Body parameters

- `suppress_notification: optional boolean`

#### Returns

- `BetaSpendLimitIncreaseRequest object`

  - `type: "spend_limit_increase_request"`

    default: spend_limit_increase_request

  - `id: string`

  - `actor: BetaSpendLimitIncreaseRequestActor`

    Who submitted the increase request.

    - `BetaSpendLimitUserActor object`

      A user within the organization. `name` and `email_address` are
      null when the underlying account is unavailable or has been deleted;
      `deleted` is true only for deleted accounts.

      - `type: "user_actor"`

        Actor type. Always `user_actor`.

        default: user_actor

      - `deleted: boolean`

        True only when the underlying account has been deleted.

        default: false

      - `email_address: string or null`

        The user's email address. Null when the account is unavailable or has been deleted.

      - `name: string or null`

        The user's current display name. Null when the account is unavailable, has been deleted, or has no name set.

      - `user_id: string`

        Tagged ID of the user.

    - `BetaSpendLimitScopedAPIKeyActor object`

      A scoped Admin API key acting on behalf of the organization.

      - `type: "scoped_api_key_actor"`

        default: scoped_api_key_actor

      - `scoped_api_key_id: string`

  - `created_at: string`

    format: date-time

  - `period: BetaSpendLimitPeriod`

    - `"daily"`

    - `"monthly"`

    - `"weekly"`

  - `resolution: BetaSpendLimitIncreaseRequestResolution or null`

    How the request was resolved, or `null` while it is pending.

    - `BetaSpendLimitIncreaseRequestDecisionResolution object`

      The request was resolved in some way other than automatic approval: an
      approve or deny call to this API, an admin's action in claude.ai, or an
      action by Anthropic.

      - `type: "decision"`

        Always `decision` for this variant.

        default: decision

    - `BetaSpendLimitIncreaseRequestAutoApprovalResolution object`

      The request was approved automatically under the organization's
      auto-approval setting. The member's per-user limit for the request's
      `period` was raised by a fixed amount for the rest of that period. While
      the raise is in place, that limit's `auto_raise` field says when it
      expires.

      - `type: "auto_approval"`

        Always `auto_approval` for this variant.

        default: auto_approval

      - `amount: string`

        The per-user limit the approval set, as a non-negative integer decimal string in the minor unit of `currency`.

      - `currency: string`

        ISO 4217 code of the currency of `amount` and `increase_amount`.

      - `increase_amount: string`

        What the approval added to the limit that stopped the member, as a non-negative integer decimal string in the minor unit of `currency`.

  - `resolved_at: string or null`

    format: date-time

  - `resolved_by: BetaSpendLimitIncreaseRequestResolvedBy or null`

    Who approved or denied the increase request.

    - `BetaSpendLimitUserActor object`

      A user within the organization. `name` and `email_address` are
      null when the underlying account is unavailable or has been deleted;
      `deleted` is true only for deleted accounts.

    - `BetaSpendLimitScopedAPIKeyActor object`

      A scoped Admin API key acting on behalf of the organization.

  - `spend_summary: BetaSpendSummary or null`

    Per-member effective-limit report row (`GET /spend_limits/effective`).

    - `actor: BetaSpendLimitUserActor or BetaSpendLimitScopedAPIKeyActor`

      - `BetaSpendLimitUserActor object`

        A user within the organization. `name` and `email_address` are
        null when the underlying account is unavailable or has been deleted;
        `deleted` is true only for deleted accounts.

      - `BetaSpendLimitScopedAPIKeyActor object`

        A scoped Admin API key acting on behalf of the organization.

    - `amount: string or null`

      Effective limit amount as a non-negative integer decimal string in the minor unit of `currency` (cents for USD). `null` means no limit applies for this row's `period` — each period resolves independently, so another period may still cap this member.

    - `auto_raise: BetaSpendLimitAutoRaise or null`

      The `auto_raise` of the limit that `spend_limit_id` identifies: `null` unless `source` is the member's own per-user limit (type `user`) and that limit has an automatic raise.

      - `expires_at: string`

        RFC 3339 datetime at which the raise expires: the start of the limit's next period. The limit keeps the raised amount until Anthropic reverts it some time later, so this can be in the past.

        format: date-time

      - `reverts_to: BetaSpendLimitAutoRaiseRevertsTo`

        What the revert does: restore the member's earlier per-user amount, or remove this limit so an inherited one applies again.

        - `BetaSpendLimitAutoRaiseRevertsToAmount object`

          The member had a per-user limit before the raise. The revert restores
          this amount.

          - `type: "amount"`

            Always `amount` for this variant.

            default: amount

          - `amount: string`

            The per-user limit the member had before the raise, as a non-negative integer decimal string in the minor unit of the limit's `currency`.

        - `BetaSpendLimitAutoRaiseRevertsToInherited object`

          The member had no per-user limit for this period before the raise. The
          revert removes this limit, and any inherited limit applies again.

          - `type: "inherited"`

            Always `inherited` for this variant.

            default: inherited

      - `spend_limit_increase_request_id: string`

        Tagged ID (`slir_...`) of the spend-limit increase request whose automatic approval set this limit.

    - `currency: string`

      ISO 4217 code of the organization's billing currency; the unit for `amount` and `period_to_date_spend`.

    - `period: BetaSpendLimitPeriod`

      Period this row's effective limit and spend are reported for.

    - `period_to_date_spend: string`

      The member's spend so far in the current period, as a non-negative decimal string in the minor unit of `currency` (cents for USD). May carry fractional minor units up to three decimal places (e.g. `"12050.5"`) — metered usage is not rounded to whole cents. Reads as `"0"` when the spend reading is temporarily unavailable.

    - `scope: BetaSpendLimitUserScope or BetaSpendLimitSeatTierScope or BetaSpendLimitRBACGroupScope or 4 more`

      - `BetaSpendLimitUserScope object`

        Scope selecting a single member of the organization.

        - `type: "user"`

          Scope type. Always `user` for this scope.

          default: user

        - `user_id: string`

          Tagged ID of the member the spend limit applies to.

      - `BetaSpendLimitSeatTierScope object`

        - `type: "seat_tier"`

          default: seat_tier

        - `seat_tier: string`

      - `BetaSpendLimitRBACGroupScope object`

        - `type: "rbac_group"`

          default: rbac_group

        - `rbac_group_id: string`

      - `BetaSpendLimitOrganizationServiceScope object`

        - `type: "organization_service"`

          default: organization_service

        - `service: string`

      - `BetaSpendLimitOrganizationScope object`

        - `type: "organization"`

          default: organization

      - `BetaSpendLimitWorkspaceScope object`

        Scope selecting one workspace of a Claude Console organization.

        - `type: "workspace"`

          Scope type. Always `workspace` for this scope.

          default: workspace

        - `workspace_id: string`

          Tagged ID of the workspace the spend limit applies to.

      - `BetaSpendLimitUsageTierScope object`

        Scope of the monthly spend cap Anthropic sets for a Claude Console
        organization from its usage tier, or a higher cap Anthropic granted the
        organization. Read-only; its `created_at` and `updated_at` are the
        organization's creation time, so `amount` can change while `updated_at` stays
        the same.

        - `type: "usage_tier"`

          Scope type. Always `usage_tier` for this scope.

          default: usage_tier

    - `source: BetaSpendLimitUserScope or BetaSpendLimitSeatTierScope or BetaSpendLimitRBACGroupScope or 4 more`

      - `BetaSpendLimitUserScope object`

        Scope selecting a single member of the organization.

      - `BetaSpendLimitSeatTierScope object`

      - `BetaSpendLimitRBACGroupScope object`

      - `BetaSpendLimitOrganizationServiceScope object`

      - `BetaSpendLimitOrganizationScope object`

      - `BetaSpendLimitWorkspaceScope object`

        Scope selecting one workspace of a Claude Console organization.

      - `BetaSpendLimitUsageTierScope object`

        Scope of the monthly spend cap Anthropic sets for a Claude Console
        organization from its usage tier, or a higher cap Anthropic granted the
        organization. Read-only; its `created_at` and `updated_at` are the
        organization's creation time, so `amount` can change while `updated_at` stays
        the same.

    - `spend_limit_id: string`

  - `status: BetaSpendLimitIncreaseRequestStatus`

    - `"approved"`

    - `"denied"`

    - `"pending"`

#### Errors

Any method can also return the general [HTTP errors](https://platform.claude.com/docs/en/api/errors?sdk=http).

Each code below is the value of `error.details.error_code` in the response body.

- `sandbox_egress_restricted` (HTTP status 403)

  The request came from a Claude sandbox with restricted network access, which is not allowed to make this request. Send it from outside the sandbox, or from a sandbox with unrestricted network access.

#### Example

```bash
curl https://api.anthropic.com/v1/organizations/spend_limit_increase_requests/$SPEND_LIMIT_INCREASE_REQUEST_ID/deny \
    -H 'Content-Type: application/json' \
    -H 'anthropic-version: 2026-10-21' \
    -H "Authorization: Bearer $ANTHROPIC_API_KEY" \
    -d '{}'
```

##### Response (200)

```json
{
  "id": "id",
  "actor": {
    "deleted": true,
    "email_address": "email_address",
    "name": "name",
    "type": "user_actor",
    "user_id": "user_01WxYzAbCdEfGhJkMnPqRsTu"
  },
  "created_at": "2019-12-27T18:11:19.117Z",
  "period": "daily",
  "resolution": {
    "type": "decision"
  },
  "resolved_at": "2019-12-27T18:11:19.117Z",
  "resolved_by": {
    "deleted": true,
    "email_address": "email_address",
    "name": "name",
    "type": "user_actor",
    "user_id": "user_01WxYzAbCdEfGhJkMnPqRsTu"
  },
  "spend_summary": {
    "actor": {
      "deleted": true,
      "email_address": "email_address",
      "name": "name",
      "type": "user_actor",
      "user_id": "user_01WxYzAbCdEfGhJkMnPqRsTu"
    },
    "amount": "50000",
    "auto_raise": {
      "expires_at": "2019-12-27T18:11:19.117Z",
      "reverts_to": {
        "amount": "50000",
        "type": "amount"
      },
      "spend_limit_increase_request_id": "spend_limit_increase_request_id"
    },
    "currency": "USD",
    "period": "daily",
    "period_to_date_spend": "12050.5",
    "scope": {
      "type": "user",
      "user_id": "user_01WxYzAbCdEfGhJkMnPqRsTu"
    },
    "source": {
      "type": "user",
      "user_id": "user_01WxYzAbCdEfGhJkMnPqRsTu"
    },
    "spend_limit_id": "spend_limit_id"
  },
  "status": "approved",
  "type": "spend_limit_increase_request"
}
```