---
title: Stop Work
url: https://platform.claude.com/docs/en/api/beta/environments/work/stop
---

# Stop Work

**POST** `/v1/environments/{environment_id}/work/{work_id}/stop`

Stop a work item, initiating graceful or forced shutdown.

## Path parameters

- `environment_id: string`

- `work_id: string`

## Headers

- `"anthropic-version": optional string`

  The version of the Claude API you want to use.

  Read more about versioning and our version history [here](https://platform.claude.com/docs/en/api/versioning?sdk=http).

- `"anthropic-beta": optional array of AnthropicBeta`

  Optional header to specify the beta version(s) you want to use.

  - `string`

  - `"computer-use-2024-10-22"`

  - `"computer-use-2025-01-24"`

  - `"output-128k-2025-02-19"`

  - `"mcp-client-2025-04-04"`

  - `"mcp-client-2025-11-20"`

  - `"dev-full-thinking-2025-05-14"`

  - `"interleaved-thinking-2025-05-14"`

  - `"code-execution-2025-05-22"`

  - `"context-1m-2025-08-07"`

  - `"context-management-2025-06-27"`

  - `"model-context-window-exceeded-2025-08-26"`

  - `"fast-mode-2026-02-01"`

  - `"output-300k-2026-03-24"`

  - `"user-profiles-2026-03-24"`

  - `"user-profiles-2026-08-18"`

  - `"user-profiles-2026-09-04"`

  - `"advisor-tool-2026-03-01"`

  - `"managed-agents-2026-04-01"`

  - `"dreaming-2026-04-21"`

  - `"thinking-token-count-2026-05-13"`

  - `"server-side-fallback-2026-06-01"`

  - `"server-side-fallback-2026-07-01"`

  - `"fallback-credit-2026-06-01"`

  - `"fallback-credit-2026-07-01"`

  - `"agent-memory-2026-07-22"`

  - `"mid-conversation-tool-changes-2026-07-01"`

  - `"compact-2026-01-12"`

  - `"computer-use-2025-11-24"`

  - `"mcp-tunnels-2026-06-22"`

  - `"structured-outputs-2025-11-13"`

  - `"task-budgets-2026-03-13"`

  - `"thinking-display-updates-2026-08-18"`

  - `"mid-conversation-output-config-2026-07-01"`

  - `"thinking-binding-controls-2026-08-01"`

  - `"mid-conversation-system-clear-at-2026-08-21"`

  - `"compact-2026-09-04"`

  - `"inline-tools-2026-09-15"`

  - `"mcp-client-2026-09-15"`

  - `"ce-plugins-2026-09-01"`

  - `"spend-limit-reads-2026-09-26"`

  - `"telemetry-destinations-2026-08-11"`

  - `"webhooks-2026-10-07"`

  - `"admin-user-sign-out-2026-10-08"`

  - `"message-threads-2026-08-12"`

  - `"analytics-usage-cost-2026-08-24"`

  - `"experimental-claude-tag-2026-10-21"`

  - `"admin-ip-allowlist-2026-10-22"`

  - `"ce-claude-code-managed-settings-2026-10-06"`

  - `"ce-connectors-2026-09-16"`

  - `"ce-project-tags-2026-10-09"`

  - `"efs-2026-10-01"`

  - `"google-managed-data-controls-2026-09-01"`

  - `"mcp-client-2026-11-21"`

  - `"platform-efs-attestation-2026-11-05"`

  - `"resumption-2026-10-08"`

  - `"thinking-display-titles-2026-12-01"`

  - `"user-profiles-billing-2026-10-01"`

- `"anthropic-workspace-id": optional string`

  Optional header to select the Workspace for this request. The value is a Workspace ID (for example, `wrkspc_011CZkZaBF1tNoB5wlCeusgy`).

  Only needed for credentials that can act on more than one Workspace. A credential that belongs to a specific Workspace may omit it; if sent, it must match that Workspace.

## Body parameters

- `force: optional boolean`

  If true, immediately stop work without graceful shutdown

  default: false

## Returns

- `BetaSelfHostedWork object`

  Work resource representing a unit of work in a self-hosted environment.

  Work items are queued when sessions are created or when long-dormant sessions
  receive new messages. The environment worker polls for work to execute in a
  self-hosted sandbox.

  - `type: "work"`

    The type of object (always 'work')

    default: work

  - `id: string`

    Work identifier (e.g., 'work_...')

  - `acknowledged_at: string or null`

    RFC 3339 timestamp when the work item was acknowledged and assigned to a self-hosted sandbox

  - `created_at: string`

    RFC 3339 timestamp when work was created

  - `data: BetaSessionWorkData`

    The actual work to be performed

    - `type: "session"`

      Type of work data

    - `id: string`

      Session identifier (e.g., 'session_...')

  - `environment_id: string`

    Environment identifier this work belongs to (e.g., `env_...`)

  - `latest_heartbeat_at: string or null`

    RFC 3339 timestamp of the most recent heartbeat

  - `metadata: map[string]`

    User-provided metadata key-value pairs associated with this work item

  - `secret: string or null`

    Credential payload used by the environment worker to execute this work item. May be populated when polling for work; null on all other retrieval paths.

  - `started_at: string or null`

    RFC 3339 timestamp when work execution started

  - `state: "queued" or "starting" or "active" or 2 more`

    Current state of the work item

    - `"queued"`

    - `"starting"`

    - `"active"`

    - `"stopping"`

    - `"stopped"`

  - `stop_requested_at: string or null`

    RFC 3339 timestamp when stop was requested

  - `stopped_at: string or null`

    RFC 3339 timestamp when work execution stopped

## Errors

Any method can also return the general [HTTP errors](https://platform.claude.com/docs/en/api/errors?sdk=http).

Each code below is the value of `error.details.error_code` in the response body.

- `claude_code_key_creator_not_member` (HTTP status 400)

  The API key belongs to the Claude Code workspace, and the user who created it is no longer a member of the organization or of that workspace.

- `organization_on_hold` (HTTP status 400)

  Anthropic has disabled the organization for trust and safety reasons. An organization disabled for any other reason, such as billing, does not get this code. `appeal_url`, when present, is where the organization can appeal.

## Example

```bash
curl https://api.anthropic.com/v1/environments/$ENVIRONMENT_ID/work/$WORK_ID/stop \
    -H 'Content-Type: application/json' \
    -H 'anthropic-version: 2026-10-21' \
    -H 'anthropic-beta: managed-agents-2026-04-01' \
    -H "Authorization: Bearer $ANTHROPIC_API_KEY" \
    -d '{}'
```

### Response (200)

```json
{
  "id": "id",
  "acknowledged_at": "acknowledged_at",
  "created_at": "created_at",
  "data": {
    "id": "id",
    "type": "session"
  },
  "environment_id": "environment_id",
  "latest_heartbeat_at": "latest_heartbeat_at",
  "metadata": {
    "foo": "string"
  },
  "secret": "secret",
  "started_at": "started_at",
  "state": "queued",
  "stop_requested_at": "stop_requested_at",
  "stopped_at": "stopped_at",
  "type": "work"
}
```

## Example (Claude Platform on AWS)

```bash
curl https://aws-external-anthropic.$AWS_REGION.api.aws/v1/environments/$ENVIRONMENT_ID/work/$WORK_ID/stop \
    -H 'Content-Type: application/json' \
    -H 'anthropic-version: 2026-10-21' \
    -H 'anthropic-beta: managed-agents-2026-04-01' \
    --aws-sigv4 "aws:amz:$AWS_REGION:aws-external-anthropic" \
    --user "$AWS_ACCESS_KEY_ID:$AWS_SECRET_ACCESS_KEY" \
    -H "x-amz-security-token: $AWS_SESSION_TOKEN" \
    -H "anthropic-workspace-id: $ANTHROPIC_AWS_WORKSPACE_ID" \
    -d '{}'
```

## Example (Google Cloud, Anthropic managed)

```bash
curl https://claude.googleapis.com/v1/projects/$ANTHROPIC_GOOGLE_CLOUD_PROJECT/locations/global/workspaces/$ANTHROPIC_GOOGLE_CLOUD_WORKSPACE_ID/invoke/v1/environments/$ENVIRONMENT_ID/work/$WORK_ID/stop \
    -H 'Content-Type: application/json' \
    -H 'anthropic-version: 2026-10-21' \
    -H 'anthropic-beta: managed-agents-2026-04-01' \
    -H "Authorization: Bearer $(gcloud auth application-default print-access-token)" \
    -d '{}'
```