---
title: Stream Events (Amazon Bedrock)
url: https://platform.claude.com/docs/en/api/beta/bedrock/sessions/events/stream
---

# Stream Events (Amazon Bedrock)

**GET** `/anthropic/v1/sessions/{session_id}/events/stream`

Streams the session's events. The result of a built-in tool call can be a `user.tool_result` event or an `agent.tool_result` event, so handle both.

## Path parameters

- `session_id: string`

  Session ID to stream events from.

## Query parameters

- `"event_deltas[]": optional array of BetaManagedAgentsBedrockDeltaType`

  When set, this connection also receives streaming deltas (`event_start`, `event_delta`) while an event is being produced, before the event itself arrives. Deltas are best-effort; when the final event is produced it carries the complete content. A model request that ends early (an error or interrupt) produces no final event — its terminal `span.model_request_end` closes the preview. Accepts one or more event types to preview and may be repeated: `agent.message` streams `content_delta` fragments; `agent.thinking` is start-only — a signal that the agent has begun extended thinking, concluded by the `agent.thinking` event itself. Only previews of the requested event types are sent.

  - `"agent.message"`

  - `"agent.thinking"`

## Headers

- `"anthropic-version": optional string`

  The version of the Claude API you want to use.

  Read more about versioning and our version history [here](https://platform.claude.com/docs/en/api/versioning?sdk=http).

- `"anthropic-beta": optional array of AnthropicBeta`

  This endpoint is in beta: requests must send `managed-agents-2026-04-01` in this header.

  - `string`

  - `"computer-use-2024-10-22"`

  - `"computer-use-2025-01-24"`

  - `"output-128k-2025-02-19"`

  - `"mcp-client-2025-04-04"`

  - `"mcp-client-2025-11-20"`

  - `"dev-full-thinking-2025-05-14"`

  - `"interleaved-thinking-2025-05-14"`

  - `"code-execution-2025-05-22"`

  - `"context-1m-2025-08-07"`

  - `"context-management-2025-06-27"`

  - `"model-context-window-exceeded-2025-08-26"`

  - `"fast-mode-2026-02-01"`

  - `"output-300k-2026-03-24"`

  - `"user-profiles-2026-03-24"`

  - `"user-profiles-2026-08-18"`

  - `"user-profiles-2026-09-04"`

  - `"advisor-tool-2026-03-01"`

  - `"managed-agents-2026-04-01"`

  - `"dreaming-2026-04-21"`

  - `"thinking-token-count-2026-05-13"`

  - `"server-side-fallback-2026-06-01"`

  - `"server-side-fallback-2026-07-01"`

  - `"fallback-credit-2026-06-01"`

  - `"fallback-credit-2026-07-01"`

  - `"agent-memory-2026-07-22"`

  - `"mid-conversation-tool-changes-2026-07-01"`

  - `"compact-2026-01-12"`

  - `"computer-use-2025-11-24"`

  - `"mcp-tunnels-2026-06-22"`

  - `"structured-outputs-2025-11-13"`

  - `"task-budgets-2026-03-13"`

  - `"thinking-display-updates-2026-08-18"`

  - `"mid-conversation-output-config-2026-07-01"`

  - `"thinking-binding-controls-2026-08-01"`

  - `"mid-conversation-system-clear-at-2026-08-21"`

  - `"compact-2026-09-04"`

  - `"inline-tools-2026-09-15"`

  - `"mcp-client-2026-09-15"`

  - `"ce-plugins-2026-09-01"`

  - `"spend-limit-reads-2026-09-26"`

  - `"telemetry-destinations-2026-08-11"`

  - `"webhooks-2026-10-07"`

  - `"admin-user-sign-out-2026-10-08"`

  - `"message-threads-2026-08-12"`

  - `"analytics-usage-cost-2026-08-24"`

  - `"experimental-claude-tag-2026-10-21"`

  - `"admin-ip-allowlist-2026-10-22"`

  - `"ce-claude-code-managed-settings-2026-10-06"`

  - `"ce-connectors-2026-09-16"`

  - `"ce-project-tags-2026-10-09"`

  - `"efs-2026-10-01"`

  - `"google-managed-data-controls-2026-09-01"`

  - `"mcp-client-2026-11-21"`

  - `"platform-efs-attestation-2026-11-05"`

  - `"resumption-2026-10-08"`

  - `"thinking-display-titles-2026-12-01"`

  - `"user-profiles-billing-2026-10-01"`

## Returns

- `BetaManagedAgentsStreamBedrockSessionEvents = BetaManagedAgentsBedrockUserMessageEvent or BetaManagedAgentsBedrockUserInterruptEvent or BetaManagedAgentsBedrockUserToolConfirmationEvent or 36 more`

  Server-sent event in the session stream.

  - `BetaManagedAgentsBedrockUserMessageEvent object`

    A user message event in the session conversation.

    - `type: "user.message"`

    - `id: string`

      Unique identifier for this event.

      pattern: ^sevt_(local_)?01[1-9A-HJ-NP-Za-km-z]{22}$

    - `content: array of BetaManagedAgentsTextBlock or BetaManagedAgentsImageBlock or BetaManagedAgentsDocumentBlock or BetaManagedAgentsRedactedBlock`

      Array of content blocks comprising the user message.

      - `BetaManagedAgentsTextBlock object`

        Regular text content.

        - `type: "text"`

        - `text: string`

          The text content.

          minLength: 1

      - `BetaManagedAgentsImageBlock object`

        Image content specified directly as base64 data or as a reference via a URL.

        - `type: "image"`

        - `source: BetaManagedAgentsBase64ImageSource or BetaManagedAgentsURLImageSource or BetaManagedAgentsFileImageSource`

          The source of the image data.

          - `BetaManagedAgentsBase64ImageSource object`

            Base64-encoded image data.

            - `type: "base64"`

            - `data: string`

              Base64-encoded image data.

              minLength: 1

            - `media_type: string`

              MIME type of the image (e.g., "image/png", "image/jpeg", "image/gif", "image/webp").

              minLength: 1

          - `BetaManagedAgentsURLImageSource object`

            Image referenced by URL.

            - `type: "url"`

            - `url: string`

              URL of the image to fetch.

              minLength: 1

          - `BetaManagedAgentsFileImageSource object`

            Image referenced by file ID.

            - `type: "file"`

            - `file_id: string`

              ID of a previously uploaded file.

              minLength: 1

      - `BetaManagedAgentsDocumentBlock object`

        Document content, either specified directly as base64 data, as text, or as a reference via a URL.

        - `type: "document"`

        - `source: BetaManagedAgentsBase64DocumentSource or BetaManagedAgentsPlainTextDocumentSource or BetaManagedAgentsURLDocumentSource or BetaManagedAgentsFileDocumentSource`

          The source of the document data.

          - `BetaManagedAgentsBase64DocumentSource object`

            Base64-encoded document data.

            - `type: "base64"`

            - `data: string`

              Base64-encoded document data.

              minLength: 1

            - `media_type: string`

              MIME type of the document (e.g., "application/pdf").

              minLength: 1

          - `BetaManagedAgentsPlainTextDocumentSource object`

            Plain text document content.

            - `type: "text"`

            - `data: string`

              The plain text content.

              minLength: 1

            - `media_type: "text/plain"`

              MIME type of the text content. Must be "text/plain".

          - `BetaManagedAgentsURLDocumentSource object`

            Document referenced by URL.

            - `type: "url"`

            - `url: string`

              URL of the document to fetch.

              minLength: 1

          - `BetaManagedAgentsFileDocumentSource object`

            Document referenced by file ID.

            - `type: "file"`

            - `file_id: string`

              ID of a previously uploaded file.

              minLength: 1

        - `context: optional string or null`

          Additional context about the document for the model.

        - `title: optional string or null`

          The title of the document.

      - `BetaManagedAgentsRedactedBlock object`

        Placeholder for content withheld by Anthropic model policy.

        - `type: "redacted"`

    - `sent_by: BetaManagedAgentsCallerIdentity or null`

      The caller that sent this event. Null when no sender was recorded.

      - `BetaManagedAgentsPersonActor object`

        A person who signed in through an identity provider.

        - `type: "person_actor"`

        - `issuer: string`

          The person's identity provider.

          maxLength: 512

        - `subject: string`

          The person's subject at that identity provider.

          maxLength: 1024

      - `BetaManagedAgentsRoleActor object`

        An IAM role.

        - `type: "role_actor"`

        - `arn: string`

          The IAM role's ARN.

          maxLength: 768

        - `role_id: string`

          The IAM role's unique ID.

          maxLength: 128

      - `BetaManagedAgentsIAMUserActor object`

        An IAM user.

        - `type: "iam_user_actor"`

        - `arn: string`

          The IAM user's ARN at the time of the request. Renaming the user changes its ARN and not its ID.

          maxLength: 768

        - `iam_user_id: string`

          The IAM user's unique ID.

          maxLength: 128

      - `BetaManagedAgentsRootUserActor object`

        The root user of an AWS account.

        - `type: "root_user_actor"`

        - `arn: string`

          The root user's ARN.

          maxLength: 768

    - `processed_at: optional string`

      Timestamp when the agent finished processing this message. Omitted while the event is queued.

      format: date-time

  - `BetaManagedAgentsBedrockUserInterruptEvent object`

    An interrupt event that pauses agent execution and returns control to the user.

    - `type: "user.interrupt"`

    - `id: string`

      Unique identifier for this event.

      pattern: ^sevt_(local_)?01[1-9A-HJ-NP-Za-km-z]{22}$

    - `sent_by: BetaManagedAgentsCallerIdentity or null`

      The caller that sent this event. Null when no sender was recorded.

    - `processed_at: optional string`

      Timestamp when the interrupt was processed. Omitted while the event is queued.

      format: date-time

    - `session_thread_id: optional string`

      If absent, interrupts every non-archived thread in a multiagent session (or the primary alone in a single-agent session). If present, interrupts only the named thread.

      pattern: ^sthr_(local_)?01[1-9A-HJ-NP-Za-km-z]{22}$

  - `BetaManagedAgentsBedrockUserToolConfirmationEvent object`

    A tool confirmation event that approves or denies a pending tool execution.

    - `type: "user.tool_confirmation"`

    - `id: string`

      Unique identifier for this event.

      pattern: ^sevt_(local_)?01[1-9A-HJ-NP-Za-km-z]{22}$

    - `result: "allow" or "deny"`

      The confirmation result: 'allow' or 'deny'.

      - `"allow"`

      - `"deny"`

    - `sent_by: BetaManagedAgentsCallerIdentity or null`

      The caller that sent this event. Null when no sender was recorded.

    - `tool_use_id: string`

      The id of the `agent.tool_use`, `agent.mcp_tool_use` or `agent.custom_tool_use` event this confirmation answers. That event has `evaluated_permission` `ask`. A `session.status_idle` event's `stop_reason.event_ids` field can also list the id, but that event can come much later, or never.

      pattern: ^(sevt_|toolu_)[A-Za-z0-9_-]+$

    - `deny_message: optional string`

      Message providing context for a 'deny' decision.

    - `processed_at: optional string`

      Timestamp when the confirmation was processed. Omitted while the event is queued.

      format: date-time

    - `session_thread_id: optional string`

      Set by the server to the subagent thread this confirmation was routed to. Omitted when it was routed to the primary thread.

      pattern: ^sthr_(local_)?01[1-9A-HJ-NP-Za-km-z]{22}$

  - `BetaManagedAgentsBedrockUserCustomToolResultEvent object`

    Event sent by the client providing the result of a custom tool execution.

    - `type: "user.custom_tool_result"`

    - `id: string`

      Unique identifier for this event.

      pattern: ^sevt_(local_)?01[1-9A-HJ-NP-Za-km-z]{22}$

    - `custom_tool_use_id: string`

      The id of the `agent.custom_tool_use` event this result corresponds to. A `session.status_idle` event's `stop_reason.event_ids` field can also list the id, but that event can come much later, or never.

    - `sent_by: BetaManagedAgentsCallerIdentity or null`

      The caller that sent this event. Null when no sender was recorded.

    - `content: optional array of BetaManagedAgentsTextBlock or BetaManagedAgentsImageBlock or BetaManagedAgentsDocumentBlock or BetaManagedAgentsSearchResultBlock`

      The result content returned by the tool.

      - `BetaManagedAgentsTextBlock object`

        Regular text content.

      - `BetaManagedAgentsImageBlock object`

        Image content specified directly as base64 data or as a reference via a URL.

      - `BetaManagedAgentsDocumentBlock object`

        Document content, either specified directly as base64 data, as text, or as a reference via a URL.

      - `BetaManagedAgentsSearchResultBlock object`

        A block containing a web search result.

        - `type: "search_result"`

        - `citations: BetaManagedAgentsSearchResultCitations`

          Citation settings for this search result.

          - `enabled: boolean`

            Whether citations are enabled for this search result.

        - `content: array of BetaManagedAgentsSearchResultContent`

          Array of text content blocks from the search result.

          - `type: "text"`

          - `text: string`

            The text content.

            minLength: 1

        - `source: string`

          The URL source of the search result.

          minLength: 1

        - `title: string`

          The title of the search result.

          minLength: 1

    - `is_error: optional boolean`

      Whether the tool execution resulted in an error.

    - `processed_at: optional string`

      Timestamp when this result was processed. Omitted while the event is queued.

      format: date-time

    - `session_thread_id: optional string`

      Set by the server to the subagent thread this result was routed to. Omitted when it was routed to the primary thread.

      pattern: ^sthr_(local_)?01[1-9A-HJ-NP-Za-km-z]{22}$

  - `BetaManagedAgentsBedrockUserDefineOutcomeEvent object`

    A stored `user.define_outcome` event. It holds the server-generated `outcome_id` that the `span.outcome_evaluation_*` events reference. Amazon Bedrock does not support outcomes: a request that sends this event fails with a 400 error. When the error has details, `error.details.error_code` is `feature_unsupported_on_platform`.

    - `type: "user.define_outcome"`

    - `id: string`

      Unique identifier for this event.

      pattern: ^sevt_(local_)?01[1-9A-HJ-NP-Za-km-z]{22}$

    - `description: string`

      What the agent should produce. Copied from the input event.

    - `max_iterations: number or null`

      Evaluate-then-revise cycles before giving up. Null when the input event set none.

      format: int32

    - `outcome_id: string`

      Server-generated `outc_` ID for this outcome. Referenced by `span.outcome_evaluation_*` events and the session's `outcome_evaluations` list.

      pattern: ^outc_(local_)?01[1-9A-HJ-NP-Za-km-z]{22}$

    - `processed_at: string`

      The arrival time while the outcome waits, then the time the server processed the event.

      format: date-time

    - `rubric: BetaManagedAgentsFileRubric or BetaManagedAgentsTextRubric`

      How to grade the outcome.

      - `BetaManagedAgentsFileRubric object`

        Rubric referenced by a file uploaded via the Files API.

        - `type: "file"`

        - `file_id: string`

          ID of the rubric file.

      - `BetaManagedAgentsTextRubric object`

        Rubric content provided inline as text.

        - `type: "text"`

        - `content: string`

          Rubric content. Plain text or markdown — the grader treats it as freeform text.

    - `sent_by: BetaManagedAgentsCallerIdentity or null`

      The caller that sent this event. Null when no sender was recorded.

  - `BetaManagedAgentsUserToolResultEvent object`

    Event sent by the client providing the result of an agent-toolset tool execution. Only valid on `self_hosted` environments, where sandbox-routed tools are executed by the client rather than the server.

    - `type: "user.tool_result"`

    - `id: string`

      Unique identifier for this event.

    - `tool_use_id: string`

      The id of the `agent.tool_use` event this result corresponds to, which can be found in the last `session.status_idle` [event's](https://platform.claude.com/docs/en/api/beta/sessions/events/list?sdk=http#beta_managed_agents_session_requires_action.event_ids) `stop_reason.event_ids` field. If the session has `async_tools` enabled, the session may never enter the idle state, so watch for `agent.tool_use` events and not session status. Run a call only if its `evaluated_permission` is `allow`, or after a `user.tool_confirmation` allows it.

    - `content: optional array of BetaManagedAgentsTextBlock or BetaManagedAgentsImageBlock or BetaManagedAgentsDocumentBlock or BetaManagedAgentsSearchResultBlock`

      The result content returned by the tool.

      - `BetaManagedAgentsTextBlock object`

        Regular text content.

      - `BetaManagedAgentsImageBlock object`

        Image content specified directly as base64 data or as a reference via a URL.

      - `BetaManagedAgentsDocumentBlock object`

        Document content, either specified directly as base64 data, as text, or as a reference via a URL.

      - `BetaManagedAgentsSearchResultBlock object`

        A block containing a web search result.

    - `is_error: optional boolean or null`

      Whether the tool execution resulted in an error.

    - `processed_at: optional string or null`

      Timestamp when this result was processed.

      format: date-time

    - `session_thread_id: optional string or null`

      Set by the server to the subagent thread this result was routed to. Omitted when it was routed to the primary thread.

  - `BetaManagedAgentsBedrockSystemMessageEvent object`

    A mid-conversation system message event. Carries system-role content that is appended to the session as a `role: "system"` turn.

    - `type: "system.message"`

    - `id: string`

      Unique identifier for this event.

      pattern: ^sevt_(local_)?01[1-9A-HJ-NP-Za-km-z]{22}$

    - `content: array of BetaManagedAgentsSystemContentBlock`

      System content blocks. Text-only.

      - `type: "text"`

      - `text: string`

        The text content.

        minLength: 1

    - `sent_by: BetaManagedAgentsCallerIdentity or null`

      The caller that sent this event. Null when no sender was recorded.

    - `processed_at: optional string`

      Timestamp when this system message was processed. Omitted while the event is queued.

      format: date-time

  - `BetaManagedAgentsAgentCustomToolUseEvent object`

    Event emitted when the agent calls a custom tool. When `evaluated_permission` is present, act on it as soon as this event arrives, without waiting for `session.status_idle`: on `allow`, run the tool and send `user.custom_tool_result`; on `ask`, send `user.tool_confirmation`; on `deny`, do not run the tool. The session stays `running` while it has other work to do, so an idle event for this call can come much later, or never. When `evaluated_permission` is absent, no decision is shown and the server may have refused the call: run it only once a `session.status_idle` lists its id in `stop_reason.event_ids`, even if that takes a long time or never happens. In either case, the server can close a call before the client answers it, for example at an interrupt: a result for this event's id that the client did not send then appears on the thread that made the call. The call is then over: do not start the tool, stop it if it is running, and send nothing more for this id.

    - `type: "agent.custom_tool_use"`

    - `id: string`

      Unique identifier for this event.

    - `input: map[unknown]`

      Input parameters for the tool call.

    - `name: string`

      Name of the custom tool being called.

    - `processed_at: string`

      Timestamp when this tool use was processed.

      format: date-time

    - `evaluated_permission: optional BetaManagedAgentsAgentEvaluatedPermission`

      The server's permission decision for this call. allow: the call waits for the client to run the tool and send `user.custom_tool_result`. ask: the call waits for a `user.tool_confirmation` naming this event's id; if the client allows the call, it then runs the tool and sends `user.custom_tool_result` for the same id, and no new `agent.custom_tool_use` event comes for it. deny: the call is not for the client to run; the server closes it with an error result itself, and any result the client sends for this id has no effect. Can be absent, for example on events recorded before custom tools carried a permission policy. An absent value is not a decision, and the server may have refused the call: run such a call only once a `session.status_idle` lists its id in `stop_reason.event_ids`. If `evaluated_permission` is present, do not wait for an idle event.

      - `"allow"`

      - `"ask"`

      - `"deny"`

    - `evaluation: optional BetaManagedAgentsAgentToolEvaluation`

      Which resolved permission_policy produced evaluated_permission: always_allow, always_ask, or auto (with the server's per-invocation judgement). Absent when evaluated_permission is absent, and when the server refused the call before any policy applied (for example, the tool was removed from the session); such a refusal has evaluated_permission deny.

      - `BetaManagedAgentsAgentToolEvaluationAlwaysAllow object`

        The resolved permission_policy was always_allow; accompanies evaluated_permission "allow".

        - `type: "always_allow"`

      - `BetaManagedAgentsAgentToolEvaluationAlwaysAsk object`

        The resolved permission_policy was always_ask; accompanies evaluated_permission "ask".

        - `type: "always_ask"`

      - `BetaManagedAgentsAgentToolEvaluationAuto object`

        The resolved permission_policy was auto: the server judged this invocation individually.

        - `type: "auto"`

        - `evaluated_permission: BetaManagedAgentsAgentAutoEvaluatedPermission`

          The server's judgement for this invocation.

          - `BetaManagedAgentsAgentAutoEvaluatedPermissionAllow object`

            The server judged the invocation safe to execute without client approval.

            - `type: "allow"`

          - `BetaManagedAgentsAgentAutoEvaluatedPermissionAsk object`

            The server reached no judgement; the invocation is held for client approval.

            - `type: "ask"`

            - `reason_code: string`

              The judgement's grounds in registry-bound terms, for client branching and audit rather than end-user display. Open registry; currently "indeterminate" (no judgement was reached). Clients must tolerate values outside this set.

              maxLength: 64

          - `BetaManagedAgentsAgentAutoEvaluatedPermissionDeny object`

            The server judged the invocation high-risk, or reached no judgement and did not hold it for client approval (for example, because the organization is out of credits or has reached a spend limit): it is not executed, and an error tool result is appended in its place.

            - `type: "deny"`

            - `reason_code: string`

              The judgement's grounds in registry-bound terms. Open registry; currently "high_risk" (judged high-risk; the call does not run) and "indeterminate" (no judgement was reached; the call does not run). Clients must tolerate values outside this set.

              maxLength: 64

    - `session_thread_id: optional string or null`

      When set, this event was cross-posted from a subagent's thread to surface its custom tool use on the primary thread's stream. Empty on the thread's own events. Informational only: the server routes the matching `user.custom_tool_result` by `custom_tool_use_id`, so clients do not send it back.

  - `BetaManagedAgentsAgentMessageEvent object`

    An agent response event in the session conversation.

    - `type: "agent.message"`

    - `id: string`

      Unique identifier for this event.

    - `content: array of BetaManagedAgentsTextBlock or BetaManagedAgentsRedactedBlock`

      Array of text blocks comprising the agent response.

      - `BetaManagedAgentsTextBlock object`

        Regular text content.

      - `BetaManagedAgentsRedactedBlock object`

        Placeholder for content withheld by Anthropic model policy.

    - `processed_at: string`

      Timestamp when this response was generated.

      format: date-time

  - `BetaManagedAgentsAgentThinkingEvent object`

    Indicates the agent is making forward progress via extended thinking. A progress signal, not a content carrier.

    - `type: "agent.thinking"`

    - `id: string`

      Unique identifier for this event.

    - `processed_at: string`

      Timestamp when this thinking was produced.

      format: date-time

  - `BetaManagedAgentsAgentMCPToolUseEvent object`

    Event emitted when the agent invokes a tool provided by an MCP server.

    - `type: "agent.mcp_tool_use"`

    - `id: string`

      Unique identifier for this event.

    - `input: map[unknown]`

      Input parameters for the tool call.

    - `mcp_server_name: string`

      Name of the MCP server providing the tool.

    - `name: string`

      Name of the MCP tool being used.

    - `processed_at: string`

      Timestamp when this event was processed.

      format: date-time

    - `evaluated_permission: optional BetaManagedAgentsAgentEvaluatedPermission`

      The evaluated permission policy for this tool invocation.

    - `evaluation: optional BetaManagedAgentsAgentToolEvaluation`

      Which resolved permission_policy produced evaluated_permission: always_allow, always_ask, or auto (with the server's per-invocation judgement). Absent only when the server refused the call before any policy applied (for example, the named tool is not enabled in the session); such a refusal has evaluated_permission deny. An event recorded before this field existed reads as the arm its evaluated_permission implies (always_allow for allow, always_ask for ask).

    - `session_thread_id: optional string or null`

      When set, this event was cross-posted from a subagent's thread to surface its permission request on the primary thread's stream. Empty on the thread's own events. Informational only: the server routes the matching `user.tool_confirmation` by `tool_use_id`, so clients do not send it back.

  - `BetaManagedAgentsBedrockAgentMCPToolResultEvent object`

    Event representing the result of an MCP tool execution.

    - `type: "agent.mcp_tool_result"`

    - `id: string`

      Unique identifier for this event.

      pattern: ^sevt_(local_)?01[1-9A-HJ-NP-Za-km-z]{22}$

    - `content: array of BetaManagedAgentsTextBlock or BetaManagedAgentsImageBlock or BetaManagedAgentsDocumentBlock or BetaManagedAgentsSearchResultBlock`

      The result content returned by the tool.

      - `BetaManagedAgentsTextBlock object`

        Regular text content.

      - `BetaManagedAgentsImageBlock object`

        Image content specified directly as base64 data or as a reference via a URL.

      - `BetaManagedAgentsDocumentBlock object`

        Document content, either specified directly as base64 data, as text, or as a reference via a URL.

      - `BetaManagedAgentsSearchResultBlock object`

        A block containing a web search result.

    - `is_error: boolean`

      Whether the tool execution resulted in an error.

    - `mcp_tool_use_id: string`

      The id of the `agent.mcp_tool_use` event this result corresponds to.

      pattern: ^sevt_(local_)?01[1-9A-HJ-NP-Za-km-z]{22}$

    - `processed_at: string or null`

      Timestamp when this event was processed. Null while the result is queued.

      format: date-time

  - `BetaManagedAgentsAgentToolUseEvent object`

    Event emitted when the agent invokes a built-in agent tool.

    - `type: "agent.tool_use"`

    - `id: string`

      Unique identifier for this event.

    - `input: map[unknown]`

      Input parameters for the tool call.

    - `name: string`

      Name of the agent tool being used.

    - `processed_at: string`

      Timestamp when this event was processed.

      format: date-time

    - `evaluated_permission: optional BetaManagedAgentsAgentEvaluatedPermission`

      The evaluated permission policy for this tool invocation.

    - `evaluation: optional BetaManagedAgentsAgentToolEvaluation`

      Which resolved permission_policy produced evaluated_permission: always_allow, always_ask, or auto (with the server's per-invocation judgement). Absent only when the server refused the call before any policy applied (for example, the named tool is not enabled in the session); such a refusal has evaluated_permission deny. An event recorded before this field existed reads as the arm its evaluated_permission implies (always_allow for allow, always_ask for ask).

    - `session_thread_id: optional string or null`

      When set, this event was cross-posted from a subagent's thread to surface its permission request on the primary thread's stream. Empty on the thread's own events. Informational only: the server routes the matching `user.tool_confirmation` or `user.tool_result` by `tool_use_id`, so clients do not send it back.

  - `BetaManagedAgentsBedrockAgentToolResultEvent object`

    The result of a tool call that the service ran or ended itself, such as a memory tool call, or a built-in tool call that was interrupted or denied. A call that goes to the sandbox normally gets a `user.tool_result` event instead, even when the sandbox does not start or stops answering. Clients cannot send either event.

    - `type: "agent.tool_result"`

    - `id: string`

      Unique identifier for this event.

      pattern: ^sevt_(local_)?01[1-9A-HJ-NP-Za-km-z]{22}$

    - `content: array of BetaManagedAgentsTextBlock or BetaManagedAgentsImageBlock or BetaManagedAgentsDocumentBlock or BetaManagedAgentsSearchResultBlock`

      The result content returned by the tool.

      - `BetaManagedAgentsTextBlock object`

        Regular text content.

      - `BetaManagedAgentsImageBlock object`

        Image content specified directly as base64 data or as a reference via a URL.

      - `BetaManagedAgentsDocumentBlock object`

        Document content, either specified directly as base64 data, as text, or as a reference via a URL.

      - `BetaManagedAgentsSearchResultBlock object`

        A block containing a web search result.

    - `is_error: boolean`

      Whether the tool execution resulted in an error.

    - `processed_at: string or null`

      Timestamp when this event was processed. Null while the result is queued.

      format: date-time

    - `tool_use_id: string`

      The id of the `agent.tool_use` event this result corresponds to.

      pattern: ^sevt_(local_)?01[1-9A-HJ-NP-Za-km-z]{22}$

  - `BetaManagedAgentsAgentThreadMessageReceivedEvent object`

    Delivery event written to the target thread's input stream when an agent-to-agent message arrives.

    - `type: "agent.thread_message_received"`

    - `id: string`

      Unique identifier for this event.

    - `content: array of BetaManagedAgentsTextBlock or BetaManagedAgentsImageBlock or BetaManagedAgentsDocumentBlock or BetaManagedAgentsRedactedBlock`

      Message content blocks.

      - `BetaManagedAgentsTextBlock object`

        Regular text content.

      - `BetaManagedAgentsImageBlock object`

        Image content specified directly as base64 data or as a reference via a URL.

      - `BetaManagedAgentsDocumentBlock object`

        Document content, either specified directly as base64 data, as text, or as a reference via a URL.

      - `BetaManagedAgentsRedactedBlock object`

        Placeholder for content withheld by Anthropic model policy.

    - `from_session_thread_id: string`

      Public `sthr_` ID of the thread that sent the message.

    - `processed_at: string`

      Timestamp when the message was received.

      format: date-time

    - `from_agent_name: optional string or null`

      Name of the callable agent this message came from. Absent when received from the primary agent.

  - `BetaManagedAgentsAgentThreadMessageSentEvent object`

    Observability event emitted to the sender's output stream when an agent-to-agent message is sent.

    - `type: "agent.thread_message_sent"`

    - `id: string`

      Unique identifier for this event.

    - `content: array of BetaManagedAgentsTextBlock or BetaManagedAgentsImageBlock or BetaManagedAgentsDocumentBlock or BetaManagedAgentsRedactedBlock`

      Message content blocks.

      - `BetaManagedAgentsTextBlock object`

        Regular text content.

      - `BetaManagedAgentsImageBlock object`

        Image content specified directly as base64 data or as a reference via a URL.

      - `BetaManagedAgentsDocumentBlock object`

        Document content, either specified directly as base64 data, as text, or as a reference via a URL.

      - `BetaManagedAgentsRedactedBlock object`

        Placeholder for content withheld by Anthropic model policy.

    - `processed_at: string`

      Timestamp when the message was sent.

      format: date-time

    - `to_session_thread_id: string`

      Public `sthr_` ID of the thread the message was sent to.

    - `to_agent_name: optional string or null`

      Name of the callable agent this message was sent to. Absent when sent to the primary agent.

  - `BetaManagedAgentsAgentThreadContextCompactedEvent object`

    Indicates that context compaction (summarization) occurred during the session.

    - `type: "agent.thread_context_compacted"`

    - `id: string`

      Unique identifier for this event.

    - `processed_at: string`

      Timestamp when compaction was processed.

      format: date-time

  - `BetaManagedAgentsBedrockSessionErrorEvent object`

    An error event indicating a problem occurred during session execution.

    - `type: "session.error"`

    - `id: string`

      Unique identifier for this event.

      pattern: ^sevt_(local_)?01[1-9A-HJ-NP-Za-km-z]{22}$

    - `error: BetaManagedAgentsUnknownErrorObject or BetaManagedAgentsModelOverloadedErrorObject or BetaManagedAgentsModelRateLimitedErrorObject or 11 more`

      - `BetaManagedAgentsUnknownErrorObject object`

        An unknown or unexpected error occurred during session execution. A fallback variant; clients that don't recognize a new error code can match on `retry_status` and `message` alone.

        - `type: "unknown_error"`

        - `message: string`

          Human-readable error description.

        - `retry_status: BetaManagedAgentsRetryStatusRetrying or BetaManagedAgentsRetryStatusExhausted or BetaManagedAgentsRetryStatusTerminal`

          What the client should do next.

          - `BetaManagedAgentsRetryStatusRetrying object`

            The server is retrying automatically. Client should wait; the same error type may fire again as retrying, then once as exhausted when the retry budget runs out.

            - `type: "retrying"`

          - `BetaManagedAgentsRetryStatusExhausted object`

            This turn is dead and the session returns to idle. Client may send a new prompt. User messages that the agent has not yet read stay queued for a later turn. If the session has `async_tools` enabled, it can stay `running` with no time limit. The client can send a new prompt before it goes idle, which can end open tool calls. It can also go idle with `requires_action` if a tool call still waits on the client.

            - `type: "exhausted"`

          - `BetaManagedAgentsRetryStatusTerminal object`

            The session encountered a terminal error and will transition to `terminated` state.

            - `type: "terminal"`

      - `BetaManagedAgentsModelOverloadedErrorObject object`

        The model is currently overloaded. Emitted after automatic retries are exhausted.

        - `type: "model_overloaded_error"`

        - `message: string`

          Human-readable error description.

        - `retry_status: BetaManagedAgentsRetryStatusRetrying or BetaManagedAgentsRetryStatusExhausted or BetaManagedAgentsRetryStatusTerminal`

          What the client should do next.

          - `BetaManagedAgentsRetryStatusRetrying object`

            The server is retrying automatically. Client should wait; the same error type may fire again as retrying, then once as exhausted when the retry budget runs out.

          - `BetaManagedAgentsRetryStatusExhausted object`

            This turn is dead and the session returns to idle. Client may send a new prompt. User messages that the agent has not yet read stay queued for a later turn. If the session has `async_tools` enabled, it can stay `running` with no time limit. The client can send a new prompt before it goes idle, which can end open tool calls. It can also go idle with `requires_action` if a tool call still waits on the client.

          - `BetaManagedAgentsRetryStatusTerminal object`

            The session encountered a terminal error and will transition to `terminated` state.

      - `BetaManagedAgentsModelRateLimitedErrorObject object`

        The model request was rate-limited.

        - `type: "model_rate_limited_error"`

        - `message: string`

          Human-readable error description.

        - `retry_status: BetaManagedAgentsRetryStatusRetrying or BetaManagedAgentsRetryStatusExhausted or BetaManagedAgentsRetryStatusTerminal`

          What the client should do next.

          - `BetaManagedAgentsRetryStatusRetrying object`

            The server is retrying automatically. Client should wait; the same error type may fire again as retrying, then once as exhausted when the retry budget runs out.

          - `BetaManagedAgentsRetryStatusExhausted object`

            This turn is dead and the session returns to idle. Client may send a new prompt. User messages that the agent has not yet read stay queued for a later turn. If the session has `async_tools` enabled, it can stay `running` with no time limit. The client can send a new prompt before it goes idle, which can end open tool calls. It can also go idle with `requires_action` if a tool call still waits on the client.

          - `BetaManagedAgentsRetryStatusTerminal object`

            The session encountered a terminal error and will transition to `terminated` state.

      - `BetaManagedAgentsModelRequestFailedErrorObject object`

        A model request failed for a reason other than overload or rate-limiting.

        - `type: "model_request_failed_error"`

        - `message: string`

          Human-readable error description.

        - `retry_status: BetaManagedAgentsRetryStatusRetrying or BetaManagedAgentsRetryStatusExhausted or BetaManagedAgentsRetryStatusTerminal`

          What the client should do next.

          - `BetaManagedAgentsRetryStatusRetrying object`

            The server is retrying automatically. Client should wait; the same error type may fire again as retrying, then once as exhausted when the retry budget runs out.

          - `BetaManagedAgentsRetryStatusExhausted object`

            This turn is dead and the session returns to idle. Client may send a new prompt. User messages that the agent has not yet read stay queued for a later turn. If the session has `async_tools` enabled, it can stay `running` with no time limit. The client can send a new prompt before it goes idle, which can end open tool calls. It can also go idle with `requires_action` if a tool call still waits on the client.

          - `BetaManagedAgentsRetryStatusTerminal object`

            The session encountered a terminal error and will transition to `terminated` state.

      - `BetaManagedAgentsMCPConnectionFailedErrorObject object`

        Failed to connect to an MCP server.

        - `type: "mcp_connection_failed_error"`

        - `mcp_server_name: string`

          Name of the MCP server that failed to connect.

        - `message: string`

          Human-readable error description.

        - `retry_status: BetaManagedAgentsRetryStatusRetrying or BetaManagedAgentsRetryStatusExhausted or BetaManagedAgentsRetryStatusTerminal`

          What the client should do next.

          - `BetaManagedAgentsRetryStatusRetrying object`

            The server is retrying automatically. Client should wait; the same error type may fire again as retrying, then once as exhausted when the retry budget runs out.

          - `BetaManagedAgentsRetryStatusExhausted object`

            This turn is dead and the session returns to idle. Client may send a new prompt. User messages that the agent has not yet read stay queued for a later turn. If the session has `async_tools` enabled, it can stay `running` with no time limit. The client can send a new prompt before it goes idle, which can end open tool calls. It can also go idle with `requires_action` if a tool call still waits on the client.

          - `BetaManagedAgentsRetryStatusTerminal object`

            The session encountered a terminal error and will transition to `terminated` state.

      - `BetaManagedAgentsMCPAuthenticationFailedErrorObject object`

        Authentication to an MCP server failed.

        - `type: "mcp_authentication_failed_error"`

        - `mcp_server_name: string`

          Name of the MCP server that failed authentication.

        - `message: string`

          Human-readable error description.

        - `retry_status: BetaManagedAgentsRetryStatusRetrying or BetaManagedAgentsRetryStatusExhausted or BetaManagedAgentsRetryStatusTerminal`

          What the client should do next.

          - `BetaManagedAgentsRetryStatusRetrying object`

            The server is retrying automatically. Client should wait; the same error type may fire again as retrying, then once as exhausted when the retry budget runs out.

          - `BetaManagedAgentsRetryStatusExhausted object`

            This turn is dead and the session returns to idle. Client may send a new prompt. User messages that the agent has not yet read stay queued for a later turn. If the session has `async_tools` enabled, it can stay `running` with no time limit. The client can send a new prompt before it goes idle, which can end open tool calls. It can also go idle with `requires_action` if a tool call still waits on the client.

          - `BetaManagedAgentsRetryStatusTerminal object`

            The session encountered a terminal error and will transition to `terminated` state.

      - `BetaManagedAgentsToolUseLimitReachedErrorObject object`

        The turn stopped at one of two limits on tool use, not because a request failed. One limit is on tool-use rounds (one model response that calls tools, plus running those tools, is one round). The other is on model responses in a row that each request a single tool call and are cut off by the model's output or context limit before the call is complete. None of those calls runs. `message` states the limit that applied. The thread goes idle with `stop_reason: retries_exhausted` (a child thread then terminates); the next `user.message` starts a new turn. If the session has `async_tools` enabled, the thread can stay `running` first. It can also go idle with `requires_action`, without terminating, if a tool call still waits on the client.

        - `type: "tool_use_limit_reached_error"`

        - `message: string`

          Human-readable error description.

        - `retry_status: BetaManagedAgentsRetryStatusRetrying or BetaManagedAgentsRetryStatusExhausted or BetaManagedAgentsRetryStatusTerminal`

          What the client should do next.

          - `BetaManagedAgentsRetryStatusRetrying object`

            The server is retrying automatically. Client should wait; the same error type may fire again as retrying, then once as exhausted when the retry budget runs out.

          - `BetaManagedAgentsRetryStatusExhausted object`

            This turn is dead and the session returns to idle. Client may send a new prompt. User messages that the agent has not yet read stay queued for a later turn. If the session has `async_tools` enabled, it can stay `running` with no time limit. The client can send a new prompt before it goes idle, which can end open tool calls. It can also go idle with `requires_action` if a tool call still waits on the client.

          - `BetaManagedAgentsRetryStatusTerminal object`

            The session encountered a terminal error and will transition to `terminated` state.

      - `BetaManagedAgentsCompactionLimitReachedErrorObject object`

        The turn stopped because the context was compacted the maximum number of times in a row without the model producing a message or a tool call, not because a request failed. The thread goes idle with `stop_reason: retries_exhausted` (a child thread then terminates); the next `user.message` starts a new turn. If the session has `async_tools` enabled, the thread can stay `running` first. It can also go idle with `requires_action`, without terminating, if a tool call still waits on the client.

        - `type: "compaction_limit_reached_error"`

        - `message: string`

          Human-readable error description.

        - `retry_status: BetaManagedAgentsRetryStatusRetrying or BetaManagedAgentsRetryStatusExhausted or BetaManagedAgentsRetryStatusTerminal`

          What the client should do next.

          - `BetaManagedAgentsRetryStatusRetrying object`

            The server is retrying automatically. Client should wait; the same error type may fire again as retrying, then once as exhausted when the retry budget runs out.

          - `BetaManagedAgentsRetryStatusExhausted object`

            This turn is dead and the session returns to idle. Client may send a new prompt. User messages that the agent has not yet read stay queued for a later turn. If the session has `async_tools` enabled, it can stay `running` with no time limit. The client can send a new prompt before it goes idle, which can end open tool calls. It can also go idle with `requires_action` if a tool call still waits on the client.

          - `BetaManagedAgentsRetryStatusTerminal object`

            The session encountered a terminal error and will transition to `terminated` state.

      - `BetaManagedAgentsS3AccessDeniedErrorObject object`

        S3 refused the sandbox's execution role, or the bucket does not belong to the account that created the session. No tool runs in the sandbox until it starts successfully.

        - `type: "s3_access_denied_error"`

        - `message: string`

          Human-readable error description.

        - `path: string or null`

          The `mount_path` of the entry that failed. Null when it could not be identified.

        - `retry_status: BetaManagedAgentsRetryStatusRetrying or BetaManagedAgentsRetryStatusExhausted or BetaManagedAgentsRetryStatusTerminal`

          What the client should do next. Always `exhausted`. Fix the cause before trying again. This error can end a running turn with the stop reason `retries_exhausted`. To retry, send a new message, which tries the mounts and copies again. Messages the session already accepted are kept, so do not send them again. If the session is already idle, it keeps its stop reason, and no `session.status_idle` event follows.

          - `BetaManagedAgentsRetryStatusRetrying object`

            The server is retrying automatically. Client should wait; the same error type may fire again as retrying, then once as exhausted when the retry budget runs out.

          - `BetaManagedAgentsRetryStatusExhausted object`

            This turn is dead and the session returns to idle. Client may send a new prompt. User messages that the agent has not yet read stay queued for a later turn. If the session has `async_tools` enabled, it can stay `running` with no time limit. The client can send a new prompt before it goes idle, which can end open tool calls. It can also go idle with `requires_action` if a tool call still waits on the client.

          - `BetaManagedAgentsRetryStatusTerminal object`

            The session encountered a terminal error and will transition to `terminated` state.

      - `BetaManagedAgentsS3NotFoundErrorObject object`

        The bucket of a mount, or the object of a copy, does not exist. No tool runs in the sandbox until it starts successfully.

        - `type: "s3_not_found_error"`

        - `message: string`

          Human-readable error description.

        - `path: string or null`

          The `mount_path` of the entry that failed. Null when it could not be identified.

        - `retry_status: BetaManagedAgentsRetryStatusRetrying or BetaManagedAgentsRetryStatusExhausted or BetaManagedAgentsRetryStatusTerminal`

          What the client should do next. Always `exhausted`. Fix the cause before trying again. This error can end a running turn with the stop reason `retries_exhausted`. To retry, send a new message, which tries the mounts and copies again. Messages the session already accepted are kept, so do not send them again. If the session is already idle, it keeps its stop reason, and no `session.status_idle` event follows.

          - `BetaManagedAgentsRetryStatusRetrying object`

            The server is retrying automatically. Client should wait; the same error type may fire again as retrying, then once as exhausted when the retry budget runs out.

          - `BetaManagedAgentsRetryStatusExhausted object`

            This turn is dead and the session returns to idle. Client may send a new prompt. User messages that the agent has not yet read stay queued for a later turn. If the session has `async_tools` enabled, it can stay `running` with no time limit. The client can send a new prompt before it goes idle, which can end open tool calls. It can also go idle with `requires_action` if a tool call still waits on the client.

          - `BetaManagedAgentsRetryStatusTerminal object`

            The session encountered a terminal error and will transition to `terminated` state.

      - `BetaManagedAgentsS3MountErrorObject object`

        A mount failed, and no more specific error type describes the cause. It can also be sent, with a null `path`, when the sandbox is not ready in time. No tool runs in the sandbox until it starts successfully.

        - `type: "s3_mount_error"`

        - `message: string`

          Human-readable error description.

        - `path: string or null`

          The `mount_path` of the entry that failed. Null when it could not be identified.

        - `retry_status: BetaManagedAgentsRetryStatusRetrying or BetaManagedAgentsRetryStatusExhausted or BetaManagedAgentsRetryStatusTerminal`

          What the client should do next. Always `exhausted`. Fix the cause, if there is one, before trying again. This error can end a running turn with the stop reason `retries_exhausted`. To retry, send a new message, which tries the mounts and copies again. Messages the session already accepted are kept, so do not send them again. If the session is already idle, it keeps its stop reason, and no `session.status_idle` event follows. If the sandbox stopped while a tool call was running and the retry fails too, create a new session.

          - `BetaManagedAgentsRetryStatusRetrying object`

            The server is retrying automatically. Client should wait; the same error type may fire again as retrying, then once as exhausted when the retry budget runs out.

          - `BetaManagedAgentsRetryStatusExhausted object`

            This turn is dead and the session returns to idle. Client may send a new prompt. User messages that the agent has not yet read stay queued for a later turn. If the session has `async_tools` enabled, it can stay `running` with no time limit. The client can send a new prompt before it goes idle, which can end open tool calls. It can also go idle with `requires_action` if a tool call still waits on the client.

          - `BetaManagedAgentsRetryStatusTerminal object`

            The session encountered a terminal error and will transition to `terminated` state.

      - `BetaManagedAgentsS3CopyErrorObject object`

        A copy failed, and no more specific error type describes the cause. An object over the `s3_object` size limits is one such cause. No tool runs in the sandbox until it starts successfully.

        - `type: "s3_copy_error"`

        - `message: string`

          Human-readable error description.

        - `path: string or null`

          The `mount_path` of the entry that failed. Null when it could not be identified.

        - `retry_status: BetaManagedAgentsRetryStatusRetrying or BetaManagedAgentsRetryStatusExhausted or BetaManagedAgentsRetryStatusTerminal`

          What the client should do next. Always `exhausted`. Fix the cause before trying again. This error can end a running turn with the stop reason `retries_exhausted`. To retry, send a new message, which tries the mounts and copies again. Messages the session already accepted are kept, so do not send them again. If the session is already idle, it keeps its stop reason, and no `session.status_idle` event follows.

          - `BetaManagedAgentsRetryStatusRetrying object`

            The server is retrying automatically. Client should wait; the same error type may fire again as retrying, then once as exhausted when the retry budget runs out.

          - `BetaManagedAgentsRetryStatusExhausted object`

            This turn is dead and the session returns to idle. Client may send a new prompt. User messages that the agent has not yet read stay queued for a later turn. If the session has `async_tools` enabled, it can stay `running` with no time limit. The client can send a new prompt before it goes idle, which can end open tool calls. It can also go idle with `requires_action` if a tool call still waits on the client.

          - `BetaManagedAgentsRetryStatusTerminal object`

            The session encountered a terminal error and will transition to `terminated` state.

      - `BetaManagedAgentsMountPathConflictErrorObject object`

        The `mount_path` of an `s3_mount` or `s3_object` is at, above, or under a mount the sandbox already holds. An `s3_object` under storage kept for this session alone, such as AgentCore session storage, is not a conflict. A retry cannot clear the conflict: create a new session with another path, or change the sandbox.

        - `type: "mount_path_conflict_error"`

        - `message: string`

          Human-readable error description.

        - `path: string or null`

          The `mount_path` of the entry that failed. Null when it could not be identified.

        - `retry_status: BetaManagedAgentsRetryStatusRetrying or BetaManagedAgentsRetryStatusExhausted or BetaManagedAgentsRetryStatusTerminal`

          What the client should do next. Always `exhausted`. Create a new session with another path, or change the sandbox. This error can end a running turn with the stop reason `retries_exhausted`. If the session is already idle, it keeps its stop reason, and no `session.status_idle` event follows.

          - `BetaManagedAgentsRetryStatusRetrying object`

            The server is retrying automatically. Client should wait; the same error type may fire again as retrying, then once as exhausted when the retry budget runs out.

          - `BetaManagedAgentsRetryStatusExhausted object`

            This turn is dead and the session returns to idle. Client may send a new prompt. User messages that the agent has not yet read stay queued for a later turn. If the session has `async_tools` enabled, it can stay `running` with no time limit. The client can send a new prompt before it goes idle, which can end open tool calls. It can also go idle with `requires_action` if a tool call still waits on the client.

          - `BetaManagedAgentsRetryStatusTerminal object`

            The session encountered a terminal error and will transition to `terminated` state.

      - `BetaManagedAgentsWorkingDirectoryErrorObject object`

        `working_directory` does not exist, and the user the session's tools run as may not create it. A retry cannot clear it: create a new session with another path, or change the sandbox.

        - `type: "working_directory_error"`

        - `message: string`

          Human-readable error description.

        - `path: string or null`

          The session's `working_directory`. Null when it could not be identified.

        - `retry_status: BetaManagedAgentsRetryStatusRetrying or BetaManagedAgentsRetryStatusExhausted or BetaManagedAgentsRetryStatusTerminal`

          What the client should do next. Always `exhausted`. Create a new session with another path, or change the sandbox. This error can end a running turn with the stop reason `retries_exhausted`. If the session is already idle, it keeps its stop reason, and no `session.status_idle` event follows.

          - `BetaManagedAgentsRetryStatusRetrying object`

            The server is retrying automatically. Client should wait; the same error type may fire again as retrying, then once as exhausted when the retry budget runs out.

          - `BetaManagedAgentsRetryStatusExhausted object`

            This turn is dead and the session returns to idle. Client may send a new prompt. User messages that the agent has not yet read stay queued for a later turn. If the session has `async_tools` enabled, it can stay `running` with no time limit. The client can send a new prompt before it goes idle, which can end open tool calls. It can also go idle with `requires_action` if a tool call still waits on the client.

          - `BetaManagedAgentsRetryStatusTerminal object`

            The session encountered a terminal error and will transition to `terminated` state.

    - `processed_at: string`

      Timestamp when the error occurred.

      format: date-time

  - `BetaManagedAgentsSessionStatusRescheduledEvent object`

    Indicates the session is recovering from an error state and is rescheduled for execution.

    - `type: "session.status_rescheduled"`

    - `id: string`

      Unique identifier for this event.

    - `processed_at: string`

      Timestamp of status change.

      format: date-time

  - `BetaManagedAgentsSessionStatusRunningEvent object`

    Indicates the session is actively running and the agent is working.

    - `type: "session.status_running"`

    - `id: string`

      Unique identifier for this event.

    - `processed_at: string`

      Timestamp of status change.

      format: date-time

  - `BetaManagedAgentsSessionStatusIdleEvent object`

    Indicates the agent has paused and is awaiting user input.

    - `type: "session.status_idle"`

    - `id: string`

      Unique identifier for this event.

    - `processed_at: string`

      Timestamp of status change.

      format: date-time

    - `stop_details: BetaManagedAgentsSessionRefusalStopDetails or null`

      Structured information about why the session stopped. `null` when there is nothing more to report.

      - `type: "refusal"`

      - `category: "cyber" or "bio" or "frontier_llm" or 3 more or null`

        The policy category that triggered the refusal, or `null` when there is no named category. New values can be added over time.

        - `"cyber"`

        - `"bio"`

        - `"frontier_llm"`

        - `"reasoning_extraction"`

        - `"general_harms"`

        - `"cryptanalysis"`

      - `explanation: string or null`

        Human-readable explanation of the refusal, or `null` when none is available. The wording can change, so do not parse it.

    - `stop_reason: BetaManagedAgentsSessionEndTurn or BetaManagedAgentsSessionRequiresAction or BetaManagedAgentsSessionRetriesExhausted or 2 more`

      - `BetaManagedAgentsSessionEndTurn object`

        The agent completed its turn naturally and is ready for the next user message.

        - `type: "end_turn"`

      - `BetaManagedAgentsSessionRequiresAction object`

        The agent is idle waiting on one or more blocking user-input events (tool confirmation, custom tool result, etc.). Resolving all of them transitions the session back to running. If the session has `async_tools` enabled, it can also go back to running after some of them are resolved, after an accepted `user.message`, or with no input from the client.

        - `type: "requires_action"`

        - `event_ids: array of string`

          The ids of events the agent is blocked on. Resolving fewer than all re-emits `session.status_idle` with the remainder. If the session has `async_tools` enabled, it can go to `running` first, and the next idle event can list other ids. Several idle events can list the same id, so execute each call only once.

      - `BetaManagedAgentsSessionRetriesExhausted object`

        The turn ended because repeated errors exhausted the retry budget or an error escalated to `retry_status: 'exhausted'`.

        - `type: "retries_exhausted"`

      - `BetaManagedAgentsSessionBudgetReached object`

        The agent stopped because the session's tracked list cost reached its budget, or because its usage includes a model with no list price (which the budget cannot measure). Raise the budget to continue — or, if raising is rejected because a model has no list price, remove the budget.

        - `type: "budget_reached"`

      - `BetaManagedAgentsSessionRefusal object`

        The turn ended because the model's response was refused, for example by a safety classifier.

        - `type: "refusal"`

  - `BetaManagedAgentsSessionStatusTerminatedEvent object`

    Indicates the session has terminated, either due to an error or completion.

    - `type: "session.status_terminated"`

    - `id: string`

      Unique identifier for this event.

    - `processed_at: string`

      Timestamp of status change.

      format: date-time

  - `BetaManagedAgentsSessionThreadCreatedEvent object`

    Emitted when a child thread is created. Written to the parent thread's output stream so clients observing the session see child creation.

    - `type: "session.thread_created"`

    - `id: string`

      Unique identifier for this event.

    - `agent_name: string`

      Name of the callable agent the thread runs.

    - `processed_at: string`

      Timestamp when the thread was created.

      format: date-time

    - `session_thread_id: string`

      Public `sthr_` ID of the newly created thread.

    - `workflow_run_id: string or null`

      Identifier of the workflow run that created the thread, or `null` for any other thread.

  - `BetaManagedAgentsSessionThreadStatusRunningEvent object`

    A session thread has begun executing. Emitted on the thread's own stream and cross-posted to the primary stream for child threads.

    - `type: "session.thread_status_running"`

    - `id: string`

      Unique identifier for this event.

    - `agent_name: string`

      Name of the agent the thread runs.

    - `processed_at: string`

      Timestamp of the status transition.

      format: date-time

    - `session_thread_id: string`

      Public sthr_ ID of the thread that started running.

  - `BetaManagedAgentsSessionThreadStatusIdleEvent object`

    A session thread has yielded and is awaiting input. Emitted on the thread's own stream and cross-posted to the primary stream for child threads.

    - `type: "session.thread_status_idle"`

    - `id: string`

      Unique identifier for this event.

    - `agent_name: string`

      Name of the agent the thread runs.

    - `processed_at: string`

      Timestamp of the status transition.

      format: date-time

    - `session_thread_id: string`

      Public sthr_ ID of the thread that went idle.

    - `stop_details: BetaManagedAgentsSessionRefusalStopDetails or null`

      Structured information about why the thread stopped. `null` when there is nothing more to report.

    - `stop_reason: BetaManagedAgentsSessionEndTurn or BetaManagedAgentsSessionRequiresAction or BetaManagedAgentsSessionRetriesExhausted or 2 more`

      - `BetaManagedAgentsSessionEndTurn object`

        The agent completed its turn naturally and is ready for the next user message.

      - `BetaManagedAgentsSessionRequiresAction object`

        The agent is idle waiting on one or more blocking user-input events (tool confirmation, custom tool result, etc.). Resolving all of them transitions the session back to running. If the session has `async_tools` enabled, it can also go back to running after some of them are resolved, after an accepted `user.message`, or with no input from the client.

      - `BetaManagedAgentsSessionRetriesExhausted object`

        The turn ended because repeated errors exhausted the retry budget or an error escalated to `retry_status: 'exhausted'`.

      - `BetaManagedAgentsSessionBudgetReached object`

        The agent stopped because the session's tracked list cost reached its budget, or because its usage includes a model with no list price (which the budget cannot measure). Raise the budget to continue — or, if raising is rejected because a model has no list price, remove the budget.

      - `BetaManagedAgentsSessionRefusal object`

        The turn ended because the model's response was refused, for example by a safety classifier.

  - `BetaManagedAgentsSessionThreadStatusTerminatedEvent object`

    A session thread has terminated and will accept no further input. Emitted on the thread's own stream and cross-posted to the primary stream for child threads.

    - `type: "session.thread_status_terminated"`

    - `id: string`

      Unique identifier for this event.

    - `agent_name: string`

      Name of the agent the thread runs.

    - `processed_at: string`

      Timestamp of the status transition.

      format: date-time

    - `session_thread_id: string`

      Public sthr_ ID of the thread that terminated.

  - `BetaManagedAgentsSessionThreadStatusRescheduledEvent object`

    A session thread hit a transient error and is retrying automatically. Emitted on the thread's own stream and cross-posted to the primary stream for child threads.

    - `type: "session.thread_status_rescheduled"`

    - `id: string`

      Unique identifier for this event.

    - `agent_name: string`

      Name of the agent the thread runs.

    - `processed_at: string`

      Timestamp of the status transition.

      format: date-time

    - `session_thread_id: string`

      Public sthr_ ID of the thread that is retrying.

  - `BetaManagedAgentsBedrockSessionUpdatedEvent object`

    Emitted when a session update changed at least one field. The new configuration applies from the next turn.

    - `type: "session.updated"`

    - `id: string`

      Unique identifier for this event.

      pattern: ^sevt_(local_)?01[1-9A-HJ-NP-Za-km-z]{22}$

    - `processed_at: string`

      Timestamp when the update was applied.

      format: date-time

    - `sent_by: BetaManagedAgentsCallerIdentity or null`

      The caller that made the update. Null when none was recorded.

    - `agent: optional BetaManagedAgentsBedrockSessionAgent`

      The session's effective agent configuration after the update. Present only when the update changed `agent` (tools or mcp_servers); when present it is the full materialised snapshot, not a diff.

      - `type: "agent"`

      - `id: string`

        Unique identifier of the agent.

      - `description: string or null`

        Description of what the agent does. Null if unset.

      - `mcp_servers: array of BetaManagedAgentsGatewayMCPServer`

        MCP servers the agent connects to.

        - `BetaManagedAgentsAWSAgentCoreGatewayMCPServer object`

          MCP server connection through an Amazon Bedrock AgentCore gateway as returned in API responses.

          - `type: "aws_agentcore_gateway"`

          - `gateway_arn: string`

            ARN of the gateway.

          - `name: string`

            Unique name of this server, referenced by mcp_toolset configurations.

      - `model: BetaManagedAgentsModelConfig`

        Model the agent uses.

        - `id: BetaManagedAgentsModel`

          The model that will power your agent.

          See [models](https://docs.anthropic.com/en/docs/models-overview) for additional details and options.

          - `"claude-opus-5-6"`

            Powerful intelligence for coding, knowledge work, and long-running agents

          - `"claude-sonnet-5-6"`

            Efficient model for coding and agents

          - `"claude-fable-5-2"`

            Built for the most ambitious work in coding, enterprise workflows, and the sciences

          - `"claude-haiku-5-5"`

            Fastest model for high-volume, real-time tasks

          - `"claude-sonnet-5-5"`

            Efficient model for coding and agents

          - `"claude-opus-5-5"`

            Powerful intelligence for coding, knowledge work, and long-running agents

          - `"claude-fable-5-1"`

            Frontier intelligence for ambitious tasks across coding, scientific discovery, and enterprise workflows

          - `"claude-sonnet-5"`

            Efficient model for coding and agents

          - `"claude-fable-5"`

            Next generation of intelligence for the hardest knowledge work and coding problems

          - `"claude-opus-5"`

            Powerful intelligence for long-running agents and coding

          - `"claude-opus-4-8"`

            Powerful intelligence for long-running agents and coding

          - `"claude-opus-4-7"`

            Powerful intelligence for long-running agents and coding

          - `"claude-opus-4-6"`

            Powerful intelligence for long-running agents and coding

          - `"claude-sonnet-4-6"`

            Best combination of speed and intelligence

          - `"claude-haiku-4-5"`

          - `"claude-haiku-4-5-20251001"`

          - `"claude-opus-4-5"`

            **Deprecated**: Will reach end-of-life on January 22, 2027. Please migrate to claude-opus-5-5. Visit https://docs.anthropic.com/en/docs/resources/model-deprecations for more information.

            Powerful intelligence for long-running agents and coding

          - `"claude-opus-4-5-20251101"`

            **Deprecated**: Will reach end-of-life on January 22, 2027. Please migrate to claude-opus-5-5. Visit https://docs.anthropic.com/en/docs/resources/model-deprecations for more information.

            Powerful intelligence for long-running agents and coding

          - `string`

        - `effort: optional BetaManagedAgentsEffortLow or BetaManagedAgentsEffortMedium or BetaManagedAgentsEffortHigh or 2 more`

          How hard Claude works on each inference call. One of `low`, `medium`, `high`, `xhigh`, `max`. Always present; resolved to the per-model default at save time when not supplied.

          - `BetaManagedAgentsEffortLow object`

            Low effort. Favors latency over reasoning depth.

            - `type: "low"`

          - `BetaManagedAgentsEffortMedium object`

            Medium effort. Balances latency and reasoning depth.

            - `type: "medium"`

          - `BetaManagedAgentsEffortHigh object`

            High effort. Favors reasoning depth.

            - `type: "high"`

          - `BetaManagedAgentsEffortXHigh object`

            Extra-high effort. Not all models accept this level.

            - `type: "xhigh"`

          - `BetaManagedAgentsEffortMax object`

            Maximum effort. Favors reasoning depth over latency.

            - `type: "max"`

        - `inference_geo: optional string`

          Geographic region for model inference. When unset, requests fall through to the workspace's default_inference_geo.

        - `speed: optional "standard" or "fast"`

          Inference speed mode. `fast` provides significantly faster output token generation at premium pricing. Defaults to `standard`. Not all models support `fast`; invalid combinations are rejected at create time.

          - `"standard"`

          - `"fast"`

      - `multiagent: BetaManagedAgentsBedrockSessionMultiagent or null`

        Resolved multiagent orchestration configuration. Null when the agent is single-threaded.

        - `BetaManagedAgentsBedrockSessionMultiagentCoordinator object`

          Resolved coordinator topology with full agent definitions for each roster member.

          - `type: "coordinator"`

          - `agents: array of BetaManagedAgentsBedrockSessionRosterEntry`

            Full `agent` definitions the coordinator may spawn as session threads.

            - `BetaManagedAgentsBedrockSessionThreadAgent object`

              Resolved `agent` definition for a single `session_thread` on Amazon Bedrock. Snapshot of the agent at thread creation time. The multiagent roster is not repeated here; read it from the session's `agent`.

              - `type: "agent"`

              - `id: string`

                Unique identifier of the agent.

              - `description: string or null`

                Description of what the agent does. Null if unset.

              - `mcp_servers: array of BetaManagedAgentsGatewayMCPServer`

                MCP servers the agent connects to.

                - `BetaManagedAgentsAWSAgentCoreGatewayMCPServer object`

                  MCP server connection through an Amazon Bedrock AgentCore gateway as returned in API responses.

              - `model: BetaManagedAgentsModelConfig`

                Model the agent uses.

              - `name: string`

                Human-readable name of the agent.

              - `skills: array of BetaManagedAgentsSandboxSkill`

                Folders of skills available to the agent, with `{session_id}` filled in.

                - `BetaManagedAgentsSandboxPathSkill object`

                  A folder in the session's sandbox that contains skills, as returned in API responses.

                  - `type: "sandbox_path"`

                  - `path: string`

                    Absolute path of the folder.

                - `BetaManagedAgentsS3MountSkill object`

                  An S3 folder that contains skills, as returned in API responses.

                  - `type: "s3_mount"`

                  - `mount_path: string`

                    Where the folder is mounted in the sandbox.

                  - `region: string`

                    AWS Region of the bucket.

                  - `s3_uri: string`

                    The S3 folder, with exactly one trailing `/`. `{session_id}` is returned as written.

              - `system: string or null`

                System prompt. Null if unset.

              - `tools: array of BetaManagedAgentsBedrockAgentTool`

                Tool configurations available to the agent.

                - `BetaManagedAgentsAgentToolset20260401 object`

                  - `type: "agent_toolset_20260401"`

                  - `configs: array of BetaManagedAgentsAgentToolConfig`

                    - `BetaManagedAgentsBashToolConfig object`

                      Configuration for the bash tool.

                      - `type: "bash"`

                      - `enabled: boolean`

                      - `name: "bash"`

                      - `permission_policy: BetaManagedAgentsAlwaysAllowPolicy or BetaManagedAgentsAlwaysAskPolicy or BetaManagedAgentsAutoPolicy`

                        Permission policy for tool execution.

                        - `BetaManagedAgentsAlwaysAllowPolicy object`

                          Tool calls are automatically approved without user confirmation.

                          - `type: "always_allow"`

                        - `BetaManagedAgentsAlwaysAskPolicy object`

                          Tool calls require user confirmation before execution.

                          - `type: "always_ask"`

                        - `BetaManagedAgentsAutoPolicy object`

                          The server decides each tool call individually: it judges, from the tool, its input, and the session content so far, whether the call is safe to execute or high-risk, and evaluates it to allow when judged safe and to deny when judged high-risk. A call the server cannot reach a judgement on evaluates to ask, or for some causes to deny, for example when the organization is out of credits or has reached a spend limit.

                          - `type: "auto"`

                    - `BetaManagedAgentsEditToolConfig object`

                      Configuration for the edit tool.

                      - `type: "edit"`

                      - `enabled: boolean`

                      - `name: "edit"`

                      - `permission_policy: BetaManagedAgentsAlwaysAllowPolicy or BetaManagedAgentsAlwaysAskPolicy or BetaManagedAgentsAutoPolicy`

                        Permission policy for tool execution.

                        - `BetaManagedAgentsAlwaysAllowPolicy object`

                          Tool calls are automatically approved without user confirmation.

                        - `BetaManagedAgentsAlwaysAskPolicy object`

                          Tool calls require user confirmation before execution.

                        - `BetaManagedAgentsAutoPolicy object`

                          The server decides each tool call individually: it judges, from the tool, its input, and the session content so far, whether the call is safe to execute or high-risk, and evaluates it to allow when judged safe and to deny when judged high-risk. A call the server cannot reach a judgement on evaluates to ask, or for some causes to deny, for example when the organization is out of credits or has reached a spend limit.

                    - `BetaManagedAgentsReadToolConfig object`

                      Configuration for the read tool.

                      - `type: "read"`

                      - `enabled: boolean`

                      - `name: "read"`

                      - `permission_policy: BetaManagedAgentsAlwaysAllowPolicy or BetaManagedAgentsAlwaysAskPolicy or BetaManagedAgentsAutoPolicy`

                        Permission policy for tool execution.

                        - `BetaManagedAgentsAlwaysAllowPolicy object`

                          Tool calls are automatically approved without user confirmation.

                        - `BetaManagedAgentsAlwaysAskPolicy object`

                          Tool calls require user confirmation before execution.

                        - `BetaManagedAgentsAutoPolicy object`

                          The server decides each tool call individually: it judges, from the tool, its input, and the session content so far, whether the call is safe to execute or high-risk, and evaluates it to allow when judged safe and to deny when judged high-risk. A call the server cannot reach a judgement on evaluates to ask, or for some causes to deny, for example when the organization is out of credits or has reached a spend limit.

                    - `BetaManagedAgentsWriteToolConfig object`

                      Configuration for the write tool.

                      - `type: "write"`

                      - `enabled: boolean`

                      - `name: "write"`

                      - `permission_policy: BetaManagedAgentsAlwaysAllowPolicy or BetaManagedAgentsAlwaysAskPolicy or BetaManagedAgentsAutoPolicy`

                        Permission policy for tool execution.

                        - `BetaManagedAgentsAlwaysAllowPolicy object`

                          Tool calls are automatically approved without user confirmation.

                        - `BetaManagedAgentsAlwaysAskPolicy object`

                          Tool calls require user confirmation before execution.

                        - `BetaManagedAgentsAutoPolicy object`

                          The server decides each tool call individually: it judges, from the tool, its input, and the session content so far, whether the call is safe to execute or high-risk, and evaluates it to allow when judged safe and to deny when judged high-risk. A call the server cannot reach a judgement on evaluates to ask, or for some causes to deny, for example when the organization is out of credits or has reached a spend limit.

                    - `BetaManagedAgentsGlobToolConfig object`

                      Configuration for the glob tool.

                      - `type: "glob"`

                      - `enabled: boolean`

                      - `name: "glob"`

                      - `permission_policy: BetaManagedAgentsAlwaysAllowPolicy or BetaManagedAgentsAlwaysAskPolicy or BetaManagedAgentsAutoPolicy`

                        Permission policy for tool execution.

                        - `BetaManagedAgentsAlwaysAllowPolicy object`

                          Tool calls are automatically approved without user confirmation.

                        - `BetaManagedAgentsAlwaysAskPolicy object`

                          Tool calls require user confirmation before execution.

                        - `BetaManagedAgentsAutoPolicy object`

                          The server decides each tool call individually: it judges, from the tool, its input, and the session content so far, whether the call is safe to execute or high-risk, and evaluates it to allow when judged safe and to deny when judged high-risk. A call the server cannot reach a judgement on evaluates to ask, or for some causes to deny, for example when the organization is out of credits or has reached a spend limit.

                    - `BetaManagedAgentsGrepToolConfig object`

                      Configuration for the grep tool.

                      - `type: "grep"`

                      - `enabled: boolean`

                      - `name: "grep"`

                      - `permission_policy: BetaManagedAgentsAlwaysAllowPolicy or BetaManagedAgentsAlwaysAskPolicy or BetaManagedAgentsAutoPolicy`

                        Permission policy for tool execution.

                        - `BetaManagedAgentsAlwaysAllowPolicy object`

                          Tool calls are automatically approved without user confirmation.

                        - `BetaManagedAgentsAlwaysAskPolicy object`

                          Tool calls require user confirmation before execution.

                        - `BetaManagedAgentsAutoPolicy object`

                          The server decides each tool call individually: it judges, from the tool, its input, and the session content so far, whether the call is safe to execute or high-risk, and evaluates it to allow when judged safe and to deny when judged high-risk. A call the server cannot reach a judgement on evaluates to ask, or for some causes to deny, for example when the organization is out of credits or has reached a spend limit.

                    - `BetaManagedAgentsWebFetchToolConfig object`

                      Configuration for the web_fetch tool.

                      - `type: "web_fetch"`

                      - `enabled: boolean`

                      - `name: "web_fetch"`

                      - `permission_policy: BetaManagedAgentsAlwaysAllowPolicy or BetaManagedAgentsAlwaysAskPolicy or BetaManagedAgentsAutoPolicy`

                        Permission policy for tool execution.

                        - `BetaManagedAgentsAlwaysAllowPolicy object`

                          Tool calls are automatically approved without user confirmation.

                        - `BetaManagedAgentsAlwaysAskPolicy object`

                          Tool calls require user confirmation before execution.

                        - `BetaManagedAgentsAutoPolicy object`

                          The server decides each tool call individually: it judges, from the tool, its input, and the session content so far, whether the call is safe to execute or high-risk, and evaluates it to allow when judged safe and to deny when judged high-risk. A call the server cannot reach a judgement on evaluates to ask, or for some causes to deny, for example when the organization is out of credits or has reached a spend limit.

                      - `url_sources: BetaManagedAgentsWebFetchURLSources or null`

                        Which sources contribute URLs the tool may fetch, always in the object form. Null when not set, which allows every source.

                        - `client_tool_results: BetaManagedAgentsWebFetchURLSourceToolFilter or null`

                          Which custom tools' results contribute URLs that may be fetched. Null when not set, which allows every custom tool's results.

                          - `BetaManagedAgentsWebFetchURLSourceAll object`

                            Every URL from this source may be fetched. This is the default.

                            - `type: "all"`

                          - `BetaManagedAgentsWebFetchURLSourceNone object`

                            This source contributes no URLs that may be fetched.

                            - `type: "none"`

                          - `BetaManagedAgentsWebFetchURLSourceOnly object`

                            Only the named tools' results contribute URLs that may be fetched.

                            - `type: "only"`

                            - `tools: array of BetaManagedAgentsWebFetchURLSourceToolReference`

                              The tools whose results contribute. Between 1 and 128 entries, each with a different name. An empty list is rejected; use "none" to allow no tool's results.

                              - `type: "tool_reference"`

                                Must be "tool_reference".

                              - `name: string`

                                Name of the tool. Compared exactly, so upper and lower case letters are different.

                                minLength: 1, maxLength: 128

                          - `BetaManagedAgentsWebFetchURLSourceExcept object`

                            Every tool's results contribute URLs that may be fetched, except the named tools' results.

                            - `type: "except"`

                            - `tools: array of BetaManagedAgentsWebFetchURLSourceToolReference`

                              The tools whose results do not contribute. Between 1 and 128 entries, each with a different name. An empty list is rejected; use "all" to leave out no tool's results.

                              - `type: "tool_reference"`

                                Must be "tool_reference".

                              - `name: string`

                                Name of the tool. Compared exactly, so upper and lower case letters are different.

                                minLength: 1, maxLength: 128

                        - `server_tool_results: BetaManagedAgentsWebFetchURLSourceToolFilter or null`

                          Which of the web_search and web_fetch tools' results contribute URLs that may be fetched. Null when not set, which allows both.

                        - `user_input: BetaManagedAgentsWebFetchURLSourceUserInput or null`

                          Whether URLs in the text of user messages may be fetched. Null when not set, which allows them.

                          - `BetaManagedAgentsWebFetchURLSourceAll object`

                            Every URL from this source may be fetched. This is the default.

                          - `BetaManagedAgentsWebFetchURLSourceNone object`

                            This source contributes no URLs that may be fetched.

                      - `allowed_domains: optional array of string`

                      - `blocked_domains: optional array of string`

                      - `max_content_tokens: optional number or null`

                        format: int32

                    - `BetaManagedAgentsWebSearchToolConfig object`

                      Configuration for the web_search tool.

                      - `type: "web_search"`

                      - `enabled: boolean`

                      - `name: "web_search"`

                      - `permission_policy: BetaManagedAgentsAlwaysAllowPolicy or BetaManagedAgentsAlwaysAskPolicy or BetaManagedAgentsAutoPolicy`

                        Permission policy for tool execution.

                        - `BetaManagedAgentsAlwaysAllowPolicy object`

                          Tool calls are automatically approved without user confirmation.

                        - `BetaManagedAgentsAlwaysAskPolicy object`

                          Tool calls require user confirmation before execution.

                        - `BetaManagedAgentsAutoPolicy object`

                          The server decides each tool call individually: it judges, from the tool, its input, and the session content so far, whether the call is safe to execute or high-risk, and evaluates it to allow when judged safe and to deny when judged high-risk. A call the server cannot reach a judgement on evaluates to ask, or for some causes to deny, for example when the organization is out of credits or has reached a spend limit.

                      - `allowed_domains: optional array of string`

                      - `blocked_domains: optional array of string`

                      - `user_location: optional BetaManagedAgentsUserLocation or null`

                        Approximate user location for search result localization.

                        - `type: "approximate"`

                          Location precision. Only "approximate" is supported.

                        - `city: optional string or null`

                          City name.

                          minLength: 1, maxLength: 255

                        - `country: optional string or null`

                          Two-letter ISO 3166-1 country code, uppercase.

                          pattern: ^[A-Z]{2}$

                        - `region: optional string or null`

                          Region or state name.

                          minLength: 1, maxLength: 255

                        - `timezone: optional string or null`

                          IANA timezone identifier, e.g. "America/Los_Angeles".

                          minLength: 1, maxLength: 255

                  - `default_config: BetaManagedAgentsAgentToolsetDefaultConfig`

                    Resolved default configuration for agent tools.

                    - `enabled: boolean`

                    - `permission_policy: BetaManagedAgentsAlwaysAllowPolicy or BetaManagedAgentsAlwaysAskPolicy or BetaManagedAgentsAutoPolicy`

                      Permission policy for tool execution.

                      - `BetaManagedAgentsAlwaysAllowPolicy object`

                        Tool calls are automatically approved without user confirmation.

                      - `BetaManagedAgentsAlwaysAskPolicy object`

                        Tool calls require user confirmation before execution.

                      - `BetaManagedAgentsAutoPolicy object`

                        The server decides each tool call individually: it judges, from the tool, its input, and the session content so far, whether the call is safe to execute or high-risk, and evaluates it to allow when judged safe and to deny when judged high-risk. A call the server cannot reach a judgement on evaluates to ask, or for some causes to deny, for example when the organization is out of credits or has reached a spend limit.

                - `BetaManagedAgentsMCPToolset object`

                  - `type: "mcp_toolset"`

                  - `configs: array of BetaManagedAgentsMCPToolConfig`

                    - `enabled: boolean`

                    - `name: string`

                    - `permission_policy: BetaManagedAgentsAlwaysAllowPolicy or BetaManagedAgentsAlwaysAskPolicy or BetaManagedAgentsAutoPolicy`

                      Permission policy for tool execution.

                      - `BetaManagedAgentsAlwaysAllowPolicy object`

                        Tool calls are automatically approved without user confirmation.

                      - `BetaManagedAgentsAlwaysAskPolicy object`

                        Tool calls require user confirmation before execution.

                      - `BetaManagedAgentsAutoPolicy object`

                        The server decides each tool call individually: it judges, from the tool, its input, and the session content so far, whether the call is safe to execute or high-risk, and evaluates it to allow when judged safe and to deny when judged high-risk. A call the server cannot reach a judgement on evaluates to ask, or for some causes to deny, for example when the organization is out of credits or has reached a spend limit.

                  - `default_config: BetaManagedAgentsMCPToolsetDefaultConfig`

                    Resolved default configuration for all tools from an MCP server.

                    - `enabled: boolean`

                    - `permission_policy: BetaManagedAgentsAlwaysAllowPolicy or BetaManagedAgentsAlwaysAskPolicy or BetaManagedAgentsAutoPolicy`

                      Permission policy for tool execution.

                      - `BetaManagedAgentsAlwaysAllowPolicy object`

                        Tool calls are automatically approved without user confirmation.

                      - `BetaManagedAgentsAlwaysAskPolicy object`

                        Tool calls require user confirmation before execution.

                      - `BetaManagedAgentsAutoPolicy object`

                        The server decides each tool call individually: it judges, from the tool, its input, and the session content so far, whether the call is safe to execute or high-risk, and evaluates it to allow when judged safe and to deny when judged high-risk. A call the server cannot reach a judgement on evaluates to ask, or for some causes to deny, for example when the organization is out of credits or has reached a spend limit.

                  - `mcp_server_name: string`

                - `BetaManagedAgentsCustomTool object`

                  A custom tool as returned in API responses.

                  - `type: "custom"`

                  - `description: string`

                  - `input_schema: BetaManagedAgentsCustomToolInputSchema`

                    JSON Schema for custom tool input parameters.

                    - `type: "object"`

                    - `properties: optional map[unknown] or null`

                    - `required: optional array of string or null`

                  - `name: string`

                  - `permission_policy: optional BetaManagedAgentsAlwaysAllowPolicy or BetaManagedAgentsAlwaysAskPolicy or BetaManagedAgentsAutoPolicy`

                    Permission policy for this tool. Can be absent when none was set, which means always_allow.

                    - `BetaManagedAgentsAlwaysAllowPolicy object`

                      Tool calls are automatically approved without user confirmation.

                    - `BetaManagedAgentsAlwaysAskPolicy object`

                      Tool calls require user confirmation before execution.

                    - `BetaManagedAgentsAutoPolicy object`

                      The server decides each tool call individually: it judges, from the tool, its input, and the session content so far, whether the call is safe to execute or high-risk, and evaluates it to allow when judged safe and to deny when judged high-risk. A call the server cannot reach a judgement on evaluates to ask, or for some causes to deny, for example when the organization is out of credits or has reached a spend limit.

                - `BetaManagedAgentsMemoryToolset20261030 object`

                  The memory toolset of an agent, with every default filled in.

                  - `type: "memory_toolset_20261030"`

                  - `configs: array of BetaManagedAgentsMemoryToolConfig`

                    The entries the request sent, in its order. Empty if it sent none.

                    - `type: BetaManagedAgentsMemoryToolName`

                      The same value as `name`.

                      - `"memory_list"`

                      - `"memory_read"`

                      - `"memory_search"`

                      - `"memory_write"`

                      - `"memory_str_replace"`

                      - `"memory_append"`

                      - `"memory_delete"`

                    - `enabled: boolean`

                    - `name: BetaManagedAgentsMemoryToolName`

                      Memory tool identifier. `memory_list`, `memory_read` and `memory_search` read. `memory_write`, `memory_str_replace`, `memory_append` and `memory_delete` write.

                    - `permission_policy: BetaManagedAgentsAlwaysAllowPolicy or BetaManagedAgentsAlwaysAskPolicy or BetaManagedAgentsAutoPolicy`

                      Permission policy for tool execution.

                      - `BetaManagedAgentsAlwaysAllowPolicy object`

                        Tool calls are automatically approved without user confirmation.

                      - `BetaManagedAgentsAlwaysAskPolicy object`

                        Tool calls require user confirmation before execution.

                      - `BetaManagedAgentsAutoPolicy object`

                        The server decides each tool call individually: it judges, from the tool, its input, and the session content so far, whether the call is safe to execute or high-risk, and evaluates it to allow when judged safe and to deny when judged high-risk. A call the server cannot reach a judgement on evaluates to ask, or for some causes to deny, for example when the organization is out of credits or has reached a spend limit.

                  - `default_config: BetaManagedAgentsAgentToolsetDefaultConfig`

                    Resolved default configuration for agent tools.

              - `version: number`

                Version of the agent the snapshot was taken from.

                format: int32

      - `name: string`

        Human-readable name of the agent.

      - `skills: array of BetaManagedAgentsSandboxSkill`

        Folders of skills available to the agent, with `{session_id}` filled in.

        - `BetaManagedAgentsSandboxPathSkill object`

          A folder in the session's sandbox that contains skills, as returned in API responses.

        - `BetaManagedAgentsS3MountSkill object`

          An S3 folder that contains skills, as returned in API responses.

      - `system: string or null`

        System prompt. Null if unset.

      - `tools: array of BetaManagedAgentsBedrockAgentTool`

        Tool configurations available to the agent.

        - `BetaManagedAgentsAgentToolset20260401 object`

        - `BetaManagedAgentsMCPToolset object`

        - `BetaManagedAgentsCustomTool object`

          A custom tool as returned in API responses.

        - `BetaManagedAgentsMemoryToolset20261030 object`

          The memory toolset of an agent, with every default filled in.

      - `version: number`

        Version of the agent the session was created from.

        format: int32

    - `budget: optional BetaManagedAgentsBudgetLimit or null`

      The session's budget after the update: the new budget when set or replaced, or null when the update removed it. Present only when the update changed the budget.

      - `type: "limit"`

      - `max_list_cost: BetaMonetaryAmount`

        Maximum list cost the session may accrue. List price is used regardless of any negotiated discount, so the cap fires at or before the actual charge.

        - `amount: string`

          Amount in minor units of the currency, as an integer decimal string with no leading zeros: "2500" is $25.00 and "50" is fifty cents. A string rather than a number so no float rounding is ever applied.

          maxLength: 19, pattern: ^(0|[1-9]\d*)$

        - `currency: BetaCurrency`

          Uppercase ISO-4217 currency code. `USD` is the only currency currently supported; the accepted set is closed and grows only when a new currency is priced.

    - `metadata: optional map[string]`

      The session's full metadata after the update, when this field has entries. If the field is absent or `{}`, the metadata did not change or was cleared. To get the metadata, read the session.

    - `title: optional string`

      The session's new title. Present only when the update changed it.

  - `BetaManagedAgentsSessionDeletedEvent object`

    Emitted when a session has been deleted. Terminates any active event stream — no further events will be emitted for this session.

    - `type: "session.deleted"`

    - `id: string`

      Unique identifier for this event.

    - `processed_at: string`

      Timestamp when the session was deleted.

      format: date-time

  - `BetaManagedAgentsSessionUsageEvent object`

    Periodic snapshot of the session's cumulative usage and tracked list cost.

    - `type: "session.usage"`

    - `id: string`

      Unique identifier for this event.

    - `processed_at: string`

      Timestamp when the snapshot was taken.

      format: date-time

    - `usage: BetaManagedAgentsSessionUsageSnapshot`

      The session's cumulative usage at the snapshot time.

      - `active_seconds: optional number`

        Cumulative time in seconds during which the session had at least one thread in running status. Overlapping activity from concurrent threads is counted once. This is the duration the session's runtime cost is priced on.

        format: double

      - `cache_creation: optional BetaManagedAgentsCacheCreationUsage`

        Tokens used to create prompt cache entries, broken down by cache TTL.

        - `ephemeral_1h_input_tokens: optional number`

          Tokens used to create 1-hour ephemeral cache entries.

          format: int64

        - `ephemeral_5m_input_tokens: optional number`

          Tokens used to create 5-minute ephemeral cache entries.

          format: int64

      - `cache_read_input_tokens: optional number`

        Total tokens read from prompt cache.

        format: int64

      - `input_tokens: optional number`

        Total input tokens consumed across all turns.

        format: int64

      - `list_cost: optional BetaMonetaryAmount`

        Cumulative list cost of the session across all turns, priced at public list rates.

      - `output_tokens: optional number`

        Total output tokens generated across all turns.

        format: int64

      - `server_tool_use: optional BetaManagedAgentsServerToolUsage`

        Cumulative server-executed tool usage across all turns.

        - `web_fetch_requests: optional number`

          Number of server-executed web fetch requests.

          format: int32

        - `web_search_requests: optional number`

          Number of server-executed web search requests.

          format: int32

    - `budget: optional BetaManagedAgentsBudgetLimit or null`

      The session's configured budget at the snapshot time, or null when the session has no budget.

  - `BetaManagedAgentsBedrockAgentMCPElicitationEvent object`

    An MCP server needs a person to act before it can finish a tool call, for example to sign in or give consent at a link. MCP calls this an elicitation. The person is the one who signed in through an identity provider and created the session: the `person_actor` in the session's `created_by`. The service sends this event only on a session that a person created and whose agent names a gateway that takes the person's token. On any other session, for example one whose `created_by` is a `role_actor`, a tool call whose MCP server asks ends with an error result.

    Show the request to the person, then send a `user.mcp_elicitation_response` event. Until then, or until a `user.interrupt` reaches the thread, the call waits. Such an interrupt ends the tool call with an error result, and the service applies no answer after it. The wait has no default answer and no time limit, but you can answer only while the session accepts events: a terminated or archived session accepts none. If the person needs a new link, send `accept`. A new link comes only if the MCP server asks again.

    Act on this event when it arrives. Do not wait for `session.status_idle`, which comes only when every thread is idle. The `session.thread_status_idle` event of the waiting thread has `stop_reason.type` `requires_action`, and its `stop_reason.event_ids` holds this event's id.

    - `type: "agent.mcp_elicitation"`

    - `id: string`

      Identifier for this event. A child thread's event has two copies, one in each stream, with the same id. A `user.mcp_elicitation_response` names it in `mcp_elicitation_id`.

      pattern: ^sevt_(local_)?01[1-9A-HJ-NP-Za-km-z]{22}$

    - `mcp_server_name: string`

      Name of the MCP server that asks. It is the same name as on the `agent.mcp_tool_use` event of the waiting call, and it names an entry of `mcp_servers` on the agent whose thread made the call.

    - `mcp_tool_use_id: string`

      The id of the `agent.mcp_tool_use` event of the waiting call. That event has the tool's name. If a child thread made the call, that event may be in the child thread's stream and not in the primary thread's stream. On the primary thread's copy of this event, `session_thread_id` names that thread.

      pattern: ^sevt_(local_)?01[1-9A-HJ-NP-Za-km-z]{22}$

    - `processed_at: string`

      Timestamp when this event was processed.

      format: date-time

    - `request: BetaManagedAgentsBedrockMCPElicitationRequest`

      What the MCP server asks the person to do.

      - `BetaManagedAgentsBedrockMCPElicitationURLRequest object`

        A link that the MCP server asks the person to open. The MCP server writes both the link and the message, and the service checks the form of the link and its host, not the page that it leads to. Every AWS account shares that host, so the host does not show who made the link or where it leads. Treat the link and the message as untrusted content from the MCP server. Show the person the whole link and which MCP server asks (`mcp_server_name` on the `agent.mcp_elicitation` event). Do not fetch or open the link until the person chooses to. Open it in a browser view that neither your application nor a model can read.

        - `type: "url"`

        - `message: string`

          Plain text from the MCP server, at most 10,000 characters. Empty when the MCP server gave none. The service takes the link out of this text: a word that holds the link's host reads `[link removed]`, and the whole text reads `[link removed]` when another word holds a part of the link that can be secret. Show it as plain text. Do not turn any address in it into a clickable link.

        - `url: string or null`

          The link, an `https` address of at most 8,192 bytes on the host `bedrock-agentcore.{region}.amazonaws.com`, where `{region}` is the AWS Region in the gateway's `gateway_arn`, with no port, user name or password. Only the person who created the session can read it. Every other caller gets null: to get the link, your application must read this event while signed in as that person.

    - `session_thread_id: string or null`

      The id of the child thread that made the call. It has a value only on the copy of this event in the primary thread's stream. Null on the child thread's own stream, and when the primary thread made the call. Both copies have the same `id`, so answer once.

      pattern: ^sthr_(local_)?01[1-9A-HJ-NP-Za-km-z]{22}$

  - `BetaManagedAgentsBedrockUserMCPElicitationResponseEvent object`

    An answer to an `agent.mcp_elicitation`, as the service returns it. The event list holds only the answer that the service applied. The response to your send-events request holds this event for every answer, even for an answer that the service did not apply.

    - `type: "user.mcp_elicitation_response"`

    - `id: string`

      Unique identifier for this event.

      pattern: ^sevt_(local_)?01[1-9A-HJ-NP-Za-km-z]{22}$

    - `mcp_elicitation_id: string`

      The id of the `agent.mcp_elicitation` event that this answers.

      pattern: ^sevt_(local_)?01[1-9A-HJ-NP-Za-km-z]{22}$

    - `processed_at: string or null`

      Timestamp when the service applied the answer. Null until then, so it is always null in the response to your send-events request.

      format: date-time

    - `response: BetaManagedAgentsBedrockMCPElicitationResponse`

      The answer. More types can be added: if you read a type that you do not recognize, treat the elicitation as answered.

      - `BetaManagedAgentsBedrockMCPElicitationAccept object`

        Send this in any of three cases: your application has completed the consent (see the parameters of `user.mcp_elicitation_response`), the person has already given the same consent at a different link, or the person needs a new link. The service then makes the tool call again with the same input, and writes no second `agent.mcp_tool_use` event. If the tool is by then removed or disabled, or the `mcp_servers` entry of that name has changed, the service does not make the call, and the tool call ends with an error result. If the first call already changed something, that change can happen twice. `accept` does not show that the consent succeeded: only the MCP server knows that, and it can ask again with a new `agent.mcp_elicitation`.

        - `type: "accept"`

      - `BetaManagedAgentsBedrockMCPElicitationDecline object`

        The person said no. The tool call ends with an error result.

        - `type: "decline"`

      - `BetaManagedAgentsBedrockMCPElicitationCancel object`

        The person left without choosing. The tool call ends with an error result.

        - `type: "cancel"`

    - `sent_by: BetaManagedAgentsCallerIdentity or null`

      The caller that sent this event. Null when no sender was recorded.

    - `session_thread_id: string or null`

      The id of the child thread that waited. Null if the primary thread made the call. It can also be null in the response to your send-events request, for an answer that the service did not apply. This event is in the primary thread's stream.

      pattern: ^sthr_(local_)?01[1-9A-HJ-NP-Za-km-z]{22}$

  - `BetaManagedAgentsSpanModelRequestStartEvent object`

    Emitted when a model request is initiated by the agent.

    - `type: "span.model_request_start"`

    - `id: string`

      Unique identifier for this event.

    - `processed_at: string`

      Timestamp when the model request started.

      format: date-time

  - `BetaManagedAgentsSpanModelRequestEndEvent object`

    Emitted when a model request completes.

    - `type: "span.model_request_end"`

    - `id: string`

      Unique identifier for this event.

    - `is_error: boolean or null`

      Whether the model request resulted in an error.

    - `model_request_start_id: string`

      The id of the corresponding `span.model_request_start` event.

    - `model_usage: BetaManagedAgentsSpanModelUsage`

      Token usage for this model request.

      - `cache_creation_input_tokens: number`

        Tokens used to create prompt cache in this request.

        format: int32

      - `cache_read_input_tokens: number`

        Tokens read from prompt cache in this request.

        format: int32

      - `input_tokens: number`

        Input tokens consumed by this request.

        format: int32

      - `output_tokens: number`

        Output tokens generated by this request.

        format: int32

      - `speed: optional "standard" or "fast" or null`

        Inference speed tier this request actually ran at. Mirrors `usage.speed` on /v1/messages. Only present when the fast-mode beta is active.

        - `"standard"`

        - `"fast"`

    - `processed_at: string`

      Timestamp when the model request completed.

      format: date-time

  - `BetaManagedAgentsSpanOutcomeEvaluationStartEvent object`

    Emitted when an outcome evaluation cycle begins.

    - `type: "span.outcome_evaluation_start"`

    - `id: string`

      Unique identifier for this event.

    - `iteration: number`

      0-indexed revision cycle. 0 is the first evaluation; 1 is the re-evaluation after the first revision; etc.

      format: int32

    - `outcome_id: string`

      The `outc_` ID of the outcome being evaluated.

    - `processed_at: string`

      Timestamp when outcome evaluation started.

      format: date-time

  - `BetaManagedAgentsSpanOutcomeEvaluationOngoingEvent object`

    Periodic heartbeat emitted while an outcome evaluation cycle is in progress. Distinguishes 'evaluation is actively running' from 'evaluation is stuck' between the corresponding `span.outcome_evaluation_start` and `span.outcome_evaluation_end` events.

    - `type: "span.outcome_evaluation_ongoing"`

    - `id: string`

      Unique identifier for this event.

    - `iteration: number`

      0-indexed revision cycle, matching the corresponding `span.outcome_evaluation_start`.

      format: int32

    - `outcome_id: string`

      The `outc_` ID of the outcome being evaluated.

    - `processed_at: string`

      Timestamp when this heartbeat was emitted.

      format: date-time

  - `BetaManagedAgentsSpanOutcomeEvaluationEndEvent object`

    Emitted when an outcome evaluation cycle completes. Carries the verdict and aggregate token usage. A verdict of `needs_revision` means another evaluation cycle follows; `satisfied`, `max_iterations_reached`, `failed`, or `interrupted` are terminal — no further evaluation cycles follow.

    - `type: "span.outcome_evaluation_end"`

    - `id: string`

      Unique identifier for this event.

    - `explanation: string`

      Human-readable explanation of the verdict. For `needs_revision`, describes which criteria failed and why.

    - `iteration: number`

      0-indexed revision cycle, matching the corresponding `span.outcome_evaluation_start`.

      format: int32

    - `outcome_evaluation_start_id: string`

      The id of the corresponding `span.outcome_evaluation_start` event.

    - `outcome_id: string`

      The `outc_` ID of the outcome being evaluated.

    - `processed_at: string`

      Timestamp when outcome evaluation ended.

      format: date-time

    - `result: string`

      Evaluation verdict. 'satisfied': criteria met, session goes idle. 'needs_revision': criteria not met, another revision cycle follows. 'max_iterations_reached': evaluation budget exhausted with criteria still unmet — one final acknowledgment turn follows before the session goes idle, but no further evaluation runs. 'failed': grader determined the rubric does not apply to the deliverables. 'interrupted': user sent an interrupt while evaluation was in progress.

    - `usage: BetaManagedAgentsSpanModelUsage`

      Aggregate token usage for this evaluation cycle. Sums across all grader model requests within the cycle.

  - `BetaManagedAgentsStartEvent object`

    Opens a preview of a buffered event. Carries the previewed event's type and id only. Followed by zero or more event_delta events with the same event id, normally concluded by the buffered event carrying that id. If the producing model request ends without that event (an error or interrupt mid-stream), its terminal span.model_request_end closes the preview. Only sent on stream connections that opt in via event_deltas; never appears in event history.

    - `type: "event_start"`

    - `event: BetaManagedAgentsStartEventPreview`

      The previewed event's type and id. The event type determines which delta types the preview's event_delta events carry: agent.message events stream content_delta fragments; agent.thinking previews are start-only — no deltas follow, and the buffered agent.thinking with the same id concludes them.

      - `BetaManagedAgentsAgentMessagePreview object`

        - `type: "agent.message"`

        - `id: string`

          The id the buffered agent.message will carry if it is emitted. Matches the event_id on this preview's event_delta events.

      - `BetaManagedAgentsAgentThinkingPreview object`

        - `type: "agent.thinking"`

        - `id: string`

          The id the buffered agent.thinking will carry if it is emitted. Start-only — no event_delta events follow.

  - `BetaManagedAgentsDeltaEvent object`

    An incremental update to an event that is still being streamed. Deltas are best-effort and may stop early; when the buffered event with id == event_id is produced it carries the complete content. A model request that ends early (an error or interrupt) produces no buffered event — its terminal span.model_request_end closes the preview. Only sent on stream connections that opt in via event_deltas; never appears in event history.

    - `type: "event_delta"`

    - `delta: BetaManagedAgentsDeltaContent`

      One fragment of the previewed event. The delta type is named for the previewed event's field it streams into: agent.message events stream content_delta fragments, each a partial element of the content array.

      - `type: "content_delta"`

      - `content: BetaManagedAgentsTextBlock`

        A partial element of the content array at index, typed like the element itself — the same shape the buffered agent.message carries in content.

      - `index: optional number`

        Which entry in the previewed event's content array this fragment lands in. Insert content as that entry when the index is new; append to the existing entry otherwise.

    - `event_id: string`

      The id of the event being previewed. Matches event.id on the corresponding event_start and the buffered event that reconciles the preview.

## Example

```bash
curl https://bedrock.$AWS_REGION.amazonaws.com/anthropic/v1/sessions/$SESSION_ID/events/stream \
    -H 'anthropic-version: 2026-10-21' \
    -H 'anthropic-beta: managed-agents-2026-04-01' \
    --aws-sigv4 "aws:amz:$AWS_REGION:bedrock" \
    --user "$AWS_ACCESS_KEY_ID:$AWS_SECRET_ACCESS_KEY" \
    -H "x-amz-security-token: $AWS_SESSION_TOKEN"
```

### Response (200)

```json
{
  "id": "sevt_011CZkZGPp1iBcp4kaQSihUm",
  "content": [
    {
      "text": "Summarize claim 2291.",
      "type": "text"
    }
  ],
  "sent_by": {
    "arn": "arn:aws:iam::111122223333:role/ExampleRole",
    "role_id": "AROAEXAMPLEID",
    "type": "role_actor"
  },
  "type": "user.message",
  "processed_at": "2026-03-15T10:00:00Z"
}
```