---
title: Stream Events
url: https://platform.claude.com/docs/en/api/beta/sessions/events/stream
---

# Stream Events

See the [Amazon Bedrock version](/docs/en/api/http/beta/bedrock/sessions/events/stream.md) of this page.

**GET** `/v1/sessions/{session_id}/events/stream`

Stream Events

## Path parameters

- `session_id: string`

## Query parameters

- `"event_deltas[]": optional array of BetaManagedAgentsDeltaType`

  When set, this connection also receives streaming deltas (`event_start`, `event_delta`) while an event is being produced, before the event itself arrives. Deltas are best-effort; when the final event is produced it carries the complete content. A model request that ends early (an error or interrupt) produces no final event — its terminal `span.model_request_end` closes the preview. Accepts one or more event types to preview and may be repeated: `agent.message` streams `content_delta` fragments; `agent.thinking` is start-only — a signal that the agent has begun extended thinking, concluded by the `agent.thinking` event itself. Only previews of the requested event types are sent.

  - `"agent.message"`

  - `"agent.thinking"`

## Headers

- `"anthropic-version": optional string`

  The version of the Claude API you want to use.

  Read more about versioning and our version history [here](https://platform.claude.com/docs/en/api/versioning?sdk=http).

- `"anthropic-beta": optional array of AnthropicBeta`

  This endpoint is in beta: requests must send `managed-agents-2026-04-01` in this header.

  - `string`

  - `"computer-use-2024-10-22"`

  - `"computer-use-2025-01-24"`

  - `"output-128k-2025-02-19"`

  - `"mcp-client-2025-04-04"`

  - `"mcp-client-2025-11-20"`

  - `"dev-full-thinking-2025-05-14"`

  - `"interleaved-thinking-2025-05-14"`

  - `"code-execution-2025-05-22"`

  - `"context-1m-2025-08-07"`

  - `"context-management-2025-06-27"`

  - `"model-context-window-exceeded-2025-08-26"`

  - `"fast-mode-2026-02-01"`

  - `"output-300k-2026-03-24"`

  - `"user-profiles-2026-03-24"`

  - `"user-profiles-2026-08-18"`

  - `"user-profiles-2026-09-04"`

  - `"advisor-tool-2026-03-01"`

  - `"managed-agents-2026-04-01"`

  - `"dreaming-2026-04-21"`

  - `"thinking-token-count-2026-05-13"`

  - `"server-side-fallback-2026-06-01"`

  - `"server-side-fallback-2026-07-01"`

  - `"fallback-credit-2026-06-01"`

  - `"fallback-credit-2026-07-01"`

  - `"agent-memory-2026-07-22"`

  - `"mid-conversation-tool-changes-2026-07-01"`

  - `"compact-2026-01-12"`

  - `"computer-use-2025-11-24"`

  - `"mcp-tunnels-2026-06-22"`

  - `"structured-outputs-2025-11-13"`

  - `"task-budgets-2026-03-13"`

  - `"thinking-display-updates-2026-08-18"`

  - `"mid-conversation-output-config-2026-07-01"`

  - `"thinking-binding-controls-2026-08-01"`

  - `"mid-conversation-system-clear-at-2026-08-21"`

  - `"compact-2026-09-04"`

  - `"inline-tools-2026-09-15"`

  - `"mcp-client-2026-09-15"`

  - `"ce-plugins-2026-09-01"`

  - `"spend-limit-reads-2026-09-26"`

  - `"telemetry-destinations-2026-08-11"`

  - `"webhooks-2026-10-07"`

  - `"admin-user-sign-out-2026-10-08"`

  - `"message-threads-2026-08-12"`

  - `"analytics-usage-cost-2026-08-24"`

  - `"experimental-claude-tag-2026-10-21"`

  - `"admin-ip-allowlist-2026-10-22"`

  - `"ce-claude-code-managed-settings-2026-10-06"`

  - `"ce-connectors-2026-09-16"`

  - `"ce-project-tags-2026-10-09"`

  - `"efs-2026-10-01"`

  - `"google-managed-data-controls-2026-09-01"`

  - `"mcp-client-2026-11-21"`

  - `"platform-efs-attestation-2026-11-05"`

  - `"resumption-2026-10-08"`

  - `"thinking-display-titles-2026-12-01"`

  - `"user-profiles-billing-2026-10-01"`

- `"anthropic-workspace-id": optional string`

  Optional header to select the Workspace for this request. The value is a Workspace ID (for example, `wrkspc_011CZkZaBF1tNoB5wlCeusgy`).

  Only needed for credentials that can act on more than one Workspace. A credential that belongs to a specific Workspace may omit it; if sent, it must match that Workspace.

## Returns

- `BetaManagedAgentsStreamSessionEvents = BetaManagedAgentsUserMessageEvent or BetaManagedAgentsUserInterruptEvent or BetaManagedAgentsUserToolConfirmationEvent or 41 more`

  Server-sent event in the session stream.

  - `BetaManagedAgentsUserMessageEvent object`

    A user message event in the session conversation.

    - `type: "user.message"`

    - `id: string`

      Unique identifier for this event.

    - `content: array of BetaManagedAgentsTextBlock or BetaManagedAgentsImageBlock or BetaManagedAgentsDocumentBlock or BetaManagedAgentsRedactedBlock`

      Array of content blocks comprising the user message.

      - `BetaManagedAgentsTextBlock object`

        Regular text content.

        - `type: "text"`

        - `text: string`

          The text content.

          minLength: 1

      - `BetaManagedAgentsImageBlock object`

        Image content specified directly as base64 data or as a reference via a URL.

        - `type: "image"`

        - `source: BetaManagedAgentsBase64ImageSource or BetaManagedAgentsURLImageSource or BetaManagedAgentsFileImageSource`

          The source of the image data.

          - `BetaManagedAgentsBase64ImageSource object`

            Base64-encoded image data.

            - `type: "base64"`

            - `data: string`

              Base64-encoded image data.

              minLength: 1

            - `media_type: string`

              MIME type of the image (e.g., "image/png", "image/jpeg", "image/gif", "image/webp").

              minLength: 1

          - `BetaManagedAgentsURLImageSource object`

            Image referenced by URL.

            - `type: "url"`

            - `url: string`

              URL of the image to fetch.

              minLength: 1

          - `BetaManagedAgentsFileImageSource object`

            Image referenced by file ID.

            - `type: "file"`

            - `file_id: string`

              ID of a previously uploaded file.

              minLength: 1

      - `BetaManagedAgentsDocumentBlock object`

        Document content, either specified directly as base64 data, as text, or as a reference via a URL.

        - `type: "document"`

        - `source: BetaManagedAgentsBase64DocumentSource or BetaManagedAgentsPlainTextDocumentSource or BetaManagedAgentsURLDocumentSource or BetaManagedAgentsFileDocumentSource`

          The source of the document data.

          - `BetaManagedAgentsBase64DocumentSource object`

            Base64-encoded document data.

            - `type: "base64"`

            - `data: string`

              Base64-encoded document data.

              minLength: 1

            - `media_type: string`

              MIME type of the document (e.g., "application/pdf").

              minLength: 1

          - `BetaManagedAgentsPlainTextDocumentSource object`

            Plain text document content.

            - `type: "text"`

            - `data: string`

              The plain text content.

              minLength: 1

            - `media_type: "text/plain"`

              MIME type of the text content. Must be "text/plain".

          - `BetaManagedAgentsURLDocumentSource object`

            Document referenced by URL.

            - `type: "url"`

            - `url: string`

              URL of the document to fetch.

              minLength: 1

          - `BetaManagedAgentsFileDocumentSource object`

            Document referenced by file ID.

            - `type: "file"`

            - `file_id: string`

              ID of a previously uploaded file.

              minLength: 1

        - `context: optional string or null`

          Additional context about the document for the model.

        - `title: optional string or null`

          The title of the document.

      - `BetaManagedAgentsRedactedBlock object`

        Placeholder for content withheld by Anthropic model policy.

        - `type: "redacted"`

    - `processed_at: optional string or null`

      Timestamp when the agent finished processing this message.

      format: date-time

  - `BetaManagedAgentsUserInterruptEvent object`

    An interrupt event that pauses agent execution and returns control to the user.

    - `type: "user.interrupt"`

    - `id: string`

      Unique identifier for this event.

    - `processed_at: optional string or null`

      Timestamp when the interrupt was processed.

      format: date-time

    - `session_thread_id: optional string or null`

      If absent, interrupts every non-archived thread in a multiagent session (or the primary alone in a single-agent session). If present, interrupts only the named thread.

  - `BetaManagedAgentsUserToolConfirmationEvent object`

    A tool confirmation event that approves or denies a pending tool execution.

    - `type: "user.tool_confirmation"`

    - `id: string`

      Unique identifier for this event.

    - `result: "allow" or "deny"`

      The confirmation result: 'allow' or 'deny'.

      - `"allow"`

      - `"deny"`

    - `tool_use_id: string`

      The id of the `agent.tool_use`, `agent.mcp_tool_use` or `agent.custom_tool_use` event this confirmation answers. That event has `evaluated_permission` `ask`. A `session.status_idle` [event's](https://platform.claude.com/docs/en/api/beta/sessions/events/list?sdk=http#beta_managed_agents_session_requires_action.event_ids) `stop_reason.event_ids` field can also list the id, but that event can come much later, or never.

    - `deny_message: optional string or null`

      Optional message providing context for a 'deny' decision. Only allowed when result is 'deny'.

      maxLength: 10000

    - `processed_at: optional string or null`

      Timestamp when the confirmation was processed.

      format: date-time

    - `session_thread_id: optional string or null`

      Set by the server to the subagent thread this confirmation was routed to. Omitted when it was routed to the primary thread.

  - `BetaManagedAgentsUserCustomToolResultEvent object`

    Event sent by the client providing the result of a custom tool execution.

    - `type: "user.custom_tool_result"`

    - `id: string`

      Unique identifier for this event.

    - `custom_tool_use_id: string`

      The id of the `agent.custom_tool_use` event this result corresponds to. A `session.status_idle` [event's](https://platform.claude.com/docs/en/api/beta/sessions/events/list?sdk=http#beta_managed_agents_session_requires_action.event_ids) `stop_reason.event_ids` field can also list the id, but that event can come much later, or never.

    - `content: optional array of BetaManagedAgentsTextBlock or BetaManagedAgentsImageBlock or BetaManagedAgentsDocumentBlock or BetaManagedAgentsSearchResultBlock`

      The result content returned by the tool.

      - `BetaManagedAgentsTextBlock object`

        Regular text content.

      - `BetaManagedAgentsImageBlock object`

        Image content specified directly as base64 data or as a reference via a URL.

      - `BetaManagedAgentsDocumentBlock object`

        Document content, either specified directly as base64 data, as text, or as a reference via a URL.

      - `BetaManagedAgentsSearchResultBlock object`

        A block containing a web search result.

        - `type: "search_result"`

        - `citations: BetaManagedAgentsSearchResultCitations`

          Citation settings for this search result.

          - `enabled: boolean`

            Whether citations are enabled for this search result.

        - `content: array of BetaManagedAgentsSearchResultContent`

          Array of text content blocks from the search result.

          - `type: "text"`

          - `text: string`

            The text content.

            minLength: 1

        - `source: string`

          The URL source of the search result.

          minLength: 1

        - `title: string`

          The title of the search result.

          minLength: 1

    - `is_error: optional boolean or null`

      Whether the tool execution resulted in an error.

    - `processed_at: optional string or null`

      Timestamp when this result was processed.

      format: date-time

    - `session_thread_id: optional string or null`

      Set by the server to the subagent thread this result was routed to. Omitted when it was routed to the primary thread.

  - `BetaManagedAgentsAgentCustomToolUseEvent object`

    Event emitted when the agent calls a custom tool. When `evaluated_permission` is present, act on it as soon as this event arrives, without waiting for `session.status_idle`: on `allow`, run the tool and send `user.custom_tool_result`; on `ask`, send `user.tool_confirmation`; on `deny`, do not run the tool. The session stays `running` while it has other work to do, so an idle event for this call can come much later, or never. When `evaluated_permission` is absent, no decision is shown and the server may have refused the call: run it only once a `session.status_idle` lists its id in `stop_reason.event_ids`, even if that takes a long time or never happens. In either case, the server can close a call before the client answers it, for example at an interrupt: a result for this event's id that the client did not send then appears on the thread that made the call. The call is then over: do not start the tool, stop it if it is running, and send nothing more for this id.

    - `type: "agent.custom_tool_use"`

    - `id: string`

      Unique identifier for this event.

    - `input: map[unknown]`

      Input parameters for the tool call.

    - `name: string`

      Name of the custom tool being called.

    - `processed_at: string`

      Timestamp when this tool use was processed.

      format: date-time

    - `evaluated_permission: optional BetaManagedAgentsAgentEvaluatedPermission`

      The server's permission decision for this call. allow: the call waits for the client to run the tool and send `user.custom_tool_result`. ask: the call waits for a `user.tool_confirmation` naming this event's id; if the client allows the call, it then runs the tool and sends `user.custom_tool_result` for the same id, and no new `agent.custom_tool_use` event comes for it. deny: the call is not for the client to run; the server closes it with an error result itself, and any result the client sends for this id has no effect. Can be absent, for example on events recorded before custom tools carried a permission policy. An absent value is not a decision, and the server may have refused the call: run such a call only once a `session.status_idle` lists its id in `stop_reason.event_ids`. If `evaluated_permission` is present, do not wait for an idle event.

      - `"allow"`

      - `"ask"`

      - `"deny"`

    - `evaluation: optional BetaManagedAgentsAgentToolEvaluation`

      Which resolved permission_policy produced evaluated_permission: always_allow, always_ask, or auto (with the server's per-invocation judgement). Absent when evaluated_permission is absent, and when the server refused the call before any policy applied (for example, the tool was removed from the session); such a refusal has evaluated_permission deny.

      - `BetaManagedAgentsAgentToolEvaluationAlwaysAllow object`

        The resolved permission_policy was always_allow; accompanies evaluated_permission "allow".

        - `type: "always_allow"`

      - `BetaManagedAgentsAgentToolEvaluationAlwaysAsk object`

        The resolved permission_policy was always_ask; accompanies evaluated_permission "ask".

        - `type: "always_ask"`

      - `BetaManagedAgentsAgentToolEvaluationAuto object`

        The resolved permission_policy was auto: the server judged this invocation individually.

        - `type: "auto"`

        - `evaluated_permission: BetaManagedAgentsAgentAutoEvaluatedPermission`

          The server's judgement for this invocation.

          - `BetaManagedAgentsAgentAutoEvaluatedPermissionAllow object`

            The server judged the invocation safe to execute without client approval.

            - `type: "allow"`

          - `BetaManagedAgentsAgentAutoEvaluatedPermissionAsk object`

            The server reached no judgement; the invocation is held for client approval.

            - `type: "ask"`

            - `reason_code: string`

              The judgement's grounds in registry-bound terms, for client branching and audit rather than end-user display. Open registry; currently "indeterminate" (no judgement was reached). Clients must tolerate values outside this set.

              maxLength: 64

          - `BetaManagedAgentsAgentAutoEvaluatedPermissionDeny object`

            The server judged the invocation high-risk, or reached no judgement and did not hold it for client approval (for example, because the organization is out of credits or has reached a spend limit): it is not executed, and an error tool result is appended in its place.

            - `type: "deny"`

            - `reason_code: string`

              The judgement's grounds in registry-bound terms. Open registry; currently "high_risk" (judged high-risk; the call does not run) and "indeterminate" (no judgement was reached; the call does not run). Clients must tolerate values outside this set.

              maxLength: 64

    - `session_thread_id: optional string or null`

      When set, this event was cross-posted from a subagent's thread to surface its custom tool use on the primary thread's stream. Empty on the thread's own events. Informational only: the server routes the matching `user.custom_tool_result` by `custom_tool_use_id`, so clients do not send it back.

  - `BetaManagedAgentsAgentMessageEvent object`

    An agent response event in the session conversation.

    - `type: "agent.message"`

    - `id: string`

      Unique identifier for this event.

    - `content: array of BetaManagedAgentsTextBlock or BetaManagedAgentsRedactedBlock`

      Array of text blocks comprising the agent response.

      - `BetaManagedAgentsTextBlock object`

        Regular text content.

      - `BetaManagedAgentsRedactedBlock object`

        Placeholder for content withheld by Anthropic model policy.

    - `processed_at: string`

      Timestamp when this response was generated.

      format: date-time

  - `BetaManagedAgentsAgentThinkingEvent object`

    Indicates the agent is making forward progress via extended thinking. A progress signal, not a content carrier.

    - `type: "agent.thinking"`

    - `id: string`

      Unique identifier for this event.

    - `processed_at: string`

      Timestamp when this thinking was produced.

      format: date-time

  - `BetaManagedAgentsAgentMCPToolUseEvent object`

    Event emitted when the agent invokes a tool provided by an MCP server.

    - `type: "agent.mcp_tool_use"`

    - `id: string`

      Unique identifier for this event.

    - `input: map[unknown]`

      Input parameters for the tool call.

    - `mcp_server_name: string`

      Name of the MCP server providing the tool.

    - `name: string`

      Name of the MCP tool being used.

    - `processed_at: string`

      Timestamp when this event was processed.

      format: date-time

    - `evaluated_permission: optional BetaManagedAgentsAgentEvaluatedPermission`

      The evaluated permission policy for this tool invocation.

    - `evaluation: optional BetaManagedAgentsAgentToolEvaluation`

      Which resolved permission_policy produced evaluated_permission: always_allow, always_ask, or auto (with the server's per-invocation judgement). Absent only when the server refused the call before any policy applied (for example, the named tool is not enabled in the session); such a refusal has evaluated_permission deny. An event recorded before this field existed reads as the arm its evaluated_permission implies (always_allow for allow, always_ask for ask).

    - `session_thread_id: optional string or null`

      When set, this event was cross-posted from a subagent's thread to surface its permission request on the primary thread's stream. Empty on the thread's own events. Informational only: the server routes the matching `user.tool_confirmation` by `tool_use_id`, so clients do not send it back.

  - `BetaManagedAgentsAgentMCPToolResultEvent object`

    Event representing the result of an MCP tool execution.

    - `type: "agent.mcp_tool_result"`

    - `id: string`

      Unique identifier for this event.

    - `mcp_tool_use_id: string`

      The id of the `agent.mcp_tool_use` event this result corresponds to.

    - `processed_at: string`

      Timestamp when this event was processed.

      format: date-time

    - `content: optional array of BetaManagedAgentsTextBlock or BetaManagedAgentsImageBlock or BetaManagedAgentsDocumentBlock or BetaManagedAgentsSearchResultBlock`

      The result content returned by the tool.

      - `BetaManagedAgentsTextBlock object`

        Regular text content.

      - `BetaManagedAgentsImageBlock object`

        Image content specified directly as base64 data or as a reference via a URL.

      - `BetaManagedAgentsDocumentBlock object`

        Document content, either specified directly as base64 data, as text, or as a reference via a URL.

      - `BetaManagedAgentsSearchResultBlock object`

        A block containing a web search result.

    - `is_error: optional boolean or null`

      Whether the tool execution resulted in an error.

  - `BetaManagedAgentsAgentToolUseEvent object`

    Event emitted when the agent invokes a built-in agent tool.

    - `type: "agent.tool_use"`

    - `id: string`

      Unique identifier for this event.

    - `input: map[unknown]`

      Input parameters for the tool call.

    - `name: string`

      Name of the agent tool being used.

    - `processed_at: string`

      Timestamp when this event was processed.

      format: date-time

    - `evaluated_permission: optional BetaManagedAgentsAgentEvaluatedPermission`

      The evaluated permission policy for this tool invocation.

    - `evaluation: optional BetaManagedAgentsAgentToolEvaluation`

      Which resolved permission_policy produced evaluated_permission: always_allow, always_ask, or auto (with the server's per-invocation judgement). Absent only when the server refused the call before any policy applied (for example, the named tool is not enabled in the session); such a refusal has evaluated_permission deny. An event recorded before this field existed reads as the arm its evaluated_permission implies (always_allow for allow, always_ask for ask).

    - `session_thread_id: optional string or null`

      When set, this event was cross-posted from a subagent's thread to surface its permission request on the primary thread's stream. Empty on the thread's own events. Informational only: the server routes the matching `user.tool_confirmation` or `user.tool_result` by `tool_use_id`, so clients do not send it back.

  - `BetaManagedAgentsAgentToolResultEvent object`

    Event representing the result of an agent tool execution.

    - `type: "agent.tool_result"`

    - `id: string`

      Unique identifier for this event.

    - `processed_at: string`

      Timestamp when this event was processed.

      format: date-time

    - `tool_use_id: string`

      The id of the `agent.tool_use` event this result corresponds to.

    - `content: optional array of BetaManagedAgentsTextBlock or BetaManagedAgentsImageBlock or BetaManagedAgentsDocumentBlock or BetaManagedAgentsSearchResultBlock`

      The result content returned by the tool.

      - `BetaManagedAgentsTextBlock object`

        Regular text content.

      - `BetaManagedAgentsImageBlock object`

        Image content specified directly as base64 data or as a reference via a URL.

      - `BetaManagedAgentsDocumentBlock object`

        Document content, either specified directly as base64 data, as text, or as a reference via a URL.

      - `BetaManagedAgentsSearchResultBlock object`

        A block containing a web search result.

    - `is_error: optional boolean or null`

      Whether the tool execution resulted in an error.

  - `BetaManagedAgentsAgentThreadMessageReceivedEvent object`

    Delivery event written to the target thread's input stream when an agent-to-agent message arrives.

    - `type: "agent.thread_message_received"`

    - `id: string`

      Unique identifier for this event.

    - `content: array of BetaManagedAgentsTextBlock or BetaManagedAgentsImageBlock or BetaManagedAgentsDocumentBlock or BetaManagedAgentsRedactedBlock`

      Message content blocks.

      - `BetaManagedAgentsTextBlock object`

        Regular text content.

      - `BetaManagedAgentsImageBlock object`

        Image content specified directly as base64 data or as a reference via a URL.

      - `BetaManagedAgentsDocumentBlock object`

        Document content, either specified directly as base64 data, as text, or as a reference via a URL.

      - `BetaManagedAgentsRedactedBlock object`

        Placeholder for content withheld by Anthropic model policy.

    - `from_session_thread_id: string`

      Public `sthr_` ID of the thread that sent the message.

    - `processed_at: string`

      Timestamp when the message was received.

      format: date-time

    - `from_agent_name: optional string or null`

      Name of the callable agent this message came from. Absent when received from the primary agent.

  - `BetaManagedAgentsAgentThreadMessageSentEvent object`

    Observability event emitted to the sender's output stream when an agent-to-agent message is sent.

    - `type: "agent.thread_message_sent"`

    - `id: string`

      Unique identifier for this event.

    - `content: array of BetaManagedAgentsTextBlock or BetaManagedAgentsImageBlock or BetaManagedAgentsDocumentBlock or BetaManagedAgentsRedactedBlock`

      Message content blocks.

      - `BetaManagedAgentsTextBlock object`

        Regular text content.

      - `BetaManagedAgentsImageBlock object`

        Image content specified directly as base64 data or as a reference via a URL.

      - `BetaManagedAgentsDocumentBlock object`

        Document content, either specified directly as base64 data, as text, or as a reference via a URL.

      - `BetaManagedAgentsRedactedBlock object`

        Placeholder for content withheld by Anthropic model policy.

    - `processed_at: string`

      Timestamp when the message was sent.

      format: date-time

    - `to_session_thread_id: string`

      Public `sthr_` ID of the thread the message was sent to.

    - `to_agent_name: optional string or null`

      Name of the callable agent this message was sent to. Absent when sent to the primary agent.

  - `BetaManagedAgentsAgentThreadContextCompactedEvent object`

    Indicates that context compaction (summarization) occurred during the session.

    - `type: "agent.thread_context_compacted"`

    - `id: string`

      Unique identifier for this event.

    - `processed_at: string`

      Timestamp when compaction was processed.

      format: date-time

  - `BetaManagedAgentsSessionErrorEvent object`

    An error event indicating a problem occurred during session execution.

    - `type: "session.error"`

    - `id: string`

      Unique identifier for this event.

    - `error: BetaManagedAgentsUnknownErrorObject or BetaManagedAgentsModelOverloadedErrorObject or BetaManagedAgentsModelRateLimitedErrorObject or 17 more`

      - `BetaManagedAgentsUnknownErrorObject object`

        An unknown or unexpected error occurred during session execution. A fallback variant; clients that don't recognize a new error code can match on `retry_status` and `message` alone.

        - `type: "unknown_error"`

        - `message: string`

          Human-readable error description.

        - `retry_status: BetaManagedAgentsRetryStatusRetrying or BetaManagedAgentsRetryStatusExhausted or BetaManagedAgentsRetryStatusTerminal`

          What the client should do next.

          - `BetaManagedAgentsRetryStatusRetrying object`

            The server is retrying automatically. Client should wait; the same error type may fire again as retrying, then once as exhausted when the retry budget runs out.

            - `type: "retrying"`

          - `BetaManagedAgentsRetryStatusExhausted object`

            This turn is dead and the session returns to idle. Client may send a new prompt. User messages that the agent has not yet read stay queued for a later turn. If the session has `async_tools` enabled, it can stay `running` with no time limit. The client can send a new prompt before it goes idle, which can end open tool calls. It can also go idle with `requires_action` if a tool call still waits on the client.

            - `type: "exhausted"`

          - `BetaManagedAgentsRetryStatusTerminal object`

            The session encountered a terminal error and will transition to `terminated` state.

            - `type: "terminal"`

      - `BetaManagedAgentsModelOverloadedErrorObject object`

        The model is currently overloaded. Emitted after automatic retries are exhausted.

        - `type: "model_overloaded_error"`

        - `message: string`

          Human-readable error description.

        - `retry_status: BetaManagedAgentsRetryStatusRetrying or BetaManagedAgentsRetryStatusExhausted or BetaManagedAgentsRetryStatusTerminal`

          What the client should do next.

          - `BetaManagedAgentsRetryStatusRetrying object`

            The server is retrying automatically. Client should wait; the same error type may fire again as retrying, then once as exhausted when the retry budget runs out.

          - `BetaManagedAgentsRetryStatusExhausted object`

            This turn is dead and the session returns to idle. Client may send a new prompt. User messages that the agent has not yet read stay queued for a later turn. If the session has `async_tools` enabled, it can stay `running` with no time limit. The client can send a new prompt before it goes idle, which can end open tool calls. It can also go idle with `requires_action` if a tool call still waits on the client.

          - `BetaManagedAgentsRetryStatusTerminal object`

            The session encountered a terminal error and will transition to `terminated` state.

      - `BetaManagedAgentsModelRateLimitedErrorObject object`

        The model request was rate-limited.

        - `type: "model_rate_limited_error"`

        - `message: string`

          Human-readable error description.

        - `retry_status: BetaManagedAgentsRetryStatusRetrying or BetaManagedAgentsRetryStatusExhausted or BetaManagedAgentsRetryStatusTerminal`

          What the client should do next.

          - `BetaManagedAgentsRetryStatusRetrying object`

            The server is retrying automatically. Client should wait; the same error type may fire again as retrying, then once as exhausted when the retry budget runs out.

          - `BetaManagedAgentsRetryStatusExhausted object`

            This turn is dead and the session returns to idle. Client may send a new prompt. User messages that the agent has not yet read stay queued for a later turn. If the session has `async_tools` enabled, it can stay `running` with no time limit. The client can send a new prompt before it goes idle, which can end open tool calls. It can also go idle with `requires_action` if a tool call still waits on the client.

          - `BetaManagedAgentsRetryStatusTerminal object`

            The session encountered a terminal error and will transition to `terminated` state.

      - `BetaManagedAgentsModelRequestFailedErrorObject object`

        A model request failed for a reason other than overload or rate-limiting.

        - `type: "model_request_failed_error"`

        - `message: string`

          Human-readable error description.

        - `retry_status: BetaManagedAgentsRetryStatusRetrying or BetaManagedAgentsRetryStatusExhausted or BetaManagedAgentsRetryStatusTerminal`

          What the client should do next.

          - `BetaManagedAgentsRetryStatusRetrying object`

            The server is retrying automatically. Client should wait; the same error type may fire again as retrying, then once as exhausted when the retry budget runs out.

          - `BetaManagedAgentsRetryStatusExhausted object`

            This turn is dead and the session returns to idle. Client may send a new prompt. User messages that the agent has not yet read stay queued for a later turn. If the session has `async_tools` enabled, it can stay `running` with no time limit. The client can send a new prompt before it goes idle, which can end open tool calls. It can also go idle with `requires_action` if a tool call still waits on the client.

          - `BetaManagedAgentsRetryStatusTerminal object`

            The session encountered a terminal error and will transition to `terminated` state.

      - `BetaManagedAgentsMCPConnectionFailedErrorObject object`

        Failed to connect to an MCP server.

        - `type: "mcp_connection_failed_error"`

        - `mcp_server_name: string`

          Name of the MCP server that failed to connect.

        - `message: string`

          Human-readable error description.

        - `retry_status: BetaManagedAgentsRetryStatusRetrying or BetaManagedAgentsRetryStatusExhausted or BetaManagedAgentsRetryStatusTerminal`

          What the client should do next.

          - `BetaManagedAgentsRetryStatusRetrying object`

            The server is retrying automatically. Client should wait; the same error type may fire again as retrying, then once as exhausted when the retry budget runs out.

          - `BetaManagedAgentsRetryStatusExhausted object`

            This turn is dead and the session returns to idle. Client may send a new prompt. User messages that the agent has not yet read stay queued for a later turn. If the session has `async_tools` enabled, it can stay `running` with no time limit. The client can send a new prompt before it goes idle, which can end open tool calls. It can also go idle with `requires_action` if a tool call still waits on the client.

          - `BetaManagedAgentsRetryStatusTerminal object`

            The session encountered a terminal error and will transition to `terminated` state.

      - `BetaManagedAgentsMCPAuthenticationFailedErrorObject object`

        Authentication to an MCP server failed.

        - `type: "mcp_authentication_failed_error"`

        - `mcp_server_name: string`

          Name of the MCP server that failed authentication.

        - `message: string`

          Human-readable error description.

        - `retry_status: BetaManagedAgentsRetryStatusRetrying or BetaManagedAgentsRetryStatusExhausted or BetaManagedAgentsRetryStatusTerminal`

          What the client should do next.

          - `BetaManagedAgentsRetryStatusRetrying object`

            The server is retrying automatically. Client should wait; the same error type may fire again as retrying, then once as exhausted when the retry budget runs out.

          - `BetaManagedAgentsRetryStatusExhausted object`

            This turn is dead and the session returns to idle. Client may send a new prompt. User messages that the agent has not yet read stay queued for a later turn. If the session has `async_tools` enabled, it can stay `running` with no time limit. The client can send a new prompt before it goes idle, which can end open tool calls. It can also go idle with `requires_action` if a tool call still waits on the client.

          - `BetaManagedAgentsRetryStatusTerminal object`

            The session encountered a terminal error and will transition to `terminated` state.

      - `BetaManagedAgentsBillingErrorObject object`

        The caller's organization or workspace cannot make model requests — out of credits or spend limit reached. Retrying with the same credentials will not succeed; the caller must resolve the billing state.

        - `type: "billing_error"`

        - `message: string`

          Human-readable error description.

        - `retry_status: BetaManagedAgentsRetryStatusRetrying or BetaManagedAgentsRetryStatusExhausted or BetaManagedAgentsRetryStatusTerminal`

          What the client should do next.

          - `BetaManagedAgentsRetryStatusRetrying object`

            The server is retrying automatically. Client should wait; the same error type may fire again as retrying, then once as exhausted when the retry budget runs out.

          - `BetaManagedAgentsRetryStatusExhausted object`

            This turn is dead and the session returns to idle. Client may send a new prompt. User messages that the agent has not yet read stay queued for a later turn. If the session has `async_tools` enabled, it can stay `running` with no time limit. The client can send a new prompt before it goes idle, which can end open tool calls. It can also go idle with `requires_action` if a tool call still waits on the client.

          - `BetaManagedAgentsRetryStatusTerminal object`

            The session encountered a terminal error and will transition to `terminated` state.

      - `BetaManagedAgentsCredentialHostUnreachableErrorObject object`

        An `environment_variable` credential's `auth.networking.allowed_hosts` includes a host the environment's network policy does not permit.

        - `type: "credential_host_unreachable_error"`

        - `credential_id: string`

          ID of the affected credential.

        - `message: string`

          Human-readable error description.

        - `retry_status: BetaManagedAgentsRetryStatusRetrying or BetaManagedAgentsRetryStatusExhausted or BetaManagedAgentsRetryStatusTerminal`

          What the client should do next.

          - `BetaManagedAgentsRetryStatusRetrying object`

            The server is retrying automatically. Client should wait; the same error type may fire again as retrying, then once as exhausted when the retry budget runs out.

          - `BetaManagedAgentsRetryStatusExhausted object`

            This turn is dead and the session returns to idle. Client may send a new prompt. User messages that the agent has not yet read stay queued for a later turn. If the session has `async_tools` enabled, it can stay `running` with no time limit. The client can send a new prompt before it goes idle, which can end open tool calls. It can also go idle with `requires_action` if a tool call still waits on the client.

          - `BetaManagedAgentsRetryStatusTerminal object`

            The session encountered a terminal error and will transition to `terminated` state.

        - `vault_id: string`

          ID of the vault containing the affected credential.

      - `BetaManagedAgentsToolUseLimitReachedErrorObject object`

        The turn stopped at one of two limits on tool use, not because a request failed. One limit is on tool-use rounds (one model response that calls tools, plus running those tools, is one round). The other is on model responses in a row that each request a single tool call and are cut off by the model's output or context limit before the call is complete. None of those calls runs. `message` states the limit that applied. The thread goes idle with `stop_reason: retries_exhausted` (a child thread then terminates); the next `user.message` starts a new turn. If the session has `async_tools` enabled, the thread can stay `running` first. It can also go idle with `requires_action`, without terminating, if a tool call still waits on the client.

        - `type: "tool_use_limit_reached_error"`

        - `message: string`

          Human-readable error description.

        - `retry_status: BetaManagedAgentsRetryStatusRetrying or BetaManagedAgentsRetryStatusExhausted or BetaManagedAgentsRetryStatusTerminal`

          What the client should do next.

          - `BetaManagedAgentsRetryStatusRetrying object`

            The server is retrying automatically. Client should wait; the same error type may fire again as retrying, then once as exhausted when the retry budget runs out.

          - `BetaManagedAgentsRetryStatusExhausted object`

            This turn is dead and the session returns to idle. Client may send a new prompt. User messages that the agent has not yet read stay queued for a later turn. If the session has `async_tools` enabled, it can stay `running` with no time limit. The client can send a new prompt before it goes idle, which can end open tool calls. It can also go idle with `requires_action` if a tool call still waits on the client.

          - `BetaManagedAgentsRetryStatusTerminal object`

            The session encountered a terminal error and will transition to `terminated` state.

      - `BetaManagedAgentsCompactionLimitReachedErrorObject object`

        The turn stopped because the context was compacted the maximum number of times in a row without the model producing a message or a tool call, not because a request failed. The thread goes idle with `stop_reason: retries_exhausted` (a child thread then terminates); the next `user.message` starts a new turn. If the session has `async_tools` enabled, the thread can stay `running` first. It can also go idle with `requires_action`, without terminating, if a tool call still waits on the client.

        - `type: "compaction_limit_reached_error"`

        - `message: string`

          Human-readable error description.

        - `retry_status: BetaManagedAgentsRetryStatusRetrying or BetaManagedAgentsRetryStatusExhausted or BetaManagedAgentsRetryStatusTerminal`

          What the client should do next.

          - `BetaManagedAgentsRetryStatusRetrying object`

            The server is retrying automatically. Client should wait; the same error type may fire again as retrying, then once as exhausted when the retry budget runs out.

          - `BetaManagedAgentsRetryStatusExhausted object`

            This turn is dead and the session returns to idle. Client may send a new prompt. User messages that the agent has not yet read stay queued for a later turn. If the session has `async_tools` enabled, it can stay `running` with no time limit. The client can send a new prompt before it goes idle, which can end open tool calls. It can also go idle with `requires_action` if a tool call still waits on the client.

          - `BetaManagedAgentsRetryStatusTerminal object`

            The session encountered a terminal error and will transition to `terminated` state.

      - `BetaManagedAgentsRepositoryAuthenticationErrorObject object`

        The repository host rejected the credentials, or required credentials and received none.

        - `type: "repository_authentication_error"`

        - `message: string`

          Human-readable error description.

        - `repository_url: string or null`

          URL of the repository that could not be cloned. Null when it could not be identified.

        - `retry_status: BetaManagedAgentsRetryStatusRetrying or BetaManagedAgentsRetryStatusExhausted or BetaManagedAgentsRetryStatusTerminal`

          What the client should do next. Always `retrying`: the session keeps running without the repository.

          - `BetaManagedAgentsRetryStatusRetrying object`

            The server is retrying automatically. Client should wait; the same error type may fire again as retrying, then once as exhausted when the retry budget runs out.

          - `BetaManagedAgentsRetryStatusExhausted object`

            This turn is dead and the session returns to idle. Client may send a new prompt. User messages that the agent has not yet read stay queued for a later turn. If the session has `async_tools` enabled, it can stay `running` with no time limit. The client can send a new prompt before it goes idle, which can end open tool calls. It can also go idle with `requires_action` if a tool call still waits on the client.

          - `BetaManagedAgentsRetryStatusTerminal object`

            The session encountered a terminal error and will transition to `terminated` state.

      - `BetaManagedAgentsRepositoryForbiddenErrorObject object`

        The repository host refused access to the repository.

        - `type: "repository_forbidden_error"`

        - `message: string`

          Human-readable error description.

        - `repository_url: string or null`

          URL of the repository that could not be cloned. Null when it could not be identified.

        - `retry_status: BetaManagedAgentsRetryStatusRetrying or BetaManagedAgentsRetryStatusExhausted or BetaManagedAgentsRetryStatusTerminal`

          What the client should do next. Always `retrying`: the session keeps running without the repository.

          - `BetaManagedAgentsRetryStatusRetrying object`

            The server is retrying automatically. Client should wait; the same error type may fire again as retrying, then once as exhausted when the retry budget runs out.

          - `BetaManagedAgentsRetryStatusExhausted object`

            This turn is dead and the session returns to idle. Client may send a new prompt. User messages that the agent has not yet read stay queued for a later turn. If the session has `async_tools` enabled, it can stay `running` with no time limit. The client can send a new prompt before it goes idle, which can end open tool calls. It can also go idle with `requires_action` if a tool call still waits on the client.

          - `BetaManagedAgentsRetryStatusTerminal object`

            The session encountered a terminal error and will transition to `terminated` state.

      - `BetaManagedAgentsRepositoryNotFoundErrorObject object`

        The repository host reported the repository as not found.

        - `type: "repository_not_found_error"`

        - `message: string`

          Human-readable error description.

        - `repository_url: string or null`

          URL of the repository that could not be cloned. Null when it could not be identified.

        - `retry_status: BetaManagedAgentsRetryStatusRetrying or BetaManagedAgentsRetryStatusExhausted or BetaManagedAgentsRetryStatusTerminal`

          What the client should do next. Always `retrying`: the session keeps running without the repository.

          - `BetaManagedAgentsRetryStatusRetrying object`

            The server is retrying automatically. Client should wait; the same error type may fire again as retrying, then once as exhausted when the retry budget runs out.

          - `BetaManagedAgentsRetryStatusExhausted object`

            This turn is dead and the session returns to idle. Client may send a new prompt. User messages that the agent has not yet read stay queued for a later turn. If the session has `async_tools` enabled, it can stay `running` with no time limit. The client can send a new prompt before it goes idle, which can end open tool calls. It can also go idle with `requires_action` if a tool call still waits on the client.

          - `BetaManagedAgentsRetryStatusTerminal object`

            The session encountered a terminal error and will transition to `terminated` state.

      - `BetaManagedAgentsRepositoryCheckoutErrorObject object`

        The requested branch or commit does not exist in the repository.

        - `type: "repository_checkout_error"`

        - `message: string`

          Human-readable error description.

        - `repository_url: string or null`

          URL of the repository that could not be cloned. Null when it could not be identified.

        - `retry_status: BetaManagedAgentsRetryStatusRetrying or BetaManagedAgentsRetryStatusExhausted or BetaManagedAgentsRetryStatusTerminal`

          What the client should do next. Always `retrying`: the session keeps running without the repository.

          - `BetaManagedAgentsRetryStatusRetrying object`

            The server is retrying automatically. Client should wait; the same error type may fire again as retrying, then once as exhausted when the retry budget runs out.

          - `BetaManagedAgentsRetryStatusExhausted object`

            This turn is dead and the session returns to idle. Client may send a new prompt. User messages that the agent has not yet read stay queued for a later turn. If the session has `async_tools` enabled, it can stay `running` with no time limit. The client can send a new prompt before it goes idle, which can end open tool calls. It can also go idle with `requires_action` if a tool call still waits on the client.

          - `BetaManagedAgentsRetryStatusTerminal object`

            The session encountered a terminal error and will transition to `terminated` state.

      - `BetaManagedAgentsRepositoryCloneErrorObject object`

        The repository could not be cloned.

        - `type: "repository_clone_error"`

        - `message: string`

          Human-readable error description.

        - `repository_url: string or null`

          URL of the repository that could not be cloned. Null when it could not be identified.

        - `retry_status: BetaManagedAgentsRetryStatusRetrying or BetaManagedAgentsRetryStatusExhausted or BetaManagedAgentsRetryStatusTerminal`

          What the client should do next. Always `retrying`: the session keeps running without the repository.

          - `BetaManagedAgentsRetryStatusRetrying object`

            The server is retrying automatically. Client should wait; the same error type may fire again as retrying, then once as exhausted when the retry budget runs out.

          - `BetaManagedAgentsRetryStatusExhausted object`

            This turn is dead and the session returns to idle. Client may send a new prompt. User messages that the agent has not yet read stay queued for a later turn. If the session has `async_tools` enabled, it can stay `running` with no time limit. The client can send a new prompt before it goes idle, which can end open tool calls. It can also go idle with `requires_action` if a tool call still waits on the client.

          - `BetaManagedAgentsRetryStatusTerminal object`

            The session encountered a terminal error and will transition to `terminated` state.

      - `BetaManagedAgentsMediaDownloadFailedErrorObject object`

        The agent went on without an image or document, because its URL could not be downloaded.

        - `type: "media_download_failed_error"`

        - `content_index: number or null`

          The block's zero-based position in that event's `content`. Null when the position is not known.

          format: int32

        - `event_id: string or null`

          The `id` of the event whose `content` holds the block. Null when the event is not known.

        - `message: string`

          Human-readable error description.

        - `retry_status: BetaManagedAgentsRetryStatusRetrying or BetaManagedAgentsRetryStatusExhausted or BetaManagedAgentsRetryStatusTerminal`

          What the client should do next. Always `retrying`: the session keeps running without the content block.

          - `BetaManagedAgentsRetryStatusRetrying object`

            The server is retrying automatically. Client should wait; the same error type may fire again as retrying, then once as exhausted when the retry budget runs out.

          - `BetaManagedAgentsRetryStatusExhausted object`

            This turn is dead and the session returns to idle. Client may send a new prompt. User messages that the agent has not yet read stay queued for a later turn. If the session has `async_tools` enabled, it can stay `running` with no time limit. The client can send a new prompt before it goes idle, which can end open tool calls. It can also go idle with `requires_action` if a tool call still waits on the client.

          - `BetaManagedAgentsRetryStatusTerminal object`

            The session encountered a terminal error and will transition to `terminated` state.

      - `BetaManagedAgentsMediaProcessingFailedErrorObject object`

        The agent went on without an image or document, because its content could not be read.

        - `type: "media_processing_failed_error"`

        - `content_index: number or null`

          The block's zero-based position in that event's `content`. Null when the position is not known.

          format: int32

        - `event_id: string or null`

          The `id` of the event whose `content` holds the block. Null when the event is not known.

        - `message: string`

          Human-readable error description.

        - `retry_status: BetaManagedAgentsRetryStatusRetrying or BetaManagedAgentsRetryStatusExhausted or BetaManagedAgentsRetryStatusTerminal`

          What the client should do next. Always `retrying`: the session keeps running without the content block.

          - `BetaManagedAgentsRetryStatusRetrying object`

            The server is retrying automatically. Client should wait; the same error type may fire again as retrying, then once as exhausted when the retry budget runs out.

          - `BetaManagedAgentsRetryStatusExhausted object`

            This turn is dead and the session returns to idle. Client may send a new prompt. User messages that the agent has not yet read stay queued for a later turn. If the session has `async_tools` enabled, it can stay `running` with no time limit. The client can send a new prompt before it goes idle, which can end open tool calls. It can also go idle with `requires_action` if a tool call still waits on the client.

          - `BetaManagedAgentsRetryStatusTerminal object`

            The session encountered a terminal error and will transition to `terminated` state.

      - `BetaManagedAgentsImageDimensionsTooLargeErrorObject object`

        The agent went on without an image, because its width or height is over the limit. The limit is lower on a model request with many images.

        - `type: "image_dimensions_too_large_error"`

        - `content_index: number or null`

          The block's zero-based position in that event's `content`. Null when the position is not known.

          format: int32

        - `event_id: string or null`

          The `id` of the event whose `content` holds the block. Null when the event is not known.

        - `message: string`

          Human-readable error description.

        - `retry_status: BetaManagedAgentsRetryStatusRetrying or BetaManagedAgentsRetryStatusExhausted or BetaManagedAgentsRetryStatusTerminal`

          What the client should do next. Always `retrying`: the session keeps running without the content block.

          - `BetaManagedAgentsRetryStatusRetrying object`

            The server is retrying automatically. Client should wait; the same error type may fire again as retrying, then once as exhausted when the retry budget runs out.

          - `BetaManagedAgentsRetryStatusExhausted object`

            This turn is dead and the session returns to idle. Client may send a new prompt. User messages that the agent has not yet read stay queued for a later turn. If the session has `async_tools` enabled, it can stay `running` with no time limit. The client can send a new prompt before it goes idle, which can end open tool calls. It can also go idle with `requires_action` if a tool call still waits on the client.

          - `BetaManagedAgentsRetryStatusTerminal object`

            The session encountered a terminal error and will transition to `terminated` state.

      - `BetaManagedAgentsFileNotFoundErrorObject object`

        The agent went on without an image or document, because its File no longer exists or the session cannot access it.

        - `type: "file_not_found_error"`

        - `content_index: number or null`

          The block's zero-based position in that event's `content`. Null when the position is not known.

          format: int32

        - `event_id: string or null`

          The `id` of the event whose `content` holds the block. Null when the event is not known.

        - `message: string`

          Human-readable error description.

        - `retry_status: BetaManagedAgentsRetryStatusRetrying or BetaManagedAgentsRetryStatusExhausted or BetaManagedAgentsRetryStatusTerminal`

          What the client should do next. Always `retrying`: the session keeps running without the content block.

          - `BetaManagedAgentsRetryStatusRetrying object`

            The server is retrying automatically. Client should wait; the same error type may fire again as retrying, then once as exhausted when the retry budget runs out.

          - `BetaManagedAgentsRetryStatusExhausted object`

            This turn is dead and the session returns to idle. Client may send a new prompt. User messages that the agent has not yet read stay queued for a later turn. If the session has `async_tools` enabled, it can stay `running` with no time limit. The client can send a new prompt before it goes idle, which can end open tool calls. It can also go idle with `requires_action` if a tool call still waits on the client.

          - `BetaManagedAgentsRetryStatusTerminal object`

            The session encountered a terminal error and will transition to `terminated` state.

      - `BetaManagedAgentsMediaRejectedErrorObject object`

        The agent went on without an image or document, because a model request was rejected for a cause that has no type of its own. The image or document may be fine.

        - `type: "media_rejected_error"`

        - `content_index: number or null`

          The block's zero-based position in that event's `content`. Null when the position is not known.

          format: int32

        - `event_id: string or null`

          The `id` of the event whose `content` holds the block. Null when the event is not known.

        - `message: string`

          Human-readable error description.

        - `retry_status: BetaManagedAgentsRetryStatusRetrying or BetaManagedAgentsRetryStatusExhausted or BetaManagedAgentsRetryStatusTerminal`

          What the client should do next. Always `retrying`: the session keeps running without the content block.

          - `BetaManagedAgentsRetryStatusRetrying object`

            The server is retrying automatically. Client should wait; the same error type may fire again as retrying, then once as exhausted when the retry budget runs out.

          - `BetaManagedAgentsRetryStatusExhausted object`

            This turn is dead and the session returns to idle. Client may send a new prompt. User messages that the agent has not yet read stay queued for a later turn. If the session has `async_tools` enabled, it can stay `running` with no time limit. The client can send a new prompt before it goes idle, which can end open tool calls. It can also go idle with `requires_action` if a tool call still waits on the client.

          - `BetaManagedAgentsRetryStatusTerminal object`

            The session encountered a terminal error and will transition to `terminated` state.

    - `processed_at: string`

      Timestamp when the error occurred.

      format: date-time

  - `BetaManagedAgentsSessionStatusRescheduledEvent object`

    Indicates the session is recovering from an error state and is rescheduled for execution.

    - `type: "session.status_rescheduled"`

    - `id: string`

      Unique identifier for this event.

    - `processed_at: string`

      Timestamp of status change.

      format: date-time

  - `BetaManagedAgentsSessionStatusRunningEvent object`

    Indicates the session is actively running and the agent is working.

    - `type: "session.status_running"`

    - `id: string`

      Unique identifier for this event.

    - `processed_at: string`

      Timestamp of status change.

      format: date-time

  - `BetaManagedAgentsSessionStatusIdleEvent object`

    Indicates the agent has paused and is awaiting user input.

    - `type: "session.status_idle"`

    - `id: string`

      Unique identifier for this event.

    - `processed_at: string`

      Timestamp of status change.

      format: date-time

    - `stop_details: BetaManagedAgentsSessionRefusalStopDetails or null`

      Structured information about why the session stopped. `null` when there is nothing more to report.

      - `type: "refusal"`

      - `category: "cyber" or "bio" or "frontier_llm" or 3 more or null`

        The policy category that triggered the refusal, or `null` when there is no named category. New values can be added over time.

        - `"cyber"`

        - `"bio"`

        - `"frontier_llm"`

        - `"reasoning_extraction"`

        - `"general_harms"`

        - `"cryptanalysis"`

      - `explanation: string or null`

        Human-readable explanation of the refusal, or `null` when none is available. The wording can change, so do not parse it.

    - `stop_reason: BetaManagedAgentsSessionEndTurn or BetaManagedAgentsSessionRequiresAction or BetaManagedAgentsSessionRetriesExhausted or 2 more`

      - `BetaManagedAgentsSessionEndTurn object`

        The agent completed its turn naturally and is ready for the next user message.

        - `type: "end_turn"`

      - `BetaManagedAgentsSessionRequiresAction object`

        The agent is idle waiting on one or more blocking user-input events (tool confirmation, custom tool result, etc.). Resolving all of them transitions the session back to running. If the session has `async_tools` enabled, it can also go back to running after some of them are resolved, after an accepted `user.message`, or with no input from the client.

        - `type: "requires_action"`

        - `event_ids: array of string`

          The ids of events the agent is blocked on. Resolving fewer than all re-emits `session.status_idle` with the remainder. If the session has `async_tools` enabled, it can go to `running` first, and the next idle event can list other ids. Several idle events can list the same id, so execute each call only once.

      - `BetaManagedAgentsSessionRetriesExhausted object`

        The turn ended because repeated errors exhausted the retry budget or an error escalated to `retry_status: 'exhausted'`.

        - `type: "retries_exhausted"`

      - `BetaManagedAgentsSessionBudgetReached object`

        The agent stopped because the session's tracked list cost reached its budget, or because its usage includes a model with no list price (which the budget cannot measure). Raise the budget to continue — or, if raising is rejected because a model has no list price, remove the budget.

        - `type: "budget_reached"`

      - `BetaManagedAgentsSessionRefusal object`

        The turn ended because the model's response was refused, for example by a safety classifier.

        - `type: "refusal"`

  - `BetaManagedAgentsSessionStatusTerminatedEvent object`

    Indicates the session has terminated, either due to an error or completion.

    - `type: "session.status_terminated"`

    - `id: string`

      Unique identifier for this event.

    - `processed_at: string`

      Timestamp of status change.

      format: date-time

  - `BetaManagedAgentsSessionThreadCreatedEvent object`

    Emitted when a child thread is created. Written to the parent thread's output stream so clients observing the session see child creation.

    - `type: "session.thread_created"`

    - `id: string`

      Unique identifier for this event.

    - `agent_name: string`

      Name of the callable agent the thread runs.

    - `processed_at: string`

      Timestamp when the thread was created.

      format: date-time

    - `session_thread_id: string`

      Public `sthr_` ID of the newly created thread.

    - `workflow_run_id: string or null`

      Identifier of the workflow run that created the thread, or `null` for any other thread.

  - `BetaManagedAgentsSpanOutcomeEvaluationStartEvent object`

    Emitted when an outcome evaluation cycle begins.

    - `type: "span.outcome_evaluation_start"`

    - `id: string`

      Unique identifier for this event.

    - `iteration: number`

      0-indexed revision cycle. 0 is the first evaluation; 1 is the re-evaluation after the first revision; etc.

      format: int32

    - `outcome_id: string`

      The `outc_` ID of the outcome being evaluated.

    - `processed_at: string`

      Timestamp when outcome evaluation started.

      format: date-time

  - `BetaManagedAgentsSpanOutcomeEvaluationEndEvent object`

    Emitted when an outcome evaluation cycle completes. Carries the verdict and aggregate token usage. A verdict of `needs_revision` means another evaluation cycle follows; `satisfied`, `max_iterations_reached`, `failed`, or `interrupted` are terminal — no further evaluation cycles follow.

    - `type: "span.outcome_evaluation_end"`

    - `id: string`

      Unique identifier for this event.

    - `explanation: string`

      Human-readable explanation of the verdict. For `needs_revision`, describes which criteria failed and why.

    - `iteration: number`

      0-indexed revision cycle, matching the corresponding `span.outcome_evaluation_start`.

      format: int32

    - `outcome_evaluation_start_id: string`

      The id of the corresponding `span.outcome_evaluation_start` event.

    - `outcome_id: string`

      The `outc_` ID of the outcome being evaluated.

    - `processed_at: string`

      Timestamp when outcome evaluation ended.

      format: date-time

    - `result: string`

      Evaluation verdict. 'satisfied': criteria met, session goes idle. 'needs_revision': criteria not met, another revision cycle follows. 'max_iterations_reached': evaluation budget exhausted with criteria still unmet — one final acknowledgment turn follows before the session goes idle, but no further evaluation runs. 'failed': grader determined the rubric does not apply to the deliverables. 'interrupted': user sent an interrupt while evaluation was in progress.

    - `usage: BetaManagedAgentsSpanModelUsage`

      Aggregate token usage for this evaluation cycle. Sums across all grader model requests within the cycle.

      - `cache_creation_input_tokens: number`

        Tokens used to create prompt cache in this request.

        format: int32

      - `cache_read_input_tokens: number`

        Tokens read from prompt cache in this request.

        format: int32

      - `input_tokens: number`

        Input tokens consumed by this request.

        format: int32

      - `output_tokens: number`

        Output tokens generated by this request.

        format: int32

      - `speed: optional "standard" or "fast" or null`

        Inference speed tier this request actually ran at. Mirrors `usage.speed` on /v1/messages. Only present when the fast-mode beta is active.

        - `"standard"`

        - `"fast"`

  - `BetaManagedAgentsSpanModelRequestStartEvent object`

    Emitted when a model request is initiated by the agent.

    - `type: "span.model_request_start"`

    - `id: string`

      Unique identifier for this event.

    - `processed_at: string`

      Timestamp when the model request started.

      format: date-time

  - `BetaManagedAgentsSpanModelRequestEndEvent object`

    Emitted when a model request completes.

    - `type: "span.model_request_end"`

    - `id: string`

      Unique identifier for this event.

    - `is_error: boolean or null`

      Whether the model request resulted in an error.

    - `model_request_start_id: string`

      The id of the corresponding `span.model_request_start` event.

    - `model_usage: BetaManagedAgentsSpanModelUsage`

      Token usage for this model request.

    - `processed_at: string`

      Timestamp when the model request completed.

      format: date-time

  - `BetaManagedAgentsSpanOutcomeEvaluationOngoingEvent object`

    Periodic heartbeat emitted while an outcome evaluation cycle is in progress. Distinguishes 'evaluation is actively running' from 'evaluation is stuck' between the corresponding `span.outcome_evaluation_start` and `span.outcome_evaluation_end` events.

    - `type: "span.outcome_evaluation_ongoing"`

    - `id: string`

      Unique identifier for this event.

    - `iteration: number`

      0-indexed revision cycle, matching the corresponding `span.outcome_evaluation_start`.

      format: int32

    - `outcome_id: string`

      The `outc_` ID of the outcome being evaluated.

    - `processed_at: string`

      Timestamp when this heartbeat was emitted.

      format: date-time

  - `BetaManagedAgentsUserDefineOutcomeEvent object`

    Echo of a `user.define_outcome` input event. Carries the server-generated `outcome_id` that subsequent `span.outcome_evaluation_*` events reference.

    - `type: "user.define_outcome"`

    - `id: string`

      Unique identifier for this event.

    - `description: string`

      What the agent should produce. Copied from the input event.

    - `max_iterations: number or null`

      Evaluate-then-revise cycles before giving up. Default 3, max 20.

      format: int32

    - `outcome_id: string`

      Server-generated `outc_` ID for this outcome. Referenced by `span.outcome_evaluation_*` events and the session's `outcome_evaluations` list.

    - `processed_at: string`

      Timestamp when the outcome was accepted.

      format: date-time

    - `rubric: BetaManagedAgentsFileRubric or BetaManagedAgentsTextRubric`

      How to grade the outcome. File rubrics are currently resolved to their text content; clients should handle both variants.

      - `BetaManagedAgentsFileRubric object`

        Rubric referenced by a file uploaded via the Files API.

        - `type: "file"`

        - `file_id: string`

          ID of the rubric file.

      - `BetaManagedAgentsTextRubric object`

        Rubric content provided inline as text.

        - `type: "text"`

        - `content: string`

          Rubric content. Plain text or markdown — the grader treats it as freeform text.

  - `BetaManagedAgentsSessionDeletedEvent object`

    Emitted when a session has been deleted. Terminates any active event stream — no further events will be emitted for this session.

    - `type: "session.deleted"`

    - `id: string`

      Unique identifier for this event.

    - `processed_at: string`

      Timestamp when the session was deleted.

      format: date-time

  - `BetaManagedAgentsSessionThreadStatusRunningEvent object`

    A session thread has begun executing. Emitted on the thread's own stream and cross-posted to the primary stream for child threads.

    - `type: "session.thread_status_running"`

    - `id: string`

      Unique identifier for this event.

    - `agent_name: string`

      Name of the agent the thread runs.

    - `processed_at: string`

      Timestamp of the status transition.

      format: date-time

    - `session_thread_id: string`

      Public sthr_ ID of the thread that started running.

  - `BetaManagedAgentsSessionThreadStatusIdleEvent object`

    A session thread has yielded and is awaiting input. Emitted on the thread's own stream and cross-posted to the primary stream for child threads.

    - `type: "session.thread_status_idle"`

    - `id: string`

      Unique identifier for this event.

    - `agent_name: string`

      Name of the agent the thread runs.

    - `processed_at: string`

      Timestamp of the status transition.

      format: date-time

    - `session_thread_id: string`

      Public sthr_ ID of the thread that went idle.

    - `stop_details: BetaManagedAgentsSessionRefusalStopDetails or null`

      Structured information about why the thread stopped. `null` when there is nothing more to report.

    - `stop_reason: BetaManagedAgentsSessionEndTurn or BetaManagedAgentsSessionRequiresAction or BetaManagedAgentsSessionRetriesExhausted or 2 more`

      - `BetaManagedAgentsSessionEndTurn object`

        The agent completed its turn naturally and is ready for the next user message.

      - `BetaManagedAgentsSessionRequiresAction object`

        The agent is idle waiting on one or more blocking user-input events (tool confirmation, custom tool result, etc.). Resolving all of them transitions the session back to running. If the session has `async_tools` enabled, it can also go back to running after some of them are resolved, after an accepted `user.message`, or with no input from the client.

      - `BetaManagedAgentsSessionRetriesExhausted object`

        The turn ended because repeated errors exhausted the retry budget or an error escalated to `retry_status: 'exhausted'`.

      - `BetaManagedAgentsSessionBudgetReached object`

        The agent stopped because the session's tracked list cost reached its budget, or because its usage includes a model with no list price (which the budget cannot measure). Raise the budget to continue — or, if raising is rejected because a model has no list price, remove the budget.

      - `BetaManagedAgentsSessionRefusal object`

        The turn ended because the model's response was refused, for example by a safety classifier.

  - `BetaManagedAgentsSessionThreadStatusTerminatedEvent object`

    A session thread has terminated and will accept no further input. Emitted on the thread's own stream and cross-posted to the primary stream for child threads.

    - `type: "session.thread_status_terminated"`

    - `id: string`

      Unique identifier for this event.

    - `agent_name: string`

      Name of the agent the thread runs.

    - `processed_at: string`

      Timestamp of the status transition.

      format: date-time

    - `session_thread_id: string`

      Public sthr_ ID of the thread that terminated.

  - `BetaManagedAgentsUserToolResultEvent object`

    Event sent by the client providing the result of an agent-toolset tool execution. Only valid on `self_hosted` environments, where sandbox-routed tools are executed by the client rather than the server.

    - `type: "user.tool_result"`

    - `id: string`

      Unique identifier for this event.

    - `tool_use_id: string`

      The id of the `agent.tool_use` event this result corresponds to, which can be found in the last `session.status_idle` [event's](https://platform.claude.com/docs/en/api/beta/sessions/events/list?sdk=http#beta_managed_agents_session_requires_action.event_ids) `stop_reason.event_ids` field. If the session has `async_tools` enabled, the session may never enter the idle state, so watch for `agent.tool_use` events and not session status. Run a call only if its `evaluated_permission` is `allow`, or after a `user.tool_confirmation` allows it.

    - `content: optional array of BetaManagedAgentsTextBlock or BetaManagedAgentsImageBlock or BetaManagedAgentsDocumentBlock or BetaManagedAgentsSearchResultBlock`

      The result content returned by the tool.

      - `BetaManagedAgentsTextBlock object`

        Regular text content.

      - `BetaManagedAgentsImageBlock object`

        Image content specified directly as base64 data or as a reference via a URL.

      - `BetaManagedAgentsDocumentBlock object`

        Document content, either specified directly as base64 data, as text, or as a reference via a URL.

      - `BetaManagedAgentsSearchResultBlock object`

        A block containing a web search result.

    - `is_error: optional boolean or null`

      Whether the tool execution resulted in an error.

    - `processed_at: optional string or null`

      Timestamp when this result was processed.

      format: date-time

    - `session_thread_id: optional string or null`

      Set by the server to the subagent thread this result was routed to. Omitted when it was routed to the primary thread.

  - `BetaManagedAgentsSessionThreadStatusRescheduledEvent object`

    A session thread hit a transient error and is retrying automatically. Emitted on the thread's own stream and cross-posted to the primary stream for child threads.

    - `type: "session.thread_status_rescheduled"`

    - `id: string`

      Unique identifier for this event.

    - `agent_name: string`

      Name of the agent the thread runs.

    - `processed_at: string`

      Timestamp of the status transition.

      format: date-time

    - `session_thread_id: string`

      Public sthr_ ID of the thread that is retrying.

  - `BetaManagedAgentsSessionUpdatedEvent object`

    Emitted when an UpdateSession request changed at least one field. Carries only the fields that changed; absent fields were not part of the update. The new configuration applies from the next turn.

    - `type: "session.updated"`

    - `id: string`

      Unique identifier for this event.

    - `processed_at: string`

      Timestamp when the update was applied.

      format: date-time

    - `agent: optional BetaManagedAgentsSessionAgent or null`

      The session's effective agent configuration after the update. Present only when the update changed `agent` (tools or mcp_servers); when present it is the full materialised snapshot, not a diff.

      - `type: "agent"`

      - `id: string`

      - `description: string or null`

      - `execution_identity: BetaManagedAgentsExecutionIdentity`

        Execution principal snapshotted from the agent at session creation. Always present; `{"type": "service_account"}` when runs carry no customer-named principal.

        - `BetaManagedAgentsAWSRoleExecutionIdentity object`

          An AWS IAM role principal as returned in API responses.

          - `type: "aws_role"`

          - `role_arn: string`

            The IAM role's ARN.

        - `BetaManagedAgentsServiceAccountExecutionIdentity object`

          The Anthropic-managed service account as returned in API responses.

          - `type: "service_account"`

      - `mcp_servers: array of BetaManagedAgentsMCPServerURLDefinition`

        - `type: "url"`

        - `name: string`

        - `url: string`

      - `model: BetaManagedAgentsModelConfig`

        Model identifier and configuration.

        - `id: BetaManagedAgentsModel`

          The model that will power your agent.

          See [models](https://docs.anthropic.com/en/docs/models-overview) for additional details and options.

          - `"claude-opus-5-6"`

            Powerful intelligence for coding, knowledge work, and long-running agents

          - `"claude-sonnet-5-6"`

            Efficient model for coding and agents

          - `"claude-fable-5-2"`

            Built for the most ambitious work in coding, enterprise workflows, and the sciences

          - `"claude-haiku-5-5"`

            Fastest model for high-volume, real-time tasks

          - `"claude-sonnet-5-5"`

            Efficient model for coding and agents

          - `"claude-opus-5-5"`

            Powerful intelligence for coding, knowledge work, and long-running agents

          - `"claude-fable-5-1"`

            Frontier intelligence for ambitious tasks across coding, scientific discovery, and enterprise workflows

          - `"claude-sonnet-5"`

            Efficient model for coding and agents

          - `"claude-fable-5"`

            Next generation of intelligence for the hardest knowledge work and coding problems

          - `"claude-opus-5"`

            Powerful intelligence for long-running agents and coding

          - `"claude-opus-4-8"`

            Powerful intelligence for long-running agents and coding

          - `"claude-opus-4-7"`

            Powerful intelligence for long-running agents and coding

          - `"claude-opus-4-6"`

            Powerful intelligence for long-running agents and coding

          - `"claude-sonnet-4-6"`

            Best combination of speed and intelligence

          - `"claude-haiku-4-5"`

          - `"claude-haiku-4-5-20251001"`

          - `"claude-opus-4-5"`

            **Deprecated**: Will reach end-of-life on January 22, 2027. Please migrate to claude-opus-5-5. Visit https://docs.anthropic.com/en/docs/resources/model-deprecations for more information.

            Powerful intelligence for long-running agents and coding

          - `"claude-opus-4-5-20251101"`

            **Deprecated**: Will reach end-of-life on January 22, 2027. Please migrate to claude-opus-5-5. Visit https://docs.anthropic.com/en/docs/resources/model-deprecations for more information.

            Powerful intelligence for long-running agents and coding

          - `string`

        - `effort: optional BetaManagedAgentsEffortLow or BetaManagedAgentsEffortMedium or BetaManagedAgentsEffortHigh or 2 more`

          How hard Claude works on each inference call. One of `low`, `medium`, `high`, `xhigh`, `max`. Always present; resolved to the per-model default at save time when not supplied.

          - `BetaManagedAgentsEffortLow object`

            Low effort. Favors latency over reasoning depth.

            - `type: "low"`

          - `BetaManagedAgentsEffortMedium object`

            Medium effort. Balances latency and reasoning depth.

            - `type: "medium"`

          - `BetaManagedAgentsEffortHigh object`

            High effort. Favors reasoning depth.

            - `type: "high"`

          - `BetaManagedAgentsEffortXHigh object`

            Extra-high effort. Not all models accept this level.

            - `type: "xhigh"`

          - `BetaManagedAgentsEffortMax object`

            Maximum effort. Favors reasoning depth over latency.

            - `type: "max"`

        - `inference_geo: optional string`

          Geographic region for model inference. When unset, requests fall through to the workspace's default_inference_geo.

        - `speed: optional "standard" or "fast"`

          Inference speed mode. `fast` provides significantly faster output token generation at premium pricing. Defaults to `standard`. Not all models support `fast`; invalid combinations are rejected at create time.

          - `"standard"`

          - `"fast"`

      - `multiagent: BetaManagedAgentsSessionMultiagent or null`

        Resolved multiagent orchestration configuration. Null when the agent is single-threaded.

        - `BetaManagedAgentsSessionMultiagentCoordinator object`

          Resolved coordinator topology with full agent definitions for each roster member.

          - `type: "coordinator"`

          - `agents: array of BetaManagedAgentsSessionThreadAgent or BetaManagedAgentsAdvisor`

            Full `agent` definitions the coordinator may spawn as session threads.

            - `BetaManagedAgentsSessionThreadAgent object`

              Resolved `agent` definition for a single `session_thread`. Snapshot of the agent at thread creation time. The multiagent roster is not repeated here; read it from `Session.agent`.

              - `type: "agent"`

              - `id: string`

              - `description: string or null`

              - `execution_identity: BetaManagedAgentsExecutionIdentity`

                Execution principal snapshotted from the agent at session creation. Always present; `{"type": "service_account"}` when runs carry no customer-named principal.

              - `mcp_servers: array of BetaManagedAgentsMCPServerURLDefinition`

                - `type: "url"`

                - `name: string`

                - `url: string`

              - `model: BetaManagedAgentsModelConfig`

                Model identifier and configuration.

              - `name: string`

              - `skills: array of BetaManagedAgentsAnthropicSkill or BetaManagedAgentsCustomSkill`

                - `BetaManagedAgentsAnthropicSkill object`

                  A resolved Anthropic-managed skill.

                  - `type: "anthropic"`

                  - `skill_id: string`

                  - `version: string`

                - `BetaManagedAgentsCustomSkill object`

                  A resolved user-created custom skill.

                  - `type: "custom"`

                  - `skill_id: string`

                  - `version: string`

              - `system: string or null`

              - `tools: array of BetaManagedAgentsAgentToolset20260401 or BetaManagedAgentsMCPToolset or BetaManagedAgentsCustomTool`

                - `BetaManagedAgentsAgentToolset20260401 object`

                  - `type: "agent_toolset_20260401"`

                  - `configs: array of BetaManagedAgentsAgentToolConfig`

                    - `BetaManagedAgentsBashToolConfig object`

                      Configuration for the bash tool.

                      - `type: "bash"`

                      - `enabled: boolean`

                      - `name: "bash"`

                      - `permission_policy: BetaManagedAgentsAlwaysAllowPolicy or BetaManagedAgentsAlwaysAskPolicy or BetaManagedAgentsAutoPolicy`

                        Permission policy for tool execution.

                        - `BetaManagedAgentsAlwaysAllowPolicy object`

                          Tool calls are automatically approved without user confirmation.

                          - `type: "always_allow"`

                        - `BetaManagedAgentsAlwaysAskPolicy object`

                          Tool calls require user confirmation before execution.

                          - `type: "always_ask"`

                        - `BetaManagedAgentsAutoPolicy object`

                          The server decides each tool call individually: it judges, from the tool, its input, and the session content so far, whether the call is safe to execute or high-risk, and evaluates it to allow when judged safe and to deny when judged high-risk. A call the server cannot reach a judgement on evaluates to ask, or for some causes to deny, for example when the organization is out of credits or has reached a spend limit.

                          - `type: "auto"`

                    - `BetaManagedAgentsEditToolConfig object`

                      Configuration for the edit tool.

                      - `type: "edit"`

                      - `enabled: boolean`

                      - `name: "edit"`

                      - `permission_policy: BetaManagedAgentsAlwaysAllowPolicy or BetaManagedAgentsAlwaysAskPolicy or BetaManagedAgentsAutoPolicy`

                        Permission policy for tool execution.

                        - `BetaManagedAgentsAlwaysAllowPolicy object`

                          Tool calls are automatically approved without user confirmation.

                        - `BetaManagedAgentsAlwaysAskPolicy object`

                          Tool calls require user confirmation before execution.

                        - `BetaManagedAgentsAutoPolicy object`

                          The server decides each tool call individually: it judges, from the tool, its input, and the session content so far, whether the call is safe to execute or high-risk, and evaluates it to allow when judged safe and to deny when judged high-risk. A call the server cannot reach a judgement on evaluates to ask, or for some causes to deny, for example when the organization is out of credits or has reached a spend limit.

                    - `BetaManagedAgentsReadToolConfig object`

                      Configuration for the read tool.

                      - `type: "read"`

                      - `enabled: boolean`

                      - `name: "read"`

                      - `permission_policy: BetaManagedAgentsAlwaysAllowPolicy or BetaManagedAgentsAlwaysAskPolicy or BetaManagedAgentsAutoPolicy`

                        Permission policy for tool execution.

                        - `BetaManagedAgentsAlwaysAllowPolicy object`

                          Tool calls are automatically approved without user confirmation.

                        - `BetaManagedAgentsAlwaysAskPolicy object`

                          Tool calls require user confirmation before execution.

                        - `BetaManagedAgentsAutoPolicy object`

                          The server decides each tool call individually: it judges, from the tool, its input, and the session content so far, whether the call is safe to execute or high-risk, and evaluates it to allow when judged safe and to deny when judged high-risk. A call the server cannot reach a judgement on evaluates to ask, or for some causes to deny, for example when the organization is out of credits or has reached a spend limit.

                    - `BetaManagedAgentsWriteToolConfig object`

                      Configuration for the write tool.

                      - `type: "write"`

                      - `enabled: boolean`

                      - `name: "write"`

                      - `permission_policy: BetaManagedAgentsAlwaysAllowPolicy or BetaManagedAgentsAlwaysAskPolicy or BetaManagedAgentsAutoPolicy`

                        Permission policy for tool execution.

                        - `BetaManagedAgentsAlwaysAllowPolicy object`

                          Tool calls are automatically approved without user confirmation.

                        - `BetaManagedAgentsAlwaysAskPolicy object`

                          Tool calls require user confirmation before execution.

                        - `BetaManagedAgentsAutoPolicy object`

                          The server decides each tool call individually: it judges, from the tool, its input, and the session content so far, whether the call is safe to execute or high-risk, and evaluates it to allow when judged safe and to deny when judged high-risk. A call the server cannot reach a judgement on evaluates to ask, or for some causes to deny, for example when the organization is out of credits or has reached a spend limit.

                    - `BetaManagedAgentsGlobToolConfig object`

                      Configuration for the glob tool.

                      - `type: "glob"`

                      - `enabled: boolean`

                      - `name: "glob"`

                      - `permission_policy: BetaManagedAgentsAlwaysAllowPolicy or BetaManagedAgentsAlwaysAskPolicy or BetaManagedAgentsAutoPolicy`

                        Permission policy for tool execution.

                        - `BetaManagedAgentsAlwaysAllowPolicy object`

                          Tool calls are automatically approved without user confirmation.

                        - `BetaManagedAgentsAlwaysAskPolicy object`

                          Tool calls require user confirmation before execution.

                        - `BetaManagedAgentsAutoPolicy object`

                          The server decides each tool call individually: it judges, from the tool, its input, and the session content so far, whether the call is safe to execute or high-risk, and evaluates it to allow when judged safe and to deny when judged high-risk. A call the server cannot reach a judgement on evaluates to ask, or for some causes to deny, for example when the organization is out of credits or has reached a spend limit.

                    - `BetaManagedAgentsGrepToolConfig object`

                      Configuration for the grep tool.

                      - `type: "grep"`

                      - `enabled: boolean`

                      - `name: "grep"`

                      - `permission_policy: BetaManagedAgentsAlwaysAllowPolicy or BetaManagedAgentsAlwaysAskPolicy or BetaManagedAgentsAutoPolicy`

                        Permission policy for tool execution.

                        - `BetaManagedAgentsAlwaysAllowPolicy object`

                          Tool calls are automatically approved without user confirmation.

                        - `BetaManagedAgentsAlwaysAskPolicy object`

                          Tool calls require user confirmation before execution.

                        - `BetaManagedAgentsAutoPolicy object`

                          The server decides each tool call individually: it judges, from the tool, its input, and the session content so far, whether the call is safe to execute or high-risk, and evaluates it to allow when judged safe and to deny when judged high-risk. A call the server cannot reach a judgement on evaluates to ask, or for some causes to deny, for example when the organization is out of credits or has reached a spend limit.

                    - `BetaManagedAgentsWebFetchToolConfig object`

                      Configuration for the web_fetch tool.

                      - `type: "web_fetch"`

                      - `enabled: boolean`

                      - `name: "web_fetch"`

                      - `permission_policy: BetaManagedAgentsAlwaysAllowPolicy or BetaManagedAgentsAlwaysAskPolicy or BetaManagedAgentsAutoPolicy`

                        Permission policy for tool execution.

                        - `BetaManagedAgentsAlwaysAllowPolicy object`

                          Tool calls are automatically approved without user confirmation.

                        - `BetaManagedAgentsAlwaysAskPolicy object`

                          Tool calls require user confirmation before execution.

                        - `BetaManagedAgentsAutoPolicy object`

                          The server decides each tool call individually: it judges, from the tool, its input, and the session content so far, whether the call is safe to execute or high-risk, and evaluates it to allow when judged safe and to deny when judged high-risk. A call the server cannot reach a judgement on evaluates to ask, or for some causes to deny, for example when the organization is out of credits or has reached a spend limit.

                      - `url_sources: BetaManagedAgentsWebFetchURLSources or null`

                        Which sources contribute URLs the tool may fetch, always in the object form. Null when not set, which allows every source.

                        - `client_tool_results: BetaManagedAgentsWebFetchURLSourceToolFilter or null`

                          Which custom tools' results contribute URLs that may be fetched. Null when not set, which allows every custom tool's results.

                          - `BetaManagedAgentsWebFetchURLSourceAll object`

                            Every URL from this source may be fetched. This is the default.

                            - `type: "all"`

                          - `BetaManagedAgentsWebFetchURLSourceNone object`

                            This source contributes no URLs that may be fetched.

                            - `type: "none"`

                          - `BetaManagedAgentsWebFetchURLSourceOnly object`

                            Only the named tools' results contribute URLs that may be fetched.

                            - `type: "only"`

                            - `tools: array of BetaManagedAgentsWebFetchURLSourceToolReference`

                              The tools whose results contribute. Between 1 and 128 entries, each with a different name. An empty list is rejected; use "none" to allow no tool's results.

                              - `type: "tool_reference"`

                                Must be "tool_reference".

                              - `name: string`

                                Name of the tool. Compared exactly, so upper and lower case letters are different.

                                minLength: 1, maxLength: 128

                          - `BetaManagedAgentsWebFetchURLSourceExcept object`

                            Every tool's results contribute URLs that may be fetched, except the named tools' results.

                            - `type: "except"`

                            - `tools: array of BetaManagedAgentsWebFetchURLSourceToolReference`

                              The tools whose results do not contribute. Between 1 and 128 entries, each with a different name. An empty list is rejected; use "all" to leave out no tool's results.

                              - `type: "tool_reference"`

                                Must be "tool_reference".

                              - `name: string`

                                Name of the tool. Compared exactly, so upper and lower case letters are different.

                                minLength: 1, maxLength: 128

                        - `server_tool_results: BetaManagedAgentsWebFetchURLSourceToolFilter or null`

                          Which of the web_search and web_fetch tools' results contribute URLs that may be fetched. Null when not set, which allows both.

                        - `user_input: BetaManagedAgentsWebFetchURLSourceUserInput or null`

                          Whether URLs in the text of user messages may be fetched. Null when not set, which allows them.

                          - `BetaManagedAgentsWebFetchURLSourceAll object`

                            Every URL from this source may be fetched. This is the default.

                          - `BetaManagedAgentsWebFetchURLSourceNone object`

                            This source contributes no URLs that may be fetched.

                      - `allowed_domains: optional array of string`

                      - `blocked_domains: optional array of string`

                      - `max_content_tokens: optional number or null`

                        format: int32

                    - `BetaManagedAgentsWebSearchToolConfig object`

                      Configuration for the web_search tool.

                      - `type: "web_search"`

                      - `enabled: boolean`

                      - `name: "web_search"`

                      - `permission_policy: BetaManagedAgentsAlwaysAllowPolicy or BetaManagedAgentsAlwaysAskPolicy or BetaManagedAgentsAutoPolicy`

                        Permission policy for tool execution.

                        - `BetaManagedAgentsAlwaysAllowPolicy object`

                          Tool calls are automatically approved without user confirmation.

                        - `BetaManagedAgentsAlwaysAskPolicy object`

                          Tool calls require user confirmation before execution.

                        - `BetaManagedAgentsAutoPolicy object`

                          The server decides each tool call individually: it judges, from the tool, its input, and the session content so far, whether the call is safe to execute or high-risk, and evaluates it to allow when judged safe and to deny when judged high-risk. A call the server cannot reach a judgement on evaluates to ask, or for some causes to deny, for example when the organization is out of credits or has reached a spend limit.

                      - `allowed_domains: optional array of string`

                      - `blocked_domains: optional array of string`

                      - `user_location: optional BetaManagedAgentsUserLocation or null`

                        Approximate user location for search result localization.

                        - `type: "approximate"`

                          Location precision. Only "approximate" is supported.

                        - `city: optional string or null`

                          City name.

                          minLength: 1, maxLength: 255

                        - `country: optional string or null`

                          Two-letter ISO 3166-1 country code, uppercase.

                          pattern: ^[A-Z]{2}$

                        - `region: optional string or null`

                          Region or state name.

                          minLength: 1, maxLength: 255

                        - `timezone: optional string or null`

                          IANA timezone identifier, e.g. "America/Los_Angeles".

                          minLength: 1, maxLength: 255

                  - `default_config: BetaManagedAgentsAgentToolsetDefaultConfig`

                    Resolved default configuration for agent tools.

                    - `enabled: boolean`

                    - `permission_policy: BetaManagedAgentsAlwaysAllowPolicy or BetaManagedAgentsAlwaysAskPolicy or BetaManagedAgentsAutoPolicy`

                      Permission policy for tool execution.

                      - `BetaManagedAgentsAlwaysAllowPolicy object`

                        Tool calls are automatically approved without user confirmation.

                      - `BetaManagedAgentsAlwaysAskPolicy object`

                        Tool calls require user confirmation before execution.

                      - `BetaManagedAgentsAutoPolicy object`

                        The server decides each tool call individually: it judges, from the tool, its input, and the session content so far, whether the call is safe to execute or high-risk, and evaluates it to allow when judged safe and to deny when judged high-risk. A call the server cannot reach a judgement on evaluates to ask, or for some causes to deny, for example when the organization is out of credits or has reached a spend limit.

                - `BetaManagedAgentsMCPToolset object`

                  - `type: "mcp_toolset"`

                  - `configs: array of BetaManagedAgentsMCPToolConfig`

                    - `enabled: boolean`

                    - `name: string`

                    - `permission_policy: BetaManagedAgentsAlwaysAllowPolicy or BetaManagedAgentsAlwaysAskPolicy or BetaManagedAgentsAutoPolicy`

                      Permission policy for tool execution.

                      - `BetaManagedAgentsAlwaysAllowPolicy object`

                        Tool calls are automatically approved without user confirmation.

                      - `BetaManagedAgentsAlwaysAskPolicy object`

                        Tool calls require user confirmation before execution.

                      - `BetaManagedAgentsAutoPolicy object`

                        The server decides each tool call individually: it judges, from the tool, its input, and the session content so far, whether the call is safe to execute or high-risk, and evaluates it to allow when judged safe and to deny when judged high-risk. A call the server cannot reach a judgement on evaluates to ask, or for some causes to deny, for example when the organization is out of credits or has reached a spend limit.

                  - `default_config: BetaManagedAgentsMCPToolsetDefaultConfig`

                    Resolved default configuration for all tools from an MCP server.

                    - `enabled: boolean`

                    - `permission_policy: BetaManagedAgentsAlwaysAllowPolicy or BetaManagedAgentsAlwaysAskPolicy or BetaManagedAgentsAutoPolicy`

                      Permission policy for tool execution.

                      - `BetaManagedAgentsAlwaysAllowPolicy object`

                        Tool calls are automatically approved without user confirmation.

                      - `BetaManagedAgentsAlwaysAskPolicy object`

                        Tool calls require user confirmation before execution.

                      - `BetaManagedAgentsAutoPolicy object`

                        The server decides each tool call individually: it judges, from the tool, its input, and the session content so far, whether the call is safe to execute or high-risk, and evaluates it to allow when judged safe and to deny when judged high-risk. A call the server cannot reach a judgement on evaluates to ask, or for some causes to deny, for example when the organization is out of credits or has reached a spend limit.

                  - `mcp_server_name: string`

                - `BetaManagedAgentsCustomTool object`

                  A custom tool as returned in API responses.

                  - `type: "custom"`

                  - `description: string`

                  - `input_schema: BetaManagedAgentsCustomToolInputSchema`

                    JSON Schema for custom tool input parameters.

                    - `type: "object"`

                    - `properties: optional map[unknown] or null`

                    - `required: optional array of string or null`

                  - `name: string`

                  - `permission_policy: optional BetaManagedAgentsAlwaysAllowPolicy or BetaManagedAgentsAlwaysAskPolicy or BetaManagedAgentsAutoPolicy`

                    Permission policy for this tool. Can be absent when none was set, which means always_allow.

                    - `BetaManagedAgentsAlwaysAllowPolicy object`

                      Tool calls are automatically approved without user confirmation.

                    - `BetaManagedAgentsAlwaysAskPolicy object`

                      Tool calls require user confirmation before execution.

                    - `BetaManagedAgentsAutoPolicy object`

                      The server decides each tool call individually: it judges, from the tool, its input, and the session content so far, whether the call is safe to execute or high-risk, and evaluates it to allow when judged safe and to deny when judged high-risk. A call the server cannot reach a judgement on evaluates to ask, or for some causes to deny, for example when the organization is out of credits or has reached a spend limit.

              - `version: number`

                format: int32

            - `BetaManagedAgentsAdvisor object`

              Platform advisor roster entry: a model the session's primary thread may consult mid-turn.

              - `type: "advisor"`

              - `model: string`

                The advisor model id.

        - `BetaManagedAgentsSessionMultiagent20261001 object`

          Resolved multiagent configuration with three members, as copied to the `session` at creation.

          - `type: "multiagent_20261001"`

          - `advisor: BetaManagedAgentsMultiagentAdvisor`

            Whether the session's primary thread can consult an advisor model.

            - `BetaManagedAgentsMultiagentAdvisorEnabled object`

              The session's primary thread can consult `model` mid-turn.

              - `type: "enabled"`

              - `model: string`

                The advisor model id.

            - `BetaManagedAgentsMultiagentAdvisorDisabled object`

              The agent has no advisor.

              - `type: "disabled"`

          - `subagents: BetaManagedAgentsSessionMultiagentSubagents`

            Whether the agent can spawn session threads.

            - `BetaManagedAgentsSessionMultiagentSubagentsEnabled object`

              The agent can spawn session threads.

              - `type: "enabled"`

              - `inline_agents: BetaManagedAgentsMultiagentInlineAgents`

                Whether the agent can define inline agents, which are not saved, when it spawns session threads.

                - `BetaManagedAgentsMultiagentInlineAgentsEnabled object`

                  The agent can define inline agents.

                  - `type: "enabled"`

                - `BetaManagedAgentsMultiagentInlineAgentsDisabled object`

                  The agent cannot define inline agents.

                  - `type: "disabled"`

              - `predefined_agents: array of BetaManagedAgentsSessionThreadAgent`

                Full `agent` definitions of the predefined agents, which are saved agents that this agent can spawn as session threads.

                - `type: "agent"`

                - `id: string`

                - `description: string or null`

                - `execution_identity: BetaManagedAgentsExecutionIdentity`

                  Execution principal snapshotted from the agent at session creation. Always present; `{"type": "service_account"}` when runs carry no customer-named principal.

                - `mcp_servers: array of BetaManagedAgentsMCPServerURLDefinition`

                - `model: BetaManagedAgentsModelConfig`

                  Model identifier and configuration.

                - `name: string`

                - `skills: array of BetaManagedAgentsAnthropicSkill or BetaManagedAgentsCustomSkill`

                - `system: string or null`

                - `tools: array of BetaManagedAgentsAgentToolset20260401 or BetaManagedAgentsMCPToolset or BetaManagedAgentsCustomTool`

                - `version: number`

                  format: int32

            - `BetaManagedAgentsMultiagentSubagentsDisabled object`

              The agent cannot spawn session threads.

              - `type: "disabled"`

          - `workflows: BetaManagedAgentsSessionMultiagentWorkflows`

            Whether the agent can start workflow runs.

            - `BetaManagedAgentsSessionMultiagentWorkflowsEnabled object`

              The agent can start workflow runs.

              - `type: "enabled"`

              - `inline_agents: BetaManagedAgentsMultiagentInlineAgents`

                Whether a run's plan can define inline agents, which are not saved.

              - `predefined_agents: array of BetaManagedAgentsSessionThreadAgent`

                Full `agent` definitions of the predefined agents, which are saved agents that a run's plan can use.

                - `type: "agent"`

                - `id: string`

                - `description: string or null`

                - `execution_identity: BetaManagedAgentsExecutionIdentity`

                  Execution principal snapshotted from the agent at session creation. Always present; `{"type": "service_account"}` when runs carry no customer-named principal.

                - `mcp_servers: array of BetaManagedAgentsMCPServerURLDefinition`

                - `model: BetaManagedAgentsModelConfig`

                  Model identifier and configuration.

                - `name: string`

                - `skills: array of BetaManagedAgentsAnthropicSkill or BetaManagedAgentsCustomSkill`

                - `system: string or null`

                - `tools: array of BetaManagedAgentsAgentToolset20260401 or BetaManagedAgentsMCPToolset or BetaManagedAgentsCustomTool`

                - `version: number`

                  format: int32

            - `BetaManagedAgentsMultiagentWorkflowsDisabled object`

              The agent cannot start workflow runs.

              - `type: "disabled"`

      - `name: string`

      - `skills: array of BetaManagedAgentsAnthropicSkill or BetaManagedAgentsCustomSkill`

        - `BetaManagedAgentsAnthropicSkill object`

          A resolved Anthropic-managed skill.

        - `BetaManagedAgentsCustomSkill object`

          A resolved user-created custom skill.

      - `system: string or null`

      - `tools: array of BetaManagedAgentsAgentToolset20260401 or BetaManagedAgentsMCPToolset or BetaManagedAgentsCustomTool`

        - `BetaManagedAgentsAgentToolset20260401 object`

        - `BetaManagedAgentsMCPToolset object`

        - `BetaManagedAgentsCustomTool object`

          A custom tool as returned in API responses.

      - `version: number`

        format: int32

    - `budget: optional BetaManagedAgentsBudgetLimit or null`

      The session's budget after the update: the new budget when set or replaced, or null when the update removed it. Present only when the update changed the budget.

      - `type: "limit"`

      - `max_list_cost: BetaMonetaryAmount`

        Maximum list cost the session may accrue. List price is used regardless of any negotiated discount, so the cap fires at or before the actual charge.

        - `amount: string`

          Amount in minor units of the currency, as an integer decimal string with no leading zeros: "2500" is $25.00 and "50" is fifty cents. A string rather than a number so no float rounding is ever applied.

          maxLength: 19, pattern: ^(0|[1-9]\d*)$

        - `currency: BetaCurrency`

          Uppercase ISO-4217 currency code. `USD` is the only currency currently supported; the accepted set is closed and grows only when a new currency is priced.

    - `metadata: optional map[string]`

      The session's full metadata bag after the update. Present when the update set non-empty metadata; absent when metadata was unchanged or cleared to empty.

    - `title: optional string or null`

      The session's new title. Present only when the update changed it.

  - `BetaManagedAgentsStartEvent object`

    Opens a preview of a buffered event. Carries the previewed event's type and id only. Followed by zero or more event_delta events with the same event id, normally concluded by the buffered event carrying that id. If the producing model request ends without that event (an error or interrupt mid-stream), its terminal span.model_request_end closes the preview. Only sent on stream connections that opt in via event_deltas; never appears in event history.

    - `type: "event_start"`

    - `event: BetaManagedAgentsStartEventPreview`

      The previewed event's type and id. The event type determines which delta types the preview's event_delta events carry: agent.message events stream content_delta fragments; agent.thinking previews are start-only — no deltas follow, and the buffered agent.thinking with the same id concludes them.

      - `BetaManagedAgentsAgentMessagePreview object`

        - `type: "agent.message"`

        - `id: string`

          The id the buffered agent.message will carry if it is emitted. Matches the event_id on this preview's event_delta events.

      - `BetaManagedAgentsAgentThinkingPreview object`

        - `type: "agent.thinking"`

        - `id: string`

          The id the buffered agent.thinking will carry if it is emitted. Start-only — no event_delta events follow.

  - `BetaManagedAgentsDeltaEvent object`

    An incremental update to an event that is still being streamed. Deltas are best-effort and may stop early; when the buffered event with id == event_id is produced it carries the complete content. A model request that ends early (an error or interrupt) produces no buffered event — its terminal span.model_request_end closes the preview. Only sent on stream connections that opt in via event_deltas; never appears in event history.

    - `type: "event_delta"`

    - `delta: BetaManagedAgentsDeltaContent`

      One fragment of the previewed event. The delta type is named for the previewed event's field it streams into: agent.message events stream content_delta fragments, each a partial element of the content array.

      - `type: "content_delta"`

      - `content: BetaManagedAgentsTextBlock`

        A partial element of the content array at index, typed like the element itself — the same shape the buffered agent.message carries in content.

      - `index: optional number`

        Which entry in the previewed event's content array this fragment lands in. Insert content as that entry when the index is new; append to the existing entry otherwise.

    - `event_id: string`

      The id of the event being previewed. Matches event.id on the corresponding event_start and the buffered event that reconciles the preview.

  - `BetaManagedAgentsSystemMessageEvent object`

    A mid-conversation system message event. Carries system-role content that is appended to the session as a `role: "system"` turn.

    - `type: "system.message"`

    - `id: string`

      Unique identifier for this event.

    - `content: array of BetaManagedAgentsSystemContentBlock`

      System content blocks. Text-only.

      - `type: "text"`

      - `text: string`

        The text content.

        minLength: 1

    - `processed_at: optional string or null`

      Timestamp when this system message was processed.

      format: date-time

  - `BetaManagedAgentsSessionUsageEvent object`

    Periodic snapshot of the session's cumulative usage and tracked list cost.

    - `type: "session.usage"`

    - `id: string`

      Unique identifier for this event.

    - `processed_at: string`

      Timestamp when the snapshot was taken.

      format: date-time

    - `usage: BetaManagedAgentsSessionUsageSnapshot`

      The session's cumulative usage at the snapshot time.

      - `active_seconds: optional number`

        Cumulative time in seconds during which the session had at least one thread in running status. Overlapping activity from concurrent threads is counted once. This is the duration the session's runtime cost is priced on.

        format: double

      - `cache_creation: optional BetaManagedAgentsCacheCreationUsage`

        Tokens used to create prompt cache entries, broken down by cache TTL.

        - `ephemeral_1h_input_tokens: optional number`

          Tokens used to create 1-hour ephemeral cache entries.

          format: int64

        - `ephemeral_5m_input_tokens: optional number`

          Tokens used to create 5-minute ephemeral cache entries.

          format: int64

      - `cache_read_input_tokens: optional number`

        Total tokens read from prompt cache.

        format: int64

      - `input_tokens: optional number`

        Total input tokens consumed across all turns.

        format: int64

      - `list_cost: optional BetaMonetaryAmount`

        Cumulative list cost of the session across all turns, priced at public list rates.

      - `output_tokens: optional number`

        Total output tokens generated across all turns.

        format: int64

      - `server_tool_use: optional BetaManagedAgentsServerToolUsage`

        Cumulative server-executed tool usage across all turns.

        - `web_fetch_requests: optional number`

          Number of server-executed web fetch requests.

          format: int32

        - `web_search_requests: optional number`

          Number of server-executed web search requests.

          format: int32

    - `budget: optional BetaManagedAgentsBudgetLimit or null`

      The session's configured budget at the snapshot time, or null when the session has no budget.

  - `BetaManagedAgentsWorkflowRunCreatedEvent object`

    A workflow run was created. A workflow run is background work that the session's agent starts. Emitted once per run, before the run's other `workflow_run.*` events.

    - `type: "workflow_run.created"`

    - `id: string`

      Unique identifier for this event.

    - `description: string or null`

      Description that the agent gave the run, passed on as written, or `null` if it gave none.

    - `name: string`

      Name that the agent gave the run, passed on as written, or a name that the server assigned.

    - `phases: array of BetaManagedAgentsWorkflowRunPhase`

      The phases that the run's plan declares, in the plan's order. Can be empty.

      - `id: string`

        Unique identifier for the phase.

      - `description: string or null`

        Description that the agent gave the phase, passed on as written, or `null` if it gave none.

      - `name: string`

        Name that the agent gave the phase, passed on as written.

    - `processed_at: string`

      Timestamp when this event was processed.

      format: date-time

    - `workflow_run_id: string`

      Identifier of the run. The same value is on all of the run's `workflow_run.*` events.

  - `BetaManagedAgentsWorkflowRunStatusEndedEvent object`

    A workflow run ended. Emitted once per run, as the last of the run's `workflow_run.*` events.

    - `type: "workflow_run.status_ended"`

    - `id: string`

      Unique identifier for this event.

    - `processed_at: string`

      Timestamp when this event was processed.

      format: date-time

    - `result: BetaManagedAgentsWorkflowRunResult`

      How the run ended.

      - `BetaManagedAgentsWorkflowRunResultCompleted object`

        The run's plan, a program that the agent wrote, finished. This does not say whether the work succeeded.

        - `type: "completed"`

      - `BetaManagedAgentsWorkflowRunResultErrorObject object`

        The run failed or reached its time limit.

        - `type: "error"`

        - `error: BetaManagedAgentsWorkflowRunErrorObject`

          Why the run did not finish.

          - `BetaManagedAgentsTimeoutWorkflowRunErrorObject object`

            The run reached its time limit.

            - `type: "timeout_error"`

            - `message: string`

              Short explanation written by the server. It never contains content from the run or its agents.

          - `BetaManagedAgentsProgramWorkflowRunErrorObject object`

            The plan, a program that the agent wrote, failed, or the server refused it.

            - `type: "program_error"`

            - `message: string`

              Short explanation written by the server. It never contains content from the run or its agents.

          - `BetaManagedAgentsUnknownWorkflowRunErrorObject object`

            A failure that has no type of its own.

            - `type: "unknown_error"`

            - `message: string`

              Short explanation written by the server. It never contains content from the run or its agents.

          - `BetaManagedAgentsThreadLimitWorkflowRunErrorObject object`

            The run exceeded the limit on the number of threads that a run can create.

            - `type: "thread_limit_error"`

            - `message: string`

              Short explanation written by the server. It never contains content from the run or its agents.

          - `BetaManagedAgentsMaxWorkflowRunsWorkflowRunErrorObject object`

            No run was created, because the session was at its limit of open workflow runs, which are runs that have not ended. Only `workflow_run.error` carries this type.

            - `type: "max_workflow_runs_error"`

            - `message: string`

              Short explanation written by the server. It never contains content from the run or its agents.

      - `BetaManagedAgentsWorkflowRunResultStopped object`

        The agent stopped the run.

        - `type: "stopped"`

    - `workflow_run_id: string`

      Identifier of the run. The same value is on all of the run's `workflow_run.*` events.

  - `BetaManagedAgentsWorkflowRunPhaseStartedEvent object`

    A workflow run's plan entered a phase.

    - `type: "workflow_run.phase_started"`

    - `id: string`

      Unique identifier for this event.

    - `processed_at: string`

      Timestamp when this event was processed.

      format: date-time

    - `workflow_run_id: string`

      Identifier of the run. The same value is on all of the run's `workflow_run.*` events.

    - `workflow_run_phase_id: string`

      Identifier of the phase, as in `phases` on the run's `workflow_run.created` event.

  - `BetaManagedAgentsWorkflowRunPhaseEndedEvent object`

    A workflow run's plan left a phase, or the run's end closed it. Emitted once for every `workflow_run.phase_started` event, before the run's `workflow_run.status_ended` event. The event does not say whether the plan finished the phase's work, or why it left.

    - `type: "workflow_run.phase_ended"`

    - `id: string`

      Unique identifier for this event.

    - `phase_started_id: string`

      Identifier of the `workflow_run.phase_started` event that opened the phase.

    - `processed_at: string`

      Timestamp when this event was processed.

      format: date-time

    - `workflow_run_id: string`

      Identifier of the run. The same value is on all of the run's `workflow_run.*` events.

    - `workflow_run_phase_id: string`

      Identifier of the phase, as in `phases` on the run's `workflow_run.created` event.

  - `BetaManagedAgentsWorkflowRunStatusRunningEvent object`

    A workflow run is running. Emitted when the run starts to execute, and each time it resumes after being idle. A run that starts idle emits `workflow_run.status_idle` first.

    - `type: "workflow_run.status_running"`

    - `id: string`

      Unique identifier for this event.

    - `processed_at: string`

      Timestamp when this event was processed.

      format: date-time

    - `workflow_run_id: string`

      Identifier of the run. The same value is on all of the run's `workflow_run.*` events.

  - `BetaManagedAgentsWorkflowRunStatusIdleEvent object`

    A workflow run is idle. Emitted each time the run goes idle, whatever the cause. If the run ends while idle, no `workflow_run.status_running` comes between this event and its `workflow_run.status_ended`.

    - `type: "workflow_run.status_idle"`

    - `id: string`

      Unique identifier for this event.

    - `processed_at: string`

      Timestamp when this event was processed.

      format: date-time

    - `workflow_run_id: string`

      Identifier of the run. The same value is on all of the run's `workflow_run.*` events.

  - `BetaManagedAgentsWorkflowRunErrorEvent object`

    A workflow run met an error, or an error kept a run from being created. A run that ends with a `result.type` of `error` emits this event before its `workflow_run.status_ended`, with the same `error`.

    - `type: "workflow_run.error"`

    - `id: string`

      Unique identifier for this event.

    - `error: BetaManagedAgentsWorkflowRunErrorObject`

      Why the run did not finish, or was not created.

    - `processed_at: string`

      Timestamp when this event was processed.

      format: date-time

    - `workflow_run_id: string or null`

      Identifier of the run that met the error, or `null` when the error kept a run from being created.

## Example

```bash
curl https://api.anthropic.com/v1/sessions/$SESSION_ID/events/stream \
    -H 'anthropic-version: 2026-10-21' \
    -H 'anthropic-beta: managed-agents-2026-04-01' \
    -H "Authorization: Bearer $ANTHROPIC_API_KEY"
```

### Response (200)

```json
{
  "id": "sevt_011CZkZGPp1iBcp4kaQSihUm",
  "content": [
    {
      "text": "Where is my order #1234?",
      "type": "text"
    }
  ],
  "type": "user.message",
  "processed_at": "2026-03-15T10:00:00Z"
}
```

## Example (Claude Platform on AWS)

```bash
curl https://aws-external-anthropic.$AWS_REGION.api.aws/v1/sessions/$SESSION_ID/events/stream \
    -H 'anthropic-version: 2026-10-21' \
    -H 'anthropic-beta: managed-agents-2026-04-01' \
    --aws-sigv4 "aws:amz:$AWS_REGION:aws-external-anthropic" \
    --user "$AWS_ACCESS_KEY_ID:$AWS_SECRET_ACCESS_KEY" \
    -H "x-amz-security-token: $AWS_SESSION_TOKEN" \
    -H "anthropic-workspace-id: $ANTHROPIC_AWS_WORKSPACE_ID"
```

## Example (Google Cloud, Anthropic managed)

```bash
curl https://claude.googleapis.com/v1/projects/$ANTHROPIC_GOOGLE_CLOUD_PROJECT/locations/global/workspaces/$ANTHROPIC_GOOGLE_CLOUD_WORKSPACE_ID/invoke/v1/sessions/$SESSION_ID/events/stream \
    -H 'anthropic-version: 2026-10-21' \
    -H 'anthropic-beta: managed-agents-2026-04-01' \
    -H "Authorization: Bearer $(gcloud auth application-default print-access-token)"
```