---
title: Stream Session Thread Events (Amazon Bedrock)
url: https://platform.claude.com/docs/en/api/beta/bedrock/sessions/threads/events/stream
---

# Stream Session Thread Events (Amazon Bedrock)

**GET** `/anthropic/v1/sessions/{session_id}/threads/{thread_id}/stream`

Streams the thread's events. The result of a built-in tool call can be a `user.tool_result` event or an `agent.tool_result` event, so handle both.

## Path parameters

- `session_id: string`

  Unique identifier of the session the thread belongs to.

- `thread_id: string`

  Thread ID to stream events from.

## Query parameters

- `"event_deltas[]": optional array of BetaManagedAgentsBedrockDeltaType`

  When set, this connection also receives streaming deltas (`event_start`, `event_delta`) while an event is being produced, before the event itself arrives. Deltas are best-effort; when the final event is produced it carries the complete content. A model request that ends early (an error or interrupt) produces no final event — its terminal `span.model_request_end` closes the preview. Accepts one or more event types to preview and may be repeated: `agent.message` streams `content_delta` fragments; `agent.thinking` is start-only — a signal that the agent has begun extended thinking, concluded by the `agent.thinking` event itself. Only previews of the requested event types are sent.

  - `"agent.message"`

  - `"agent.thinking"`

## Headers

- `"anthropic-version": optional string`

  The version of the Claude API you want to use.

  Read more about versioning and our version history [here](https://platform.claude.com/docs/en/api/versioning?sdk=http).

- `"anthropic-beta": optional array of AnthropicBeta`

  This endpoint is in beta: requests must send `managed-agents-2026-04-01` in this header.

  - `string`

  - `"computer-use-2024-10-22"`

  - `"computer-use-2025-01-24"`

  - `"output-128k-2025-02-19"`

  - `"mcp-client-2025-04-04"`

  - `"mcp-client-2025-11-20"`

  - `"dev-full-thinking-2025-05-14"`

  - `"interleaved-thinking-2025-05-14"`

  - `"code-execution-2025-05-22"`

  - `"context-1m-2025-08-07"`

  - `"context-management-2025-06-27"`

  - `"model-context-window-exceeded-2025-08-26"`

  - `"fast-mode-2026-02-01"`

  - `"output-300k-2026-03-24"`

  - `"user-profiles-2026-03-24"`

  - `"user-profiles-2026-08-18"`

  - `"user-profiles-2026-09-04"`

  - `"advisor-tool-2026-03-01"`

  - `"managed-agents-2026-04-01"`

  - `"dreaming-2026-04-21"`

  - `"thinking-token-count-2026-05-13"`

  - `"server-side-fallback-2026-06-01"`

  - `"server-side-fallback-2026-07-01"`

  - `"fallback-credit-2026-06-01"`

  - `"fallback-credit-2026-07-01"`

  - `"agent-memory-2026-07-22"`

  - `"mid-conversation-tool-changes-2026-07-01"`

  - `"compact-2026-01-12"`

  - `"computer-use-2025-11-24"`

  - `"mcp-tunnels-2026-06-22"`

  - `"structured-outputs-2025-11-13"`

  - `"task-budgets-2026-03-13"`

  - `"thinking-display-updates-2026-08-18"`

  - `"mid-conversation-output-config-2026-07-01"`

  - `"thinking-binding-controls-2026-08-01"`

  - `"mid-conversation-system-clear-at-2026-08-21"`

  - `"compact-2026-09-04"`

  - `"inline-tools-2026-09-15"`

  - `"mcp-client-2026-09-15"`

  - `"ce-plugins-2026-09-01"`

  - `"spend-limit-reads-2026-09-26"`

  - `"telemetry-destinations-2026-08-11"`

  - `"webhooks-2026-10-07"`

  - `"admin-user-sign-out-2026-10-08"`

  - `"message-threads-2026-08-12"`

  - `"analytics-usage-cost-2026-08-24"`

  - `"experimental-claude-tag-2026-10-21"`

  - `"admin-ip-allowlist-2026-10-22"`

  - `"ce-claude-code-managed-settings-2026-10-06"`

  - `"ce-connectors-2026-09-16"`

  - `"ce-project-tags-2026-10-09"`

  - `"efs-2026-10-01"`

  - `"google-managed-data-controls-2026-09-01"`

  - `"mcp-client-2026-11-21"`

  - `"platform-efs-attestation-2026-11-05"`

  - `"resumption-2026-10-08"`

  - `"thinking-display-titles-2026-12-01"`

  - `"user-profiles-billing-2026-10-01"`

## Returns

- `BetaManagedAgentsStreamBedrockSessionThreadEvents = BetaManagedAgentsBedrockUserMessageEvent or BetaManagedAgentsBedrockUserInterruptEvent or BetaManagedAgentsBedrockUserToolConfirmationEvent or 36 more`

  Server-sent event in a single thread's stream.

  - `BetaManagedAgentsBedrockUserMessageEvent object`

    A user message event in the session conversation.

    - `type: "user.message"`

    - `id: string`

      Unique identifier for this event.

      pattern: ^sevt_(local_)?01[1-9A-HJ-NP-Za-km-z]{22}$

    - `content: array of BetaManagedAgentsTextBlock or BetaManagedAgentsImageBlock or BetaManagedAgentsDocumentBlock or BetaManagedAgentsRedactedBlock`

      Array of content blocks comprising the user message.

      - `BetaManagedAgentsTextBlock object`

        Regular text content.

        - `type: "text"`

        - `text: string`

          The text content.

          minLength: 1

      - `BetaManagedAgentsImageBlock object`

        Image content specified directly as base64 data or as a reference via a URL.

        - `type: "image"`

        - `source: BetaManagedAgentsBase64ImageSource or BetaManagedAgentsURLImageSource or BetaManagedAgentsFileImageSource`

          The source of the image data.

          - `BetaManagedAgentsBase64ImageSource object`

            Base64-encoded image data.

            - `type: "base64"`

            - `data: string`

              Base64-encoded image data.

              minLength: 1

            - `media_type: string`

              MIME type of the image (e.g., "image/png", "image/jpeg", "image/gif", "image/webp").

              minLength: 1

          - `BetaManagedAgentsURLImageSource object`

            Image referenced by URL.

            - `type: "url"`

            - `url: string`

              URL of the image to fetch.

              minLength: 1

          - `BetaManagedAgentsFileImageSource object`

            Image referenced by file ID.

            - `type: "file"`

            - `file_id: string`

              ID of a previously uploaded file.

              minLength: 1

      - `BetaManagedAgentsDocumentBlock object`

        Document content, either specified directly as base64 data, as text, or as a reference via a URL.

        - `type: "document"`

        - `source: BetaManagedAgentsBase64DocumentSource or BetaManagedAgentsPlainTextDocumentSource or BetaManagedAgentsURLDocumentSource or BetaManagedAgentsFileDocumentSource`

          The source of the document data.

          - `BetaManagedAgentsBase64DocumentSource object`

            Base64-encoded document data.

            - `type: "base64"`

            - `data: string`

              Base64-encoded document data.

              minLength: 1

            - `media_type: string`

              MIME type of the document (e.g., "application/pdf").

              minLength: 1

          - `BetaManagedAgentsPlainTextDocumentSource object`

            Plain text document content.

            - `type: "text"`

            - `data: string`

              The plain text content.

              minLength: 1

            - `media_type: "text/plain"`

              MIME type of the text content. Must be "text/plain".

          - `BetaManagedAgentsURLDocumentSource object`

            Document referenced by URL.

            - `type: "url"`

            - `url: string`

              URL of the document to fetch.

              minLength: 1

          - `BetaManagedAgentsFileDocumentSource object`

            Document referenced by file ID.

            - `type: "file"`

            - `file_id: string`

              ID of a previously uploaded file.

              minLength: 1

        - `context: optional string or null`

          Additional context about the document for the model.

        - `title: optional string or null`

          The title of the document.

      - `BetaManagedAgentsRedactedBlock object`

        Placeholder for content withheld by Anthropic model policy.

        - `type: "redacted"`

    - `sent_by: BetaManagedAgentsCallerIdentity or null`

      The caller that sent this event. Null when no sender was recorded.

      - `BetaManagedAgentsPersonActor object`

        A person who signed in through an identity provider.

        - `type: "person_actor"`

        - `issuer: string`

          The person's identity provider.

          maxLength: 512

        - `subject: string`

          The person's subject at that identity provider.

          maxLength: 1024

      - `BetaManagedAgentsRoleActor object`

        An IAM role.

        - `type: "role_actor"`

        - `arn: string`

          The IAM role's ARN.

          maxLength: 768

        - `role_id: string`

          The IAM role's unique ID.

          maxLength: 128

      - `BetaManagedAgentsIAMUserActor object`

        An IAM user.

        - `type: "iam_user_actor"`

        - `arn: string`

          The IAM user's ARN at the time of the request. Renaming the user changes its ARN and not its ID.

          maxLength: 768

        - `iam_user_id: string`

          The IAM user's unique ID.

          maxLength: 128

      - `BetaManagedAgentsRootUserActor object`

        The root user of an AWS account.

        - `type: "root_user_actor"`

        - `arn: string`

          The root user's ARN.

          maxLength: 768

    - `processed_at: optional string`

      Timestamp when the agent finished processing this message. Omitted while the event is queued.

      format: date-time

  - `BetaManagedAgentsBedrockUserInterruptEvent object`

    An interrupt event that pauses agent execution and returns control to the user.

    - `type: "user.interrupt"`

    - `id: string`

      Unique identifier for this event.

      pattern: ^sevt_(local_)?01[1-9A-HJ-NP-Za-km-z]{22}$

    - `sent_by: BetaManagedAgentsCallerIdentity or null`

      The caller that sent this event. Null when no sender was recorded.

    - `processed_at: optional string`

      Timestamp when the interrupt was processed. Omitted while the event is queued.

      format: date-time

    - `session_thread_id: optional string`

      If absent, interrupts every non-archived thread in a multiagent session (or the primary alone in a single-agent session). If present, interrupts only the named thread.

      pattern: ^sthr_(local_)?01[1-9A-HJ-NP-Za-km-z]{22}$

  - `BetaManagedAgentsBedrockUserToolConfirmationEvent object`

    A tool confirmation event that approves or denies a pending tool execution.

    - `type: "user.tool_confirmation"`

    - `id: string`

      Unique identifier for this event.

      pattern: ^sevt_(local_)?01[1-9A-HJ-NP-Za-km-z]{22}$

    - `result: "allow" or "deny"`

      The confirmation result: 'allow' or 'deny'.

      - `"allow"`

      - `"deny"`

    - `sent_by: BetaManagedAgentsCallerIdentity or null`

      The caller that sent this event. Null when no sender was recorded.

    - `tool_use_id: string`

      The id of the `agent.tool_use`, `agent.mcp_tool_use` or `agent.custom_tool_use` event this confirmation answers. That event has `evaluated_permission` `ask`. A `session.status_idle` event's `stop_reason.event_ids` field can also list the id, but that event can come much later, or never.

      pattern: ^(sevt_|toolu_)[A-Za-z0-9_-]+$

    - `deny_message: optional string`

      Message providing context for a 'deny' decision.

    - `processed_at: optional string`

      Timestamp when the confirmation was processed. Omitted while the event is queued.

      format: date-time

    - `session_thread_id: optional string`

      Set by the server to the subagent thread this confirmation was routed to. Omitted when it was routed to the primary thread.

      pattern: ^sthr_(local_)?01[1-9A-HJ-NP-Za-km-z]{22}$

  - `BetaManagedAgentsBedrockUserCustomToolResultEvent object`

    Event sent by the client providing the result of a custom tool execution.

    - `type: "user.custom_tool_result"`

    - `id: string`

      Unique identifier for this event.

      pattern: ^sevt_(local_)?01[1-9A-HJ-NP-Za-km-z]{22}$

    - `custom_tool_use_id: string`

      The id of the `agent.custom_tool_use` event this result corresponds to. A `session.status_idle` event's `stop_reason.event_ids` field can also list the id, but that event can come much later, or never.

    - `sent_by: BetaManagedAgentsCallerIdentity or null`

      The caller that sent this event. Null when no sender was recorded.

    - `content: optional array of BetaManagedAgentsTextBlock or BetaManagedAgentsImageBlock or BetaManagedAgentsDocumentBlock or BetaManagedAgentsSearchResultBlock`

      The result content returned by the tool.

      - `BetaManagedAgentsTextBlock object`

        Regular text content.

      - `BetaManagedAgentsImageBlock object`

        Image content specified directly as base64 data or as a reference via a URL.

      - `BetaManagedAgentsDocumentBlock object`

        Document content, either specified directly as base64 data, as text, or as a reference via a URL.

      - `BetaManagedAgentsSearchResultBlock object`

        A block containing a web search result.

        - `type: "search_result"`

        - `citations: BetaManagedAgentsSearchResultCitations`

          Citation settings for this search result.

          - `enabled: boolean`

            Whether citations are enabled for this search result.

        - `content: array of BetaManagedAgentsSearchResultContent`

          Array of text content blocks from the search result.

          - `type: "text"`

          - `text: string`

            The text content.

            minLength: 1

        - `source: string`

          The URL source of the search result.

          minLength: 1

        - `title: string`

          The title of the search result.

          minLength: 1

    - `is_error: optional boolean`

      Whether the tool execution resulted in an error.

    - `processed_at: optional string`

      Timestamp when this result was processed. Omitted while the event is queued.

      format: date-time

    - `session_thread_id: optional string`

      Set by the server to the subagent thread this result was routed to. Omitted when it was routed to the primary thread.

      pattern: ^sthr_(local_)?01[1-9A-HJ-NP-Za-km-z]{22}$

  - `BetaManagedAgentsBedrockUserDefineOutcomeEvent object`

    A stored `user.define_outcome` event. It holds the server-generated `outcome_id` that the `span.outcome_evaluation_*` events reference. Amazon Bedrock does not support outcomes: a request that sends this event fails with a 400 error. When the error has details, `error.details.error_code` is `feature_unsupported_on_platform`.

    - `type: "user.define_outcome"`

    - `id: string`

      Unique identifier for this event.

      pattern: ^sevt_(local_)?01[1-9A-HJ-NP-Za-km-z]{22}$

    - `description: string`

      What the agent should produce. Copied from the input event.

    - `max_iterations: number or null`

      Evaluate-then-revise cycles before giving up. Null when the input event set none.

      format: int32

    - `outcome_id: string`

      Server-generated `outc_` ID for this outcome. Referenced by `span.outcome_evaluation_*` events and the session's `outcome_evaluations` list.

      pattern: ^outc_(local_)?01[1-9A-HJ-NP-Za-km-z]{22}$

    - `processed_at: string`

      The arrival time while the outcome waits, then the time the server processed the event.

      format: date-time

    - `rubric: BetaManagedAgentsFileRubric or BetaManagedAgentsTextRubric`

      How to grade the outcome.

      - `BetaManagedAgentsFileRubric object`

        Rubric referenced by a file uploaded via the Files API.

        - `type: "file"`

        - `file_id: string`

          ID of the rubric file.

      - `BetaManagedAgentsTextRubric object`

        Rubric content provided inline as text.

        - `type: "text"`

        - `content: string`

          Rubric content. Plain text or markdown — the grader treats it as freeform text.

    - `sent_by: BetaManagedAgentsCallerIdentity or null`

      The caller that sent this event. Null when no sender was recorded.

  - `BetaManagedAgentsUserToolResultEvent object`

    Event sent by the client providing the result of an agent-toolset tool execution. Only valid on `self_hosted` environments, where sandbox-routed tools are executed by the client rather than the server.

    - `type: "user.tool_result"`

    - `id: string`

      Unique identifier for this event.

    - `tool_use_id: string`

      The id of the `agent.tool_use` event this result corresponds to, which can be found in the last `session.status_idle` [event's](https://platform.claude.com/docs/en/api/beta/sessions/events/list?sdk=http#beta_managed_agents_session_requires_action.event_ids) `stop_reason.event_ids` field. If the session has `async_tools` enabled, the session may never enter the idle state, so watch for `agent.tool_use` events and not session status. Run a call only if its `evaluated_permission` is `allow`, or after a `user.tool_confirmation` allows it.

    - `content: optional array of BetaManagedAgentsTextBlock or BetaManagedAgentsImageBlock or BetaManagedAgentsDocumentBlock or BetaManagedAgentsSearchResultBlock`

      The result content returned by the tool.

      - `BetaManagedAgentsTextBlock object`

        Regular text content.

      - `BetaManagedAgentsImageBlock object`

        Image content specified directly as base64 data or as a reference via a URL.

      - `BetaManagedAgentsDocumentBlock object`

        Document content, either specified directly as base64 data, as text, or as a reference via a URL.

      - `BetaManagedAgentsSearchResultBlock object`

        A block containing a web search result.

    - `is_error: optional boolean or null`

      Whether the tool execution resulted in an error.

    - `processed_at: optional string or null`

      Timestamp when this result was processed.

      format: date-time

    - `session_thread_id: optional string or null`

      Set by the server to the subagent thread this result was routed to. Omitted when it was routed to the primary thread.

  - `BetaManagedAgentsBedrockSystemMessageEvent object`

    A mid-conversation system message event. Carries system-role content that is appended to the session as a `role: "system"` turn.

    - `type: "system.message"`

    - `id: string`

      Unique identifier for this event.

      pattern: ^sevt_(local_)?01[1-9A-HJ-NP-Za-km-z]{22}$

    - `content: array of BetaManagedAgentsSystemContentBlock`

      System content blocks. Text-only.

      - `type: "text"`

      - `text: string`

        The text content.

        minLength: 1

    - `sent_by: BetaManagedAgentsCallerIdentity or null`

      The caller that sent this event. Null when no sender was recorded.

    - `processed_at: optional string`

      Timestamp when this system message was processed. Omitted while the event is queued.

      format: date-time

  - `BetaManagedAgentsAgentCustomToolUseEvent object`

    Event emitted when the agent calls a custom tool. When `evaluated_permission` is present, act on it as soon as this event arrives, without waiting for `session.status_idle`: on `allow`, run the tool and send `user.custom_tool_result`; on `ask`, send `user.tool_confirmation`; on `deny`, do not run the tool. The session stays `running` while it has other work to do, so an idle event for this call can come much later, or never. When `evaluated_permission` is absent, no decision is shown and the server may have refused the call: run it only once a `session.status_idle` lists its id in `stop_reason.event_ids`, even if that takes a long time or never happens. In either case, the server can close a call before the client answers it, for example at an interrupt: a result for this event's id that the client did not send then appears on the thread that made the call. The call is then over: do not start the tool, stop it if it is running, and send nothing more for this id.

    - `type: "agent.custom_tool_use"`

    - `id: string`

      Unique identifier for this event.

    - `input: map[unknown]`

      Input parameters for the tool call.

    - `name: string`

      Name of the custom tool being called.

    - `processed_at: string`

      Timestamp when this tool use was processed.

      format: date-time

    - `evaluated_permission: optional BetaManagedAgentsAgentEvaluatedPermission`

      The server's permission decision for this call. allow: the call waits for the client to run the tool and send `user.custom_tool_result`. ask: the call waits for a `user.tool_confirmation` naming this event's id; if the client allows the call, it then runs the tool and sends `user.custom_tool_result` for the same id, and no new `agent.custom_tool_use` event comes for it. deny: the call is not for the client to run; the server closes it with an error result itself, and any result the client sends for this id has no effect. Can be absent, for example on events recorded before custom tools carried a permission policy. An absent value is not a decision, and the server may have refused the call: run such a call only once a `session.status_idle` lists its id in `stop_reason.event_ids`. If `evaluated_permission` is present, do not wait for an idle event.

      - `"allow"`

      - `"ask"`

      - `"deny"`

    - `evaluation: optional BetaManagedAgentsAgentToolEvaluation`

      Which resolved permission_policy produced evaluated_permission: always_allow, always_ask, or auto (with the server's per-invocation judgement). Absent when evaluated_permission is absent, and when the server refused the call before any policy applied (for example, the tool was removed from the session); such a refusal has evaluated_permission deny.

      - `BetaManagedAgentsAgentToolEvaluationAlwaysAllow object`

        The resolved permission_policy was always_allow; accompanies evaluated_permission "allow".

        - `type: "always_allow"`

      - `BetaManagedAgentsAgentToolEvaluationAlwaysAsk object`

        The resolved permission_policy was always_ask; accompanies evaluated_permission "ask".

        - `type: "always_ask"`

      - `BetaManagedAgentsAgentToolEvaluationAuto object`

        The resolved permission_policy was auto: the server judged this invocation individually.

        - `type: "auto"`

        - `evaluated_permission: BetaManagedAgentsAgentAutoEvaluatedPermission`

          The server's judgement for this invocation.

          - `BetaManagedAgentsAgentAutoEvaluatedPermissionAllow object`

            The server judged the invocation safe to execute without client approval.

            - `type: "allow"`

          - `BetaManagedAgentsAgentAutoEvaluatedPermissionAsk object`

            The server reached no judgement; the invocation is held for client approval.

            - `type: "ask"`

            - `reason_code: string`

              The judgement's grounds in registry-bound terms, for client branching and audit rather than end-user display. Open registry; currently "indeterminate" (no judgement was reached). Clients must tolerate values outside this set.

              maxLength: 64

          - `BetaManagedAgentsAgentAutoEvaluatedPermissionDeny object`

            The server judged the invocation high-risk, or reached no judgement and did not hold it for client approval (for example, because the organization is out of credits or has reached a spend limit): it is not executed, and an error tool result is appended in its place.

            - `type: "deny"`

            - `reason_code: string`

              The judgement's grounds in registry-bound terms. Open registry; currently "high_risk" (judged high-risk; the call does not run) and "indeterminate" (no judgement was reached; the call does not run). Clients must tolerate values outside this set.

              maxLength: 64

    - `session_thread_id: optional string or null`

      When set, this event was cross-posted from a subagent's thread to surface its custom tool use on the primary thread's stream. Empty on the thread's own events. Informational only: the server routes the matching `user.custom_tool_result` by `custom_tool_use_id`, so clients do not send it back.

  - `BetaManagedAgentsAgentMessageEvent object`

    An agent response event in the session conversation.

    - `type: "agent.message"`

    - `id: string`

      Unique identifier for this event.

    - `content: array of BetaManagedAgentsTextBlock or BetaManagedAgentsRedactedBlock`

      Array of text blocks comprising the agent response.

      - `BetaManagedAgentsTextBlock object`

        Regular text content.

      - `BetaManagedAgentsRedactedBlock object`

        Placeholder for content withheld by Anthropic model policy.

    - `processed_at: string`

      Timestamp when this response was generated.

      format: date-time

  - `BetaManagedAgentsAgentThinkingEvent object`

    Indicates the agent is making forward progress via extended thinking. A progress signal, not a content carrier.

    - `type: "agent.thinking"`

    - `id: string`

      Unique identifier for this event.

    - `processed_at: string`

      Timestamp when this thinking was produced.

      format: date-time

  - `BetaManagedAgentsAgentMCPToolUseEvent object`

    Event emitted when the agent invokes a tool provided by an MCP server.

    - `type: "agent.mcp_tool_use"`

    - `id: string`

      Unique identifier for this event.

    - `input: map[unknown]`

      Input parameters for the tool call.

    - `mcp_server_name: string`

      Name of the MCP server providing the tool.

    - `name: string`

      Name of the MCP tool being used.

    - `processed_at: string`

      Timestamp when this event was processed.

      format: date-time

    - `evaluated_permission: optional BetaManagedAgentsAgentEvaluatedPermission`

      The evaluated permission policy for this tool invocation.

    - `evaluation: optional BetaManagedAgentsAgentToolEvaluation`

      Which resolved permission_policy produced evaluated_permission: always_allow, always_ask, or auto (with the server's per-invocation judgement). Absent only when the server refused the call before any policy applied (for example, the named tool is not enabled in the session); such a refusal has evaluated_permission deny. An event recorded before this field existed reads as the arm its evaluated_permission implies (always_allow for allow, always_ask for ask).

    - `session_thread_id: optional string or null`

      When set, this event was cross-posted from a subagent's thread to surface its permission request on the primary thread's stream. Empty on the thread's own events. Informational only: the server routes the matching `user.tool_confirmation` by `tool_use_id`, so clients do not send it back.

  - `BetaManagedAgentsBedrockAgentMCPToolResultEvent object`

    Event representing the result of an MCP tool execution.

    - `type: "agent.mcp_tool_result"`

    - `id: string`

      Unique identifier for this event.

      pattern: ^sevt_(local_)?01[1-9A-HJ-NP-Za-km-z]{22}$

    - `content: array of BetaManagedAgentsTextBlock or BetaManagedAgentsImageBlock or BetaManagedAgentsDocumentBlock or BetaManagedAgentsSearchResultBlock`

      The result content returned by the tool.

      - `BetaManagedAgentsTextBlock object`

        Regular text content.

      - `BetaManagedAgentsImageBlock object`

        Image content specified directly as base64 data or as a reference via a URL.

      - `BetaManagedAgentsDocumentBlock object`

        Document content, either specified directly as base64 data, as text, or as a reference via a URL.

      - `BetaManagedAgentsSearchResultBlock object`

        A block containing a web search result.

    - `is_error: boolean`

      Whether the tool execution resulted in an error.

    - `mcp_tool_use_id: string`

      The id of the `agent.mcp_tool_use` event this result corresponds to.

      pattern: ^sevt_(local_)?01[1-9A-HJ-NP-Za-km-z]{22}$

    - `processed_at: string or null`

      Timestamp when this event was processed. Null while the result is queued.

      format: date-time

  - `BetaManagedAgentsAgentToolUseEvent object`

    Event emitted when the agent invokes a built-in agent tool.

    - `type: "agent.tool_use"`

    - `id: string`

      Unique identifier for this event.

    - `input: map[unknown]`

      Input parameters for the tool call.

    - `name: string`

      Name of the agent tool being used.

    - `processed_at: string`

      Timestamp when this event was processed.

      format: date-time

    - `evaluated_permission: optional BetaManagedAgentsAgentEvaluatedPermission`

      The evaluated permission policy for this tool invocation.

    - `evaluation: optional BetaManagedAgentsAgentToolEvaluation`

      Which resolved permission_policy produced evaluated_permission: always_allow, always_ask, or auto (with the server's per-invocation judgement). Absent only when the server refused the call before any policy applied (for example, the named tool is not enabled in the session); such a refusal has evaluated_permission deny. An event recorded before this field existed reads as the arm its evaluated_permission implies (always_allow for allow, always_ask for ask).

    - `session_thread_id: optional string or null`

      When set, this event was cross-posted from a subagent's thread to surface its permission request on the primary thread's stream. Empty on the thread's own events. Informational only: the server routes the matching `user.tool_confirmation` or `user.tool_result` by `tool_use_id`, so clients do not send it back.

  - `BetaManagedAgentsBedrockAgentToolResultEvent object`

    The result of a tool call that the service ran or ended itself, such as a memory tool call, or a built-in tool call that was interrupted or denied. A call that goes to the sandbox normally gets a `user.tool_result` event instead, even when the sandbox does not start or stops answering. Clients cannot send either event.

    - `type: "agent.tool_result"`

    - `id: string`

      Unique identifier for this event.

      pattern: ^sevt_(local_)?01[1-9A-HJ-NP-Za-km-z]{22}$

    - `content: array of BetaManagedAgentsTextBlock or BetaManagedAgentsImageBlock or BetaManagedAgentsDocumentBlock or BetaManagedAgentsSearchResultBlock`

      The result content returned by the tool.

      - `BetaManagedAgentsTextBlock object`

        Regular text content.

      - `BetaManagedAgentsImageBlock object`

        Image content specified directly as base64 data or as a reference via a URL.

      - `BetaManagedAgentsDocumentBlock object`

        Document content, either specified directly as base64 data, as text, or as a reference via a URL.

      - `BetaManagedAgentsSearchResultBlock object`

        A block containing a web search result.

    - `is_error: boolean`

      Whether the tool execution resulted in an error.

    - `processed_at: string or null`

      Timestamp when this event was processed. Null while the result is queued.

      format: date-time

    - `tool_use_id: string`

      The id of the `agent.tool_use` event this result corresponds to.

      pattern: ^sevt_(local_)?01[1-9A-HJ-NP-Za-km-z]{22}$

  - `BetaManagedAgentsAgentThreadMessageReceivedEvent object`

    Delivery event written to the target thread's input stream when an agent-to-agent message arrives.

    - `type: "agent.thread_message_received"`

    - `id: string`

      Unique identifier for this event.

    - `content: array of BetaManagedAgentsTextBlock or BetaManagedAgentsImageBlock or BetaManagedAgentsDocumentBlock or BetaManagedAgentsRedactedBlock`

      Message content blocks.

      - `BetaManagedAgentsTextBlock object`

        Regular text content.

      - `BetaManagedAgentsImageBlock object`

        Image content specified directly as base64 data or as a reference via a URL.

      - `BetaManagedAgentsDocumentBlock object`

        Document content, either specified directly as base64 data, as text, or as a reference via a URL.

      - `BetaManagedAgentsRedactedBlock object`

        Placeholder for content withheld by Anthropic model policy.

    - `from_session_thread_id: string`

      Public `sthr_` ID of the thread that sent the message.

    - `processed_at: string`

      Timestamp when the message was received.

      format: date-time

    - `from_agent_name: optional string or null`

      Name of the callable agent this message came from. Absent when received from the primary agent.

  - `BetaManagedAgentsAgentThreadMessageSentEvent object`

    Observability event emitted to the sender's output stream when an agent-to-agent message is sent.

    - `type: "agent.thread_message_sent"`

    - `id: string`

      Unique identifier for this event.

    - `content: array of BetaManagedAgentsTextBlock or BetaManagedAgentsImageBlock or BetaManagedAgentsDocumentBlock or BetaManagedAgentsRedactedBlock`

      Message content blocks.

      - `BetaManagedAgentsTextBlock object`

        Regular text content.

      - `BetaManagedAgentsImageBlock object`

        Image content specified directly as base64 data or as a reference via a URL.

      - `BetaManagedAgentsDocumentBlock object`

        Document content, either specified directly as base64 data, as text, or as a reference via a URL.

      - `BetaManagedAgentsRedactedBlock object`

        Placeholder for content withheld by Anthropic model policy.

    - `processed_at: string`

      Timestamp when the message was sent.

      format: date-time

    - `to_session_thread_id: string`

      Public `sthr_` ID of the thread the message was sent to.

    - `to_agent_name: optional string or null`

      Name of the callable agent this message was sent to. Absent when sent to the primary agent.

  - `BetaManagedAgentsAgentThreadContextCompactedEvent object`

    Indicates that context compaction (summarization) occurred during the session.

    - `type: "agent.thread_context_compacted"`

    - `id: string`

      Unique identifier for this event.

    - `processed_at: string`

      Timestamp when compaction was processed.

      format: date-time

  - `BetaManagedAgentsBedrockSessionErrorEvent object`

    An error event indicating a problem occurred during session execution.

    - `type: "session.error"`

    - `id: string`

      Unique identifier for this event.

      pattern: ^sevt_(local_)?01[1-9A-HJ-NP-Za-km-z]{22}$

    - `error: BetaManagedAgentsUnknownErrorObject or BetaManagedAgentsModelOverloadedErrorObject or BetaManagedAgentsModelRateLimitedErrorObject or 11 more`

      - `BetaManagedAgentsUnknownErrorObject object`

        An unknown or unexpected error occurred during session execution. A fallback variant; clients that don't recognize a new error code can match on `retry_status` and `message` alone.

        - `type: "unknown_error"`

        - `message: string`

          Human-readable error description.

        - `retry_status: BetaManagedAgentsRetryStatusRetrying or BetaManagedAgentsRetryStatusExhausted or BetaManagedAgentsRetryStatusTerminal`

          What the client should do next.

          - `BetaManagedAgentsRetryStatusRetrying object`

            The server is retrying automatically. Client should wait; the same error type may fire again as retrying, then once as exhausted when the retry budget runs out.

            - `type: "retrying"`

          - `BetaManagedAgentsRetryStatusExhausted object`

            This turn is dead and the session returns to idle. Client may send a new prompt. User messages that the agent has not yet read stay queued for a later turn. If the session has `async_tools` enabled, it can stay `running` with no time limit. The client can send a new prompt before it goes idle, which can end open tool calls. It can also go idle with `requires_action` if a tool call still waits on the client.

            - `type: "exhausted"`

          - `BetaManagedAgentsRetryStatusTerminal object`

            The session encountered a terminal error and will transition to `terminated` state.

            - `type: "terminal"`

      - `BetaManagedAgentsModelOverloadedErrorObject object`

        The model is currently overloaded. Emitted after automatic retries are exhausted.

        - `type: "model_overloaded_error"`

        - `message: string`

          Human-readable error description.

        - `retry_status: BetaManagedAgentsRetryStatusRetrying or BetaManagedAgentsRetryStatusExhausted or BetaManagedAgentsRetryStatusTerminal`

          What the client should do next.

          - `BetaManagedAgentsRetryStatusRetrying object`

            The server is retrying automatically. Client should wait; the same error type may fire again as retrying, then once as exhausted when the retry budget runs out.

          - `BetaManagedAgentsRetryStatusExhausted object`

            This turn is dead and the session returns to idle. Client may send a new prompt. User messages that the agent has not yet read stay queued for a later turn. If the session has `async_tools` enabled, it can stay `running` with no time limit. The client can send a new prompt before it goes idle, which can end open tool calls. It can also go idle with `requires_action` if a tool call still waits on the client.

          - `BetaManagedAgentsRetryStatusTerminal object`

            The session encountered a terminal error and will transition to `terminated` state.

      - `BetaManagedAgentsModelRateLimitedErrorObject object`

        The model request was rate-limited.

        - `type: "model_rate_limited_error"`

        - `message: string`

          Human-readable error description.

        - `retry_status: BetaManagedAgentsRetryStatusRetrying or BetaManagedAgentsRetryStatusExhausted or BetaManagedAgentsRetryStatusTerminal`

          What the client should do next.

          - `BetaManagedAgentsRetryStatusRetrying object`

            The server is retrying automatically. Client should wait; the same error type may fire again as retrying, then once as exhausted when the retry budget runs out.

          - `BetaManagedAgentsRetryStatusExhausted object`

            This turn is dead and the session returns to idle. Client may send a new prompt. User messages that the agent has not yet read stay queued for a later turn. If the session has `async_tools` enabled, it can stay `running` with no time limit. The client can send a new prompt before it goes idle, which can end open tool calls. It can also go idle with `requires_action` if a tool call still waits on the client.

          - `BetaManagedAgentsRetryStatusTerminal object`

            The session encountered a terminal error and will transition to `terminated` state.

      - `BetaManagedAgentsModelRequestFailedErrorObject object`

        A model request failed for a reason other than overload or rate-limiting.

        - `type: "model_request_failed_error"`

        - `message: string`

          Human-readable error description.

        - `retry_status: BetaManagedAgentsRetryStatusRetrying or BetaManagedAgentsRetryStatusExhausted or BetaManagedAgentsRetryStatusTerminal`

          What the client should do next.

          - `BetaManagedAgentsRetryStatusRetrying object`

            The server is retrying automatically. Client should wait; the same error type may fire again as retrying, then once as exhausted when the retry budget runs out.

          - `BetaManagedAgentsRetryStatusExhausted object`

            This turn is dead and the session returns to idle. Client may send a new prompt. User messages that the agent has not yet read stay queued for a later turn. If the session has `async_tools` enabled, it can stay `running` with no time limit. The client can send a new prompt before it goes idle, which can end open tool calls. It can also go idle with `requires_action` if a tool call still waits on the client.

          - `BetaManagedAgentsRetryStatusTerminal object`

            The session encountered a terminal error and will transition to `terminated` state.

      - `BetaManagedAgentsMCPConnectionFailedErrorObject object`

        Failed to connect to an MCP server.

        - `type: "mcp_connection_failed_error"`

        - `mcp_server_name: string`

          Name of the MCP server that failed to connect.

        - `message: string`

          Human-readable error description.

        - `retry_status: BetaManagedAgentsRetryStatusRetrying or BetaManagedAgentsRetryStatusExhausted or BetaManagedAgentsRetryStatusTerminal`

          What the client should do next.

          - `BetaManagedAgentsRetryStatusRetrying object`

            The server is retrying automatically. Client should wait; the same error type may fire again as retrying, then once as exhausted when the retry budget runs out.

          - `BetaManagedAgentsRetryStatusExhausted object`

            This turn is dead and the session returns to idle. Client may send a new prompt. User messages that the agent has not yet read stay queued for a later turn. If the session has `async_tools` enabled, it can stay `running` with no time limit. The client can send a new prompt before it goes idle, which can end open tool calls. It can also go idle with `requires_action` if a tool call still waits on the client.

          - `BetaManagedAgentsRetryStatusTerminal object`

            The session encountered a terminal error and will transition to `terminated` state.

      - `BetaManagedAgentsMCPAuthenticationFailedErrorObject object`

        Authentication to an MCP server failed.

        - `type: "mcp_authentication_failed_error"`

        - `mcp_server_name: string`

          Name of the MCP server that failed authentication.

        - `message: string`

          Human-readable error description.

        - `retry_status: BetaManagedAgentsRetryStatusRetrying or BetaManagedAgentsRetryStatusExhausted or BetaManagedAgentsRetryStatusTerminal`

          What the client should do next.

          - `BetaManagedAgentsRetryStatusRetrying object`

            The server is retrying automatically. Client should wait; the same error type may fire again as retrying, then once as exhausted when the retry budget runs out.

          - `BetaManagedAgentsRetryStatusExhausted object`

            This turn is dead and the session returns to idle. Client may send a new prompt. User messages that the agent has not yet read stay queued for a later turn. If the session has `async_tools` enabled, it can stay `running` with no time limit. The client can send a new prompt before it goes idle, which can end open tool calls. It can also go idle with `requires_action` if a tool call still waits on the client.

          - `BetaManagedAgentsRetryStatusTerminal object`

            The session encountered a terminal error and will transition to `terminated` state.

      - `BetaManagedAgentsToolUseLimitReachedErrorObject object`

        The turn stopped at one of two limits on tool use, not because a request failed. One limit is on tool-use rounds (one model response that calls tools, plus running those tools, is one round). The other is on model responses in a row that each request a single tool call and are cut off by the model's output or context limit before the call is complete. None of those calls runs. `message` states the limit that applied. The thread goes idle with `stop_reason: retries_exhausted` (a child thread then terminates); the next `user.message` starts a new turn. If the session has `async_tools` enabled, the thread can stay `running` first. It can also go idle with `requires_action`, without terminating, if a tool call still waits on the client.

        - `type: "tool_use_limit_reached_error"`

        - `message: string`

          Human-readable error description.

        - `retry_status: BetaManagedAgentsRetryStatusRetrying or BetaManagedAgentsRetryStatusExhausted or BetaManagedAgentsRetryStatusTerminal`

          What the client should do next.

          - `BetaManagedAgentsRetryStatusRetrying object`

            The server is retrying automatically. Client should wait; the same error type may fire again as retrying, then once as exhausted when the retry budget runs out.

          - `BetaManagedAgentsRetryStatusExhausted object`

            This turn is dead and the session returns to idle. Client may send a new prompt. User messages that the agent has not yet read stay queued for a later turn. If the session has `async_tools` enabled, it can stay `running` with no time limit. The client can send a new prompt before it goes idle, which can end open tool calls. It can also go idle with `requires_action` if a tool call still waits on the client.

          - `BetaManagedAgentsRetryStatusTerminal object`

            The session encountered a terminal error and will transition to `terminated` state.

      - `BetaManagedAgentsCompactionLimitReachedErrorObject object`

        The turn stopped because the context was compacted the maximum number of times in a row without the model producing a message or a tool call, not because a request failed. The thread goes idle with `stop_reason: retries_exhausted` (a child thread then terminates); the next `user.message` starts a new turn. If the session has `async_tools` enabled, the thread can stay `running` first. It can also go idle with `requires_action`, without terminating, if a tool call still waits on the client.

        - `type: "compaction_limit_reached_error"`

        - `message: string`

          Human-readable error description.

        - `retry_status: BetaManagedAgentsRetryStatusRetrying or BetaManagedAgentsRetryStatusExhausted or BetaManagedAgentsRetryStatusTerminal`

          What the client should do next.

          - `BetaManagedAgentsRetryStatusRetrying object`

            The server is retrying automatically. Client should wait; the same error type may fire again as retrying, then once as exhausted when the retry budget runs out.

          - `BetaManagedAgentsRetryStatusExhausted object`

            This turn is dead and the session returns to idle. Client may send a new prompt. User messages that the agent has not yet read stay queued for a later turn. If the session has `async_tools` enabled, it can stay `running` with no time limit. The client can send a new prompt before it goes idle, which can end open tool calls. It can also go idle with `requires_action` if a tool call still waits on the client.

          - `BetaManagedAgentsRetryStatusTerminal object`

            The session encountered a terminal error and will transition to `terminated` state.

      - `BetaManagedAgentsS3AccessDeniedErrorObject object`

        S3 refused the sandbox's execution role, or the bucket does not belong to the account that created the session. No tool runs in the sandbox until it starts successfully.

        - `type: "s3_access_denied_error"`

        - `message: string`

          Human-readable error description.

        - `path: string or null`

          The `mount_path` of the entry that failed. Null when it could not be identified.

        - `retry_status: BetaManagedAgentsRetryStatusRetrying or BetaManagedAgentsRetryStatusExhausted or BetaManagedAgentsRetryStatusTerminal`

          What the client should do next. Always `exhausted`. Fix the cause before trying again. This error can end a running turn with the stop reason `retries_exhausted`. To retry, send a new message, which tries the mounts and copies again. Messages the session already accepted are kept, so do not send them again. If the session is already idle, it keeps its stop reason, and no `session.status_idle` event follows.

          - `BetaManagedAgentsRetryStatusRetrying object`

            The server is retrying automatically. Client should wait; the same error type may fire again as retrying, then once as exhausted when the retry budget runs out.

          - `BetaManagedAgentsRetryStatusExhausted object`

            This turn is dead and the session returns to idle. Client may send a new prompt. User messages that the agent has not yet read stay queued for a later turn. If the session has `async_tools` enabled, it can stay `running` with no time limit. The client can send a new prompt before it goes idle, which can end open tool calls. It can also go idle with `requires_action` if a tool call still waits on the client.

          - `BetaManagedAgentsRetryStatusTerminal object`

            The session encountered a terminal error and will transition to `terminated` state.

      - `BetaManagedAgentsS3NotFoundErrorObject object`

        The bucket of a mount, or the object of a copy, does not exist. No tool runs in the sandbox until it starts successfully.

        - `type: "s3_not_found_error"`

        - `message: string`

          Human-readable error description.

        - `path: string or null`

          The `mount_path` of the entry that failed. Null when it could not be identified.

        - `retry_status: BetaManagedAgentsRetryStatusRetrying or BetaManagedAgentsRetryStatusExhausted or BetaManagedAgentsRetryStatusTerminal`

          What the client should do next. Always `exhausted`. Fix the cause before trying again. This error can end a running turn with the stop reason `retries_exhausted`. To retry, send a new message, which tries the mounts and copies again. Messages the session already accepted are kept, so do not send them again. If the session is already idle, it keeps its stop reason, and no `session.status_idle` event follows.

          - `BetaManagedAgentsRetryStatusRetrying object`

            The server is retrying automatically. Client should wait; the same error type may fire again as retrying, then once as exhausted when the retry budget runs out.

          - `BetaManagedAgentsRetryStatusExhausted object`

            This turn is dead and the session returns to idle. Client may send a new prompt. User messages that the agent has not yet read stay queued for a later turn. If the session has `async_tools` enabled, it can stay `running` with no time limit. The client can send a new prompt before it goes idle, which can end open tool calls. It can also go idle with `requires_action` if a tool call still waits on the client.

          - `BetaManagedAgentsRetryStatusTerminal object`

            The session encountered a terminal error and will transition to `terminated` state.

      - `BetaManagedAgentsS3MountErrorObject object`

        A mount failed, and no more specific error type describes the cause. It can also be sent, with a null `path`, when the sandbox is not ready in time. No tool runs in the sandbox until it starts successfully.

        - `type: "s3_mount_error"`

        - `message: string`

          Human-readable error description.

        - `path: string or null`

          The `mount_path` of the entry that failed. Null when it could not be identified.

        - `retry_status: BetaManagedAgentsRetryStatusRetrying or BetaManagedAgentsRetryStatusExhausted or BetaManagedAgentsRetryStatusTerminal`

          What the client should do next. Always `exhausted`. Fix the cause, if there is one, before trying again. This error can end a running turn with the stop reason `retries_exhausted`. To retry, send a new message, which tries the mounts and copies again. Messages the session already accepted are kept, so do not send them again. If the session is already idle, it keeps its stop reason, and no `session.status_idle` event follows. If the sandbox stopped while a tool call was running and the retry fails too, create a new session.

          - `BetaManagedAgentsRetryStatusRetrying object`

            The server is retrying automatically. Client should wait; the same error type may fire again as retrying, then once as exhausted when the retry budget runs out.

          - `BetaManagedAgentsRetryStatusExhausted object`

            This turn is dead and the session returns to idle. Client may send a new prompt. User messages that the agent has not yet read stay queued for a later turn. If the session has `async_tools` enabled, it can stay `running` with no time limit. The client can send a new prompt before it goes idle, which can end open tool calls. It can also go idle with `requires_action` if a tool call still waits on the client.

          - `BetaManagedAgentsRetryStatusTerminal object`

            The session encountered a terminal error and will transition to `terminated` state.

      - `BetaManagedAgentsS3CopyErrorObject object`

        A copy failed, and no more specific error type describes the cause. An object over the `s3_object` size limits is one such cause. No tool runs in the sandbox until it starts successfully.

        - `type: "s3_copy_error"`

        - `message: string`

          Human-readable error description.

        - `path: string or null`

          The `mount_path` of the entry that failed. Null when it could not be identified.

        - `retry_status: BetaManagedAgentsRetryStatusRetrying or BetaManagedAgentsRetryStatusExhausted or BetaManagedAgentsRetryStatusTerminal`

          What the client should do next. Always `exhausted`. Fix the cause before trying again. This error can end a running turn with the stop reason `retries_exhausted`. To retry, send a new message, which tries the mounts and copies again. Messages the session already accepted are kept, so do not send them again. If the session is already idle, it keeps its stop reason, and no `session.status_idle` event follows.

          - `BetaManagedAgentsRetryStatusRetrying object`

            The server is retrying automatically. Client should wait; the same error type may fire again as retrying, then once as exhausted when the retry budget runs out.

          - `BetaManagedAgentsRetryStatusExhausted object`

            This turn is dead and the session returns to idle. Client may send a new prompt. User messages that the agent has not yet read stay queued for a later turn. If the session has `async_tools` enabled, it can stay `running` with no time limit. The client can send a new prompt before it goes idle, which can end open tool calls. It can also go idle with `requires_action` if a tool call still waits on the client.

          - `BetaManagedAgentsRetryStatusTerminal object`

            The session encountered a terminal error and will transition to `terminated` state.

      - `BetaManagedAgentsMountPathConflictErrorObject object`

        The `mount_path` of an `s3_mount` or `s3_object` is at, above, or under a mount the sandbox already holds. An `s3_object` under storage kept for this session alone, such as AgentCore session storage, is not a conflict. A retry cannot clear the conflict: create a new session with another path, or change the sandbox.

        - `type: "mount_path_conflict_error"`

        - `message: string`

          Human-readable error description.

        - `path: string or null`

          The `mount_path` of the entry that failed. Null when it could not be identified.

        - `retry_status: BetaManagedAgentsRetryStatusRetrying or BetaManagedAgentsRetryStatusExhausted or BetaManagedAgentsRetryStatusTerminal`

          What the client should do next. Always `exhausted`. Create a new session with another path, or change the sandbox. This error can end a running turn with the stop reason `retries_exhausted`. If the session is already idle, it keeps its stop reason, and no `session.status_idle` event follows.

          - `BetaManagedAgentsRetryStatusRetrying object`

            The server is retrying automatically. Client should wait; the same error type may fire again as retrying, then once as exhausted when the retry budget runs out.

          - `BetaManagedAgentsRetryStatusExhausted object`

            This turn is dead and the session returns to idle. Client may send a new prompt. User messages that the agent has not yet read stay queued for a later turn. If the session has `async_tools` enabled, it can stay `running` with no time limit. The client can send a new prompt before it goes idle, which can end open tool calls. It can also go idle with `requires_action` if a tool call still waits on the client.

          - `BetaManagedAgentsRetryStatusTerminal object`

            The session encountered a terminal error and will transition to `terminated` state.

      - `BetaManagedAgentsWorkingDirectoryErrorObject object`

        `working_directory` does not exist, and the user the session's tools run as may not create it. A retry cannot clear it: create a new session with another path, or change the sandbox.

        - `type: "working_directory_error"`

        - `message: string`

          Human-readable error description.

        - `path: string or null`

          The session's `working_directory`. Null when it could not be identified.

        - `retry_status: BetaManagedAgentsRetryStatusRetrying or BetaManagedAgentsRetryStatusExhausted or BetaManagedAgentsRetryStatusTerminal`

          What the client should do next. Always `exhausted`. Create a new session with another path, or change the sandbox. This error can end a running turn with the stop reason `retries_exhausted`. If the session is already idle, it keeps its stop reason, and no `session.status_idle` event follows.

          - `BetaManagedAgentsRetryStatusRetrying object`

            The server is retrying automatically. Client should wait; the same error type may fire again as retrying, then once as exhausted when the retry budget runs out.

          - `BetaManagedAgentsRetryStatusExhausted object`

            This turn is dead and the session returns to idle. Client may send a new prompt. User messages that the agent has not yet read stay queued for a later turn. If the session has `async_tools` enabled, it can stay `running` with no time limit. The client can send a new prompt before it goes idle, which can end open tool calls. It can also go idle with `requires_action` if a tool call still waits on the client.

          - `BetaManagedAgentsRetryStatusTerminal object`

            The session encountered a terminal error and will transition to `terminated` state.

    - `processed_at: string`

      Timestamp when the error occurred.

      format: date-time

  - `BetaManagedAgentsSessionStatusRescheduledEvent object`

    Indicates the session is recovering from an error state and is rescheduled for execution.

    - `type: "session.status_rescheduled"`

    - `id: string`

      Unique identifier for this event.

    - `processed_at: string`

      Timestamp of status change.

      format: date-time

  - `BetaManagedAgentsSessionStatusRunningEvent object`

    Indicates the session is actively running and the agent is working.

    - `type: "session.status_running"`

    - `id: string`

      Unique identifier for this event.

    - `processed_at: string`

      Timestamp of status change.

      format: date-time

  - `BetaManagedAgentsSessionStatusIdleEvent object`

    Indicates the agent has paused and is awaiting user input.

    - `type: "session.status_idle"`

    - `id: string`

      Unique identifier for this event.

    - `processed_at: string`

      Timestamp of status change.

      format: date-time

    - `stop_details: BetaManagedAgentsSessionRefusalStopDetails or null`

      Structured information about why the session stopped. `null` when there is nothing more to report.

      - `type: "refusal"`

      - `category: "cyber" or "bio" or "frontier_llm" or 3 more or null`

        The policy category that triggered the refusal, or `null` when there is no named category. New values can be added over time.

        - `"cyber"`

        - `"bio"`

        - `"frontier_llm"`

        - `"reasoning_extraction"`

        - `"general_harms"`

        - `"cryptanalysis"`

      - `explanation: string or null`

        Human-readable explanation of the refusal, or `null` when none is available. The wording can change, so do not parse it.

    - `stop_reason: BetaManagedAgentsSessionEndTurn or BetaManagedAgentsSessionRequiresAction or BetaManagedAgentsSessionRetriesExhausted or 2 more`

      - `BetaManagedAgentsSessionEndTurn object`

        The agent completed its turn naturally and is ready for the next user message.

        - `type: "end_turn"`

      - `BetaManagedAgentsSessionRequiresAction object`

        The agent is idle waiting on one or more blocking user-input events (tool confirmation, custom tool result, etc.). Resolving all of them transitions the session back to running. If the session has `async_tools` enabled, it can also go back to running after some of them are resolved, after an accepted `user.message`, or with no input from the client.

        - `type: "requires_action"`

        - `event_ids: array of string`

          The ids of events the agent is blocked on. Resolving fewer than all re-emits `session.status_idle` with the remainder. If the session has `async_tools` enabled, it can go to `running` first, and the next idle event can list other ids. Several idle events can list the same id, so execute each call only once.

      - `BetaManagedAgentsSessionRetriesExhausted object`

        The turn ended because repeated errors exhausted the retry budget or an error escalated to `retry_status: 'exhausted'`.

        - `type: "retries_exhausted"`

      - `BetaManagedAgentsSessionBudgetReached object`

        The agent stopped because the session's tracked list cost reached its budget, or because its usage includes a model with no list price (which the budget cannot measure). Raise the budget to continue — or, if raising is rejected because a model has no list price, remove the budget.

        - `type: "budget_reached"`

      - `BetaManagedAgentsSessionRefusal object`

        The turn ended because the model's response was refused, for example by a safety classifier.

        - `type: "refusal"`

  - `BetaManagedAgentsSessionStatusTerminatedEvent object`

    Indicates the session has terminated, either due to an error or completion.

    - `type: "session.status_terminated"`

    - `id: string`

      Unique identifier for this event.

    - `processed_at: string`

      Timestamp of status change.

      format: date-time

  - `BetaManagedAgentsSessionThreadCreatedEvent object`

    Emitted when a child thread is created. Written to the parent thread's output stream so clients observing the session see child creation.

    - `type: "session.thread_created"`

    - `id: string`

      Unique identifier for this event.

    - `agent_name: string`

      Name of the callable agent the thread runs.

    - `processed_at: string`

      Timestamp when the thread was created.

      format: date-time

    - `session_thread_id: string`

      Public `sthr_` ID of the newly created thread.

    - `workflow_run_id: string or null`

      Identifier of the workflow run that created the thread, or `null` for any other thread.

  - `BetaManagedAgentsSessionThreadStatusRunningEvent object`

    A session thread has begun executing. Emitted on the thread's own stream and cross-posted to the primary stream for child threads.

    - `type: "session.thread_status_running"`

    - `id: string`

      Unique identifier for this event.

    - `agent_name: string`

      Name of the agent the thread runs.

    - `processed_at: string`

      Timestamp of the status transition.

      format: date-time

    - `session_thread_id: string`

      Public sthr_ ID of the thread that started running.

  - `BetaManagedAgentsSessionThreadStatusIdleEvent object`

    A session thread has yielded and is awaiting input. Emitted on the thread's own stream and cross-posted to the primary stream for child threads.

    - `type: "session.thread_status_idle"`

    - `id: string`

      Unique identifier for this event.

    - `agent_name: string`

      Name of the agent the thread runs.

    - `processed_at: string`

      Timestamp of the status transition.

      format: date-time

    - `session_thread_id: string`

      Public sthr_ ID of the thread that went idle.

    - `stop_details: BetaManagedAgentsSessionRefusalStopDetails or null`

      Structured information about why the thread stopped. `null` when there is nothing more to report.

    - `stop_reason: BetaManagedAgentsSessionEndTurn or BetaManagedAgentsSessionRequiresAction or BetaManagedAgentsSessionRetriesExhausted or 2 more`

      - `BetaManagedAgentsSessionEndTurn object`

        The agent completed its turn naturally and is ready for the next user message.

      - `BetaManagedAgentsSessionRequiresAction object`

        The agent is idle waiting on one or more blocking user-input events (tool confirmation, custom tool result, etc.). Resolving all of them transitions the session back to running. If the session has `async_tools` enabled, it can also go back to running after some of them are resolved, after an accepted `user.message`, or with no input from the client.

      - `BetaManagedAgentsSessionRetriesExhausted object`

        The turn ended because repeated errors exhausted the retry budget or an error escalated to `retry_status: 'exhausted'`.

      - `BetaManagedAgentsSessionBudgetReached object`

        The agent stopped because the session's tracked list cost reached its budget, or because its usage includes a model with no list price (which the budget cannot measure). Raise the budget to continue — or, if raising is rejected because a model has no list price, remove the budget.

      - `BetaManagedAgentsSessionRefusal object`

        The turn ended because the model's response was refused, for example by a safety classifier.

  - `BetaManagedAgentsSessionThreadStatusTerminatedEvent object`

    A session thread has terminated and will accept no further input. Emitted on the thread's own stream and cross-posted to the primary stream for child threads.

    - `type: "session.thread_status_terminated"`

    - `id: string`

      Unique identifier for this event.

    - `agent_name: string`

      Name of the agent the thread runs.

    - `processed_at: string`

      Timestamp of the status transition.

      format: date-time

    - `session_thread_id: string`

      Public sthr_ ID of the thread that terminated.

  - `BetaManagedAgentsSessionThreadStatusRescheduledEvent object`

    A session thread hit a transient error and is retrying automatically. Emitted on the thread's own stream and cross-posted to the primary stream for child threads.

    - `type: "session.thread_status_rescheduled"`

    - `id: string`

      Unique identifier for this event.

    - `agent_name: string`

      Name of the agent the thread runs.

    - `processed_at: string`

      Timestamp of the status transition.

      format: date-time

    - `session_thread_id: string`

      Public sthr_ ID of the thread that is retrying.

  - `BetaManagedAgentsBedrockSessionUpdatedEvent object`

    Emitted when a session update changed at least one field. The new configuration applies from the next turn.

    - `type: "session.updated"`

    - `id: string`

      Unique identifier for this event.

      pattern: ^sevt_(local_)?01[1-9A-HJ-NP-Za-km-z]{22}$

    - `processed_at: string`

      Timestamp when the update was applied.

      format: date-time

    - `sent_by: BetaManagedAgentsCallerIdentity or null`

      The caller that made the update. Null when none was recorded.

    - `agent: optional BetaManagedAgentsBedrockSessionAgent`

      The session's effective agent configuration after the update. Present only when the update changed `agent` (tools or mcp_servers); when present it is the full materialised snapshot, not a diff.

      - `type: "agent"`

      - `id: string`

        Unique identifier of the agent.

      - `description: string or null`

        Description of what the agent does. Null if unset.

      - `mcp_servers: array of BetaManagedAgentsGatewayMCPServer`

        MCP servers the agent connects to.

        - `BetaManagedAgentsAWSAgentCoreGatewayMCPServer object`

          MCP server connection through an Amazon Bedrock AgentCore gateway as returned in API responses.

          - `type: "aws_agentcore_gateway"`

          - `gateway_arn: string`

            ARN of the gateway.

          - `name: string`

            Unique name of this server, referenced by mcp_toolset configurations.

      - `model: BetaManagedAgentsModelConfig`

        Model the agent uses.

        - `id: BetaManagedAgentsModel`

          The model that will power your agent.

          See [models](https://docs.anthropic.com/en/docs/models-overview) for additional details and options.

          - `"claude-opus-5-6"`

            Powerful intelligence for coding, knowledge work, and long-running agents

          - `"claude-sonnet-5-6"`

            Efficient model for coding and agents

          - `"claude-fable-5-2"`

            Built for the most ambitious work in coding, enterprise workflows, and the sciences

          - `"claude-haiku-5-5"`

            Fastest model for high-volume, real-time tasks

          - `"claude-sonnet-5-5"`

            Efficient model for coding and agents

          - `"claude-opus-5-5"`

            Powerful intelligence for coding, knowledge work, and long-running agents

          - `"claude-fable-5-1"`

            Frontier intelligence for ambitious tasks across coding, scientific discovery, and enterprise workflows

          - `"claude-sonnet-5"`

            Efficient model for coding and agents

          - `"claude-fable-5"`

            Next generation of intelligence for the hardest knowledge work and coding problems

          - `"claude-opus-5"`

            Powerful intelligence for long-running agents and coding

          - `"claude-opus-4-8"`

            Powerful intelligence for long-running agents and coding

          - `"claude-opus-4-7"`

            Powerful intelligence for long-running agents and coding

          - `"claude-opus-4-6"`

            Powerful intelligence for long-running agents and coding

          - `"claude-sonnet-4-6"`

            Best combination of speed and intelligence

          - `"claude-haiku-4-5"`

          - `"claude-haiku-4-5-20251001"`

          - `"claude-opus-4-5"`

            **Deprecated**: Will reach end-of-life on January 22, 2027. Please migrate to claude-opus-5-5. Visit https://docs.anthropic.com/en/docs/resources/model-deprecations for more information.

            Powerful intelligence for long-running agents and coding

          - `"claude-opus-4-5-20251101"`

            **Deprecated**: Will reach end-of-life on January 22, 2027. Please migrate to claude-opus-5-5. Visit https://docs.anthropic.com/en/docs/resources/model-deprecations for more information.

            Powerful intelligence for long-running agents and coding

          - `string`

        - `effort: optional BetaManagedAgentsEffortLow or BetaManagedAgentsEffortMedium or BetaManagedAgentsEffortHigh or 2 more`

          How hard Claude works on each inference call. One of `low`, `medium`, `high`, `xhigh`, `max`. Always present; resolved to the per-model default at save time when not supplied.

          - `BetaManagedAgentsEffortLow object`

            Low effort. Favors latency over reasoning depth.

            - `type: "low"`

          - `BetaManagedAgentsEffortMedium object`

            Medium effort. Balances latency and reasoning depth.

            - `type: "medium"`

          - `BetaManagedAgentsEffortHigh object`

            High effort. Favors reasoning depth.

            - `type: "high"`

          - `BetaManagedAgentsEffortXHigh object`

            Extra-high effort. Not all models accept this level.

            - `type: "xhigh"`

          - `BetaManagedAgentsEffortMax object`

            Maximum effort. Favors reasoning depth over latency.

            - `type: "max"`

        - `inference_geo: optional string`

          Geographic region for model inference. When unset, requests fall through to the workspace's default_inference_geo.

        - `speed: optional "standard" or "fast"`

          Inference speed mode. `fast` provides significantly faster output token generation at premium pricing. Defaults to `standard`. Not all models support `fast`; invalid combinations are rejected at create time.

          - `"standard"`

          - `"fast"`

      - `multiagent: BetaManagedAgentsBedrockSessionMultiagent or null`

        Resolved multiagent orchestration configuration. Null when the agent is single-threaded.

        - `BetaManagedAgentsBedrockSessionMultiagentCoordinator object`

          Resolved coordinator topology with full agent definitions for each roster member.

          - `type: "coordinator"`

          - `agents: array of BetaManagedAgentsBedrockSessionRosterEntry`

            Full `agent` definitions the coordinator may spawn as session threads.

            - `BetaManagedAgentsBedrockSessionThreadAgent object`

              Resolved `agent` definition for a single `session_thread` on Amazon Bedrock. Snapshot of the agent at thread creation time. The multiagent roster is not repeated here; read it from the session's `agent`.

              - `type: "agent"`

              - `id: string`

                Unique identifier of the agent.

              - `description: string or null`

                Description of what the agent does. Null if unset.

              - `mcp_servers: array of BetaManagedAgentsGatewayMCPServer`

                MCP servers the agent connects to.

                - `BetaManagedAgentsAWSAgentCoreGatewayMCPServer object`

                  MCP server connection through an Amazon Bedrock AgentCore gateway as returned in API responses.

              - `model: BetaManagedAgentsModelConfig`

                Model the agent uses.

              - `name: string`

                Human-readable name of the agent.

              - `skills: array of BetaManagedAgentsSandboxSkill`

                Folders of skills available to the agent, with `{session_id}` filled in.

                - `BetaManagedAgentsSandboxPathSkill object`

                  A folder in the session's sandbox that contains skills, as returned in API responses.

                  - `type: "sandbox_path"`

                  - `path: string`

                    Absolute path of the folder.

                - `BetaManagedAgentsS3MountSkill object`

                  An S3 folder that contains skills, as returned in API responses.

                  - `type: "s3_mount"`

                  - `mount_path: string`

                    Where the folder is mounted in the sandbox.

                  - `region: string`

                    AWS Region of the bucket.

                  - `s3_uri: string`

                    The S3 folder, with exactly one trailing `/`. `{session_id}` is returned as written.

              - `system: string or null`

                System prompt. Null if unset.

              - `tools: array of BetaManagedAgentsBedrockAgentTool`

                Tool configurations available to the agent.

                - `BetaManagedAgentsAgentToolset20260401 object`

                  - `type: "agent_toolset_20260401"`

                  - `configs: array of BetaManagedAgentsAgentToolConfig`

                    - `BetaManagedAgentsBashToolConfig object`

                      Configuration for the bash tool.

                      - `type: "bash"`

                      - `enabled: boolean`

                      - `name: "bash"`

                      - `permission_policy: BetaManagedAgentsAlwaysAllowPolicy or BetaManagedAgentsAlwaysAskPolicy or BetaManagedAgentsAutoPolicy`

                        Permission policy for tool execution.

                        - `BetaManagedAgentsAlwaysAllowPolicy object`

                          Tool calls are automatically approved without user confirmation.

                          - `type: "always_allow"`

                        - `BetaManagedAgentsAlwaysAskPolicy object`

                          Tool calls require user confirmation before execution.

                          - `type: "always_ask"`

                        - `BetaManagedAgentsAutoPolicy object`

                          The server decides each tool call individually: it judges, from the tool, its input, and the session content so far, whether the call is safe to execute or high-risk, and evaluates it to allow when judged safe and to deny when judged high-risk. A call the server cannot reach a judgement on evaluates to ask, or for some causes to deny, for example when the organization is out of credits or has reached a spend limit.

                          - `type: "auto"`

                    - `BetaManagedAgentsEditToolConfig object`

                      Configuration for the edit tool.

                      - `type: "edit"`

                      - `enabled: boolean`

                      - `name: "edit"`

                      - `permission_policy: BetaManagedAgentsAlwaysAllowPolicy or BetaManagedAgentsAlwaysAskPolicy or BetaManagedAgentsAutoPolicy`

                        Permission policy for tool execution.

                        - `BetaManagedAgentsAlwaysAllowPolicy object`

                          Tool calls are automatically approved without user confirmation.

                        - `BetaManagedAgentsAlwaysAskPolicy object`

                          Tool calls require user confirmation before execution.

                        - `BetaManagedAgentsAutoPolicy object`

                          The server decides each tool call individually: it judges, from the tool, its input, and the session content so far, whether the call is safe to execute or high-risk, and evaluates it to allow when judged safe and to deny when judged high-risk. A call the server cannot reach a judgement on evaluates to ask, or for some causes to deny, for example when the organization is out of credits or has reached a spend limit.

                    - `BetaManagedAgentsReadToolConfig object`

                      Configuration for the read tool.

                      - `type: "read"`

                      - `enabled: boolean`

                      - `name: "read"`

                      - `permission_policy: BetaManagedAgentsAlwaysAllowPolicy or BetaManagedAgentsAlwaysAskPolicy or BetaManagedAgentsAutoPolicy`

                        Permission policy for tool execution.

                        - `BetaManagedAgentsAlwaysAllowPolicy object`

                          Tool calls are automatically approved without user confirmation.

                        - `BetaManagedAgentsAlwaysAskPolicy object`

                          Tool calls require user confirmation before execution.

                        - `BetaManagedAgentsAutoPolicy object`

                          The server decides each tool call individually: it judges, from the tool, its input, and the session content so far, whether the call is safe to execute or high-risk, and evaluates it to allow when judged safe and to deny when judged high-risk. A call the server cannot reach a judgement on evaluates to ask, or for some causes to deny, for example when the organization is out of credits or has reached a spend limit.

                    - `BetaManagedAgentsWriteToolConfig object`

                      Configuration for the write tool.

                      - `type: "write"`

                      - `enabled: boolean`

                      - `name: "write"`

                      - `permission_policy: BetaManagedAgentsAlwaysAllowPolicy or BetaManagedAgentsAlwaysAskPolicy or BetaManagedAgentsAutoPolicy`

                        Permission policy for tool execution.

                        - `BetaManagedAgentsAlwaysAllowPolicy object`

                          Tool calls are automatically approved without user confirmation.

                        - `BetaManagedAgentsAlwaysAskPolicy object`

                          Tool calls require user confirmation before execution.

                        - `BetaManagedAgentsAutoPolicy object`

                          The server decides each tool call individually: it judges, from the tool, its input, and the session content so far, whether the call is safe to execute or high-risk, and evaluates it to allow when judged safe and to deny when judged high-risk. A call the server cannot reach a judgement on evaluates to ask, or for some causes to deny, for example when the organization is out of credits or has reached a spend limit.

                    - `BetaManagedAgentsGlobToolConfig object`

                      Configuration for the glob tool.

                      - `type: "glob"`

                      - `enabled: boolean`

                      - `name: "glob"`

                      - `permission_policy: BetaManagedAgentsAlwaysAllowPolicy or BetaManagedAgentsAlwaysAskPolicy or BetaManagedAgentsAutoPolicy`

                        Permission policy for tool execution.

                        - `BetaManagedAgentsAlwaysAllowPolicy object`

                          Tool calls are automatically approved without user confirmation.

                        - `BetaManagedAgentsAlwaysAskPolicy object`

                          Tool calls require user confirmation before execution.

                        - `BetaManagedAgentsAutoPolicy object`

                          The server decides each tool call individually: it judges, from the tool, its input, and the session content so far, whether the call is safe to execute or high-risk, and evaluates it to allow when judged safe and to deny when judged high-risk. A call the server cannot reach a judgement on evaluates to ask, or for some causes to deny, for example when the organization is out of credits or has reached a spend limit.

                    - `BetaManagedAgentsGrepToolConfig object`

                      Configuration for the grep tool.

                      - `type: "grep"`

                      - `enabled: boolean`

                      - `name: "grep"`

                      - `permission_policy: BetaManagedAgentsAlwaysAllowPolicy or BetaManagedAgentsAlwaysAskPolicy or BetaManagedAgentsAutoPolicy`

                        Permission policy for tool execution.

                        - `BetaManagedAgentsAlwaysAllowPolicy object`

                          Tool calls are automatically approved without user confirmation.

                        - `BetaManagedAgentsAlwaysAskPolicy object`

                          Tool calls require user confirmation before execution.

                        - `BetaManagedAgentsAutoPolicy object`

                          The server decides each tool call individually: it judges, from the tool, its input, and the session content so far, whether the call is safe to execute or high-risk, and evaluates it to allow when judged safe and to deny when judged high-risk. A call the server cannot reach a judgement on evaluates to ask, or for some causes to deny, for example when the organization is out of credits or has reached a spend limit.

                    - `BetaManagedAgentsWebFetchToolConfig object`

                      Configuration for the web_fetch tool.

                      - `type: "web_fetch"`

                      - `enabled: boolean`

                      - `name: "web_fetch"`

                      - `permission_policy: BetaManagedAgentsAlwaysAllowPolicy or BetaManagedAgentsAlwaysAskPolicy or BetaManagedAgentsAutoPolicy`

                        Permission policy for tool execution.

                        - `BetaManagedAgentsAlwaysAllowPolicy object`

                          Tool calls are automatically approved without user confirmation.

                        - `BetaManagedAgentsAlwaysAskPolicy object`

                          Tool calls require user confirmation before execution.

                        - `BetaManagedAgentsAutoPolicy object`

                          The server decides each tool call individually: it judges, from the tool, its input, and the session content so far, whether the call is safe to execute or high-risk, and evaluates it to allow when judged safe and to deny when judged high-risk. A call the server cannot reach a judgement on evaluates to ask, or for some causes to deny, for example when the organization is out of credits or has reached a spend limit.

                      - `url_sources: BetaManagedAgentsWebFetchURLSources or null`

                        Which sources contribute URLs the tool may fetch, always in the object form. Null when not set, which allows every source.

                        - `client_tool_results: BetaManagedAgentsWebFetchURLSourceToolFilter or null`

                          Which custom tools' results contribute URLs that may be fetched. Null when not set, which allows every custom tool's results.

                          - `BetaManagedAgentsWebFetchURLSourceAll object`

                            Every URL from this source may be fetched. This is the default.

                            - `type: "all"`

                          - `BetaManagedAgentsWebFetchURLSourceNone object`

                            This source contributes no URLs that may be fetched.

                            - `type: "none"`

                          - `BetaManagedAgentsWebFetchURLSourceOnly object`

                            Only the named tools' results contribute URLs that may be fetched.

                            - `type: "only"`

                            - `tools: array of BetaManagedAgentsWebFetchURLSourceToolReference`

                              The tools whose results contribute. Between 1 and 128 entries, each with a different name. An empty list is rejected; use "none" to allow no tool's results.

                              - `type: "tool_reference"`

                                Must be "tool_reference".

                              - `name: string`

                                Name of the tool. Compared exactly, so upper and lower case letters are different.

                                minLength: 1, maxLength: 128

                          - `BetaManagedAgentsWebFetchURLSourceExcept object`

                            Every tool's results contribute URLs that may be fetched, except the named tools' results.

                            - `type: "except"`

                            - `tools: array of BetaManagedAgentsWebFetchURLSourceToolReference`

                              The tools whose results do not contribute. Between 1 and 128 entries, each with a different name. An empty list is rejected; use "all" to leave out no tool's results.

                              - `type: "tool_reference"`

                                Must be "tool_reference".

                              - `name: string`

                                Name of the tool. Compared exactly, so upper and lower case letters are different.

                                minLength: 1, maxLength: 128

                        - `server_tool_results: BetaManagedAgentsWebFetchURLSourceToolFilter or null`

                          Which of the web_search and web_fetch tools' results contribute URLs that may be fetched. Null when not set, which allows both.

                        - `user_input: BetaManagedAgentsWebFetchURLSourceUserInput or null`

                          Whether URLs in the text of user messages may be fetched. Null when not set, which allows them.

                          - `BetaManagedAgentsWebFetchURLSourceAll object`

                            Every URL from this source may be fetched. This is the default.

                          - `BetaManagedAgentsWebFetchURLSourceNone object`

                            This source contributes no URLs that may be fetched.

                      - `allowed_domains: optional array of string`

                      - `blocked_domains: optional array of string`

                      - `max_content_tokens: optional number or null`

                        format: int32

                    - `BetaManagedAgentsWebSearchToolConfig object`

                      Configuration for the web_search tool.

                      - `type: "web_search"`

                      - `enabled: boolean`

                      - `name: "web_search"`

                      - `permission_policy: BetaManagedAgentsAlwaysAllowPolicy or BetaManagedAgentsAlwaysAskPolicy or BetaManagedAgentsAutoPolicy`

                        Permission policy for tool execution.

                        - `BetaManagedAgentsAlwaysAllowPolicy object`

                          Tool calls are automatically approved without user confirmation.

                        - `BetaManagedAgentsAlwaysAskPolicy object`

                          Tool calls require user confirmation before execution.

                        - `BetaManagedAgentsAutoPolicy object`

                          The server decides each tool call individually: it judges, from the tool, its input, and the session content so far, whether the call is safe to execute or high-risk, and evaluates it to allow when judged safe and to deny when judged high-risk. A call the server cannot reach a judgement on evaluates to ask, or for some causes to deny, for example when the organization is out of credits or has reached a spend limit.

                      - `allowed_domains: optional array of string`

                      - `blocked_domains: optional array of string`

                      - `user_location: optional BetaManagedAgentsUserLocation or null`

                        Approximate user location for search result localization.

                        - `type: "approximate"`

                          Location precision. Only "approximate" is supported.

                        - `city: optional string or null`

                          City name.

                          minLength: 1, maxLength: 255

                        - `country: optional string or null`

                          Two-letter ISO 3166-1 country code, uppercase.

                          pattern: ^[A-Z]{2}$

                        - `region: optional string or null`

                          Region or state name.

                          minLength: 1, maxLength: 255

                        - `timezone: optional string or null`

                          IANA timezone identifier, e.g. "America/Los_Angeles".

                          minLength: 1, maxLength: 255

                  - `default_config: BetaManagedAgentsAgentToolsetDefaultConfig`

                    Resolved default configuration for agent tools.

                    - `enabled: boolean`

                    - `permission_policy: BetaManagedAgentsAlwaysAllowPolicy or BetaManagedAgentsAlwaysAskPolicy or BetaManagedAgentsAutoPolicy`

                      Permission policy for tool execution.

                      - `BetaManagedAgentsAlwaysAllowPolicy object`

                        Tool calls are automatically approved without user confirmation.

                      - `BetaManagedAgentsAlwaysAskPolicy object`

                        Tool calls require user confirmation before execution.

                      - `BetaManagedAgentsAutoPolicy object`

                        The server decides each tool call individually: it judges, from the tool, its input, and the session content so far, whether the call is safe to execute or high-risk, and evaluates it to allow when judged safe and to deny when judged high-risk. A call the server cannot reach a judgement on evaluates to ask, or for some causes to deny, for example when the organization is out of credits or has reached a spend limit.

                - `BetaManagedAgentsMCPToolset object`

                  - `type: "mcp_toolset"`

                  - `configs: array of BetaManagedAgentsMCPToolConfig`

                    - `enabled: boolean`

                    - `name: string`

                    - `permission_policy: BetaManagedAgentsAlwaysAllowPolicy or BetaManagedAgentsAlwaysAskPolicy or BetaManagedAgentsAutoPolicy`

                      Permission policy for tool execution.

                      - `BetaManagedAgentsAlwaysAllowPolicy object`

                        Tool calls are automatically approved without user confirmation.

                      - `BetaManagedAgentsAlwaysAskPolicy object`

                        Tool calls require user confirmation before execution.

                      - `BetaManagedAgentsAutoPolicy object`

                        The server decides each tool call individually: it judges, from the tool, its input, and the session content so far, whether the call is safe to execute or high-risk, and evaluates it to allow when judged safe and to deny when judged high-risk. A call the server cannot reach a judgement on evaluates to ask, or for some causes to deny, for example when the organization is out of credits or has reached a spend limit.

                  - `default_config: BetaManagedAgentsMCPToolsetDefaultConfig`

                    Resolved default configuration for all tools from an MCP server.

                    - `enabled: boolean`

                    - `permission_policy: BetaManagedAgentsAlwaysAllowPolicy or BetaManagedAgentsAlwaysAskPolicy or BetaManagedAgentsAutoPolicy`

                      Permission policy for tool execution.

                      - `BetaManagedAgentsAlwaysAllowPolicy object`

                        Tool calls are automatically approved without user confirmation.

                      - `BetaManagedAgentsAlwaysAskPolicy object`

                        Tool calls require user confirmation before execution.

                      - `BetaManagedAgentsAutoPolicy object`

                        The server decides each tool call individually: it judges, from the tool, its input, and the session content so far, whether the call is safe to execute or high-risk, and evaluates it to allow when judged safe and to deny when judged high-risk. A call the server cannot reach a judgement on evaluates to ask, or for some causes to deny, for example when the organization is out of credits or has reached a spend limit.

                  - `mcp_server_name: string`

                - `BetaManagedAgentsCustomTool object`

                  A custom tool as returned in API responses.

                  - `type: "custom"`

                  - `description: string`

                  - `input_schema: BetaManagedAgentsCustomToolInputSchema`

                    JSON Schema for custom tool input parameters.

                    - `type: "object"`

                    - `properties: optional map[unknown] or null`

                    - `required: optional array of string or null`

                  - `name: string`

                  - `permission_policy: optional BetaManagedAgentsAlwaysAllowPolicy or BetaManagedAgentsAlwaysAskPolicy or BetaManagedAgentsAutoPolicy`

                    Permission policy for this tool. Can be absent when none was set, which means always_allow.

                    - `BetaManagedAgentsAlwaysAllowPolicy object`

                      Tool calls are automatically approved without user confirmation.

                    - `BetaManagedAgentsAlwaysAskPolicy object`

                      Tool calls require user confirmation before execution.

                    - `BetaManagedAgentsAutoPolicy object`

                      The server decides each tool call individually: it judges, from the tool, its input, and the session content so far, whether the call is safe to execute or high-risk, and evaluates it to allow when judged safe and to deny when judged high-risk. A call the server cannot reach a judgement on evaluates to ask, or for some causes to deny, for example when the organization is out of credits or has reached a spend limit.

                - `BetaManagedAgentsMemoryToolset20261030 object`

                  The memory toolset of an agent, with every default filled in.

                  - `type: "memory_toolset_20261030"`

                  - `configs: array of BetaManagedAgentsMemoryToolConfig`

                    The entries the request sent, in its order. Empty if it sent none.

                    - `type: BetaManagedAgentsMemoryToolName`

                      The same value as `name`.

                      - `"memory_list"`

                      - `"memory_read"`

                      - `"memory_search"`

                      - `"memory_write"`

                      - `"memory_str_replace"`

                      - `"memory_append"`

                      - `"memory_delete"`

                    - `enabled: boolean`

                    - `name: BetaManagedAgentsMemoryToolName`

                      Memory tool identifier. `memory_list`, `memory_read` and `memory_search` read. `memory_write`, `memory_str_replace`, `memory_append` and `memory_delete` write.

                    - `permission_policy: BetaManagedAgentsAlwaysAllowPolicy or BetaManagedAgentsAlwaysAskPolicy or BetaManagedAgentsAutoPolicy`

                      Permission policy for tool execution.

                      - `BetaManagedAgentsAlwaysAllowPolicy object`

                        Tool calls are automatically approved without user confirmation.

                      - `BetaManagedAgentsAlwaysAskPolicy object`

                        Tool calls require user confirmation before execution.

                      - `BetaManagedAgentsAutoPolicy object`

                        The server decides each tool call individually: it judges, from the tool, its input, and the session content so far, whether the call is safe to execute or high-risk, and evaluates it to allow when judged safe and to deny when judged high-risk. A call the server cannot reach a judgement on evaluates to ask, or for some causes to deny, for example when the organization is out of credits or has reached a spend limit.

                  - `default_config: BetaManagedAgentsAgentToolsetDefaultConfig`

                    Resolved default configuration for agent tools.

              - `version: number`

                Version of the agent the snapshot was taken from.

                format: int32

      - `name: string`

        Human-readable name of the agent.

      - `skills: array of BetaManagedAgentsSandboxSkill`

        Folders of skills available to the agent, with `{session_id}` filled in.

        - `BetaManagedAgentsSandboxPathSkill object`

          A folder in the session's sandbox that contains skills, as returned in API responses.

        - `BetaManagedAgentsS3MountSkill object`

          An S3 folder that contains skills, as returned in API responses.

      - `system: string or null`

        System prompt. Null if unset.

      - `tools: array of BetaManagedAgentsBedrockAgentTool`

        Tool configurations available to the agent.

        - `BetaManagedAgentsAgentToolset20260401 object`

        - `BetaManagedAgentsMCPToolset object`

        - `BetaManagedAgentsCustomTool object`

          A custom tool as returned in API responses.

        - `BetaManagedAgentsMemoryToolset20261030 object`

          The memory toolset of an agent, with every default filled in.

      - `version: number`

        Version of the agent the session was created from.

        format: int32

    - `budget: optional BetaManagedAgentsBudgetLimit or null`

      The session's budget after the update: the new budget when set or replaced, or null when the update removed it. Present only when the update changed the budget.

      - `type: "limit"`

      - `max_list_cost: BetaMonetaryAmount`

        Maximum list cost the session may accrue. List price is used regardless of any negotiated discount, so the cap fires at or before the actual charge.

        - `amount: string`

          Amount in minor units of the currency, as an integer decimal string with no leading zeros: "2500" is $25.00 and "50" is fifty cents. A string rather than a number so no float rounding is ever applied.

          maxLength: 19, pattern: ^(0|[1-9]\d*)$

        - `currency: BetaCurrency`

          Uppercase ISO-4217 currency code. `USD` is the only currency currently supported; the accepted set is closed and grows only when a new currency is priced.

    - `metadata: optional map[string]`

      The session's full metadata after the update, when this field has entries. If the field is absent or `{}`, the metadata did not change or was cleared. To get the metadata, read the session.

    - `title: optional string`

      The session's new title. Present only when the update changed it.

  - `BetaManagedAgentsSessionDeletedEvent object`

    Emitted when a session has been deleted. Terminates any active event stream — no further events will be emitted for this session.

    - `type: "session.deleted"`

    - `id: string`

      Unique identifier for this event.

    - `processed_at: string`

      Timestamp when the session was deleted.

      format: date-time

  - `BetaManagedAgentsSessionUsageEvent object`

    Periodic snapshot of the session's cumulative usage and tracked list cost.

    - `type: "session.usage"`

    - `id: string`

      Unique identifier for this event.

    - `processed_at: string`

      Timestamp when the snapshot was taken.

      format: date-time

    - `usage: BetaManagedAgentsSessionUsageSnapshot`

      The session's cumulative usage at the snapshot time.

      - `active_seconds: optional number`

        Cumulative time in seconds during which the session had at least one thread in running status. Overlapping activity from concurrent threads is counted once. This is the duration the session's runtime cost is priced on.

        format: double

      - `cache_creation: optional BetaManagedAgentsCacheCreationUsage`

        Tokens used to create prompt cache entries, broken down by cache TTL.

        - `ephemeral_1h_input_tokens: optional number`

          Tokens used to create 1-hour ephemeral cache entries.

          format: int64

        - `ephemeral_5m_input_tokens: optional number`

          Tokens used to create 5-minute ephemeral cache entries.

          format: int64

      - `cache_read_input_tokens: optional number`

        Total tokens read from prompt cache.

        format: int64

      - `input_tokens: optional number`

        Total input tokens consumed across all turns.

        format: int64

      - `list_cost: optional BetaMonetaryAmount`

        Cumulative list cost of the session across all turns, priced at public list rates.

      - `output_tokens: optional number`

        Total output tokens generated across all turns.

        format: int64

      - `server_tool_use: optional BetaManagedAgentsServerToolUsage`

        Cumulative server-executed tool usage across all turns.

        - `web_fetch_requests: optional number`

          Number of server-executed web fetch requests.

          format: int32

        - `web_search_requests: optional number`

          Number of server-executed web search requests.

          format: int32

    - `budget: optional BetaManagedAgentsBudgetLimit or null`

      The session's configured budget at the snapshot time, or null when the session has no budget.

  - `BetaManagedAgentsBedrockAgentMCPElicitationEvent object`

    An MCP server needs a person to act before it can finish a tool call, for example to sign in or give consent at a link. MCP calls this an elicitation. The person is the one who signed in through an identity provider and created the session: the `person_actor` in the session's `created_by`. The service sends this event only on a session that a person created and whose agent names a gateway that takes the person's token. On any other session, for example one whose `created_by` is a `role_actor`, a tool call whose MCP server asks ends with an error result.

    Show the request to the person, then send a `user.mcp_elicitation_response` event. Until then, or until a `user.interrupt` reaches the thread, the call waits. Such an interrupt ends the tool call with an error result, and the service applies no answer after it. The wait has no default answer and no time limit, but you can answer only while the session accepts events: a terminated or archived session accepts none. If the person needs a new link, send `accept`. A new link comes only if the MCP server asks again.

    Act on this event when it arrives. Do not wait for `session.status_idle`, which comes only when every thread is idle. The `session.thread_status_idle` event of the waiting thread has `stop_reason.type` `requires_action`, and its `stop_reason.event_ids` holds this event's id.

    - `type: "agent.mcp_elicitation"`

    - `id: string`

      Identifier for this event. A child thread's event has two copies, one in each stream, with the same id. A `user.mcp_elicitation_response` names it in `mcp_elicitation_id`.

      pattern: ^sevt_(local_)?01[1-9A-HJ-NP-Za-km-z]{22}$

    - `mcp_server_name: string`

      Name of the MCP server that asks. It is the same name as on the `agent.mcp_tool_use` event of the waiting call, and it names an entry of `mcp_servers` on the agent whose thread made the call.

    - `mcp_tool_use_id: string`

      The id of the `agent.mcp_tool_use` event of the waiting call. That event has the tool's name. If a child thread made the call, that event may be in the child thread's stream and not in the primary thread's stream. On the primary thread's copy of this event, `session_thread_id` names that thread.

      pattern: ^sevt_(local_)?01[1-9A-HJ-NP-Za-km-z]{22}$

    - `processed_at: string`

      Timestamp when this event was processed.

      format: date-time

    - `request: BetaManagedAgentsBedrockMCPElicitationRequest`

      What the MCP server asks the person to do.

      - `BetaManagedAgentsBedrockMCPElicitationURLRequest object`

        A link that the MCP server asks the person to open. The MCP server writes both the link and the message, and the service checks the form of the link and its host, not the page that it leads to. Every AWS account shares that host, so the host does not show who made the link or where it leads. Treat the link and the message as untrusted content from the MCP server. Show the person the whole link and which MCP server asks (`mcp_server_name` on the `agent.mcp_elicitation` event). Do not fetch or open the link until the person chooses to. Open it in a browser view that neither your application nor a model can read.

        - `type: "url"`

        - `message: string`

          Plain text from the MCP server, at most 10,000 characters. Empty when the MCP server gave none. The service takes the link out of this text: a word that holds the link's host reads `[link removed]`, and the whole text reads `[link removed]` when another word holds a part of the link that can be secret. Show it as plain text. Do not turn any address in it into a clickable link.

        - `url: string or null`

          The link, an `https` address of at most 8,192 bytes on the host `bedrock-agentcore.{region}.amazonaws.com`, where `{region}` is the AWS Region in the gateway's `gateway_arn`, with no port, user name or password. Only the person who created the session can read it. Every other caller gets null: to get the link, your application must read this event while signed in as that person.

    - `session_thread_id: string or null`

      The id of the child thread that made the call. It has a value only on the copy of this event in the primary thread's stream. Null on the child thread's own stream, and when the primary thread made the call. Both copies have the same `id`, so answer once.

      pattern: ^sthr_(local_)?01[1-9A-HJ-NP-Za-km-z]{22}$

  - `BetaManagedAgentsBedrockUserMCPElicitationResponseEvent object`

    An answer to an `agent.mcp_elicitation`, as the service returns it. The event list holds only the answer that the service applied. The response to your send-events request holds this event for every answer, even for an answer that the service did not apply.

    - `type: "user.mcp_elicitation_response"`

    - `id: string`

      Unique identifier for this event.

      pattern: ^sevt_(local_)?01[1-9A-HJ-NP-Za-km-z]{22}$

    - `mcp_elicitation_id: string`

      The id of the `agent.mcp_elicitation` event that this answers.

      pattern: ^sevt_(local_)?01[1-9A-HJ-NP-Za-km-z]{22}$

    - `processed_at: string or null`

      Timestamp when the service applied the answer. Null until then, so it is always null in the response to your send-events request.

      format: date-time

    - `response: BetaManagedAgentsBedrockMCPElicitationResponse`

      The answer. More types can be added: if you read a type that you do not recognize, treat the elicitation as answered.

      - `BetaManagedAgentsBedrockMCPElicitationAccept object`

        Send this in any of three cases: your application has completed the consent (see the parameters of `user.mcp_elicitation_response`), the person has already given the same consent at a different link, or the person needs a new link. The service then makes the tool call again with the same input, and writes no second `agent.mcp_tool_use` event. If the tool is by then removed or disabled, or the `mcp_servers` entry of that name has changed, the service does not make the call, and the tool call ends with an error result. If the first call already changed something, that change can happen twice. `accept` does not show that the consent succeeded: only the MCP server knows that, and it can ask again with a new `agent.mcp_elicitation`.

        - `type: "accept"`

      - `BetaManagedAgentsBedrockMCPElicitationDecline object`

        The person said no. The tool call ends with an error result.

        - `type: "decline"`

      - `BetaManagedAgentsBedrockMCPElicitationCancel object`

        The person left without choosing. The tool call ends with an error result.

        - `type: "cancel"`

    - `sent_by: BetaManagedAgentsCallerIdentity or null`

      The caller that sent this event. Null when no sender was recorded.

    - `session_thread_id: string or null`

      The id of the child thread that waited. Null if the primary thread made the call. It can also be null in the response to your send-events request, for an answer that the service did not apply. This event is in the primary thread's stream.

      pattern: ^sthr_(local_)?01[1-9A-HJ-NP-Za-km-z]{22}$

  - `BetaManagedAgentsSpanModelRequestStartEvent object`

    Emitted when a model request is initiated by the agent.

    - `type: "span.model_request_start"`

    - `id: string`

      Unique identifier for this event.

    - `processed_at: string`

      Timestamp when the model request started.

      format: date-time

  - `BetaManagedAgentsSpanModelRequestEndEvent object`

    Emitted when a model request completes.

    - `type: "span.model_request_end"`

    - `id: string`

      Unique identifier for this event.

    - `is_error: boolean or null`

      Whether the model request resulted in an error.

    - `model_request_start_id: string`

      The id of the corresponding `span.model_request_start` event.

    - `model_usage: BetaManagedAgentsSpanModelUsage`

      Token usage for this model request.

      - `cache_creation_input_tokens: number`

        Tokens used to create prompt cache in this request.

        format: int32

      - `cache_read_input_tokens: number`

        Tokens read from prompt cache in this request.

        format: int32

      - `input_tokens: number`

        Input tokens consumed by this request.

        format: int32

      - `output_tokens: number`

        Output tokens generated by this request.

        format: int32

      - `speed: optional "standard" or "fast" or null`

        Inference speed tier this request actually ran at. Mirrors `usage.speed` on /v1/messages. Only present when the fast-mode beta is active.

        - `"standard"`

        - `"fast"`

    - `processed_at: string`

      Timestamp when the model request completed.

      format: date-time

  - `BetaManagedAgentsSpanOutcomeEvaluationStartEvent object`

    Emitted when an outcome evaluation cycle begins.

    - `type: "span.outcome_evaluation_start"`

    - `id: string`

      Unique identifier for this event.

    - `iteration: number`

      0-indexed revision cycle. 0 is the first evaluation; 1 is the re-evaluation after the first revision; etc.

      format: int32

    - `outcome_id: string`

      The `outc_` ID of the outcome being evaluated.

    - `processed_at: string`

      Timestamp when outcome evaluation started.

      format: date-time

  - `BetaManagedAgentsSpanOutcomeEvaluationOngoingEvent object`

    Periodic heartbeat emitted while an outcome evaluation cycle is in progress. Distinguishes 'evaluation is actively running' from 'evaluation is stuck' between the corresponding `span.outcome_evaluation_start` and `span.outcome_evaluation_end` events.

    - `type: "span.outcome_evaluation_ongoing"`

    - `id: string`

      Unique identifier for this event.

    - `iteration: number`

      0-indexed revision cycle, matching the corresponding `span.outcome_evaluation_start`.

      format: int32

    - `outcome_id: string`

      The `outc_` ID of the outcome being evaluated.

    - `processed_at: string`

      Timestamp when this heartbeat was emitted.

      format: date-time

  - `BetaManagedAgentsSpanOutcomeEvaluationEndEvent object`

    Emitted when an outcome evaluation cycle completes. Carries the verdict and aggregate token usage. A verdict of `needs_revision` means another evaluation cycle follows; `satisfied`, `max_iterations_reached`, `failed`, or `interrupted` are terminal — no further evaluation cycles follow.

    - `type: "span.outcome_evaluation_end"`

    - `id: string`

      Unique identifier for this event.

    - `explanation: string`

      Human-readable explanation of the verdict. For `needs_revision`, describes which criteria failed and why.

    - `iteration: number`

      0-indexed revision cycle, matching the corresponding `span.outcome_evaluation_start`.

      format: int32

    - `outcome_evaluation_start_id: string`

      The id of the corresponding `span.outcome_evaluation_start` event.

    - `outcome_id: string`

      The `outc_` ID of the outcome being evaluated.

    - `processed_at: string`

      Timestamp when outcome evaluation ended.

      format: date-time

    - `result: string`

      Evaluation verdict. 'satisfied': criteria met, session goes idle. 'needs_revision': criteria not met, another revision cycle follows. 'max_iterations_reached': evaluation budget exhausted with criteria still unmet — one final acknowledgment turn follows before the session goes idle, but no further evaluation runs. 'failed': grader determined the rubric does not apply to the deliverables. 'interrupted': user sent an interrupt while evaluation was in progress.

    - `usage: BetaManagedAgentsSpanModelUsage`

      Aggregate token usage for this evaluation cycle. Sums across all grader model requests within the cycle.

  - `BetaManagedAgentsStartEvent object`

    Opens a preview of a buffered event. Carries the previewed event's type and id only. Followed by zero or more event_delta events with the same event id, normally concluded by the buffered event carrying that id. If the producing model request ends without that event (an error or interrupt mid-stream), its terminal span.model_request_end closes the preview. Only sent on stream connections that opt in via event_deltas; never appears in event history.

    - `type: "event_start"`

    - `event: BetaManagedAgentsStartEventPreview`

      The previewed event's type and id. The event type determines which delta types the preview's event_delta events carry: agent.message events stream content_delta fragments; agent.thinking previews are start-only — no deltas follow, and the buffered agent.thinking with the same id concludes them.

      - `BetaManagedAgentsAgentMessagePreview object`

        - `type: "agent.message"`

        - `id: string`

          The id the buffered agent.message will carry if it is emitted. Matches the event_id on this preview's event_delta events.

      - `BetaManagedAgentsAgentThinkingPreview object`

        - `type: "agent.thinking"`

        - `id: string`

          The id the buffered agent.thinking will carry if it is emitted. Start-only — no event_delta events follow.

  - `BetaManagedAgentsDeltaEvent object`

    An incremental update to an event that is still being streamed. Deltas are best-effort and may stop early; when the buffered event with id == event_id is produced it carries the complete content. A model request that ends early (an error or interrupt) produces no buffered event — its terminal span.model_request_end closes the preview. Only sent on stream connections that opt in via event_deltas; never appears in event history.

    - `type: "event_delta"`

    - `delta: BetaManagedAgentsDeltaContent`

      One fragment of the previewed event. The delta type is named for the previewed event's field it streams into: agent.message events stream content_delta fragments, each a partial element of the content array.

      - `type: "content_delta"`

      - `content: BetaManagedAgentsTextBlock`

        A partial element of the content array at index, typed like the element itself — the same shape the buffered agent.message carries in content.

      - `index: optional number`

        Which entry in the previewed event's content array this fragment lands in. Insert content as that entry when the index is new; append to the existing entry otherwise.

    - `event_id: string`

      The id of the event being previewed. Matches event.id on the corresponding event_start and the buffered event that reconciles the preview.

## Example

```bash
curl https://bedrock.$AWS_REGION.amazonaws.com/anthropic/v1/sessions/$SESSION_ID/threads/$THREAD_ID/stream \
    -H 'anthropic-version: 2026-10-21' \
    -H 'anthropic-beta: managed-agents-2026-04-01' \
    --aws-sigv4 "aws:amz:$AWS_REGION:bedrock" \
    --user "$AWS_ACCESS_KEY_ID:$AWS_SECRET_ACCESS_KEY" \
    -H "x-amz-security-token: $AWS_SESSION_TOKEN"
```

### Response (200)

```json
{
  "id": "sevt_011CZkZGPp1iBcp4kaQSihUm",
  "content": [
    {
      "text": "Summarize claim 2291.",
      "type": "text"
    }
  ],
  "sent_by": {
    "arn": "arn:aws:iam::111122223333:role/ExampleRole",
    "role_id": "AROAEXAMPLEID",
    "type": "role_actor"
  },
  "type": "user.message",
  "processed_at": "2026-03-15T10:00:00Z"
}
```