---
title: Stream Session Thread Events
url: https://platform.claude.com/docs/en/api/beta/sessions/threads/events/stream
---

# Stream Session Thread Events

See the [Amazon Bedrock version](/docs/en/api/http/beta/bedrock/sessions/threads/events/stream.md) of this page.

**GET** `/v1/sessions/{session_id}/threads/{thread_id}/stream`

Stream Session Thread Events

## Path parameters

- `session_id: string`

- `thread_id: string`

## Query parameters

- `"event_deltas[]": optional array of BetaManagedAgentsDeltaType`

  When set, this connection also receives streaming deltas (`event_start`, `event_delta`) while an event is being produced, before the event itself arrives. Deltas are best-effort; when the final event is produced it carries the complete content. A model request that ends early (an error or interrupt) produces no final event — its terminal `span.model_request_end` closes the preview. Accepts one or more event types to preview and may be repeated: `agent.message` streams `content_delta` fragments; `agent.thinking` is start-only — a signal that the agent has begun extended thinking, concluded by the `agent.thinking` event itself. Only previews of the requested event types are sent.

  - `"agent.message"`

  - `"agent.thinking"`

## Headers

- `"anthropic-version": optional string`

  The version of the Claude API you want to use.

  Read more about versioning and our version history [here](https://platform.claude.com/docs/en/api/versioning?sdk=http).

- `"anthropic-beta": optional array of AnthropicBeta`

  This endpoint is in beta: requests must send `managed-agents-2026-04-01` in this header.

  - `string`

  - `"computer-use-2024-10-22"`

  - `"computer-use-2025-01-24"`

  - `"output-128k-2025-02-19"`

  - `"mcp-client-2025-04-04"`

  - `"mcp-client-2025-11-20"`

  - `"dev-full-thinking-2025-05-14"`

  - `"interleaved-thinking-2025-05-14"`

  - `"code-execution-2025-05-22"`

  - `"context-1m-2025-08-07"`

  - `"context-management-2025-06-27"`

  - `"model-context-window-exceeded-2025-08-26"`

  - `"fast-mode-2026-02-01"`

  - `"output-300k-2026-03-24"`

  - `"user-profiles-2026-03-24"`

  - `"user-profiles-2026-08-18"`

  - `"user-profiles-2026-09-04"`

  - `"advisor-tool-2026-03-01"`

  - `"managed-agents-2026-04-01"`

  - `"dreaming-2026-04-21"`

  - `"thinking-token-count-2026-05-13"`

  - `"server-side-fallback-2026-06-01"`

  - `"server-side-fallback-2026-07-01"`

  - `"fallback-credit-2026-06-01"`

  - `"fallback-credit-2026-07-01"`

  - `"agent-memory-2026-07-22"`

  - `"mid-conversation-tool-changes-2026-07-01"`

  - `"compact-2026-01-12"`

  - `"computer-use-2025-11-24"`

  - `"mcp-tunnels-2026-06-22"`

  - `"structured-outputs-2025-11-13"`

  - `"task-budgets-2026-03-13"`

  - `"thinking-display-updates-2026-08-18"`

  - `"mid-conversation-output-config-2026-07-01"`

  - `"thinking-binding-controls-2026-08-01"`

  - `"mid-conversation-system-clear-at-2026-08-21"`

  - `"compact-2026-09-04"`

  - `"inline-tools-2026-09-15"`

  - `"mcp-client-2026-09-15"`

  - `"ce-plugins-2026-09-01"`

  - `"spend-limit-reads-2026-09-26"`

  - `"telemetry-destinations-2026-08-11"`

  - `"webhooks-2026-10-07"`

  - `"admin-user-sign-out-2026-10-08"`

  - `"message-threads-2026-08-12"`

  - `"analytics-usage-cost-2026-08-24"`

  - `"experimental-claude-tag-2026-10-21"`

  - `"admin-ip-allowlist-2026-10-22"`

  - `"ce-claude-code-managed-settings-2026-10-06"`

  - `"ce-connectors-2026-09-16"`

  - `"ce-project-tags-2026-10-09"`

  - `"efs-2026-10-01"`

  - `"google-managed-data-controls-2026-09-01"`

  - `"mcp-client-2026-11-21"`

  - `"platform-efs-attestation-2026-11-05"`

  - `"resumption-2026-10-08"`

  - `"thinking-display-titles-2026-12-01"`

  - `"user-profiles-billing-2026-10-01"`

- `"anthropic-workspace-id": optional string`

  Optional header to select the Workspace for this request. The value is a Workspace ID (for example, `wrkspc_011CZkZaBF1tNoB5wlCeusgy`).

  Only needed for credentials that can act on more than one Workspace. A credential that belongs to a specific Workspace may omit it; if sent, it must match that Workspace.

## Returns

- `BetaManagedAgentsStreamSessionThreadEvents = BetaManagedAgentsUserMessageEvent or BetaManagedAgentsUserInterruptEvent or BetaManagedAgentsUserToolConfirmationEvent or 41 more`

  Server-sent event in a single thread's stream.

  - `BetaManagedAgentsUserMessageEvent object`

    A user message event in the session conversation.

    - `type: "user.message"`

    - `id: string`

      Unique identifier for this event.

    - `content: array of BetaManagedAgentsTextBlock or BetaManagedAgentsImageBlock or BetaManagedAgentsDocumentBlock or BetaManagedAgentsRedactedBlock`

      Array of content blocks comprising the user message.

      - `BetaManagedAgentsTextBlock object`

        Regular text content.

        - `type: "text"`

        - `text: string`

          The text content.

          minLength: 1

      - `BetaManagedAgentsImageBlock object`

        Image content specified directly as base64 data or as a reference via a URL.

        - `type: "image"`

        - `source: BetaManagedAgentsBase64ImageSource or BetaManagedAgentsURLImageSource or BetaManagedAgentsFileImageSource`

          The source of the image data.

          - `BetaManagedAgentsBase64ImageSource object`

            Base64-encoded image data.

            - `type: "base64"`

            - `data: string`

              Base64-encoded image data.

              minLength: 1

            - `media_type: string`

              MIME type of the image (e.g., "image/png", "image/jpeg", "image/gif", "image/webp").

              minLength: 1

          - `BetaManagedAgentsURLImageSource object`

            Image referenced by URL.

            - `type: "url"`

            - `url: string`

              URL of the image to fetch.

              minLength: 1

          - `BetaManagedAgentsFileImageSource object`

            Image referenced by file ID.

            - `type: "file"`

            - `file_id: string`

              ID of a previously uploaded file.

              minLength: 1

      - `BetaManagedAgentsDocumentBlock object`

        Document content, either specified directly as base64 data, as text, or as a reference via a URL.

        - `type: "document"`

        - `source: BetaManagedAgentsBase64DocumentSource or BetaManagedAgentsPlainTextDocumentSource or BetaManagedAgentsURLDocumentSource or BetaManagedAgentsFileDocumentSource`

          The source of the document data.

          - `BetaManagedAgentsBase64DocumentSource object`

            Base64-encoded document data.

            - `type: "base64"`

            - `data: string`

              Base64-encoded document data.

              minLength: 1

            - `media_type: string`

              MIME type of the document (e.g., "application/pdf").

              minLength: 1

          - `BetaManagedAgentsPlainTextDocumentSource object`

            Plain text document content.

            - `type: "text"`

            - `data: string`

              The plain text content.

              minLength: 1

            - `media_type: "text/plain"`

              MIME type of the text content. Must be "text/plain".

          - `BetaManagedAgentsURLDocumentSource object`

            Document referenced by URL.

            - `type: "url"`

            - `url: string`

              URL of the document to fetch.

              minLength: 1

          - `BetaManagedAgentsFileDocumentSource object`

            Document referenced by file ID.

            - `type: "file"`

            - `file_id: string`

              ID of a previously uploaded file.

              minLength: 1

        - `context: optional string or null`

          Additional context about the document for the model.

        - `title: optional string or null`

          The title of the document.

      - `BetaManagedAgentsRedactedBlock object`

        Placeholder for content withheld by Anthropic model policy.

        - `type: "redacted"`

    - `processed_at: optional string or null`

      Timestamp when the agent finished processing this message.

      format: date-time

  - `BetaManagedAgentsUserInterruptEvent object`

    An interrupt event that pauses agent execution and returns control to the user.

    - `type: "user.interrupt"`

    - `id: string`

      Unique identifier for this event.

    - `processed_at: optional string or null`

      Timestamp when the interrupt was processed.

      format: date-time

    - `session_thread_id: optional string or null`

      If absent, interrupts every non-archived thread in a multiagent session (or the primary alone in a single-agent session). If present, interrupts only the named thread.

  - `BetaManagedAgentsUserToolConfirmationEvent object`

    A tool confirmation event that approves or denies a pending tool execution.

    - `type: "user.tool_confirmation"`

    - `id: string`

      Unique identifier for this event.

    - `result: "allow" or "deny"`

      The confirmation result: 'allow' or 'deny'.

      - `"allow"`

      - `"deny"`

    - `tool_use_id: string`

      The id of the `agent.tool_use`, `agent.mcp_tool_use` or `agent.custom_tool_use` event this confirmation answers. That event has `evaluated_permission` `ask`. A `session.status_idle` [event's](https://platform.claude.com/docs/en/api/beta/sessions/events/list?sdk=http#beta_managed_agents_session_requires_action.event_ids) `stop_reason.event_ids` field can also list the id, but that event can come much later, or never.

    - `deny_message: optional string or null`

      Optional message providing context for a 'deny' decision. Only allowed when result is 'deny'.

      maxLength: 10000

    - `processed_at: optional string or null`

      Timestamp when the confirmation was processed.

      format: date-time

    - `session_thread_id: optional string or null`

      Set by the server to the subagent thread this confirmation was routed to. Omitted when it was routed to the primary thread.

  - `BetaManagedAgentsUserCustomToolResultEvent object`

    Event sent by the client providing the result of a custom tool execution.

    - `type: "user.custom_tool_result"`

    - `id: string`

      Unique identifier for this event.

    - `custom_tool_use_id: string`

      The id of the `agent.custom_tool_use` event this result corresponds to. A `session.status_idle` [event's](https://platform.claude.com/docs/en/api/beta/sessions/events/list?sdk=http#beta_managed_agents_session_requires_action.event_ids) `stop_reason.event_ids` field can also list the id, but that event can come much later, or never.

    - `content: optional array of BetaManagedAgentsTextBlock or BetaManagedAgentsImageBlock or BetaManagedAgentsDocumentBlock or BetaManagedAgentsSearchResultBlock`

      The result content returned by the tool.

      - `BetaManagedAgentsTextBlock object`

        Regular text content.

      - `BetaManagedAgentsImageBlock object`

        Image content specified directly as base64 data or as a reference via a URL.

      - `BetaManagedAgentsDocumentBlock object`

        Document content, either specified directly as base64 data, as text, or as a reference via a URL.

      - `BetaManagedAgentsSearchResultBlock object`

        A block containing a web search result.

        - `type: "search_result"`

        - `citations: BetaManagedAgentsSearchResultCitations`

          Citation settings for this search result.

          - `enabled: boolean`

            Whether citations are enabled for this search result.

        - `content: array of BetaManagedAgentsSearchResultContent`

          Array of text content blocks from the search result.

          - `type: "text"`

          - `text: string`

            The text content.

            minLength: 1

        - `source: string`

          The URL source of the search result.

          minLength: 1

        - `title: string`

          The title of the search result.

          minLength: 1

    - `is_error: optional boolean or null`

      Whether the tool execution resulted in an error.

    - `processed_at: optional string or null`

      Timestamp when this result was processed.

      format: date-time

    - `session_thread_id: optional string or null`

      Set by the server to the subagent thread this result was routed to. Omitted when it was routed to the primary thread.

  - `BetaManagedAgentsAgentCustomToolUseEvent object`

    Event emitted when the agent calls a custom tool. When `evaluated_permission` is present, act on it as soon as this event arrives, without waiting for `session.status_idle`: on `allow`, run the tool and send `user.custom_tool_result`; on `ask`, send `user.tool_confirmation`; on `deny`, do not run the tool. The session stays `running` while it has other work to do, so an idle event for this call can come much later, or never. When `evaluated_permission` is absent, no decision is shown and the server may have refused the call: run it only once a `session.status_idle` lists its id in `stop_reason.event_ids`, even if that takes a long time or never happens. In either case, the server can close a call before the client answers it, for example at an interrupt: a result for this event's id that the client did not send then appears on the thread that made the call. The call is then over: do not start the tool, stop it if it is running, and send nothing more for this id.

    - `type: "agent.custom_tool_use"`

    - `id: string`

      Unique identifier for this event.

    - `input: map[unknown]`

      Input parameters for the tool call.

    - `name: string`

      Name of the custom tool being called.

    - `processed_at: string`

      Timestamp when this tool use was processed.

      format: date-time

    - `evaluated_permission: optional BetaManagedAgentsAgentEvaluatedPermission`

      The server's permission decision for this call. allow: the call waits for the client to run the tool and send `user.custom_tool_result`. ask: the call waits for a `user.tool_confirmation` naming this event's id; if the client allows the call, it then runs the tool and sends `user.custom_tool_result` for the same id, and no new `agent.custom_tool_use` event comes for it. deny: the call is not for the client to run; the server closes it with an error result itself, and any result the client sends for this id has no effect. Can be absent, for example on events recorded before custom tools carried a permission policy. An absent value is not a decision, and the server may have refused the call: run such a call only once a `session.status_idle` lists its id in `stop_reason.event_ids`. If `evaluated_permission` is present, do not wait for an idle event.

      - `"allow"`

      - `"ask"`

      - `"deny"`

    - `evaluation: optional BetaManagedAgentsAgentToolEvaluation`

      Which resolved permission_policy produced evaluated_permission: always_allow, always_ask, or auto (with the server's per-invocation judgement). Absent when evaluated_permission is absent, and when the server refused the call before any policy applied (for example, the tool was removed from the session); such a refusal has evaluated_permission deny.

      - `BetaManagedAgentsAgentToolEvaluationAlwaysAllow object`

        The resolved permission_policy was always_allow; accompanies evaluated_permission "allow".

        - `type: "always_allow"`

      - `BetaManagedAgentsAgentToolEvaluationAlwaysAsk object`

        The resolved permission_policy was always_ask; accompanies evaluated_permission "ask".

        - `type: "always_ask"`

      - `BetaManagedAgentsAgentToolEvaluationAuto object`

        The resolved permission_policy was auto: the server judged this invocation individually.

        - `type: "auto"`

        - `evaluated_permission: BetaManagedAgentsAgentAutoEvaluatedPermission`

          The server's judgement for this invocation.

          - `BetaManagedAgentsAgentAutoEvaluatedPermissionAllow object`

            The server judged the invocation safe to execute without client approval.

            - `type: "allow"`

          - `BetaManagedAgentsAgentAutoEvaluatedPermissionAsk object`

            The server reached no judgement; the invocation is held for client approval.

            - `type: "ask"`

            - `reason_code: string`

              The judgement's grounds in registry-bound terms, for client branching and audit rather than end-user display. Open registry; currently "indeterminate" (no judgement was reached). Clients must tolerate values outside this set.

              maxLength: 64

          - `BetaManagedAgentsAgentAutoEvaluatedPermissionDeny object`

            The server judged the invocation high-risk, or reached no judgement and did not hold it for client approval (for example, because the organization is out of credits or has reached a spend limit): it is not executed, and an error tool result is appended in its place.

            - `type: "deny"`

            - `reason_code: string`

              The judgement's grounds in registry-bound terms. Open registry; currently "high_risk" (judged high-risk; the call does not run) and "indeterminate" (no judgement was reached; the call does not run). Clients must tolerate values outside this set.

              maxLength: 64

    - `session_thread_id: optional string or null`

      When set, this event was cross-posted from a subagent's thread to surface its custom tool use on the primary thread's stream. Empty on the thread's own events. Informational only: the server routes the matching `user.custom_tool_result` by `custom_tool_use_id`, so clients do not send it back.

  - `BetaManagedAgentsAgentMessageEvent object`

    An agent response event in the session conversation.

    - `type: "agent.message"`

    - `id: string`

      Unique identifier for this event.

    - `content: array of BetaManagedAgentsTextBlock or BetaManagedAgentsRedactedBlock`

      Array of text blocks comprising the agent response.

      - `BetaManagedAgentsTextBlock object`

        Regular text content.

      - `BetaManagedAgentsRedactedBlock object`

        Placeholder for content withheld by Anthropic model policy.

    - `processed_at: string`

      Timestamp when this response was generated.

      format: date-time

  - `BetaManagedAgentsAgentThinkingEvent object`

    Indicates the agent is making forward progress via extended thinking. A progress signal, not a content carrier.

    - `type: "agent.thinking"`

    - `id: string`

      Unique identifier for this event.

    - `processed_at: string`

      Timestamp when this thinking was produced.

      format: date-time

  - `BetaManagedAgentsAgentMCPToolUseEvent object`

    Event emitted when the agent invokes a tool provided by an MCP server.

    - `type: "agent.mcp_tool_use"`

    - `id: string`

      Unique identifier for this event.

    - `input: map[unknown]`

      Input parameters for the tool call.

    - `mcp_server_name: string`

      Name of the MCP server providing the tool.

    - `name: string`

      Name of the MCP tool being used.

    - `processed_at: string`

      Timestamp when this event was processed.

      format: date-time

    - `evaluated_permission: optional BetaManagedAgentsAgentEvaluatedPermission`

      The evaluated permission policy for this tool invocation.

    - `evaluation: optional BetaManagedAgentsAgentToolEvaluation`

      Which resolved permission_policy produced evaluated_permission: always_allow, always_ask, or auto (with the server's per-invocation judgement). Absent only when the server refused the call before any policy applied (for example, the named tool is not enabled in the session); such a refusal has evaluated_permission deny. An event recorded before this field existed reads as the arm its evaluated_permission implies (always_allow for allow, always_ask for ask).

    - `session_thread_id: optional string or null`

      When set, this event was cross-posted from a subagent's thread to surface its permission request on the primary thread's stream. Empty on the thread's own events. Informational only: the server routes the matching `user.tool_confirmation` by `tool_use_id`, so clients do not send it back.

  - `BetaManagedAgentsAgentMCPToolResultEvent object`

    Event representing the result of an MCP tool execution.

    - `type: "agent.mcp_tool_result"`

    - `id: string`

      Unique identifier for this event.

    - `mcp_tool_use_id: string`

      The id of the `agent.mcp_tool_use` event this result corresponds to.

    - `processed_at: string`

      Timestamp when this event was processed.

      format: date-time

    - `content: optional array of BetaManagedAgentsTextBlock or BetaManagedAgentsImageBlock or BetaManagedAgentsDocumentBlock or BetaManagedAgentsSearchResultBlock`

      The result content returned by the tool.

      - `BetaManagedAgentsTextBlock object`

        Regular text content.

      - `BetaManagedAgentsImageBlock object`

        Image content specified directly as base64 data or as a reference via a URL.

      - `BetaManagedAgentsDocumentBlock object`

        Document content, either specified directly as base64 data, as text, or as a reference via a URL.

      - `BetaManagedAgentsSearchResultBlock object`

        A block containing a web search result.

    - `is_error: optional boolean or null`

      Whether the tool execution resulted in an error.

  - `BetaManagedAgentsAgentToolUseEvent object`

    Event emitted when the agent invokes a built-in agent tool.

    - `type: "agent.tool_use"`

    - `id: string`

      Unique identifier for this event.

    - `input: map[unknown]`

      Input parameters for the tool call.

    - `name: string`

      Name of the agent tool being used.

    - `processed_at: string`

      Timestamp when this event was processed.

      format: date-time

    - `evaluated_permission: optional BetaManagedAgentsAgentEvaluatedPermission`

      The evaluated permission policy for this tool invocation.

    - `evaluation: optional BetaManagedAgentsAgentToolEvaluation`

      Which resolved permission_policy produced evaluated_permission: always_allow, always_ask, or auto (with the server's per-invocation judgement). Absent only when the server refused the call before any policy applied (for example, the named tool is not enabled in the session); such a refusal has evaluated_permission deny. An event recorded before this field existed reads as the arm its evaluated_permission implies (always_allow for allow, always_ask for ask).

    - `session_thread_id: optional string or null`

      When set, this event was cross-posted from a subagent's thread to surface its permission request on the primary thread's stream. Empty on the thread's own events. Informational only: the server routes the matching `user.tool_confirmation` or `user.tool_result` by `tool_use_id`, so clients do not send it back.

  - `BetaManagedAgentsAgentToolResultEvent object`

    Event representing the result of an agent tool execution.

    - `type: "agent.tool_result"`

    - `id: string`

      Unique identifier for this event.

    - `processed_at: string`

      Timestamp when this event was processed.

      format: date-time

    - `tool_use_id: string`

      The id of the `agent.tool_use` event this result corresponds to.

    - `content: optional array of BetaManagedAgentsTextBlock or BetaManagedAgentsImageBlock or BetaManagedAgentsDocumentBlock or BetaManagedAgentsSearchResultBlock`

      The result content returned by the tool.

      - `BetaManagedAgentsTextBlock object`

        Regular text content.

      - `BetaManagedAgentsImageBlock object`

        Image content specified directly as base64 data or as a reference via a URL.

      - `BetaManagedAgentsDocumentBlock object`

        Document content, either specified directly as base64 data, as text, or as a reference via a URL.

      - `BetaManagedAgentsSearchResultBlock object`

        A block containing a web search result.

    - `is_error: optional boolean or null`

      Whether the tool execution resulted in an error.

  - `BetaManagedAgentsAgentThreadMessageReceivedEvent object`

    Delivery event written to the target thread's input stream when an agent-to-agent message arrives.

    - `type: "agent.thread_message_received"`

    - `id: string`

      Unique identifier for this event.

    - `content: array of BetaManagedAgentsTextBlock or BetaManagedAgentsImageBlock or BetaManagedAgentsDocumentBlock or BetaManagedAgentsRedactedBlock`

      Message content blocks.

      - `BetaManagedAgentsTextBlock object`

        Regular text content.

      - `BetaManagedAgentsImageBlock object`

        Image content specified directly as base64 data or as a reference via a URL.

      - `BetaManagedAgentsDocumentBlock object`

        Document content, either specified directly as base64 data, as text, or as a reference via a URL.

      - `BetaManagedAgentsRedactedBlock object`

        Placeholder for content withheld by Anthropic model policy.

    - `from_session_thread_id: string`

      Public `sthr_` ID of the thread that sent the message.

    - `processed_at: string`

      Timestamp when the message was received.

      format: date-time

    - `from_agent_name: optional string or null`

      Name of the callable agent this message came from. Absent when received from the primary agent.

  - `BetaManagedAgentsAgentThreadMessageSentEvent object`

    Observability event emitted to the sender's output stream when an agent-to-agent message is sent.

    - `type: "agent.thread_message_sent"`

    - `id: string`

      Unique identifier for this event.

    - `content: array of BetaManagedAgentsTextBlock or BetaManagedAgentsImageBlock or BetaManagedAgentsDocumentBlock or BetaManagedAgentsRedactedBlock`

      Message content blocks.

      - `BetaManagedAgentsTextBlock object`

        Regular text content.

      - `BetaManagedAgentsImageBlock object`

        Image content specified directly as base64 data or as a reference via a URL.

      - `BetaManagedAgentsDocumentBlock object`

        Document content, either specified directly as base64 data, as text, or as a reference via a URL.

      - `BetaManagedAgentsRedactedBlock object`

        Placeholder for content withheld by Anthropic model policy.

    - `processed_at: string`

      Timestamp when the message was sent.

      format: date-time

    - `to_session_thread_id: string`

      Public `sthr_` ID of the thread the message was sent to.

    - `to_agent_name: optional string or null`

      Name of the callable agent this message was sent to. Absent when sent to the primary agent.

  - `BetaManagedAgentsAgentThreadContextCompactedEvent object`

    Indicates that context compaction (summarization) occurred during the session.

    - `type: "agent.thread_context_compacted"`

    - `id: string`

      Unique identifier for this event.

    - `processed_at: string`

      Timestamp when compaction was processed.

      format: date-time

  - `BetaManagedAgentsSessionErrorEvent object`

    An error event indicating a problem occurred during session execution.

    - `type: "session.error"`

    - `id: string`

      Unique identifier for this event.

    - `error: BetaManagedAgentsUnknownErrorObject or BetaManagedAgentsModelOverloadedErrorObject or BetaManagedAgentsModelRateLimitedErrorObject or 17 more`

      - `BetaManagedAgentsUnknownErrorObject object`

        An unknown or unexpected error occurred during session execution. A fallback variant; clients that don't recognize a new error code can match on `retry_status` and `message` alone.

        - `type: "unknown_error"`

        - `message: string`

          Human-readable error description.

        - `retry_status: BetaManagedAgentsRetryStatusRetrying or BetaManagedAgentsRetryStatusExhausted or BetaManagedAgentsRetryStatusTerminal`

          What the client should do next.

          - `BetaManagedAgentsRetryStatusRetrying object`

            The server is retrying automatically. Client should wait; the same error type may fire again as retrying, then once as exhausted when the retry budget runs out.

            - `type: "retrying"`

          - `BetaManagedAgentsRetryStatusExhausted object`

            This turn is dead and the session returns to idle. Client may send a new prompt. User messages that the agent has not yet read stay queued for a later turn. If the session has `async_tools` enabled, it can stay `running` with no time limit. The client can send a new prompt before it goes idle, which can end open tool calls. It can also go idle with `requires_action` if a tool call still waits on the client.

            - `type: "exhausted"`

          - `BetaManagedAgentsRetryStatusTerminal object`

            The session encountered a terminal error and will transition to `terminated` state.

            - `type: "terminal"`

      - `BetaManagedAgentsModelOverloadedErrorObject object`

        The model is currently overloaded. Emitted after automatic retries are exhausted.

        - `type: "model_overloaded_error"`

        - `message: string`

          Human-readable error description.

        - `retry_status: BetaManagedAgentsRetryStatusRetrying or BetaManagedAgentsRetryStatusExhausted or BetaManagedAgentsRetryStatusTerminal`

          What the client should do next.

          - `BetaManagedAgentsRetryStatusRetrying object`

            The server is retrying automatically. Client should wait; the same error type may fire again as retrying, then once as exhausted when the retry budget runs out.

          - `BetaManagedAgentsRetryStatusExhausted object`

            This turn is dead and the session returns to idle. Client may send a new prompt. User messages that the agent has not yet read stay queued for a later turn. If the session has `async_tools` enabled, it can stay `running` with no time limit. The client can send a new prompt before it goes idle, which can end open tool calls. It can also go idle with `requires_action` if a tool call still waits on the client.

          - `BetaManagedAgentsRetryStatusTerminal object`

            The session encountered a terminal error and will transition to `terminated` state.

      - `BetaManagedAgentsModelRateLimitedErrorObject object`

        The model request was rate-limited.

        - `type: "model_rate_limited_error"`

        - `message: string`

          Human-readable error description.

        - `retry_status: BetaManagedAgentsRetryStatusRetrying or BetaManagedAgentsRetryStatusExhausted or BetaManagedAgentsRetryStatusTerminal`

          What the client should do next.

          - `BetaManagedAgentsRetryStatusRetrying object`

            The server is retrying automatically. Client should wait; the same error type may fire again as retrying, then once as exhausted when the retry budget runs out.

          - `BetaManagedAgentsRetryStatusExhausted object`

            This turn is dead and the session returns to idle. Client may send a new prompt. User messages that the agent has not yet read stay queued for a later turn. If the session has `async_tools` enabled, it can stay `running` with no time limit. The client can send a new prompt before it goes idle, which can end open tool calls. It can also go idle with `requires_action` if a tool call still waits on the client.

          - `BetaManagedAgentsRetryStatusTerminal object`

            The session encountered a terminal error and will transition to `terminated` state.

      - `BetaManagedAgentsModelRequestFailedErrorObject object`

        A model request failed for a reason other than overload or rate-limiting.

        - `type: "model_request_failed_error"`

        - `message: string`

          Human-readable error description.

        - `retry_status: BetaManagedAgentsRetryStatusRetrying or BetaManagedAgentsRetryStatusExhausted or BetaManagedAgentsRetryStatusTerminal`

          What the client should do next.

          - `BetaManagedAgentsRetryStatusRetrying object`

            The server is retrying automatically. Client should wait; the same error type may fire again as retrying, then once as exhausted when the retry budget runs out.

          - `BetaManagedAgentsRetryStatusExhausted object`

            This turn is dead and the session returns to idle. Client may send a new prompt. User messages that the agent has not yet read stay queued for a later turn. If the session has `async_tools` enabled, it can stay `running` with no time limit. The client can send a new prompt before it goes idle, which can end open tool calls. It can also go idle with `requires_action` if a tool call still waits on the client.

          - `BetaManagedAgentsRetryStatusTerminal object`

            The session encountered a terminal error and will transition to `terminated` state.

      - `BetaManagedAgentsMCPConnectionFailedErrorObject object`

        Failed to connect to an MCP server.

        - `type: "mcp_connection_failed_error"`

        - `mcp_server_name: string`

          Name of the MCP server that failed to connect.

        - `message: string`

          Human-readable error description.

        - `retry_status: BetaManagedAgentsRetryStatusRetrying or BetaManagedAgentsRetryStatusExhausted or BetaManagedAgentsRetryStatusTerminal`

          What the client should do next.

          - `BetaManagedAgentsRetryStatusRetrying object`

            The server is retrying automatically. Client should wait; the same error type may fire again as retrying, then once as exhausted when the retry budget runs out.

          - `BetaManagedAgentsRetryStatusExhausted object`

            This turn is dead and the session returns to idle. Client may send a new prompt. User messages that the agent has not yet read stay queued for a later turn. If the session has `async_tools` enabled, it can stay `running` with no time limit. The client can send a new prompt before it goes idle, which can end open tool calls. It can also go idle with `requires_action` if a tool call still waits on the client.

          - `BetaManagedAgentsRetryStatusTerminal object`

            The session encountered a terminal error and will transition to `terminated` state.

      - `BetaManagedAgentsMCPAuthenticationFailedErrorObject object`

        Authentication to an MCP server failed.

        - `type: "mcp_authentication_failed_error"`

        - `mcp_server_name: string`

          Name of the MCP server that failed authentication.

        - `message: string`

          Human-readable error description.

        - `retry_status: BetaManagedAgentsRetryStatusRetrying or BetaManagedAgentsRetryStatusExhausted or BetaManagedAgentsRetryStatusTerminal`

          What the client should do next.

          - `BetaManagedAgentsRetryStatusRetrying object`

            The server is retrying automatically. Client should wait; the same error type may fire again as retrying, then once as exhausted when the retry budget runs out.

          - `BetaManagedAgentsRetryStatusExhausted object`

            This turn is dead and the session returns to idle. Client may send a new prompt. User messages that the agent has not yet read stay queued for a later turn. If the session has `async_tools` enabled, it can stay `running` with no time limit. The client can send a new prompt before it goes idle, which can end open tool calls. It can also go idle with `requires_action` if a tool call still waits on the client.

          - `BetaManagedAgentsRetryStatusTerminal object`

            The session encountered a terminal error and will transition to `terminated` state.

      - `BetaManagedAgentsBillingErrorObject object`

        The caller's organization or workspace cannot make model requests — out of credits or spend limit reached. Retrying with the same credentials will not succeed; the caller must resolve the billing state.

        - `type: "billing_error"`

        - `message: string`

          Human-readable error description.

        - `retry_status: BetaManagedAgentsRetryStatusRetrying or BetaManagedAgentsRetryStatusExhausted or BetaManagedAgentsRetryStatusTerminal`

          What the client should do next.

          - `BetaManagedAgentsRetryStatusRetrying object`

            The server is retrying automatically. Client should wait; the same error type may fire again as retrying, then once as exhausted when the retry budget runs out.

          - `BetaManagedAgentsRetryStatusExhausted object`

            This turn is dead and the session returns to idle. Client may send a new prompt. User messages that the agent has not yet read stay queued for a later turn. If the session has `async_tools` enabled, it can stay `running` with no time limit. The client can send a new prompt before it goes idle, which can end open tool calls. It can also go idle with `requires_action` if a tool call still waits on the client.

          - `BetaManagedAgentsRetryStatusTerminal object`

            The session encountered a terminal error and will transition to `terminated` state.

      - `BetaManagedAgentsCredentialHostUnreachableErrorObject object`

        An `environment_variable` credential's `auth.networking.allowed_hosts` includes a host the environment's network policy does not permit.

        - `type: "credential_host_unreachable_error"`

        - `credential_id: string`

          ID of the affected credential.

        - `message: string`

          Human-readable error description.

        - `retry_status: BetaManagedAgentsRetryStatusRetrying or BetaManagedAgentsRetryStatusExhausted or BetaManagedAgentsRetryStatusTerminal`

          What the client should do next.

          - `BetaManagedAgentsRetryStatusRetrying object`

            The server is retrying automatically. Client should wait; the same error type may fire again as retrying, then once as exhausted when the retry budget runs out.

          - `BetaManagedAgentsRetryStatusExhausted object`

            This turn is dead and the session returns to idle. Client may send a new prompt. User messages that the agent has not yet read stay queued for a later turn. If the session has `async_tools` enabled, it can stay `running` with no time limit. The client can send a new prompt before it goes idle, which can end open tool calls. It can also go idle with `requires_action` if a tool call still waits on the client.

          - `BetaManagedAgentsRetryStatusTerminal object`

            The session encountered a terminal error and will transition to `terminated` state.

        - `vault_id: string`

          ID of the vault containing the affected credential.

      - `BetaManagedAgentsToolUseLimitReachedErrorObject object`

        The turn stopped at one of two limits on tool use, not because a request failed. One limit is on tool-use rounds (one model response that calls tools, plus running those tools, is one round). The other is on model responses in a row that each request a single tool call and are cut off by the model's output or context limit before the call is complete. None of those calls runs. `message` states the limit that applied. The thread goes idle with `stop_reason: retries_exhausted` (a child thread then terminates); the next `user.message` starts a new turn. If the session has `async_tools` enabled, the thread can stay `running` first. It can also go idle with `requires_action`, without terminating, if a tool call still waits on the client.

        - `type: "tool_use_limit_reached_error"`

        - `message: string`

          Human-readable error description.

        - `retry_status: BetaManagedAgentsRetryStatusRetrying or BetaManagedAgentsRetryStatusExhausted or BetaManagedAgentsRetryStatusTerminal`

          What the client should do next.

          - `BetaManagedAgentsRetryStatusRetrying object`

            The server is retrying automatically. Client should wait; the same error type may fire again as retrying, then once as exhausted when the retry budget runs out.

          - `BetaManagedAgentsRetryStatusExhausted object`

            This turn is dead and the session returns to idle. Client may send a new prompt. User messages that the agent has not yet read stay queued for a later turn. If the session has `async_tools` enabled, it can stay `running` with no time limit. The client can send a new prompt before it goes idle, which can end open tool calls. It can also go idle with `requires_action` if a tool call still waits on the client.

          - `BetaManagedAgentsRetryStatusTerminal object`

            The session encountered a terminal error and will transition to `terminated` state.

      - `BetaManagedAgentsCompactionLimitReachedErrorObject object`

        The turn stopped because the context was compacted the maximum number of times in a row without the model producing a message or a tool call, not because a request failed. The thread goes idle with `stop_reason: retries_exhausted` (a child thread then terminates); the next `user.message` starts a new turn. If the session has `async_tools` enabled, the thread can stay `running` first. It can also go idle with `requires_action`, without terminating, if a tool call still waits on the client.

        - `type: "compaction_limit_reached_error"`

        - `message: string`

          Human-readable error description.

        - `retry_status: BetaManagedAgentsRetryStatusRetrying or BetaManagedAgentsRetryStatusExhausted or BetaManagedAgentsRetryStatusTerminal`

          What the client should do next.

          - `BetaManagedAgentsRetryStatusRetrying object`

            The server is retrying automatically. Client should wait; the same error type may fire again as retrying, then once as exhausted when the retry budget runs out.

          - `BetaManagedAgentsRetryStatusExhausted object`

            This turn is dead and the session returns to idle. Client may send a new prompt. User messages that the agent has not yet read stay queued for a later turn. If the session has `async_tools` enabled, it can stay `running` with no time limit. The client can send a new prompt before it goes idle, which can end open tool calls. It can also go idle with `requires_action` if a tool call still waits on the client.

          - `BetaManagedAgentsRetryStatusTerminal object`

            The session encountered a terminal error and will transition to `terminated` state.

      - `BetaManagedAgentsRepositoryAuthenticationErrorObject object`

        The repository host rejected the credentials, or required credentials and received none.

        - `type: "repository_authentication_error"`

        - `message: string`

          Human-readable error description.

        - `repository_url: string or null`

          URL of the repository that could not be cloned. Null when it could not be identified.

        - `retry_status: BetaManagedAgentsRetryStatusRetrying or BetaManagedAgentsRetryStatusExhausted or BetaManagedAgentsRetryStatusTerminal`

          What the client should do next. Always `retrying`: the session keeps running without the repository.

          - `BetaManagedAgentsRetryStatusRetrying object`

            The server is retrying automatically. Client should wait; the same error type may fire again as retrying, then once as exhausted when the retry budget runs out.

          - `BetaManagedAgentsRetryStatusExhausted object`

            This turn is dead and the session returns to idle. Client may send a new prompt. User messages that the agent has not yet read stay queued for a later turn. If the session has `async_tools` enabled, it can stay `running` with no time limit. The client can send a new prompt before it goes idle, which can end open tool calls. It can also go idle with `requires_action` if a tool call still waits on the client.

          - `BetaManagedAgentsRetryStatusTerminal object`

            The session encountered a terminal error and will transition to `terminated` state.

      - `BetaManagedAgentsRepositoryForbiddenErrorObject object`

        The repository host refused access to the repository.

        - `type: "repository_forbidden_error"`

        - `message: string`

          Human-readable error description.

        - `repository_url: string or null`

          URL of the repository that could not be cloned. Null when it could not be identified.

        - `retry_status: BetaManagedAgentsRetryStatusRetrying or BetaManagedAgentsRetryStatusExhausted or BetaManagedAgentsRetryStatusTerminal`

          What the client should do next. Always `retrying`: the session keeps running without the repository.

          - `BetaManagedAgentsRetryStatusRetrying object`

            The server is retrying automatically. Client should wait; the same error type may fire again as retrying, then once as exhausted when the retry budget runs out.

          - `BetaManagedAgentsRetryStatusExhausted object`

            This turn is dead and the session returns to idle. Client may send a new prompt. User messages that the agent has not yet read stay queued for a later turn. If the session has `async_tools` enabled, it can stay `running` with no time limit. The client can send a new prompt before it goes idle, which can end open tool calls. It can also go idle with `requires_action` if a tool call still waits on the client.

          - `BetaManagedAgentsRetryStatusTerminal object`

            The session encountered a terminal error and will transition to `terminated` state.

      - `BetaManagedAgentsRepositoryNotFoundErrorObject object`

        The repository host reported the repository as not found.

        - `type: "repository_not_found_error"`

        - `message: string`

          Human-readable error description.

        - `repository_url: string or null`

          URL of the repository that could not be cloned. Null when it could not be identified.

        - `retry_status: BetaManagedAgentsRetryStatusRetrying or BetaManagedAgentsRetryStatusExhausted or BetaManagedAgentsRetryStatusTerminal`

          What the client should do next. Always `retrying`: the session keeps running without the repository.

          - `BetaManagedAgentsRetryStatusRetrying object`

            The server is retrying automatically. Client should wait; the same error type may fire again as retrying, then once as exhausted when the retry budget runs out.

          - `BetaManagedAgentsRetryStatusExhausted object`

            This turn is dead and the session returns to idle. Client may send a new prompt. User messages that the agent has not yet read stay queued for a later turn. If the session has `async_tools` enabled, it can stay `running` with no time limit. The client can send a new prompt before it goes idle, which can end open tool calls. It can also go idle with `requires_action` if a tool call still waits on the client.

          - `BetaManagedAgentsRetryStatusTerminal object`

            The session encountered a terminal error and will transition to `terminated` state.

      - `BetaManagedAgentsRepositoryCheckoutErrorObject object`

        The requested branch or commit does not exist in the repository.

        - `type: "repository_checkout_error"`

        - `message: string`

          Human-readable error description.

        - `repository_url: string or null`

          URL of the repository that could not be cloned. Null when it could not be identified.

        - `retry_status: BetaManagedAgentsRetryStatusRetrying or BetaManagedAgentsRetryStatusExhausted or BetaManagedAgentsRetryStatusTerminal`

          What the client should do next. Always `retrying`: the session keeps running without the repository.

          - `BetaManagedAgentsRetryStatusRetrying object`

            The server is retrying automatically. Client should wait; the same error type may fire again as retrying, then once as exhausted when the retry budget runs out.

          - `BetaManagedAgentsRetryStatusExhausted object`

            This turn is dead and the session returns to idle. Client may send a new prompt. User messages that the agent has not yet read stay queued for a later turn. If the session has `async_tools` enabled, it can stay `running` with no time limit. The client can send a new prompt before it goes idle, which can end open tool calls. It can also go idle with `requires_action` if a tool call still waits on the client.

          - `BetaManagedAgentsRetryStatusTerminal object`

            The session encountered a terminal error and will transition to `terminated` state.

      - `BetaManagedAgentsRepositoryCloneErrorObject object`

        The repository could not be cloned.

        - `type: "repository_clone_error"`

        - `message: string`

          Human-readable error description.

        - `repository_url: string or null`

          URL of the repository that could not be cloned. Null when it could not be identified.

        - `retry_status: BetaManagedAgentsRetryStatusRetrying or BetaManagedAgentsRetryStatusExhausted or BetaManagedAgentsRetryStatusTerminal`

          What the client should do next. Always `retrying`: the session keeps running without the repository.

          - `BetaManagedAgentsRetryStatusRetrying object`

            The server is retrying automatically. Client should wait; the same error type may fire again as retrying, then once as exhausted when the retry budget runs out.

          - `BetaManagedAgentsRetryStatusExhausted object`

            This turn is dead and the session returns to idle. Client may send a new prompt. User messages that the agent has not yet read stay queued for a later turn. If the session has `async_tools` enabled, it can stay `running` with no time limit. The client can send a new prompt before it goes idle, which can end open tool calls. It can also go idle with `requires_action` if a tool call still waits on the client.

          - `BetaManagedAgentsRetryStatusTerminal object`

            The session encountered a terminal error and will transition to `terminated` state.

      - `BetaManagedAgentsMediaDownloadFailedErrorObject object`

        The agent went on without an image or document, because its URL could not be downloaded.

        - `type: "media_download_failed_error"`

        - `content_index: number or null`

          The block's zero-based position in that event's `content`. Null when the position is not known.

          format: int32

        - `event_id: string or null`

          The `id` of the event whose `content` holds the block. Null when the event is not known.

        - `message: string`

          Human-readable error description.

        - `retry_status: BetaManagedAgentsRetryStatusRetrying or BetaManagedAgentsRetryStatusExhausted or BetaManagedAgentsRetryStatusTerminal`

          What the client should do next. Always `retrying`: the session keeps running without the content block.

          - `BetaManagedAgentsRetryStatusRetrying object`

            The server is retrying automatically. Client should wait; the same error type may fire again as retrying, then once as exhausted when the retry budget runs out.

          - `BetaManagedAgentsRetryStatusExhausted object`

            This turn is dead and the session returns to idle. Client may send a new prompt. User messages that the agent has not yet read stay queued for a later turn. If the session has `async_tools` enabled, it can stay `running` with no time limit. The client can send a new prompt before it goes idle, which can end open tool calls. It can also go idle with `requires_action` if a tool call still waits on the client.

          - `BetaManagedAgentsRetryStatusTerminal object`

            The session encountered a terminal error and will transition to `terminated` state.

      - `BetaManagedAgentsMediaProcessingFailedErrorObject object`

        The agent went on without an image or document, because its content could not be read.

        - `type: "media_processing_failed_error"`

        - `content_index: number or null`

          The block's zero-based position in that event's `content`. Null when the position is not known.

          format: int32

        - `event_id: string or null`

          The `id` of the event whose `content` holds the block. Null when the event is not known.

        - `message: string`

          Human-readable error description.

        - `retry_status: BetaManagedAgentsRetryStatusRetrying or BetaManagedAgentsRetryStatusExhausted or BetaManagedAgentsRetryStatusTerminal`

          What the client should do next. Always `retrying`: the session keeps running without the content block.

          - `BetaManagedAgentsRetryStatusRetrying object`

            The server is retrying automatically. Client should wait; the same error type may fire again as retrying, then once as exhausted when the retry budget runs out.

          - `BetaManagedAgentsRetryStatusExhausted object`

            This turn is dead and the session returns to idle. Client may send a new prompt. User messages that the agent has not yet read stay queued for a later turn. If the session has `async_tools` enabled, it can stay `running` with no time limit. The client can send a new prompt before it goes idle, which can end open tool calls. It can also go idle with `requires_action` if a tool call still waits on the client.

          - `BetaManagedAgentsRetryStatusTerminal object`

            The session encountered a terminal error and will transition to `terminated` state.

      - `BetaManagedAgentsImageDimensionsTooLargeErrorObject object`

        The agent went on without an image, because its width or height is over the limit. The limit is lower on a model request with many images.

        - `type: "image_dimensions_too_large_error"`

        - `content_index: number or null`

          The block's zero-based position in that event's `content`. Null when the position is not known.

          format: int32

        - `event_id: string or null`

          The `id` of the event whose `content` holds the block. Null when the event is not known.

        - `message: string`

          Human-readable error description.

        - `retry_status: BetaManagedAgentsRetryStatusRetrying or BetaManagedAgentsRetryStatusExhausted or BetaManagedAgentsRetryStatusTerminal`

          What the client should do next. Always `retrying`: the session keeps running without the content block.

          - `BetaManagedAgentsRetryStatusRetrying object`

            The server is retrying automatically. Client should wait; the same error type may fire again as retrying, then once as exhausted when the retry budget runs out.

          - `BetaManagedAgentsRetryStatusExhausted object`

            This turn is dead and the session returns to idle. Client may send a new prompt. User messages that the agent has not yet read stay queued for a later turn. If the session has `async_tools` enabled, it can stay `running` with no time limit. The client can send a new prompt before it goes idle, which can end open tool calls. It can also go idle with `requires_action` if a tool call still waits on the client.

          - `BetaManagedAgentsRetryStatusTerminal object`

            The session encountered a terminal error and will transition to `terminated` state.

      - `BetaManagedAgentsFileNotFoundErrorObject object`

        The agent went on without an image or document, because its File no longer exists or the session cannot access it.

        - `type: "file_not_found_error"`

        - `content_index: number or null`

          The block's zero-based position in that event's `content`. Null when the position is not known.

          format: int32

        - `event_id: string or null`

          The `id` of the event whose `content` holds the block. Null when the event is not known.

        - `message: string`

          Human-readable error description.

        - `retry_status: BetaManagedAgentsRetryStatusRetrying or BetaManagedAgentsRetryStatusExhausted or BetaManagedAgentsRetryStatusTerminal`

          What the client should do next. Always `retrying`: the session keeps running without the content block.

          - `BetaManagedAgentsRetryStatusRetrying object`

            The server is retrying automatically. Client should wait; the same error type may fire again as retrying, then once as exhausted when the retry budget runs out.

          - `BetaManagedAgentsRetryStatusExhausted object`

            This turn is dead and the session returns to idle. Client may send a new prompt. User messages that the agent has not yet read stay queued for a later turn. If the session has `async_tools` enabled, it can stay `running` with no time limit. The client can send a new prompt before it goes idle, which can end open tool calls. It can also go idle with `requires_action` if a tool call still waits on the client.

          - `BetaManagedAgentsRetryStatusTerminal object`

            The session encountered a terminal error and will transition to `terminated` state.

      - `BetaManagedAgentsMediaRejectedErrorObject object`

        The agent went on without an image or document, because a model request was rejected for a cause that has no type of its own. The image or document may be fine.

        - `type: "media_rejected_error"`

        - `content_index: number or null`

          The block's zero-based position in that event's `content`. Null when the position is not known.

          format: int32

        - `event_id: string or null`

          The `id` of the event whose `content` holds the block. Null when the event is not known.

        - `message: string`

          Human-readable error description.

        - `retry_status: BetaManagedAgentsRetryStatusRetrying or BetaManagedAgentsRetryStatusExhausted or BetaManagedAgentsRetryStatusTerminal`

          What the client should do next. Always `retrying`: the session keeps running without the content block.

          - `BetaManagedAgentsRetryStatusRetrying object`

            The server is retrying automatically. Client should wait; the same error type may fire again as retrying, then once as exhausted when the retry budget runs out.

          - `BetaManagedAgentsRetryStatusExhausted object`

            This turn is dead and the session returns to idle. Client may send a new prompt. User messages that the agent has not yet read stay queued for a later turn. If the session has `async_tools` enabled, it can stay `running` with no time limit. The client can send a new prompt before it goes idle, which can end open tool calls. It can also go idle with `requires_action` if a tool call still waits on the client.

          - `BetaManagedAgentsRetryStatusTerminal object`

            The session encountered a terminal error and will transition to `terminated` state.

    - `processed_at: string`

      Timestamp when the error occurred.

      format: date-time

  - `BetaManagedAgentsSessionStatusRescheduledEvent object`

    Indicates the session is recovering from an error state and is rescheduled for execution.

    - `type: "session.status_rescheduled"`

    - `id: string`

      Unique identifier for this event.

    - `processed_at: string`

      Timestamp of status change.

      format: date-time

  - `BetaManagedAgentsSessionStatusRunningEvent object`

    Indicates the session is actively running and the agent is working.

    - `type: "session.status_running"`

    - `id: string`

      Unique identifier for this event.

    - `processed_at: string`

      Timestamp of status change.

      format: date-time

  - `BetaManagedAgentsSessionStatusIdleEvent object`

    Indicates the agent has paused and is awaiting user input.

    - `type: "session.status_idle"`

    - `id: string`

      Unique identifier for this event.

    - `processed_at: string`

      Timestamp of status change.

      format: date-time

    - `stop_details: BetaManagedAgentsSessionRefusalStopDetails or null`

      Structured information about why the session stopped. `null` when there is nothing more to report.

      - `type: "refusal"`

      - `category: "cyber" or "bio" or "frontier_llm" or 3 more or null`

        The policy category that triggered the refusal, or `null` when there is no named category. New values can be added over time.

        - `"cyber"`

        - `"bio"`

        - `"frontier_llm"`

        - `"reasoning_extraction"`

        - `"general_harms"`

        - `"cryptanalysis"`

      - `explanation: string or null`

        Human-readable explanation of the refusal, or `null` when none is available. The wording can change, so do not parse it.

    - `stop_reason: BetaManagedAgentsSessionEndTurn or BetaManagedAgentsSessionRequiresAction or BetaManagedAgentsSessionRetriesExhausted or 2 more`

      - `BetaManagedAgentsSessionEndTurn object`

        The agent completed its turn naturally and is ready for the next user message.

        - `type: "end_turn"`

      - `BetaManagedAgentsSessionRequiresAction object`

        The agent is idle waiting on one or more blocking user-input events (tool confirmation, custom tool result, etc.). Resolving all of them transitions the session back to running. If the session has `async_tools` enabled, it can also go back to running after some of them are resolved, after an accepted `user.message`, or with no input from the client.

        - `type: "requires_action"`

        - `event_ids: array of string`

          The ids of events the agent is blocked on. Resolving fewer than all re-emits `session.status_idle` with the remainder. If the session has `async_tools` enabled, it can go to `running` first, and the next idle event can list other ids. Several idle events can list the same id, so execute each call only once.

      - `BetaManagedAgentsSessionRetriesExhausted object`

        The turn ended because repeated errors exhausted the retry budget or an error escalated to `retry_status: 'exhausted'`.

        - `type: "retries_exhausted"`

      - `BetaManagedAgentsSessionBudgetReached object`

        The agent stopped because the session's tracked list cost reached its budget, or because its usage includes a model with no list price (which the budget cannot measure). Raise the budget to continue — or, if raising is rejected because a model has no list price, remove the budget.

        - `type: "budget_reached"`

      - `BetaManagedAgentsSessionRefusal object`

        The turn ended because the model's response was refused, for example by a safety classifier.

        - `type: "refusal"`

  - `BetaManagedAgentsSessionStatusTerminatedEvent object`

    Indicates the session has terminated, either due to an error or completion.

    - `type: "session.status_terminated"`

    - `id: string`

      Unique identifier for this event.

    - `processed_at: string`

      Timestamp of status change.

      format: date-time

  - `BetaManagedAgentsSessionThreadCreatedEvent object`

    Emitted when a child thread is created. Written to the parent thread's output stream so clients observing the session see child creation.

    - `type: "session.thread_created"`

    - `id: string`

      Unique identifier for this event.

    - `agent_name: string`

      Name of the callable agent the thread runs.

    - `processed_at: string`

      Timestamp when the thread was created.

      format: date-time

    - `session_thread_id: string`

      Public `sthr_` ID of the newly created thread.

    - `workflow_run_id: string or null`

      Identifier of the workflow run that created the thread, or `null` for any other thread.

  - `BetaManagedAgentsSpanOutcomeEvaluationStartEvent object`

    Emitted when an outcome evaluation cycle begins.

    - `type: "span.outcome_evaluation_start"`

    - `id: string`

      Unique identifier for this event.

    - `iteration: number`

      0-indexed revision cycle. 0 is the first evaluation; 1 is the re-evaluation after the first revision; etc.

      format: int32

    - `outcome_id: string`

      The `outc_` ID of the outcome being evaluated.

    - `processed_at: string`

      Timestamp when outcome evaluation started.

      format: date-time

  - `BetaManagedAgentsSpanOutcomeEvaluationEndEvent object`

    Emitted when an outcome evaluation cycle completes. Carries the verdict and aggregate token usage. A verdict of `needs_revision` means another evaluation cycle follows; `satisfied`, `max_iterations_reached`, `failed`, or `interrupted` are terminal — no further evaluation cycles follow.

    - `type: "span.outcome_evaluation_end"`

    - `id: string`

      Unique identifier for this event.

    - `explanation: string`

      Human-readable explanation of the verdict. For `needs_revision`, describes which criteria failed and why.

    - `iteration: number`

      0-indexed revision cycle, matching the corresponding `span.outcome_evaluation_start`.

      format: int32

    - `outcome_evaluation_start_id: string`

      The id of the corresponding `span.outcome_evaluation_start` event.

    - `outcome_id: string`

      The `outc_` ID of the outcome being evaluated.

    - `processed_at: string`

      Timestamp when outcome evaluation ended.

      format: date-time

    - `result: string`

      Evaluation verdict. 'satisfied': criteria met, session goes idle. 'needs_revision': criteria not met, another revision cycle follows. 'max_iterations_reached': evaluation budget exhausted with criteria still unmet — one final acknowledgment turn follows before the session goes idle, but no further evaluation runs. 'failed': grader determined the rubric does not apply to the deliverables. 'interrupted': user sent an interrupt while evaluation was in progress.

    - `usage: BetaManagedAgentsSpanModelUsage`

      Aggregate token usage for this evaluation cycle. Sums across all grader model requests within the cycle.

      - `cache_creation_input_tokens: number`

        Tokens used to create prompt cache in this request.

        format: int32

      - `cache_read_input_tokens: number`

        Tokens read from prompt cache in this request.

        format: int32

      - `input_tokens: number`

        Input tokens consumed by this request.

        format: int32

      - `output_tokens: number`

        Output tokens generated by this request.

        format: int32

      - `speed: optional "standard" or "fast" or null`

        Inference speed tier this request actually ran at. Mirrors `usage.speed` on /v1/messages. Only present when the fast-mode beta is active.

        - `"standard"`

        - `"fast"`

  - `BetaManagedAgentsSpanModelRequestStartEvent object`

    Emitted when a model request is initiated by the agent.

    - `type: "span.model_request_start"`

    - `id: string`

      Unique identifier for this event.

    - `processed_at: string`

      Timestamp when the model request started.

      format: date-time

  - `BetaManagedAgentsSpanModelRequestEndEvent object`

    Emitted when a model request completes.

    - `type: "span.model_request_end"`

    - `id: string`

      Unique identifier for this event.

    - `is_error: boolean or null`

      Whether the model request resulted in an error.

    - `model_request_start_id: string`

      The id of the corresponding `span.model_request_start` event.

    - `model_usage: BetaManagedAgentsSpanModelUsage`

      Token usage for this model request.

    - `processed_at: string`

      Timestamp when the model request completed.

      format: date-time

  - `BetaManagedAgentsSpanOutcomeEvaluationOngoingEvent object`

    Periodic heartbeat emitted while an outcome evaluation cycle is in progress. Distinguishes 'evaluation is actively running' from 'evaluation is stuck' between the corresponding `span.outcome_evaluation_start` and `span.outcome_evaluation_end` events.

    - `type: "span.outcome_evaluation_ongoing"`

    - `id: string`

      Unique identifier for this event.

    - `iteration: number`

      0-indexed revision cycle, matching the corresponding `span.outcome_evaluation_start`.

      format: int32

    - `outcome_id: string`

      The `outc_` ID of the outcome being evaluated.

    - `processed_at: string`

      Timestamp when this heartbeat was emitted.

      format: date-time

  - `BetaManagedAgentsUserDefineOutcomeEvent object`

    Echo of a `user.define_outcome` input event. Carries the server-generated `outcome_id` that subsequent `span.outcome_evaluation_*` events reference.

    - `type: "user.define_outcome"`

    - `id: string`

      Unique identifier for this event.

    - `description: string`

      What the agent should produce. Copied from the input event.

    - `max_iterations: number or null`

      Evaluate-then-revise cycles before giving up. Default 3, max 20.

      format: int32

    - `outcome_id: string`

      Server-generated `outc_` ID for this outcome. Referenced by `span.outcome_evaluation_*` events and the session's `outcome_evaluations` list.

    - `processed_at: string`

      Timestamp when the outcome was accepted.

      format: date-time

    - `rubric: BetaManagedAgentsFileRubric or BetaManagedAgentsTextRubric`

      How to grade the outcome. File rubrics are currently resolved to their text content; clients should handle both variants.

      - `BetaManagedAgentsFileRubric object`

        Rubric referenced by a file uploaded via the Files API.

        - `type: "file"`

        - `file_id: string`

          ID of the rubric file.

      - `BetaManagedAgentsTextRubric object`

        Rubric content provided inline as text.

        - `type: "text"`

        - `content: string`

          Rubric content. Plain text or markdown — the grader treats it as freeform text.

  - `BetaManagedAgentsSessionDeletedEvent object`

    Emitted when a session has been deleted. Terminates any active event stream — no further events will be emitted for this session.

    - `type: "session.deleted"`

    - `id: string`

      Unique identifier for this event.

    - `processed_at: string`

      Timestamp when the session was deleted.

      format: date-time

  - `BetaManagedAgentsSessionThreadStatusRunningEvent object`

    A session thread has begun executing. Emitted on the thread's own stream and cross-posted to the primary stream for child threads.

    - `type: "session.thread_status_running"`

    - `id: string`

      Unique identifier for this event.

    - `agent_name: string`

      Name of the agent the thread runs.

    - `processed_at: string`

      Timestamp of the status transition.

      format: date-time

    - `session_thread_id: string`

      Public sthr_ ID of the thread that started running.

  - `BetaManagedAgentsSessionThreadStatusIdleEvent object`

    A session thread has yielded and is awaiting input. Emitted on the thread's own stream and cross-posted to the primary stream for child threads.

    - `type: "session.thread_status_idle"`

    - `id: string`

      Unique identifier for this event.

    - `agent_name: string`

      Name of the agent the thread runs.

    - `processed_at: string`

      Timestamp of the status transition.

      format: date-time

    - `session_thread_id: string`

      Public sthr_ ID of the thread that went idle.

    - `stop_details: BetaManagedAgentsSessionRefusalStopDetails or null`

      Structured information about why the thread stopped. `null` when there is nothing more to report.

    - `stop_reason: BetaManagedAgentsSessionEndTurn or BetaManagedAgentsSessionRequiresAction or BetaManagedAgentsSessionRetriesExhausted or 2 more`

      - `BetaManagedAgentsSessionEndTurn object`

        The agent completed its turn naturally and is ready for the next user message.

      - `BetaManagedAgentsSessionRequiresAction object`

        The agent is idle waiting on one or more blocking user-input events (tool confirmation, custom tool result, etc.). Resolving all of them transitions the session back to running. If the session has `async_tools` enabled, it can also go back to running after some of them are resolved, after an accepted `user.message`, or with no input from the client.

      - `BetaManagedAgentsSessionRetriesExhausted object`

        The turn ended because repeated errors exhausted the retry budget or an error escalated to `retry_status: 'exhausted'`.

      - `BetaManagedAgentsSessionBudgetReached object`

        The agent stopped because the session's tracked list cost reached its budget, or because its usage includes a model with no list price (which the budget cannot measure). Raise the budget to continue — or, if raising is rejected because a model has no list price, remove the budget.

      - `BetaManagedAgentsSessionRefusal object`

        The turn ended because the model's response was refused, for example by a safety classifier.

  - `BetaManagedAgentsSessionThreadStatusTerminatedEvent object`

    A session thread has terminated and will accept no further input. Emitted on the thread's own stream and cross-posted to the primary stream for child threads.

    - `type: "session.thread_status_terminated"`

    - `id: string`

      Unique identifier for this event.

    - `agent_name: string`

      Name of the agent the thread runs.

    - `processed_at: string`

      Timestamp of the status transition.

      format: date-time

    - `session_thread_id: string`

      Public sthr_ ID of the thread that terminated.

  - `BetaManagedAgentsUserToolResultEvent object`

    Event sent by the client providing the result of an agent-toolset tool execution. Only valid on `self_hosted` environments, where sandbox-routed tools are executed by the client rather than the server.

    - `type: "user.tool_result"`

    - `id: string`

      Unique identifier for this event.

    - `tool_use_id: string`

      The id of the `agent.tool_use` event this result corresponds to, which can be found in the last `session.status_idle` [event's](https://platform.claude.com/docs/en/api/beta/sessions/events/list?sdk=http#beta_managed_agents_session_requires_action.event_ids) `stop_reason.event_ids` field. If the session has `async_tools` enabled, the session may never enter the idle state, so watch for `agent.tool_use` events and not session status. Run a call only if its `evaluated_permission` is `allow`, or after a `user.tool_confirmation` allows it.

    - `content: optional array of BetaManagedAgentsTextBlock or BetaManagedAgentsImageBlock or BetaManagedAgentsDocumentBlock or BetaManagedAgentsSearchResultBlock`

      The result content returned by the tool.

      - `BetaManagedAgentsTextBlock object`

        Regular text content.

      - `BetaManagedAgentsImageBlock object`

        Image content specified directly as base64 data or as a reference via a URL.

      - `BetaManagedAgentsDocumentBlock object`

        Document content, either specified directly as base64 data, as text, or as a reference via a URL.

      - `BetaManagedAgentsSearchResultBlock object`

        A block containing a web search result.

    - `is_error: optional boolean or null`

      Whether the tool execution resulted in an error.

    - `processed_at: optional string or null`

      Timestamp when this result was processed.

      format: date-time

    - `session_thread_id: optional string or null`

      Set by the server to the subagent thread this result was routed to. Omitted when it was routed to the primary thread.

  - `BetaManagedAgentsSessionThreadStatusRescheduledEvent object`

    A session thread hit a transient error and is retrying automatically. Emitted on the thread's own stream and cross-posted to the primary stream for child threads.

    - `type: "session.thread_status_rescheduled"`

    - `id: string`

      Unique identifier for this event.

    - `agent_name: string`

      Name of the agent the thread runs.

    - `processed_at: string`

      Timestamp of the status transition.

      format: date-time

    - `session_thread_id: string`

      Public sthr_ ID of the thread that is retrying.

  - `BetaManagedAgentsSessionUpdatedEvent object`

    Emitted when an UpdateSession request changed at least one field. Carries only the fields that changed; absent fields were not part of the update. The new configuration applies from the next turn.

    - `type: "session.updated"`

    - `id: string`

      Unique identifier for this event.

    - `processed_at: string`

      Timestamp when the update was applied.

      format: date-time

    - `agent: optional BetaManagedAgentsSessionAgent or null`

      The session's effective agent configuration after the update. Present only when the update changed `agent` (tools or mcp_servers); when present it is the full materialised snapshot, not a diff.

      - `type: "agent"`

      - `id: string`

      - `description: string or null`

      - `execution_identity: BetaManagedAgentsExecutionIdentity`

        Execution principal snapshotted from the agent at session creation. Always present; `{"type": "service_account"}` when runs carry no customer-named principal.

        - `BetaManagedAgentsAWSRoleExecutionIdentity object`

          An AWS IAM role principal as returned in API responses.

          - `type: "aws_role"`

          - `role_arn: string`

            The IAM role's ARN.

        - `BetaManagedAgentsServiceAccountExecutionIdentity object`

          The Anthropic-managed service account as returned in API responses.

          - `type: "service_account"`

      - `mcp_servers: array of BetaManagedAgentsMCPServerURLDefinition`

        - `type: "url"`

        - `name: string`

        - `url: string`

      - `model: BetaManagedAgentsModelConfig`

        Model identifier and configuration.

        - `id: BetaManagedAgentsModel`

          The model that will power your agent.

          See [models](https://docs.anthropic.com/en/docs/models-overview) for additional details and options.

          - `"claude-opus-5-6"`

            Powerful intelligence for coding, knowledge work, and long-running agents

          - `"claude-sonnet-5-6"`

            Efficient model for coding and agents

          - `"claude-fable-5-2"`

            Built for the most ambitious work in coding, enterprise workflows, and the sciences

          - `"claude-haiku-5-5"`

            Fastest model for high-volume, real-time tasks

          - `"claude-sonnet-5-5"`

            Efficient model for coding and agents

          - `"claude-opus-5-5"`

            Powerful intelligence for coding, knowledge work, and long-running agents

          - `"claude-fable-5-1"`

            Frontier intelligence for ambitious tasks across coding, scientific discovery, and enterprise workflows

          - `"claude-sonnet-5"`

            Efficient model for coding and agents

          - `"claude-fable-5"`

            Next generation of intelligence for the hardest knowledge work and coding problems

          - `"claude-opus-5"`

            Powerful intelligence for long-running agents and coding

          - `"claude-opus-4-8"`

            Powerful intelligence for long-running agents and coding

          - `"claude-opus-4-7"`

            Powerful intelligence for long-running agents and coding

          - `"claude-opus-4-6"`

            Powerful intelligence for long-running agents and coding

          - `"claude-sonnet-4-6"`

            Best combination of speed and intelligence

          - `"claude-haiku-4-5"`

          - `"claude-haiku-4-5-20251001"`

          - `"claude-opus-4-5"`

            **Deprecated**: Will reach end-of-life on January 22, 2027. Please migrate to claude-opus-5-5. Visit https://docs.anthropic.com/en/docs/resources/model-deprecations for more information.

            Powerful intelligence for long-running agents and coding

          - `"claude-opus-4-5-20251101"`

            **Deprecated**: Will reach end-of-life on January 22, 2027. Please migrate to claude-opus-5-5. Visit https://docs.anthropic.com/en/docs/resources/model-deprecations for more information.

            Powerful intelligence for long-running agents and coding

          - `string`

        - `effort: optional BetaManagedAgentsEffortLow or BetaManagedAgentsEffortMedium or BetaManagedAgentsEffortHigh or 2 more`

          How hard Claude works on each inference call. One of `low`, `medium`, `high`, `xhigh`, `max`. Always present; resolved to the per-model default at save time when not supplied.

          - `BetaManagedAgentsEffortLow object`

            Low effort. Favors latency over reasoning depth.

            - `type: "low"`

          - `BetaManagedAgentsEffortMedium object`

            Medium effort. Balances latency and reasoning depth.

            - `type: "medium"`

          - `BetaManagedAgentsEffortHigh object`

            High effort. Favors reasoning depth.

            - `type: "high"`

          - `BetaManagedAgentsEffortXHigh object`

            Extra-high effort. Not all models accept this level.

            - `type: "xhigh"`

          - `BetaManagedAgentsEffortMax object`

            Maximum effort. Favors reasoning depth over latency.

            - `type: "max"`

        - `inference_geo: optional string`

          Geographic region for model inference. When unset, requests fall through to the workspace's default_inference_geo.

        - `speed: optional "standard" or "fast"`

          Inference speed mode. `fast` provides significantly faster output token generation at premium pricing. Defaults to `standard`. Not all models support `fast`; invalid combinations are rejected at create time.

          - `"standard"`

          - `"fast"`

      - `multiagent: BetaManagedAgentsSessionMultiagent or null`

        Resolved multiagent orchestration configuration. Null when the agent is single-threaded.

        - `BetaManagedAgentsSessionMultiagentCoordinator object`

          Resolved coordinator topology with full agent definitions for each roster member.

          - `type: "coordinator"`

          - `agents: array of BetaManagedAgentsSessionThreadAgent or BetaManagedAgentsAdvisor`

            Full `agent` definitions the coordinator may spawn as session threads.

            - `BetaManagedAgentsSessionThreadAgent object`

              Resolved `agent` definition for a single `session_thread`. Snapshot of the agent at thread creation time. The multiagent roster is not repeated here; read it from `Session.agent`.

              - `type: "agent"`

              - `id: string`

              - `description: string or null`

              - `execution_identity: BetaManagedAgentsExecutionIdentity`

                Execution principal snapshotted from the agent at session creation. Always present; `{"type": "service_account"}` when runs carry no customer-named principal.

              - `mcp_servers: array of BetaManagedAgentsMCPServerURLDefinition`

                - `type: "url"`

                - `name: string`

                - `url: string`

              - `model: BetaManagedAgentsModelConfig`

                Model identifier and configuration.

              - `name: string`

              - `skills: array of BetaManagedAgentsAnthropicSkill or BetaManagedAgentsCustomSkill`

                - `BetaManagedAgentsAnthropicSkill object`

                  A resolved Anthropic-managed skill.

                  - `type: "anthropic"`

                  - `skill_id: string`

                  - `version: string`

                - `BetaManagedAgentsCustomSkill object`

                  A resolved user-created custom skill.

                  - `type: "custom"`

                  - `skill_id: string`

                  - `version: string`

              - `system: string or null`

              - `tools: array of BetaManagedAgentsAgentToolset20260401 or BetaManagedAgentsMCPToolset or BetaManagedAgentsCustomTool`

                - `BetaManagedAgentsAgentToolset20260401 object`

                  - `type: "agent_toolset_20260401"`

                  - `configs: array of BetaManagedAgentsAgentToolConfig`

                    - `BetaManagedAgentsBashToolConfig object`

                      Configuration for the bash tool.

                      - `type: "bash"`

                      - `enabled: boolean`

                      - `name: "bash"`

                      - `permission_policy: BetaManagedAgentsAlwaysAllowPolicy or BetaManagedAgentsAlwaysAskPolicy or BetaManagedAgentsAutoPolicy`

                        Permission policy for tool execution.

                        - `BetaManagedAgentsAlwaysAllowPolicy object`

                          Tool calls are automatically approved without user confirmation.

                          - `type: "always_allow"`

                        - `BetaManagedAgentsAlwaysAskPolicy object`

                          Tool calls require user confirmation before execution.

                          - `type: "always_ask"`

                        - `BetaManagedAgentsAutoPolicy object`

                          The server decides each tool call individually: it judges, from the tool, its input, and the session content so far, whether the call is safe to execute or high-risk, and evaluates it to allow when judged safe and to deny when judged high-risk. A call the server cannot reach a judgement on evaluates to ask, or for some causes to deny, for example when the organization is out of credits or has reached a spend limit.

                          - `type: "auto"`

                    - `BetaManagedAgentsEditToolConfig object`

                      Configuration for the edit tool.

                      - `type: "edit"`

                      - `enabled: boolean`

                      - `name: "edit"`

                      - `permission_policy: BetaManagedAgentsAlwaysAllowPolicy or BetaManagedAgentsAlwaysAskPolicy or BetaManagedAgentsAutoPolicy`

                        Permission policy for tool execution.

                        - `BetaManagedAgentsAlwaysAllowPolicy object`

                          Tool calls are automatically approved without user confirmation.

                        - `BetaManagedAgentsAlwaysAskPolicy object`

                          Tool calls require user confirmation before execution.

                        - `BetaManagedAgentsAutoPolicy object`

                          The server decides each tool call individually: it judges, from the tool, its input, and the session content so far, whether the call is safe to execute or high-risk, and evaluates it to allow when judged safe and to deny when judged high-risk. A call the server cannot reach a judgement on evaluates to ask, or for some causes to deny, for example when the organization is out of credits or has reached a spend limit.

                    - `BetaManagedAgentsReadToolConfig object`

                      Configuration for the read tool.

                      - `type: "read"`

                      - `enabled: boolean`

                      - `name: "read"`

                      - `permission_policy: BetaManagedAgentsAlwaysAllowPolicy or BetaManagedAgentsAlwaysAskPolicy or BetaManagedAgentsAutoPolicy`

                        Permission policy for tool execution.

                        - `BetaManagedAgentsAlwaysAllowPolicy object`

                          Tool calls are automatically approved without user confirmation.

                        - `BetaManagedAgentsAlwaysAskPolicy object`

                          Tool calls require user confirmation before execution.

                        - `BetaManagedAgentsAutoPolicy object`

                          The server decides each tool call individually: it judges, from the tool, its input, and the session content so far, whether the call is safe to execute or high-risk, and evaluates it to allow when judged safe and to deny when judged high-risk. A call the server cannot reach a judgement on evaluates to ask, or for some causes to deny, for example when the organization is out of credits or has reached a spend limit.

                    - `BetaManagedAgentsWriteToolConfig object`

                      Configuration for the write tool.

                      - `type: "write"`

                      - `enabled: boolean`

                      - `name: "write"`

                      - `permission_policy: BetaManagedAgentsAlwaysAllowPolicy or BetaManagedAgentsAlwaysAskPolicy or BetaManagedAgentsAutoPolicy`

                        Permission policy for tool execution.

                        - `BetaManagedAgentsAlwaysAllowPolicy object`

                          Tool calls are automatically approved without user confirmation.

                        - `BetaManagedAgentsAlwaysAskPolicy object`

                          Tool calls require user confirmation before execution.

                        - `BetaManagedAgentsAutoPolicy object`

                          The server decides each tool call individually: it judges, from the tool, its input, and the session content so far, whether the call is safe to execute or high-risk, and evaluates it to allow when judged safe and to deny when judged high-risk. A call the server cannot reach a judgement on evaluates to ask, or for some causes to deny, for example when the organization is out of credits or has reached a spend limit.

                    - `BetaManagedAgentsGlobToolConfig object`

                      Configuration for the glob tool.

                      - `type: "glob"`

                      - `enabled: boolean`

                      - `name: "glob"`

                      - `permission_policy: BetaManagedAgentsAlwaysAllowPolicy or BetaManagedAgentsAlwaysAskPolicy or BetaManagedAgentsAutoPolicy`

                        Permission policy for tool execution.

                        - `BetaManagedAgentsAlwaysAllowPolicy object`

                          Tool calls are automatically approved without user confirmation.

                        - `BetaManagedAgentsAlwaysAskPolicy object`

                          Tool calls require user confirmation before execution.

                        - `BetaManagedAgentsAutoPolicy object`

                          The server decides each tool call individually: it judges, from the tool, its input, and the session content so far, whether the call is safe to execute or high-risk, and evaluates it to allow when judged safe and to deny when judged high-risk. A call the server cannot reach a judgement on evaluates to ask, or for some causes to deny, for example when the organization is out of credits or has reached a spend limit.

                    - `BetaManagedAgentsGrepToolConfig object`

                      Configuration for the grep tool.

                      - `type: "grep"`

                      - `enabled: boolean`

                      - `name: "grep"`

                      - `permission_policy: BetaManagedAgentsAlwaysAllowPolicy or BetaManagedAgentsAlwaysAskPolicy or BetaManagedAgentsAutoPolicy`

                        Permission policy for tool execution.

                        - `BetaManagedAgentsAlwaysAllowPolicy object`

                          Tool calls are automatically approved without user confirmation.

                        - `BetaManagedAgentsAlwaysAskPolicy object`

                          Tool calls require user confirmation before execution.

                        - `BetaManagedAgentsAutoPolicy object`

                          The server decides each tool call individually: it judges, from the tool, its input, and the session content so far, whether the call is safe to execute or high-risk, and evaluates it to allow when judged safe and to deny when judged high-risk. A call the server cannot reach a judgement on evaluates to ask, or for some causes to deny, for example when the organization is out of credits or has reached a spend limit.

                    - `BetaManagedAgentsWebFetchToolConfig object`

                      Configuration for the web_fetch tool.

                      - `type: "web_fetch"`

                      - `enabled: boolean`

                      - `name: "web_fetch"`

                      - `permission_policy: BetaManagedAgentsAlwaysAllowPolicy or BetaManagedAgentsAlwaysAskPolicy or BetaManagedAgentsAutoPolicy`

                        Permission policy for tool execution.

                        - `BetaManagedAgentsAlwaysAllowPolicy object`

                          Tool calls are automatically approved without user confirmation.

                        - `BetaManagedAgentsAlwaysAskPolicy object`

                          Tool calls require user confirmation before execution.

                        - `BetaManagedAgentsAutoPolicy object`

                          The server decides each tool call individually: it judges, from the tool, its input, and the session content so far, whether the call is safe to execute or high-risk, and evaluates it to allow when judged safe and to deny when judged high-risk. A call the server cannot reach a judgement on evaluates to ask, or for some causes to deny, for example when the organization is out of credits or has reached a spend limit.

                      - `url_sources: BetaManagedAgentsWebFetchURLSources or null`

                        Which sources contribute URLs the tool may fetch, always in the object form. Null when not set, which allows every source.

                        - `client_tool_results: BetaManagedAgentsWebFetchURLSourceToolFilter or null`

                          Which custom tools' results contribute URLs that may be fetched. Null when not set, which allows every custom tool's results.

                          - `BetaManagedAgentsWebFetchURLSourceAll object`

                            Every URL from this source may be fetched. This is the default.

                            - `type: "all"`

                          - `BetaManagedAgentsWebFetchURLSourceNone object`

                            This source contributes no URLs that may be fetched.

                            - `type: "none"`

                          - `BetaManagedAgentsWebFetchURLSourceOnly object`

                            Only the named tools' results contribute URLs that may be fetched.

                            - `type: "only"`

                            - `tools: array of BetaManagedAgentsWebFetchURLSourceToolReference`

                              The tools whose results contribute. Between 1 and 128 entries, each with a different name. An empty list is rejected; use "none" to allow no tool's results.

                              - `type: "tool_reference"`

                                Must be "tool_reference".

                              - `name: string`

                                Name of the tool. Compared exactly, so upper and lower case letters are different.

                                minLength: 1, maxLength: 128

                          - `BetaManagedAgentsWebFetchURLSourceExcept object`

                            Every tool's results contribute URLs that may be fetched, except the named tools' results.

                            - `type: "except"`

                            - `tools: array of BetaManagedAgentsWebFetchURLSourceToolReference`

                              The tools whose results do not contribute. Between 1 and 128 entries, each with a different name. An empty list is rejected; use "all" to leave out no tool's results.

                              - `type: "tool_reference"`

                                Must be "tool_reference".

                              - `name: string`

                                Name of the tool. Compared exactly, so upper and lower case letters are different.

                                minLength: 1, maxLength: 128

                        - `server_tool_results: BetaManagedAgentsWebFetchURLSourceToolFilter or null`

                          Which of the web_search and web_fetch tools' results contribute URLs that may be fetched. Null when not set, which allows both.

                        - `user_input: BetaManagedAgentsWebFetchURLSourceUserInput or null`

                          Whether URLs in the text of user messages may be fetched. Null when not set, which allows them.

                          - `BetaManagedAgentsWebFetchURLSourceAll object`

                            Every URL from this source may be fetched. This is the default.

                          - `BetaManagedAgentsWebFetchURLSourceNone object`

                            This source contributes no URLs that may be fetched.

                      - `allowed_domains: optional array of string`

                      - `blocked_domains: optional array of string`

                      - `max_content_tokens: optional number or null`

                        format: int32

                    - `BetaManagedAgentsWebSearchToolConfig object`

                      Configuration for the web_search tool.

                      - `type: "web_search"`

                      - `enabled: boolean`

                      - `name: "web_search"`

                      - `permission_policy: BetaManagedAgentsAlwaysAllowPolicy or BetaManagedAgentsAlwaysAskPolicy or BetaManagedAgentsAutoPolicy`

                        Permission policy for tool execution.

                        - `BetaManagedAgentsAlwaysAllowPolicy object`

                          Tool calls are automatically approved without user confirmation.

                        - `BetaManagedAgentsAlwaysAskPolicy object`

                          Tool calls require user confirmation before execution.

                        - `BetaManagedAgentsAutoPolicy object`

                          The server decides each tool call individually: it judges, from the tool, its input, and the session content so far, whether the call is safe to execute or high-risk, and evaluates it to allow when judged safe and to deny when judged high-risk. A call the server cannot reach a judgement on evaluates to ask, or for some causes to deny, for example when the organization is out of credits or has reached a spend limit.

                      - `allowed_domains: optional array of string`

                      - `blocked_domains: optional array of string`

                      - `user_location: optional BetaManagedAgentsUserLocation or null`

                        Approximate user location for search result localization.

                        - `type: "approximate"`

                          Location precision. Only "approximate" is supported.

                        - `city: optional string or null`

                          City name.

                          minLength: 1, maxLength: 255

                        - `country: optional string or null`

                          Two-letter ISO 3166-1 country code, uppercase.

                          pattern: ^[A-Z]{2}$

                        - `region: optional string or null`

                          Region or state name.

                          minLength: 1, maxLength: 255

                        - `timezone: optional string or null`

                          IANA timezone identifier, e.g. "America/Los_Angeles".

                          minLength: 1, maxLength: 255

                  - `default_config: BetaManagedAgentsAgentToolsetDefaultConfig`

                    Resolved default configuration for agent tools.

                    - `enabled: boolean`

                    - `permission_policy: BetaManagedAgentsAlwaysAllowPolicy or BetaManagedAgentsAlwaysAskPolicy or BetaManagedAgentsAutoPolicy`

                      Permission policy for tool execution.

                      - `BetaManagedAgentsAlwaysAllowPolicy object`

                        Tool calls are automatically approved without user confirmation.

                      - `BetaManagedAgentsAlwaysAskPolicy object`

                        Tool calls require user confirmation before execution.

                      - `BetaManagedAgentsAutoPolicy object`

                        The server decides each tool call individually: it judges, from the tool, its input, and the session content so far, whether the call is safe to execute or high-risk, and evaluates it to allow when judged safe and to deny when judged high-risk. A call the server cannot reach a judgement on evaluates to ask, or for some causes to deny, for example when the organization is out of credits or has reached a spend limit.

                - `BetaManagedAgentsMCPToolset object`

                  - `type: "mcp_toolset"`

                  - `configs: array of BetaManagedAgentsMCPToolConfig`

                    - `enabled: boolean`

                    - `name: string`

                    - `permission_policy: BetaManagedAgentsAlwaysAllowPolicy or BetaManagedAgentsAlwaysAskPolicy or BetaManagedAgentsAutoPolicy`

                      Permission policy for tool execution.

                      - `BetaManagedAgentsAlwaysAllowPolicy object`

                        Tool calls are automatically approved without user confirmation.

                      - `BetaManagedAgentsAlwaysAskPolicy object`

                        Tool calls require user confirmation before execution.

                      - `BetaManagedAgentsAutoPolicy object`

                        The server decides each tool call individually: it judges, from the tool, its input, and the session content so far, whether the call is safe to execute or high-risk, and evaluates it to allow when judged safe and to deny when judged high-risk. A call the server cannot reach a judgement on evaluates to ask, or for some causes to deny, for example when the organization is out of credits or has reached a spend limit.

                  - `default_config: BetaManagedAgentsMCPToolsetDefaultConfig`

                    Resolved default configuration for all tools from an MCP server.

                    - `enabled: boolean`

                    - `permission_policy: BetaManagedAgentsAlwaysAllowPolicy or BetaManagedAgentsAlwaysAskPolicy or BetaManagedAgentsAutoPolicy`

                      Permission policy for tool execution.

                      - `BetaManagedAgentsAlwaysAllowPolicy object`

                        Tool calls are automatically approved without user confirmation.

                      - `BetaManagedAgentsAlwaysAskPolicy object`

                        Tool calls require user confirmation before execution.

                      - `BetaManagedAgentsAutoPolicy object`

                        The server decides each tool call individually: it judges, from the tool, its input, and the session content so far, whether the call is safe to execute or high-risk, and evaluates it to allow when judged safe and to deny when judged high-risk. A call the server cannot reach a judgement on evaluates to ask, or for some causes to deny, for example when the organization is out of credits or has reached a spend limit.

                  - `mcp_server_name: string`

                - `BetaManagedAgentsCustomTool object`

                  A custom tool as returned in API responses.

                  - `type: "custom"`

                  - `description: string`

                  - `input_schema: BetaManagedAgentsCustomToolInputSchema`

                    JSON Schema for custom tool input parameters.

                    - `type: "object"`

                    - `properties: optional map[unknown] or null`

                    - `required: optional array of string or null`

                  - `name: string`

                  - `permission_policy: optional BetaManagedAgentsAlwaysAllowPolicy or BetaManagedAgentsAlwaysAskPolicy or BetaManagedAgentsAutoPolicy`

                    Permission policy for this tool. Can be absent when none was set, which means always_allow.

                    - `BetaManagedAgentsAlwaysAllowPolicy object`

                      Tool calls are automatically approved without user confirmation.

                    - `BetaManagedAgentsAlwaysAskPolicy object`

                      Tool calls require user confirmation before execution.

                    - `BetaManagedAgentsAutoPolicy object`

                      The server decides each tool call individually: it judges, from the tool, its input, and the session content so far, whether the call is safe to execute or high-risk, and evaluates it to allow when judged safe and to deny when judged high-risk. A call the server cannot reach a judgement on evaluates to ask, or for some causes to deny, for example when the organization is out of credits or has reached a spend limit.

              - `version: number`

                format: int32

            - `BetaManagedAgentsAdvisor object`

              Platform advisor roster entry: a model the session's primary thread may consult mid-turn.

              - `type: "advisor"`

              - `model: string`

                The advisor model id.

        - `BetaManagedAgentsSessionMultiagent20261001 object`

          Resolved multiagent configuration with three members, as copied to the `session` at creation.

          - `type: "multiagent_20261001"`

          - `advisor: BetaManagedAgentsMultiagentAdvisor`

            Whether the session's primary thread can consult an advisor model.

            - `BetaManagedAgentsMultiagentAdvisorEnabled object`

              The session's primary thread can consult `model` mid-turn.

              - `type: "enabled"`

              - `model: string`

                The advisor model id.

            - `BetaManagedAgentsMultiagentAdvisorDisabled object`

              The agent has no advisor.

              - `type: "disabled"`

          - `subagents: BetaManagedAgentsSessionMultiagentSubagents`

            Whether the agent can spawn session threads.

            - `BetaManagedAgentsSessionMultiagentSubagentsEnabled object`

              The agent can spawn session threads.

              - `type: "enabled"`

              - `inline_agents: BetaManagedAgentsMultiagentInlineAgents`

                Whether the agent can define inline agents, which are not saved, when it spawns session threads.

                - `BetaManagedAgentsMultiagentInlineAgentsEnabled object`

                  The agent can define inline agents.

                  - `type: "enabled"`

                - `BetaManagedAgentsMultiagentInlineAgentsDisabled object`

                  The agent cannot define inline agents.

                  - `type: "disabled"`

              - `predefined_agents: array of BetaManagedAgentsSessionThreadAgent`

                Full `agent` definitions of the predefined agents, which are saved agents that this agent can spawn as session threads.

                - `type: "agent"`

                - `id: string`

                - `description: string or null`

                - `execution_identity: BetaManagedAgentsExecutionIdentity`

                  Execution principal snapshotted from the agent at session creation. Always present; `{"type": "service_account"}` when runs carry no customer-named principal.

                - `mcp_servers: array of BetaManagedAgentsMCPServerURLDefinition`

                - `model: BetaManagedAgentsModelConfig`

                  Model identifier and configuration.

                - `name: string`

                - `skills: array of BetaManagedAgentsAnthropicSkill or BetaManagedAgentsCustomSkill`

                - `system: string or null`

                - `tools: array of BetaManagedAgentsAgentToolset20260401 or BetaManagedAgentsMCPToolset or BetaManagedAgentsCustomTool`

                - `version: number`

                  format: int32

            - `BetaManagedAgentsMultiagentSubagentsDisabled object`

              The agent cannot spawn session threads.

              - `type: "disabled"`

          - `workflows: BetaManagedAgentsSessionMultiagentWorkflows`

            Whether the agent can start workflow runs.

            - `BetaManagedAgentsSessionMultiagentWorkflowsEnabled object`

              The agent can start workflow runs.

              - `type: "enabled"`

              - `inline_agents: BetaManagedAgentsMultiagentInlineAgents`

                Whether a run's plan can define inline agents, which are not saved.

              - `predefined_agents: array of BetaManagedAgentsSessionThreadAgent`

                Full `agent` definitions of the predefined agents, which are saved agents that a run's plan can use.

                - `type: "agent"`

                - `id: string`

                - `description: string or null`

                - `execution_identity: BetaManagedAgentsExecutionIdentity`

                  Execution principal snapshotted from the agent at session creation. Always present; `{"type": "service_account"}` when runs carry no customer-named principal.

                - `mcp_servers: array of BetaManagedAgentsMCPServerURLDefinition`

                - `model: BetaManagedAgentsModelConfig`

                  Model identifier and configuration.

                - `name: string`

                - `skills: array of BetaManagedAgentsAnthropicSkill or BetaManagedAgentsCustomSkill`

                - `system: string or null`

                - `tools: array of BetaManagedAgentsAgentToolset20260401 or BetaManagedAgentsMCPToolset or BetaManagedAgentsCustomTool`

                - `version: number`

                  format: int32

            - `BetaManagedAgentsMultiagentWorkflowsDisabled object`

              The agent cannot start workflow runs.

              - `type: "disabled"`

      - `name: string`

      - `skills: array of BetaManagedAgentsAnthropicSkill or BetaManagedAgentsCustomSkill`

        - `BetaManagedAgentsAnthropicSkill object`

          A resolved Anthropic-managed skill.

        - `BetaManagedAgentsCustomSkill object`

          A resolved user-created custom skill.

      - `system: string or null`

      - `tools: array of BetaManagedAgentsAgentToolset20260401 or BetaManagedAgentsMCPToolset or BetaManagedAgentsCustomTool`

        - `BetaManagedAgentsAgentToolset20260401 object`

        - `BetaManagedAgentsMCPToolset object`

        - `BetaManagedAgentsCustomTool object`

          A custom tool as returned in API responses.

      - `version: number`

        format: int32

    - `budget: optional BetaManagedAgentsBudgetLimit or null`

      The session's budget after the update: the new budget when set or replaced, or null when the update removed it. Present only when the update changed the budget.

      - `type: "limit"`

      - `max_list_cost: BetaMonetaryAmount`

        Maximum list cost the session may accrue. List price is used regardless of any negotiated discount, so the cap fires at or before the actual charge.

        - `amount: string`

          Amount in minor units of the currency, as an integer decimal string with no leading zeros: "2500" is $25.00 and "50" is fifty cents. A string rather than a number so no float rounding is ever applied.

          maxLength: 19, pattern: ^(0|[1-9]\d*)$

        - `currency: BetaCurrency`

          Uppercase ISO-4217 currency code. `USD` is the only currency currently supported; the accepted set is closed and grows only when a new currency is priced.

    - `metadata: optional map[string]`

      The session's full metadata bag after the update. Present when the update set non-empty metadata; absent when metadata was unchanged or cleared to empty.

    - `title: optional string or null`

      The session's new title. Present only when the update changed it.

  - `BetaManagedAgentsStartEvent object`

    Opens a preview of a buffered event. Carries the previewed event's type and id only. Followed by zero or more event_delta events with the same event id, normally concluded by the buffered event carrying that id. If the producing model request ends without that event (an error or interrupt mid-stream), its terminal span.model_request_end closes the preview. Only sent on stream connections that opt in via event_deltas; never appears in event history.

    - `type: "event_start"`

    - `event: BetaManagedAgentsStartEventPreview`

      The previewed event's type and id. The event type determines which delta types the preview's event_delta events carry: agent.message events stream content_delta fragments; agent.thinking previews are start-only — no deltas follow, and the buffered agent.thinking with the same id concludes them.

      - `BetaManagedAgentsAgentMessagePreview object`

        - `type: "agent.message"`

        - `id: string`

          The id the buffered agent.message will carry if it is emitted. Matches the event_id on this preview's event_delta events.

      - `BetaManagedAgentsAgentThinkingPreview object`

        - `type: "agent.thinking"`

        - `id: string`

          The id the buffered agent.thinking will carry if it is emitted. Start-only — no event_delta events follow.

  - `BetaManagedAgentsDeltaEvent object`

    An incremental update to an event that is still being streamed. Deltas are best-effort and may stop early; when the buffered event with id == event_id is produced it carries the complete content. A model request that ends early (an error or interrupt) produces no buffered event — its terminal span.model_request_end closes the preview. Only sent on stream connections that opt in via event_deltas; never appears in event history.

    - `type: "event_delta"`

    - `delta: BetaManagedAgentsDeltaContent`

      One fragment of the previewed event. The delta type is named for the previewed event's field it streams into: agent.message events stream content_delta fragments, each a partial element of the content array.

      - `type: "content_delta"`

      - `content: BetaManagedAgentsTextBlock`

        A partial element of the content array at index, typed like the element itself — the same shape the buffered agent.message carries in content.

      - `index: optional number`

        Which entry in the previewed event's content array this fragment lands in. Insert content as that entry when the index is new; append to the existing entry otherwise.

    - `event_id: string`

      The id of the event being previewed. Matches event.id on the corresponding event_start and the buffered event that reconciles the preview.

  - `BetaManagedAgentsSystemMessageEvent object`

    A mid-conversation system message event. Carries system-role content that is appended to the session as a `role: "system"` turn.

    - `type: "system.message"`

    - `id: string`

      Unique identifier for this event.

    - `content: array of BetaManagedAgentsSystemContentBlock`

      System content blocks. Text-only.

      - `type: "text"`

      - `text: string`

        The text content.

        minLength: 1

    - `processed_at: optional string or null`

      Timestamp when this system message was processed.

      format: date-time

  - `BetaManagedAgentsSessionUsageEvent object`

    Periodic snapshot of the session's cumulative usage and tracked list cost.

    - `type: "session.usage"`

    - `id: string`

      Unique identifier for this event.

    - `processed_at: string`

      Timestamp when the snapshot was taken.

      format: date-time

    - `usage: BetaManagedAgentsSessionUsageSnapshot`

      The session's cumulative usage at the snapshot time.

      - `active_seconds: optional number`

        Cumulative time in seconds during which the session had at least one thread in running status. Overlapping activity from concurrent threads is counted once. This is the duration the session's runtime cost is priced on.

        format: double

      - `cache_creation: optional BetaManagedAgentsCacheCreationUsage`

        Tokens used to create prompt cache entries, broken down by cache TTL.

        - `ephemeral_1h_input_tokens: optional number`

          Tokens used to create 1-hour ephemeral cache entries.

          format: int64

        - `ephemeral_5m_input_tokens: optional number`

          Tokens used to create 5-minute ephemeral cache entries.

          format: int64

      - `cache_read_input_tokens: optional number`

        Total tokens read from prompt cache.

        format: int64

      - `input_tokens: optional number`

        Total input tokens consumed across all turns.

        format: int64

      - `list_cost: optional BetaMonetaryAmount`

        Cumulative list cost of the session across all turns, priced at public list rates.

      - `output_tokens: optional number`

        Total output tokens generated across all turns.

        format: int64

      - `server_tool_use: optional BetaManagedAgentsServerToolUsage`

        Cumulative server-executed tool usage across all turns.

        - `web_fetch_requests: optional number`

          Number of server-executed web fetch requests.

          format: int32

        - `web_search_requests: optional number`

          Number of server-executed web search requests.

          format: int32

    - `budget: optional BetaManagedAgentsBudgetLimit or null`

      The session's configured budget at the snapshot time, or null when the session has no budget.

  - `BetaManagedAgentsWorkflowRunCreatedEvent object`

    A workflow run was created. A workflow run is background work that the session's agent starts. Emitted once per run, before the run's other `workflow_run.*` events.

    - `type: "workflow_run.created"`

    - `id: string`

      Unique identifier for this event.

    - `description: string or null`

      Description that the agent gave the run, passed on as written, or `null` if it gave none.

    - `name: string`

      Name that the agent gave the run, passed on as written, or a name that the server assigned.

    - `phases: array of BetaManagedAgentsWorkflowRunPhase`

      The phases that the run's plan declares, in the plan's order. Can be empty.

      - `id: string`

        Unique identifier for the phase.

      - `description: string or null`

        Description that the agent gave the phase, passed on as written, or `null` if it gave none.

      - `name: string`

        Name that the agent gave the phase, passed on as written.

    - `processed_at: string`

      Timestamp when this event was processed.

      format: date-time

    - `workflow_run_id: string`

      Identifier of the run. The same value is on all of the run's `workflow_run.*` events.

  - `BetaManagedAgentsWorkflowRunStatusEndedEvent object`

    A workflow run ended. Emitted once per run, as the last of the run's `workflow_run.*` events.

    - `type: "workflow_run.status_ended"`

    - `id: string`

      Unique identifier for this event.

    - `processed_at: string`

      Timestamp when this event was processed.

      format: date-time

    - `result: BetaManagedAgentsWorkflowRunResult`

      How the run ended.

      - `BetaManagedAgentsWorkflowRunResultCompleted object`

        The run's plan, a program that the agent wrote, finished. This does not say whether the work succeeded.

        - `type: "completed"`

      - `BetaManagedAgentsWorkflowRunResultErrorObject object`

        The run failed or reached its time limit.

        - `type: "error"`

        - `error: BetaManagedAgentsWorkflowRunErrorObject`

          Why the run did not finish.

          - `BetaManagedAgentsTimeoutWorkflowRunErrorObject object`

            The run reached its time limit.

            - `type: "timeout_error"`

            - `message: string`

              Short explanation written by the server. It never contains content from the run or its agents.

          - `BetaManagedAgentsProgramWorkflowRunErrorObject object`

            The plan, a program that the agent wrote, failed, or the server refused it.

            - `type: "program_error"`

            - `message: string`

              Short explanation written by the server. It never contains content from the run or its agents.

          - `BetaManagedAgentsUnknownWorkflowRunErrorObject object`

            A failure that has no type of its own.

            - `type: "unknown_error"`

            - `message: string`

              Short explanation written by the server. It never contains content from the run or its agents.

          - `BetaManagedAgentsThreadLimitWorkflowRunErrorObject object`

            The run exceeded the limit on the number of threads that a run can create.

            - `type: "thread_limit_error"`

            - `message: string`

              Short explanation written by the server. It never contains content from the run or its agents.

          - `BetaManagedAgentsMaxWorkflowRunsWorkflowRunErrorObject object`

            No run was created, because the session was at its limit of open workflow runs, which are runs that have not ended. Only `workflow_run.error` carries this type.

            - `type: "max_workflow_runs_error"`

            - `message: string`

              Short explanation written by the server. It never contains content from the run or its agents.

      - `BetaManagedAgentsWorkflowRunResultStopped object`

        The agent stopped the run.

        - `type: "stopped"`

    - `workflow_run_id: string`

      Identifier of the run. The same value is on all of the run's `workflow_run.*` events.

  - `BetaManagedAgentsWorkflowRunPhaseStartedEvent object`

    A workflow run's plan entered a phase.

    - `type: "workflow_run.phase_started"`

    - `id: string`

      Unique identifier for this event.

    - `processed_at: string`

      Timestamp when this event was processed.

      format: date-time

    - `workflow_run_id: string`

      Identifier of the run. The same value is on all of the run's `workflow_run.*` events.

    - `workflow_run_phase_id: string`

      Identifier of the phase, as in `phases` on the run's `workflow_run.created` event.

  - `BetaManagedAgentsWorkflowRunPhaseEndedEvent object`

    A workflow run's plan left a phase, or the run's end closed it. Emitted once for every `workflow_run.phase_started` event, before the run's `workflow_run.status_ended` event. The event does not say whether the plan finished the phase's work, or why it left.

    - `type: "workflow_run.phase_ended"`

    - `id: string`

      Unique identifier for this event.

    - `phase_started_id: string`

      Identifier of the `workflow_run.phase_started` event that opened the phase.

    - `processed_at: string`

      Timestamp when this event was processed.

      format: date-time

    - `workflow_run_id: string`

      Identifier of the run. The same value is on all of the run's `workflow_run.*` events.

    - `workflow_run_phase_id: string`

      Identifier of the phase, as in `phases` on the run's `workflow_run.created` event.

  - `BetaManagedAgentsWorkflowRunStatusRunningEvent object`

    A workflow run is running. Emitted when the run starts to execute, and each time it resumes after being idle. A run that starts idle emits `workflow_run.status_idle` first.

    - `type: "workflow_run.status_running"`

    - `id: string`

      Unique identifier for this event.

    - `processed_at: string`

      Timestamp when this event was processed.

      format: date-time

    - `workflow_run_id: string`

      Identifier of the run. The same value is on all of the run's `workflow_run.*` events.

  - `BetaManagedAgentsWorkflowRunStatusIdleEvent object`

    A workflow run is idle. Emitted each time the run goes idle, whatever the cause. If the run ends while idle, no `workflow_run.status_running` comes between this event and its `workflow_run.status_ended`.

    - `type: "workflow_run.status_idle"`

    - `id: string`

      Unique identifier for this event.

    - `processed_at: string`

      Timestamp when this event was processed.

      format: date-time

    - `workflow_run_id: string`

      Identifier of the run. The same value is on all of the run's `workflow_run.*` events.

  - `BetaManagedAgentsWorkflowRunErrorEvent object`

    A workflow run met an error, or an error kept a run from being created. A run that ends with a `result.type` of `error` emits this event before its `workflow_run.status_ended`, with the same `error`.

    - `type: "workflow_run.error"`

    - `id: string`

      Unique identifier for this event.

    - `error: BetaManagedAgentsWorkflowRunErrorObject`

      Why the run did not finish, or was not created.

    - `processed_at: string`

      Timestamp when this event was processed.

      format: date-time

    - `workflow_run_id: string or null`

      Identifier of the run that met the error, or `null` when the error kept a run from being created.

## Example

```bash
curl https://api.anthropic.com/v1/sessions/$SESSION_ID/threads/$THREAD_ID/stream \
    -H 'anthropic-version: 2026-10-21' \
    -H 'anthropic-beta: managed-agents-2026-04-01' \
    -H "Authorization: Bearer $ANTHROPIC_API_KEY"
```

### Response (200)

```json
{
  "id": "sevt_011CZkZGPp1iBcp4kaQSihUm",
  "content": [
    {
      "text": "Where is my order #1234?",
      "type": "text"
    }
  ],
  "type": "user.message",
  "processed_at": "2026-03-15T10:00:00Z"
}
```

## Example (Claude Platform on AWS)

```bash
curl https://aws-external-anthropic.$AWS_REGION.api.aws/v1/sessions/$SESSION_ID/threads/$THREAD_ID/stream \
    -H 'anthropic-version: 2026-10-21' \
    -H 'anthropic-beta: managed-agents-2026-04-01' \
    --aws-sigv4 "aws:amz:$AWS_REGION:aws-external-anthropic" \
    --user "$AWS_ACCESS_KEY_ID:$AWS_SECRET_ACCESS_KEY" \
    -H "x-amz-security-token: $AWS_SESSION_TOKEN" \
    -H "anthropic-workspace-id: $ANTHROPIC_AWS_WORKSPACE_ID"
```

## Example (Google Cloud, Anthropic managed)

```bash
curl https://claude.googleapis.com/v1/projects/$ANTHROPIC_GOOGLE_CLOUD_PROJECT/locations/global/workspaces/$ANTHROPIC_GOOGLE_CLOUD_WORKSPACE_ID/invoke/v1/sessions/$SESSION_ID/threads/$THREAD_ID/stream \
    -H 'anthropic-version: 2026-10-21' \
    -H 'anthropic-beta: managed-agents-2026-04-01' \
    -H "Authorization: Bearer $(gcloud auth application-default print-access-token)"
```