---
title: Summaries
url: https://platform.claude.com/docs/en/api/beta/organization/analytics/summaries
---

# Summaries

## Get Activity Summaries

**GET** `/v1/organizations/analytics/summaries`

Get organization-wide activity summaries for a date range.

Returns one entry per day from `starting_date` (inclusive) to `ending_date`
(exclusive) in `data`, the same `data` / `next_page` envelope as the other
analytics list endpoints; the series is currently returned in full, so
`next_page` is always null.
Data is typically available with a 1-day lag and may be revised by a few
percent over the following days: when `ending_date` is omitted it
defaults to the most recent available day + 1, so the last entry covers
the most recent available day. The series can be scoped to an RBAC group
via `filter[]=rbac_group_id:{id}`. Available to organizations on a Claude
Enterprise plan. Requires an API key with the `read:analytics` scope.

### Query parameters

- `starting_date: string`

  UTC date in YYYY-MM-DD format. Start of the date range (inclusive). Data is typically available with a 1-day lag (varies by query; the error for a too-recent date names the latest available day) and may be revised by a few percent over the following days. No earlier than 2026-01-01.

  format: date

- `ending_date: optional string`

  UTC date in YYYY-MM-DD format. End of the date range (exclusive). Data is typically available with a 1-day lag, so this can be at most today — which is also the default when omitted, making the last entry cover the most recent available day. Data may be revised by a few percent over the following days. The range may span at most 366 days.

  format: date

- `"filter[]": optional array of string`

  Filters as `dimension:value`. Only `rbac_group_id` is supported (e.g. `filter[]=rbac_group_id:{id}`); repeat the param to OR across groups. Scopes the whole day series to members of the matching group(s), re-aggregated from member-level activity — org-wide seat/invite fields and the adoption rates derived from them are null on scoped rows. `rbac_group_id` accepts the tagged id (`rbac_group_...`, as emitted in responses and by the spend-limits API) or a bare group UUID, and matches users who held the group at any point during each UTC day (time-of-usage attribution). At most 100 entries.

  maxItems: 100

- `limit: optional number`

  Number of results per page (1-1000, default 100). The day series (at most 366 entries) is currently returned in full in a single page, so `limit` does not yet shorten it.

  minimum: 1, maximum: 1000

- `page: optional string`

  Opaque cursor from a previous response's `next_page` field. `next_page` is currently always null, so there is never a cursor to send.

### Headers

- `"anthropic-version": optional string`

  The version of the Claude API you want to use.

  Read more about versioning and our version history [here](https://platform.claude.com/docs/en/api/versioning?sdk=http).

### Returns

- `data: array of BetaAnalyticsSingleDayActivitySummary`

  One entry per day in the requested range, ascending by date.

  - `assigned_seat_count: number or null`

    Number of seats currently assigned to members. Null when the response is scoped to an RBAC group — seat assignment is org-wide and has no per-group analogue.

  - `cowork_daily_active_user_count: number`

    Number of users with Cowork activity on the requested day

  - `cowork_monthly_active_user_count: number`

    Number of users with Cowork activity in the 30-day rolling window

  - `cowork_weekly_active_user_count: number`

    Number of users with Cowork activity in the 7-day rolling window

  - `daily_active_user_count: number`

    Number of users with token consumption on the requested day

  - `daily_adoption_rate: number or null`

    Percentage of assigned seats with activity on the requested day (`DAU / assigned_seat_count * 100`). Null when the response is scoped to an RBAC group.

  - `ending_at: string`

    End of the aggregation period (exclusive), UTC midnight in RFC 3339 format (e.g. `2026-01-16T00:00:00Z`).

    format: date-time

  - `monthly_active_user_count: number`

    Number of users with token consumption in the 30-day rolling window

  - `monthly_adoption_rate: number or null`

    Percentage of assigned seats with activity in the 30-day rolling window (`MAU / assigned_seat_count * 100`). Null when the response is scoped to an RBAC group.

  - `pending_invite_count: number or null`

    Number of pending invitations to join the organization. Null when the response is scoped to an RBAC group.

  - `starting_at: string`

    Start of the aggregation period (inclusive), UTC midnight in RFC 3339 format (e.g. `2026-01-15T00:00:00Z`).

    format: date-time

  - `weekly_active_user_count: number`

    Number of users with token consumption in the 7-day rolling window

  - `weekly_adoption_rate: number or null`

    Percentage of assigned seats with activity in the 7-day rolling window (`WAU / assigned_seat_count * 100`). Null when the response is scoped to an RBAC group.

  - `chat_cowork_unified_daily_active_user_count: optional number or null`

    Number of users with activity in Chat and Cowork unified on the requested day. Omitted from the response where Chat and Cowork unified is not available.

  - `chat_cowork_unified_monthly_active_user_count: optional number or null`

    Number of users with activity in Chat and Cowork unified in the 28-day rolling window (30 days when the request filters by `rbac_group_id`). Omitted from the response where Chat and Cowork unified is not available.

  - `chat_cowork_unified_weekly_active_user_count: optional number or null`

    Number of users with activity in Chat and Cowork unified in the 7-day rolling window. Omitted from the response where Chat and Cowork unified is not available.

  - `chat_daily_active_user_count: optional number or null`

    Number of users with claude.ai (chat) activity on the requested day. Omitted from the response while the per-product breakdown is not enabled for this organization.

  - `chat_monthly_active_user_count: optional number or null`

    Number of users with claude.ai (chat) activity in the 30-day rolling window. Omitted from the response while the per-product breakdown is not enabled for this organization.

  - `chat_weekly_active_user_count: optional number or null`

    Number of users with claude.ai (chat) activity in the 7-day rolling window. Omitted from the response while the per-product breakdown is not enabled for this organization.

  - `claude_code_daily_active_user_count: optional number or null`

    Number of users with Claude Code activity on the requested day. Omitted from the response while the per-product breakdown is not enabled for this organization.

  - `claude_code_monthly_active_user_count: optional number or null`

    Number of users with Claude Code activity in the 30-day rolling window. Omitted from the response while the per-product breakdown is not enabled for this organization.

  - `claude_code_weekly_active_user_count: optional number or null`

    Number of users with Claude Code activity in the 7-day rolling window. Omitted from the response while the per-product breakdown is not enabled for this organization.

  - `claude_design_daily_active_user_count: optional number or null`

    Number of users with Claude Design activity on the requested day. Omitted from the response while the per-product breakdown is not enabled for this organization.

  - `claude_design_monthly_active_user_count: optional number or null`

    Number of users with Claude Design activity in the 30-day rolling window. Omitted from the response while the per-product breakdown is not enabled for this organization.

  - `claude_design_weekly_active_user_count: optional number or null`

    Number of users with Claude Design activity in the 7-day rolling window. Omitted from the response while the per-product breakdown is not enabled for this organization.

  - `claude_tag_daily_active_user_count: optional number or null`

    Number of Slack users active in Claude Tag on the requested day. Counts distinct Slack users, including users who have not linked a Claude account, so it can exceed `daily_active_user_count` and `assigned_seat_count`. Null on a day with no measured value, when Claude Tag data cannot be read for the request, and when the response is scoped to an RBAC group, because an unlinked user belongs to no group. Omitted from the response on deployments that do not offer Claude Tag reporting.

  - `claude_tag_monthly_active_user_count: optional number or null`

    Number of Slack users active in Claude Tag in the 28-day rolling window. Counts distinct Slack users, including users who have not linked a Claude account, so it can exceed `daily_active_user_count` and `assigned_seat_count`. Null on a day with no measured value, when Claude Tag data cannot be read for the request, and when the response is scoped to an RBAC group, because an unlinked user belongs to no group. Omitted from the response on deployments that do not offer Claude Tag reporting.

  - `claude_tag_weekly_active_user_count: optional number or null`

    Number of Slack users active in Claude Tag in the 7-day rolling window. Counts distinct Slack users, including users who have not linked a Claude account, so it can exceed `daily_active_user_count` and `assigned_seat_count`. Null on a day with no measured value, when Claude Tag data cannot be read for the request, and when the response is scoped to an RBAC group, because an unlinked user belongs to no group. Omitted from the response on deployments that do not offer Claude Tag reporting.

  - `office_agent_daily_active_user_count: optional number or null`

    Number of users with Claude in Office activity on the requested day. Omitted from the response while the per-product breakdown is not enabled for this organization.

  - `office_agent_monthly_active_user_count: optional number or null`

    Number of users with Claude in Office activity in the 30-day rolling window. Omitted from the response while the per-product breakdown is not enabled for this organization.

  - `office_agent_weekly_active_user_count: optional number or null`

    Number of users with Claude in Office activity in the 7-day rolling window. Omitted from the response while the per-product breakdown is not enabled for this organization.

  - `science_daily_active_user_count: optional number or null`

    Number of users with Claude Science activity on the requested day. Omitted from the response while the per-product breakdown is not enabled for this organization.

  - `science_entitled_user_count: optional number or null`

    Number of users with a Claude Science seat entitlement (per-seat RBAC) at the time of the daily snapshot. The funnel top; independent of the org-level Claude Science toggle. Null when the response is scoped to an RBAC group — entitlement is org-wide and has no per-group analogue. Omitted from the response while the per-product breakdown is not enabled for this organization.

  - `science_monthly_active_user_count: optional number or null`

    Number of users with Claude Science activity in the 30-day rolling window. Omitted from the response while the per-product breakdown is not enabled for this organization.

  - `science_weekly_active_user_count: optional number or null`

    Number of users with Claude Science activity in the 7-day rolling window. Omitted from the response while the per-product breakdown is not enabled for this organization.

- `next_page: string or null`

  Opaque cursor for the next page, or null if no more results. Currently always null: the day series is returned in full.

### Example

```bash
curl -G https://api.anthropic.com/v1/organizations/analytics/summaries \
    -H 'anthropic-version: 2026-10-21' \
    -H "Authorization: Bearer $ANTHROPIC_API_KEY" \
    -d 'starting_date=2026-09-01'
```

#### Response (200)

```json
{
  "data": [
    {
      "assigned_seat_count": 0,
      "cowork_daily_active_user_count": 0,
      "cowork_monthly_active_user_count": 0,
      "cowork_weekly_active_user_count": 0,
      "daily_active_user_count": 0,
      "daily_adoption_rate": 0,
      "ending_at": "2019-12-27T18:11:19.117Z",
      "monthly_active_user_count": 0,
      "monthly_adoption_rate": 0,
      "pending_invite_count": 0,
      "starting_at": "2019-12-27T18:11:19.117Z",
      "weekly_active_user_count": 0,
      "weekly_adoption_rate": 0,
      "chat_cowork_unified_daily_active_user_count": 0,
      "chat_cowork_unified_monthly_active_user_count": 0,
      "chat_cowork_unified_weekly_active_user_count": 0,
      "chat_daily_active_user_count": 0,
      "chat_monthly_active_user_count": 0,
      "chat_weekly_active_user_count": 0,
      "claude_code_daily_active_user_count": 0,
      "claude_code_monthly_active_user_count": 0,
      "claude_code_weekly_active_user_count": 0,
      "claude_design_daily_active_user_count": 0,
      "claude_design_monthly_active_user_count": 0,
      "claude_design_weekly_active_user_count": 0,
      "claude_tag_daily_active_user_count": 0,
      "claude_tag_monthly_active_user_count": 0,
      "claude_tag_weekly_active_user_count": 0,
      "office_agent_daily_active_user_count": 0,
      "office_agent_monthly_active_user_count": 0,
      "office_agent_weekly_active_user_count": 0,
      "science_daily_active_user_count": 0,
      "science_entitled_user_count": 0,
      "science_monthly_active_user_count": 0,
      "science_weekly_active_user_count": 0
    }
  ],
  "next_page": "next_page"
}
```