---
title: Tags
url: https://platform.claude.com/docs/en/api/beta/organization/apps/projects/tags
---

# Tags

## Get Project Tags

**GET** `/v1/organizations/apps/projects/{claude_project_id}/tags`

Retrieve a project's tags.

Not every project can have tags. See [Which projects can have tags](https://platform.claude.com/docs/en/manage-claude/project-tags?sdk=http#which-projects-can-have-tags).

**Accepted credentials:** an organization-level Admin API key with the `read:project_tags` scope.

Every request must include the beta header `anthropic-beta: ce-project-tags-2026-10-09`. The SDKs and the `ant` CLI send it for you. A request without it, or from an organization that doesn't have access to project tags, returns `404`. The Admin API for project tags is in beta for eligible Claude Enterprise organizations. See [Before you begin](https://platform.claude.com/docs/en/manage-claude/project-tags?sdk=http#before-you-begin).

### Path parameters

- `claude_project_id: string`

  ID of the project. Treat it as an opaque string. These endpoints don't list projects. To get the ID, see [Find a project's ID](https://platform.claude.com/docs/en/manage-claude/project-tags?sdk=http#find-a-projects-id).

### Headers

- `"anthropic-version": optional string`

  The version of the Claude API you want to use.

  Read more about versioning and our version history [here](https://platform.claude.com/docs/en/api/versioning?sdk=http).

- `"anthropic-beta": array of AnthropicBeta`

  This endpoint is in beta: requests must send `ce-project-tags-2026-10-09` in this header.

  - `string`

  - `"computer-use-2024-10-22"`

  - `"computer-use-2025-01-24"`

  - `"output-128k-2025-02-19"`

  - `"mcp-client-2025-04-04"`

  - `"mcp-client-2025-11-20"`

  - `"dev-full-thinking-2025-05-14"`

  - `"interleaved-thinking-2025-05-14"`

  - `"code-execution-2025-05-22"`

  - `"context-1m-2025-08-07"`

  - `"context-management-2025-06-27"`

  - `"model-context-window-exceeded-2025-08-26"`

  - `"fast-mode-2026-02-01"`

  - `"output-300k-2026-03-24"`

  - `"user-profiles-2026-03-24"`

  - `"user-profiles-2026-08-18"`

  - `"user-profiles-2026-09-04"`

  - `"advisor-tool-2026-03-01"`

  - `"managed-agents-2026-04-01"`

  - `"dreaming-2026-04-21"`

  - `"thinking-token-count-2026-05-13"`

  - `"server-side-fallback-2026-06-01"`

  - `"server-side-fallback-2026-07-01"`

  - `"fallback-credit-2026-06-01"`

  - `"fallback-credit-2026-07-01"`

  - `"agent-memory-2026-07-22"`

  - `"mid-conversation-tool-changes-2026-07-01"`

  - `"compact-2026-01-12"`

  - `"computer-use-2025-11-24"`

  - `"mcp-tunnels-2026-06-22"`

  - `"structured-outputs-2025-11-13"`

  - `"task-budgets-2026-03-13"`

  - `"thinking-display-updates-2026-08-18"`

  - `"mid-conversation-output-config-2026-07-01"`

  - `"thinking-binding-controls-2026-08-01"`

  - `"mid-conversation-system-clear-at-2026-08-21"`

  - `"compact-2026-09-04"`

  - `"inline-tools-2026-09-15"`

  - `"mcp-client-2026-09-15"`

  - `"ce-plugins-2026-09-01"`

  - `"spend-limit-reads-2026-09-26"`

  - `"telemetry-destinations-2026-08-11"`

  - `"webhooks-2026-10-07"`

  - `"admin-user-sign-out-2026-10-08"`

  - `"message-threads-2026-08-12"`

  - `"analytics-usage-cost-2026-08-24"`

  - `"experimental-claude-tag-2026-10-21"`

  - `"admin-ip-allowlist-2026-10-22"`

  - `"ce-claude-code-managed-settings-2026-10-06"`

  - `"ce-connectors-2026-09-16"`

  - `"ce-project-tags-2026-10-09"`

  - `"efs-2026-10-01"`

  - `"google-managed-data-controls-2026-09-01"`

  - `"mcp-client-2026-11-21"`

  - `"platform-efs-attestation-2026-11-05"`

  - `"resumption-2026-10-08"`

  - `"thinking-display-titles-2026-12-01"`

  - `"user-profiles-billing-2026-10-01"`

### Returns

- `BetaProjectTags object`

  A project's tags.

  - `type: "project_tags"`

    Object type. Always `project_tags`.

    default: project_tags

  - `claude_project_id: string`

    The project's ID. Treat it as an opaque string.

  - `tags: map[string]`

    The project's tags. Each name is a tag key's `key`, and each value is the project's value for that key. Archived keys are included. A key with no value is absent, and the object is empty when the project has no tags.

### Errors

Any method can also return the general [HTTP errors](https://platform.claude.com/docs/en/api/errors?sdk=http).

Each code below is the value of `error.details.error_code` in the response body.

- `cmek_key_disabled` (HTTP status 400)

  The workspace's customer-managed encryption key is disabled or revoked. Re-enable the key, then retry.

- `sandbox_egress_restricted` (HTTP status 403)

  The request came from a Claude sandbox with restricted network access, which is not allowed to make this request. Send it from outside the sandbox, or from a sandbox with unrestricted network access.

### Example

```bash
curl https://api.anthropic.com/v1/organizations/apps/projects/$CLAUDE_PROJECT_ID/tags \
    -H 'anthropic-version: 2026-10-21' \
    -H 'anthropic-beta: ce-project-tags-2026-10-09' \
    -H "Authorization: Bearer $ANTHROPIC_API_KEY"
```

#### Response (200)

```json
{
  "claude_project_id": "claude_project_id",
  "tags": {
    "foo": "string"
  },
  "type": "project_tags"
}
```

## Update Project Tags

**POST** `/v1/organizations/apps/projects/{claude_project_id}/tags`

Set or remove a project's tags, merging the changes into the tags it has. Values for keys you don't name are kept.

Not every project can have tags. See [Which projects can have tags](https://platform.claude.com/docs/en/manage-claude/project-tags?sdk=http#which-projects-can-have-tags).

A tag set with an upgraded project's classic ID stays on the classic project and doesn't reach the upgraded project.

On the project that the request names, all of the changes apply, or none do. A project can have values for at most 16 tag keys, archived keys included. The limit applies to the result, so one request can remove a tag and add another.

**Accepted credentials:** an organization-level Admin API key with the `write:project_tags` scope.

Every request must include the beta header `anthropic-beta: ce-project-tags-2026-10-09`. The SDKs and the `ant` CLI send it for you. A request without it, or from an organization that doesn't have access to project tags, returns `404`. The Admin API for project tags is in beta for eligible Claude Enterprise organizations. See [Before you begin](https://platform.claude.com/docs/en/manage-claude/project-tags?sdk=http#before-you-begin).

A write that returns `503` may have applied. Retrying it is safe.

### Path parameters

- `claude_project_id: string`

  ID of the project. Treat it as an opaque string. These endpoints don't list projects. To get the ID, see [Find a project's ID](https://platform.claude.com/docs/en/manage-claude/project-tags?sdk=http#find-a-projects-id).

### Headers

- `"anthropic-version": optional string`

  The version of the Claude API you want to use.

  Read more about versioning and our version history [here](https://platform.claude.com/docs/en/api/versioning?sdk=http).

- `"anthropic-beta": array of AnthropicBeta`

  This endpoint is in beta: requests must send `ce-project-tags-2026-10-09` in this header.

  - `string`

  - `"computer-use-2024-10-22"`

  - `"computer-use-2025-01-24"`

  - `"output-128k-2025-02-19"`

  - `"mcp-client-2025-04-04"`

  - `"mcp-client-2025-11-20"`

  - `"dev-full-thinking-2025-05-14"`

  - `"interleaved-thinking-2025-05-14"`

  - `"code-execution-2025-05-22"`

  - `"context-1m-2025-08-07"`

  - `"context-management-2025-06-27"`

  - `"model-context-window-exceeded-2025-08-26"`

  - `"fast-mode-2026-02-01"`

  - `"output-300k-2026-03-24"`

  - `"user-profiles-2026-03-24"`

  - `"user-profiles-2026-08-18"`

  - `"user-profiles-2026-09-04"`

  - `"advisor-tool-2026-03-01"`

  - `"managed-agents-2026-04-01"`

  - `"dreaming-2026-04-21"`

  - `"thinking-token-count-2026-05-13"`

  - `"server-side-fallback-2026-06-01"`

  - `"server-side-fallback-2026-07-01"`

  - `"fallback-credit-2026-06-01"`

  - `"fallback-credit-2026-07-01"`

  - `"agent-memory-2026-07-22"`

  - `"mid-conversation-tool-changes-2026-07-01"`

  - `"compact-2026-01-12"`

  - `"computer-use-2025-11-24"`

  - `"mcp-tunnels-2026-06-22"`

  - `"structured-outputs-2025-11-13"`

  - `"task-budgets-2026-03-13"`

  - `"thinking-display-updates-2026-08-18"`

  - `"mid-conversation-output-config-2026-07-01"`

  - `"thinking-binding-controls-2026-08-01"`

  - `"mid-conversation-system-clear-at-2026-08-21"`

  - `"compact-2026-09-04"`

  - `"inline-tools-2026-09-15"`

  - `"mcp-client-2026-09-15"`

  - `"ce-plugins-2026-09-01"`

  - `"spend-limit-reads-2026-09-26"`

  - `"telemetry-destinations-2026-08-11"`

  - `"webhooks-2026-10-07"`

  - `"admin-user-sign-out-2026-10-08"`

  - `"message-threads-2026-08-12"`

  - `"analytics-usage-cost-2026-08-24"`

  - `"experimental-claude-tag-2026-10-21"`

  - `"admin-ip-allowlist-2026-10-22"`

  - `"ce-claude-code-managed-settings-2026-10-06"`

  - `"ce-connectors-2026-09-16"`

  - `"ce-project-tags-2026-10-09"`

  - `"efs-2026-10-01"`

  - `"google-managed-data-controls-2026-09-01"`

  - `"mcp-client-2026-11-21"`

  - `"platform-efs-attestation-2026-11-05"`

  - `"resumption-2026-10-08"`

  - `"thinking-display-titles-2026-12-01"`

  - `"user-profiles-billing-2026-10-01"`

### Body parameters

- `tags: map[string]`

  Changes to merge into the project's tags, at most 64 tag keys. Each name must match a tag key's `key` exactly, including letter case. A string of 1 to 256 characters sets or replaces the tag key's value, and `null` removes it. Tag keys that you don't name keep their values, and `{}` changes nothing.

### Returns

- `BetaProjectTags object`

  A project's tags.

  - `type: "project_tags"`

    Object type. Always `project_tags`.

    default: project_tags

  - `claude_project_id: string`

    The project's ID. Treat it as an opaque string.

  - `tags: map[string]`

    The project's tags. Each name is a tag key's `key`, and each value is the project's value for that key. Archived keys are included. A key with no value is absent, and the object is empty when the project has no tags.

### Errors

Any method can also return the general [HTTP errors](https://platform.claude.com/docs/en/api/errors?sdk=http).

Each code below is the value of `error.details.error_code` in the response body.

- `cmek_key_disabled` (HTTP status 400)

  The workspace's customer-managed encryption key is disabled or revoked. Re-enable the key, then retry.

- `invalid_tag_value` (HTTP status 400)

  A tag value is not a string of 1 to 256 characters with no leading or trailing whitespace, no `anthropic:` prefix in any letter case, and no control, line-break, invisible or blank-looking characters. A project's tags also take `null`, which removes a key's value.

- `tag_key_archived` (HTTP status 400)

  The tag key is archived. Values cannot be added to it, and a project's value for it can only be removed or sent back unchanged.

- `tag_value_archived` (HTTP status 400)

  The tag key accepts any value except the archived values on its list, and this is one of them, so only a project that already has it can keep it. Use another value.

- `tag_value_not_on_list` (HTTP status 400)

  The tag key accepts only its active listed values, or the value the project already has. Add the value to the list first; an archived value must be made active again in claude.ai's settings.

- `too_many_unlisted_tag_values` (HTTP status 400)

  The tag key accepts any value and has reached its limit of different values that are not on its list. Use a value it has had before, use another tag key, or have an owner switch it to a list in claude.ai's settings and add the value to the list.

- `unknown_tag_key` (HTTP status 400)

  A key in `tags` does not exactly match the name of one of the organization's tag keys (case-sensitive).

- `sandbox_egress_restricted` (HTTP status 403)

  The request came from a Claude sandbox with restricted network access, which is not allowed to make this request. Send it from outside the sandbox, or from a sandbox with unrestricted network access.

### Example

```bash
curl https://api.anthropic.com/v1/organizations/apps/projects/$CLAUDE_PROJECT_ID/tags \
    -H 'Content-Type: application/json' \
    -H 'anthropic-version: 2026-10-21' \
    -H 'anthropic-beta: ce-project-tags-2026-10-09' \
    -H "Authorization: Bearer $ANTHROPIC_API_KEY" \
    -d '{
          "tags": {
            "foo": "x"
          }
        }'
```

#### Response (200)

```json
{
  "claude_project_id": "claude_project_id",
  "tags": {
    "foo": "string"
  },
  "type": "project_tags"
}
```

## Domain types

### Beta Project Tags

- `BetaProjectTags object`

  A project's tags.

  - `type: "project_tags"`

    Object type. Always `project_tags`.

    default: project_tags

  - `claude_project_id: string`

    The project's ID. Treat it as an opaque string.

  - `tags: map[string]`

    The project's tags. Each name is a tag key's `key`, and each value is the project's value for that key. Archived keys are included. A key with no value is absent, and the object is empty when the project has no tags.