---
title: Targets
url: https://platform.claude.com/docs/en/api/beta/organization/claude_tag/bundles/targets
---

# Targets

## List Bundle Targets

**GET** `/v1/organizations/claude_tag/bundles/{bundle_id}/targets`

List the Slack channels and Slack workspaces a Bundle is attached to, newest first by `created_at`. Only channels and workspaces the organization owns are listed; a Bundle that is attached to anything else has no Bundle Target for it.

### Path parameters

- `bundle_id: string`

  The Bundle's identifier, starting with `capp_`.

### Query parameters

- `limit: optional number`

  Number of items to return per page, between 1 and 100. Defaults to 20.

  format: int32, maximum: 100

- `page: optional string`

  Opaque cursor from a previous response's `next_page`.

### Headers

- `"anthropic-version": optional string`

  The version of the Claude API you want to use.

  Read more about versioning and our version history [here](https://platform.claude.com/docs/en/api/versioning?sdk=http).

- `"anthropic-beta": optional array of AnthropicBeta`

  This endpoint is in beta: requests must send `experimental-claude-tag-2026-10-21` in this header.

  - `string`

  - `"computer-use-2024-10-22"`

  - `"computer-use-2025-01-24"`

  - `"output-128k-2025-02-19"`

  - `"mcp-client-2025-04-04"`

  - `"mcp-client-2025-11-20"`

  - `"dev-full-thinking-2025-05-14"`

  - `"interleaved-thinking-2025-05-14"`

  - `"code-execution-2025-05-22"`

  - `"context-1m-2025-08-07"`

  - `"context-management-2025-06-27"`

  - `"model-context-window-exceeded-2025-08-26"`

  - `"fast-mode-2026-02-01"`

  - `"output-300k-2026-03-24"`

  - `"user-profiles-2026-03-24"`

  - `"user-profiles-2026-08-18"`

  - `"user-profiles-2026-09-04"`

  - `"advisor-tool-2026-03-01"`

  - `"managed-agents-2026-04-01"`

  - `"dreaming-2026-04-21"`

  - `"thinking-token-count-2026-05-13"`

  - `"server-side-fallback-2026-06-01"`

  - `"server-side-fallback-2026-07-01"`

  - `"fallback-credit-2026-06-01"`

  - `"fallback-credit-2026-07-01"`

  - `"agent-memory-2026-07-22"`

  - `"mid-conversation-tool-changes-2026-07-01"`

  - `"compact-2026-01-12"`

  - `"computer-use-2025-11-24"`

  - `"mcp-tunnels-2026-06-22"`

  - `"structured-outputs-2025-11-13"`

  - `"task-budgets-2026-03-13"`

  - `"thinking-display-updates-2026-08-18"`

  - `"mid-conversation-output-config-2026-07-01"`

  - `"thinking-binding-controls-2026-08-01"`

  - `"mid-conversation-system-clear-at-2026-08-21"`

  - `"compact-2026-09-04"`

  - `"inline-tools-2026-09-15"`

  - `"mcp-client-2026-09-15"`

  - `"ce-plugins-2026-09-01"`

  - `"spend-limit-reads-2026-09-26"`

  - `"telemetry-destinations-2026-08-11"`

  - `"webhooks-2026-10-07"`

  - `"admin-user-sign-out-2026-10-08"`

  - `"message-threads-2026-08-12"`

  - `"analytics-usage-cost-2026-08-24"`

  - `"experimental-claude-tag-2026-10-21"`

  - `"admin-ip-allowlist-2026-10-22"`

  - `"ce-claude-code-managed-settings-2026-10-06"`

  - `"ce-connectors-2026-09-16"`

  - `"ce-project-tags-2026-10-09"`

  - `"efs-2026-10-01"`

  - `"google-managed-data-controls-2026-09-01"`

  - `"mcp-client-2026-11-21"`

  - `"platform-efs-attestation-2026-11-05"`

  - `"resumption-2026-10-08"`

  - `"thinking-display-titles-2026-12-01"`

  - `"user-profiles-billing-2026-10-01"`

### Returns

- `data: array of BetaClaudeTagBundleTarget`

  Bundle Targets on this page, newest first.

  - `BetaClaudeTagSlackChannelBundleTarget object`

    One Bundle attached to one Slack channel. The Bundle can be used in that channel only.

    - `type: "slack_channel"`

    - `id: string`

      The Bundle Target's identifier. Starts with `btgt_`. No two Bundle Targets have the same one, and the same Bundle and target always give the same one, also after a detach and a new attach. It is opaque.

    - `created_at: string`

      Time the Bundle was attached.

      format: date-time

    - `slack_channel_id: string`

      The identifier of the Slack channel the Bundle is attached to, starting with `slch_`. It is the channel object's `id`, not Slack's `channel_id`.

  - `BetaClaudeTagSlackWorkspaceBundleTarget object`

    One Bundle attached to one Slack workspace. The Bundle can be used in the workspace and in every channel in it.

    - `type: "slack_workspace"`

    - `id: string`

      The Bundle Target's identifier. Starts with `btgt_`. No two Bundle Targets have the same one, and the same Bundle and target always give the same one, also after a detach and a new attach. It is opaque.

    - `created_at: string`

      Time the Bundle was attached.

      format: date-time

    - `slack_workspace_id: string`

      The identifier of the Slack workspace the Bundle is attached to, starting with `slws_`.

- `next_page: string or null`

  Cursor for the next page. Null on the last page.

### Errors

Any method can also return the general [HTTP errors](https://platform.claude.com/docs/en/api/errors?sdk=http).

Each code below is the value of `error.details.error_code` in the response body.

- `api_key_scope_missing` (HTTP status 403)

  The API key lacks the scope the request needs: `read:claude_tag` for a read, `write:claude_tag` for a change.

- `claude_tag_writes_not_enabled` (HTTP status 403)

  Changes through the Claude Tag API are not enabled for the organization.

- `compliance_configuration_restricted` (HTTP status 403)

  The organization's compliance configuration does not let Claude Tag store anything new.

- `organization_level_scoped_api_key_required` (HTTP status 403)

  The credential is not a scoped API key that is bound at the organization level.

### Example

```bash
curl https://api.anthropic.com/v1/organizations/claude_tag/bundles/$BUNDLE_ID/targets \
    -H 'anthropic-version: 2026-10-21' \
    -H 'anthropic-beta: experimental-claude-tag-2026-10-21' \
    -H "Authorization: Bearer $ANTHROPIC_API_KEY"
```

#### Response (200)

```json
{
  "data": [
    {
      "id": "id",
      "created_at": "2019-12-27T18:11:19.117Z",
      "slack_channel_id": "slack_channel_id",
      "type": "slack_channel"
    }
  ],
  "next_page": "next_page"
}
```

## Attach Bundle

**POST** `/v1/organizations/claude_tag/bundles/{bundle_id}/targets`

Attach a Bundle to a Slack channel or a Slack workspace. A Bundle attached to a workspace can be used in the workspace and in every channel in it. Attaching a Bundle to a channel or workspace it is already attached to returns the existing Bundle Target. The channel or workspace must be set up: attaching never sets a channel up. A group direct message takes no Bundle and returns 400.

### Path parameters

- `bundle_id: string`

  The Bundle's identifier, starting with `capp_`.

### Headers

- `"anthropic-version": optional string`

  The version of the Claude API you want to use.

  Read more about versioning and our version history [here](https://platform.claude.com/docs/en/api/versioning?sdk=http).

- `"anthropic-beta": optional array of AnthropicBeta`

  This endpoint is in beta: requests must send `experimental-claude-tag-2026-10-21` in this header.

  - `string`

  - `"computer-use-2024-10-22"`

  - `"computer-use-2025-01-24"`

  - `"output-128k-2025-02-19"`

  - `"mcp-client-2025-04-04"`

  - `"mcp-client-2025-11-20"`

  - `"dev-full-thinking-2025-05-14"`

  - `"interleaved-thinking-2025-05-14"`

  - `"code-execution-2025-05-22"`

  - `"context-1m-2025-08-07"`

  - `"context-management-2025-06-27"`

  - `"model-context-window-exceeded-2025-08-26"`

  - `"fast-mode-2026-02-01"`

  - `"output-300k-2026-03-24"`

  - `"user-profiles-2026-03-24"`

  - `"user-profiles-2026-08-18"`

  - `"user-profiles-2026-09-04"`

  - `"advisor-tool-2026-03-01"`

  - `"managed-agents-2026-04-01"`

  - `"dreaming-2026-04-21"`

  - `"thinking-token-count-2026-05-13"`

  - `"server-side-fallback-2026-06-01"`

  - `"server-side-fallback-2026-07-01"`

  - `"fallback-credit-2026-06-01"`

  - `"fallback-credit-2026-07-01"`

  - `"agent-memory-2026-07-22"`

  - `"mid-conversation-tool-changes-2026-07-01"`

  - `"compact-2026-01-12"`

  - `"computer-use-2025-11-24"`

  - `"mcp-tunnels-2026-06-22"`

  - `"structured-outputs-2025-11-13"`

  - `"task-budgets-2026-03-13"`

  - `"thinking-display-updates-2026-08-18"`

  - `"mid-conversation-output-config-2026-07-01"`

  - `"thinking-binding-controls-2026-08-01"`

  - `"mid-conversation-system-clear-at-2026-08-21"`

  - `"compact-2026-09-04"`

  - `"inline-tools-2026-09-15"`

  - `"mcp-client-2026-09-15"`

  - `"ce-plugins-2026-09-01"`

  - `"spend-limit-reads-2026-09-26"`

  - `"telemetry-destinations-2026-08-11"`

  - `"webhooks-2026-10-07"`

  - `"admin-user-sign-out-2026-10-08"`

  - `"message-threads-2026-08-12"`

  - `"analytics-usage-cost-2026-08-24"`

  - `"experimental-claude-tag-2026-10-21"`

  - `"admin-ip-allowlist-2026-10-22"`

  - `"ce-claude-code-managed-settings-2026-10-06"`

  - `"ce-connectors-2026-09-16"`

  - `"ce-project-tags-2026-10-09"`

  - `"efs-2026-10-01"`

  - `"google-managed-data-controls-2026-09-01"`

  - `"mcp-client-2026-11-21"`

  - `"platform-efs-attestation-2026-11-05"`

  - `"resumption-2026-10-08"`

  - `"thinking-display-titles-2026-12-01"`

  - `"user-profiles-billing-2026-10-01"`

### Body parameters

- `target: BetaClaudeTagBundleTargetCreate`

  - `BetaClaudeTagSlackChannelBundleTargetCreate object`

    Attach the Bundle to a Slack channel.

    - `type: "slack_channel"`

    - `slack_channel_id: string`

      The identifier of the Slack channel to attach the Bundle to, starting with `slch_`. It is the channel object's `id`, not Slack's `channel_id`.

      minLength: 8, maxLength: 64

  - `BetaClaudeTagSlackWorkspaceBundleTargetCreate object`

    Attach the Bundle to a Slack workspace.

    - `type: "slack_workspace"`

    - `slack_workspace_id: string`

      The identifier of the Slack workspace to attach the Bundle to, starting with `slws_`.

      minLength: 8, maxLength: 64

### Returns

- `BetaClaudeTagBundleTarget = BetaClaudeTagSlackChannelBundleTarget or BetaClaudeTagSlackWorkspaceBundleTarget`

  One Bundle attached to one Slack channel or one Slack workspace. More types of target can be added.

  - `BetaClaudeTagSlackChannelBundleTarget object`

    One Bundle attached to one Slack channel. The Bundle can be used in that channel only.

    - `type: "slack_channel"`

    - `id: string`

      The Bundle Target's identifier. Starts with `btgt_`. No two Bundle Targets have the same one, and the same Bundle and target always give the same one, also after a detach and a new attach. It is opaque.

    - `created_at: string`

      Time the Bundle was attached.

      format: date-time

    - `slack_channel_id: string`

      The identifier of the Slack channel the Bundle is attached to, starting with `slch_`. It is the channel object's `id`, not Slack's `channel_id`.

  - `BetaClaudeTagSlackWorkspaceBundleTarget object`

    One Bundle attached to one Slack workspace. The Bundle can be used in the workspace and in every channel in it.

    - `type: "slack_workspace"`

    - `id: string`

      The Bundle Target's identifier. Starts with `btgt_`. No two Bundle Targets have the same one, and the same Bundle and target always give the same one, also after a detach and a new attach. It is opaque.

    - `created_at: string`

      Time the Bundle was attached.

      format: date-time

    - `slack_workspace_id: string`

      The identifier of the Slack workspace the Bundle is attached to, starting with `slws_`.

### Errors

Any method can also return the general [HTTP errors](https://platform.claude.com/docs/en/api/errors?sdk=http).

Each code below is the value of `error.details.error_code` in the response body.

- `api_key_scope_missing` (HTTP status 403)

  The API key lacks the scope the request needs: `read:claude_tag` for a read, `write:claude_tag` for a change.

- `claude_tag_writes_not_enabled` (HTTP status 403)

  Changes through the Claude Tag API are not enabled for the organization.

- `compliance_configuration_restricted` (HTTP status 403)

  The organization's compliance configuration does not let Claude Tag store anything new.

- `organization_level_scoped_api_key_required` (HTTP status 403)

  The credential is not a scoped API key that is bound at the organization level.

### Example

```bash
curl https://api.anthropic.com/v1/organizations/claude_tag/bundles/$BUNDLE_ID/targets \
    -H 'Content-Type: application/json' \
    -H 'anthropic-version: 2026-10-21' \
    -H 'anthropic-beta: experimental-claude-tag-2026-10-21' \
    -H "Authorization: Bearer $ANTHROPIC_API_KEY" \
    -d '{
          "slack_channel_id": "slch_01SvpyRQK3nN6eH9uhRA7n1q",
          "type": "slack_channel"
        }'
```

#### Response (200)

```json
{
  "id": "id",
  "created_at": "2019-12-27T18:11:19.117Z",
  "slack_channel_id": "slack_channel_id",
  "type": "slack_channel"
}
```

## Get Bundle Target

**GET** `/v1/organizations/claude_tag/bundles/{bundle_id}/targets/{target_id}`

Get one Bundle Target. Returns 404 when `target_id` is the identifier of another Bundle's Bundle Target, or the Bundle Target was detached.

### Path parameters

- `bundle_id: string`

  The Bundle's identifier, starting with `capp_`.

- `target_id: string`

  The Bundle Target's identifier, starting with `btgt_`. Attach Bundle and List Bundle Targets return it. It is never the identifier of the channel or workspace.

### Headers

- `"anthropic-version": optional string`

  The version of the Claude API you want to use.

  Read more about versioning and our version history [here](https://platform.claude.com/docs/en/api/versioning?sdk=http).

- `"anthropic-beta": optional array of AnthropicBeta`

  This endpoint is in beta: requests must send `experimental-claude-tag-2026-10-21` in this header.

  - `string`

  - `"computer-use-2024-10-22"`

  - `"computer-use-2025-01-24"`

  - `"output-128k-2025-02-19"`

  - `"mcp-client-2025-04-04"`

  - `"mcp-client-2025-11-20"`

  - `"dev-full-thinking-2025-05-14"`

  - `"interleaved-thinking-2025-05-14"`

  - `"code-execution-2025-05-22"`

  - `"context-1m-2025-08-07"`

  - `"context-management-2025-06-27"`

  - `"model-context-window-exceeded-2025-08-26"`

  - `"fast-mode-2026-02-01"`

  - `"output-300k-2026-03-24"`

  - `"user-profiles-2026-03-24"`

  - `"user-profiles-2026-08-18"`

  - `"user-profiles-2026-09-04"`

  - `"advisor-tool-2026-03-01"`

  - `"managed-agents-2026-04-01"`

  - `"dreaming-2026-04-21"`

  - `"thinking-token-count-2026-05-13"`

  - `"server-side-fallback-2026-06-01"`

  - `"server-side-fallback-2026-07-01"`

  - `"fallback-credit-2026-06-01"`

  - `"fallback-credit-2026-07-01"`

  - `"agent-memory-2026-07-22"`

  - `"mid-conversation-tool-changes-2026-07-01"`

  - `"compact-2026-01-12"`

  - `"computer-use-2025-11-24"`

  - `"mcp-tunnels-2026-06-22"`

  - `"structured-outputs-2025-11-13"`

  - `"task-budgets-2026-03-13"`

  - `"thinking-display-updates-2026-08-18"`

  - `"mid-conversation-output-config-2026-07-01"`

  - `"thinking-binding-controls-2026-08-01"`

  - `"mid-conversation-system-clear-at-2026-08-21"`

  - `"compact-2026-09-04"`

  - `"inline-tools-2026-09-15"`

  - `"mcp-client-2026-09-15"`

  - `"ce-plugins-2026-09-01"`

  - `"spend-limit-reads-2026-09-26"`

  - `"telemetry-destinations-2026-08-11"`

  - `"webhooks-2026-10-07"`

  - `"admin-user-sign-out-2026-10-08"`

  - `"message-threads-2026-08-12"`

  - `"analytics-usage-cost-2026-08-24"`

  - `"experimental-claude-tag-2026-10-21"`

  - `"admin-ip-allowlist-2026-10-22"`

  - `"ce-claude-code-managed-settings-2026-10-06"`

  - `"ce-connectors-2026-09-16"`

  - `"ce-project-tags-2026-10-09"`

  - `"efs-2026-10-01"`

  - `"google-managed-data-controls-2026-09-01"`

  - `"mcp-client-2026-11-21"`

  - `"platform-efs-attestation-2026-11-05"`

  - `"resumption-2026-10-08"`

  - `"thinking-display-titles-2026-12-01"`

  - `"user-profiles-billing-2026-10-01"`

### Returns

- `BetaClaudeTagBundleTarget = BetaClaudeTagSlackChannelBundleTarget or BetaClaudeTagSlackWorkspaceBundleTarget`

  One Bundle attached to one Slack channel or one Slack workspace. More types of target can be added.

  - `BetaClaudeTagSlackChannelBundleTarget object`

    One Bundle attached to one Slack channel. The Bundle can be used in that channel only.

    - `type: "slack_channel"`

    - `id: string`

      The Bundle Target's identifier. Starts with `btgt_`. No two Bundle Targets have the same one, and the same Bundle and target always give the same one, also after a detach and a new attach. It is opaque.

    - `created_at: string`

      Time the Bundle was attached.

      format: date-time

    - `slack_channel_id: string`

      The identifier of the Slack channel the Bundle is attached to, starting with `slch_`. It is the channel object's `id`, not Slack's `channel_id`.

  - `BetaClaudeTagSlackWorkspaceBundleTarget object`

    One Bundle attached to one Slack workspace. The Bundle can be used in the workspace and in every channel in it.

    - `type: "slack_workspace"`

    - `id: string`

      The Bundle Target's identifier. Starts with `btgt_`. No two Bundle Targets have the same one, and the same Bundle and target always give the same one, also after a detach and a new attach. It is opaque.

    - `created_at: string`

      Time the Bundle was attached.

      format: date-time

    - `slack_workspace_id: string`

      The identifier of the Slack workspace the Bundle is attached to, starting with `slws_`.

### Errors

Any method can also return the general [HTTP errors](https://platform.claude.com/docs/en/api/errors?sdk=http).

Each code below is the value of `error.details.error_code` in the response body.

- `api_key_scope_missing` (HTTP status 403)

  The API key lacks the scope the request needs: `read:claude_tag` for a read, `write:claude_tag` for a change.

- `claude_tag_writes_not_enabled` (HTTP status 403)

  Changes through the Claude Tag API are not enabled for the organization.

- `compliance_configuration_restricted` (HTTP status 403)

  The organization's compliance configuration does not let Claude Tag store anything new.

- `organization_level_scoped_api_key_required` (HTTP status 403)

  The credential is not a scoped API key that is bound at the organization level.

### Example

```bash
curl https://api.anthropic.com/v1/organizations/claude_tag/bundles/$BUNDLE_ID/targets/$TARGET_ID \
    -H 'anthropic-version: 2026-10-21' \
    -H 'anthropic-beta: experimental-claude-tag-2026-10-21' \
    -H "Authorization: Bearer $ANTHROPIC_API_KEY"
```

#### Response (200)

```json
{
  "id": "id",
  "created_at": "2019-12-27T18:11:19.117Z",
  "slack_channel_id": "slack_channel_id",
  "type": "slack_channel"
}
```

## Detach Bundle

**DELETE** `/v1/organizations/claude_tag/bundles/{bundle_id}/targets/{target_id}`

Detach a Bundle from a Slack channel or a Slack workspace. A repeated detach returns 404.

### Path parameters

- `bundle_id: string`

  The Bundle's identifier, starting with `capp_`.

- `target_id: string`

  The Bundle Target's identifier, starting with `btgt_`. Attach Bundle and List Bundle Targets return it. It is never the identifier of the channel or workspace.

### Headers

- `"anthropic-version": optional string`

  The version of the Claude API you want to use.

  Read more about versioning and our version history [here](https://platform.claude.com/docs/en/api/versioning?sdk=http).

- `"anthropic-beta": optional array of AnthropicBeta`

  This endpoint is in beta: requests must send `experimental-claude-tag-2026-10-21` in this header.

  - `string`

  - `"computer-use-2024-10-22"`

  - `"computer-use-2025-01-24"`

  - `"output-128k-2025-02-19"`

  - `"mcp-client-2025-04-04"`

  - `"mcp-client-2025-11-20"`

  - `"dev-full-thinking-2025-05-14"`

  - `"interleaved-thinking-2025-05-14"`

  - `"code-execution-2025-05-22"`

  - `"context-1m-2025-08-07"`

  - `"context-management-2025-06-27"`

  - `"model-context-window-exceeded-2025-08-26"`

  - `"fast-mode-2026-02-01"`

  - `"output-300k-2026-03-24"`

  - `"user-profiles-2026-03-24"`

  - `"user-profiles-2026-08-18"`

  - `"user-profiles-2026-09-04"`

  - `"advisor-tool-2026-03-01"`

  - `"managed-agents-2026-04-01"`

  - `"dreaming-2026-04-21"`

  - `"thinking-token-count-2026-05-13"`

  - `"server-side-fallback-2026-06-01"`

  - `"server-side-fallback-2026-07-01"`

  - `"fallback-credit-2026-06-01"`

  - `"fallback-credit-2026-07-01"`

  - `"agent-memory-2026-07-22"`

  - `"mid-conversation-tool-changes-2026-07-01"`

  - `"compact-2026-01-12"`

  - `"computer-use-2025-11-24"`

  - `"mcp-tunnels-2026-06-22"`

  - `"structured-outputs-2025-11-13"`

  - `"task-budgets-2026-03-13"`

  - `"thinking-display-updates-2026-08-18"`

  - `"mid-conversation-output-config-2026-07-01"`

  - `"thinking-binding-controls-2026-08-01"`

  - `"mid-conversation-system-clear-at-2026-08-21"`

  - `"compact-2026-09-04"`

  - `"inline-tools-2026-09-15"`

  - `"mcp-client-2026-09-15"`

  - `"ce-plugins-2026-09-01"`

  - `"spend-limit-reads-2026-09-26"`

  - `"telemetry-destinations-2026-08-11"`

  - `"webhooks-2026-10-07"`

  - `"admin-user-sign-out-2026-10-08"`

  - `"message-threads-2026-08-12"`

  - `"analytics-usage-cost-2026-08-24"`

  - `"experimental-claude-tag-2026-10-21"`

  - `"admin-ip-allowlist-2026-10-22"`

  - `"ce-claude-code-managed-settings-2026-10-06"`

  - `"ce-connectors-2026-09-16"`

  - `"ce-project-tags-2026-10-09"`

  - `"efs-2026-10-01"`

  - `"google-managed-data-controls-2026-09-01"`

  - `"mcp-client-2026-11-21"`

  - `"platform-efs-attestation-2026-11-05"`

  - `"resumption-2026-10-08"`

  - `"thinking-display-titles-2026-12-01"`

  - `"user-profiles-billing-2026-10-01"`

### Returns

- `BetaClaudeTagDeletedBundleTarget object`

  Confirms that a Bundle was detached.

  - `type: "bundle_target_deleted"`

  - `bundle_target_id: string`

    The identifier the Bundle Target had.

  - `id: string`

    **Deprecated**: Use `bundle_target_id` instead. It always has the same value as `id`.

    The identifier the Bundle Target had.

### Errors

Any method can also return the general [HTTP errors](https://platform.claude.com/docs/en/api/errors?sdk=http).

Each code below is the value of `error.details.error_code` in the response body.

- `api_key_scope_missing` (HTTP status 403)

  The API key lacks the scope the request needs: `read:claude_tag` for a read, `write:claude_tag` for a change.

- `claude_tag_writes_not_enabled` (HTTP status 403)

  Changes through the Claude Tag API are not enabled for the organization.

- `compliance_configuration_restricted` (HTTP status 403)

  The organization's compliance configuration does not let Claude Tag store anything new.

- `organization_level_scoped_api_key_required` (HTTP status 403)

  The credential is not a scoped API key that is bound at the organization level.

### Example

```bash
curl https://api.anthropic.com/v1/organizations/claude_tag/bundles/$BUNDLE_ID/targets/$TARGET_ID \
    -X DELETE \
    -H 'anthropic-version: 2026-10-21' \
    -H 'anthropic-beta: experimental-claude-tag-2026-10-21' \
    -H "Authorization: Bearer $ANTHROPIC_API_KEY"
```

#### Response (200)

```json
{
  "id": "id",
  "bundle_target_id": "bundle_target_id",
  "type": "bundle_target_deleted"
}
```

## Domain types

### Beta Claude Tag Bundle Target

- `BetaClaudeTagBundleTarget = BetaClaudeTagSlackChannelBundleTarget or BetaClaudeTagSlackWorkspaceBundleTarget`

  One Bundle attached to one Slack channel or one Slack workspace. More types of target can be added.

  - `BetaClaudeTagSlackChannelBundleTarget object`

    One Bundle attached to one Slack channel. The Bundle can be used in that channel only.

    - `type: "slack_channel"`

    - `id: string`

      The Bundle Target's identifier. Starts with `btgt_`. No two Bundle Targets have the same one, and the same Bundle and target always give the same one, also after a detach and a new attach. It is opaque.

    - `created_at: string`

      Time the Bundle was attached.

      format: date-time

    - `slack_channel_id: string`

      The identifier of the Slack channel the Bundle is attached to, starting with `slch_`. It is the channel object's `id`, not Slack's `channel_id`.

  - `BetaClaudeTagSlackWorkspaceBundleTarget object`

    One Bundle attached to one Slack workspace. The Bundle can be used in the workspace and in every channel in it.

    - `type: "slack_workspace"`

    - `id: string`

      The Bundle Target's identifier. Starts with `btgt_`. No two Bundle Targets have the same one, and the same Bundle and target always give the same one, also after a detach and a new attach. It is opaque.

    - `created_at: string`

      Time the Bundle was attached.

      format: date-time

    - `slack_workspace_id: string`

      The identifier of the Slack workspace the Bundle is attached to, starting with `slws_`.

### Beta Claude Tag Bundle Target Create

- `BetaClaudeTagBundleTargetCreate = BetaClaudeTagSlackChannelBundleTargetCreate or BetaClaudeTagSlackWorkspaceBundleTargetCreate`

  - `BetaClaudeTagSlackChannelBundleTargetCreate object`

    Attach the Bundle to a Slack channel.

    - `type: "slack_channel"`

    - `slack_channel_id: string`

      The identifier of the Slack channel to attach the Bundle to, starting with `slch_`. It is the channel object's `id`, not Slack's `channel_id`.

      minLength: 8, maxLength: 64

  - `BetaClaudeTagSlackWorkspaceBundleTargetCreate object`

    Attach the Bundle to a Slack workspace.

    - `type: "slack_workspace"`

    - `slack_workspace_id: string`

      The identifier of the Slack workspace to attach the Bundle to, starting with `slws_`.

      minLength: 8, maxLength: 64

### Beta Claude Tag Deleted Bundle Target

- `BetaClaudeTagDeletedBundleTarget object`

  Confirms that a Bundle was detached.

  - `type: "bundle_target_deleted"`

  - `bundle_target_id: string`

    The identifier the Bundle Target had.

  - `id: string`

    **Deprecated**: Use `bundle_target_id` instead. It always has the same value as `id`.

    The identifier the Bundle Target had.

### Beta Claude Tag Slack Channel Bundle Target

- `BetaClaudeTagSlackChannelBundleTarget object`

  One Bundle attached to one Slack channel. The Bundle can be used in that channel only.

  - `type: "slack_channel"`

  - `id: string`

    The Bundle Target's identifier. Starts with `btgt_`. No two Bundle Targets have the same one, and the same Bundle and target always give the same one, also after a detach and a new attach. It is opaque.

  - `created_at: string`

    Time the Bundle was attached.

    format: date-time

  - `slack_channel_id: string`

    The identifier of the Slack channel the Bundle is attached to, starting with `slch_`. It is the channel object's `id`, not Slack's `channel_id`.

### Beta Claude Tag Slack Channel Bundle Target Create

- `BetaClaudeTagSlackChannelBundleTargetCreate object`

  Attach the Bundle to a Slack channel.

  - `type: "slack_channel"`

  - `slack_channel_id: string`

    The identifier of the Slack channel to attach the Bundle to, starting with `slch_`. It is the channel object's `id`, not Slack's `channel_id`.

    minLength: 8, maxLength: 64

### Beta Claude Tag Slack Workspace Bundle Target

- `BetaClaudeTagSlackWorkspaceBundleTarget object`

  One Bundle attached to one Slack workspace. The Bundle can be used in the workspace and in every channel in it.

  - `type: "slack_workspace"`

  - `id: string`

    The Bundle Target's identifier. Starts with `btgt_`. No two Bundle Targets have the same one, and the same Bundle and target always give the same one, also after a detach and a new attach. It is opaque.

  - `created_at: string`

    Time the Bundle was attached.

    format: date-time

  - `slack_workspace_id: string`

    The identifier of the Slack workspace the Bundle is attached to, starting with `slws_`.

### Beta Claude Tag Slack Workspace Bundle Target Create

- `BetaClaudeTagSlackWorkspaceBundleTargetCreate object`

  Attach the Bundle to a Slack workspace.

  - `type: "slack_workspace"`

  - `slack_workspace_id: string`

    The identifier of the Slack workspace to attach the Bundle to, starting with `slws_`.

    minLength: 8, maxLength: 64