---
title: Telemetry Destinations
url: https://platform.claude.com/docs/en/api/beta/organization/telemetry_destinations
---

# Telemetry Destinations

## Create a Telemetry Destination

**POST** `/v1/organizations/telemetry_destinations`

Register an OpenTelemetry destination for the organization.

The destination starts in state `enabled`. An organization can have at most 10 destinations, including disabled ones.

See the [OpenTelemetry export guide](https://platform.claude.com/docs/en/manage-claude/opentelemetry/api?sdk=http#add-a-destination) to learn more about adding a destination.

### Headers

- `"anthropic-version": optional string`

  The version of the Claude API you want to use.

  Read more about versioning and our version history [here](https://platform.claude.com/docs/en/api/versioning?sdk=http).

- `"anthropic-beta": optional array of AnthropicBeta`

  Optional header to specify the beta version(s) you want to use.

  - `string`

  - `"computer-use-2024-10-22"`

  - `"computer-use-2025-01-24"`

  - `"output-128k-2025-02-19"`

  - `"mcp-client-2025-04-04"`

  - `"mcp-client-2025-11-20"`

  - `"dev-full-thinking-2025-05-14"`

  - `"interleaved-thinking-2025-05-14"`

  - `"code-execution-2025-05-22"`

  - `"context-1m-2025-08-07"`

  - `"context-management-2025-06-27"`

  - `"model-context-window-exceeded-2025-08-26"`

  - `"fast-mode-2026-02-01"`

  - `"output-300k-2026-03-24"`

  - `"user-profiles-2026-03-24"`

  - `"user-profiles-2026-08-18"`

  - `"user-profiles-2026-09-04"`

  - `"advisor-tool-2026-03-01"`

  - `"managed-agents-2026-04-01"`

  - `"dreaming-2026-04-21"`

  - `"thinking-token-count-2026-05-13"`

  - `"server-side-fallback-2026-06-01"`

  - `"server-side-fallback-2026-07-01"`

  - `"fallback-credit-2026-06-01"`

  - `"fallback-credit-2026-07-01"`

  - `"agent-memory-2026-07-22"`

  - `"mid-conversation-tool-changes-2026-07-01"`

  - `"compact-2026-01-12"`

  - `"computer-use-2025-11-24"`

  - `"mcp-tunnels-2026-06-22"`

  - `"structured-outputs-2025-11-13"`

  - `"task-budgets-2026-03-13"`

  - `"thinking-display-updates-2026-08-18"`

  - `"mid-conversation-output-config-2026-07-01"`

  - `"thinking-binding-controls-2026-08-01"`

  - `"mid-conversation-system-clear-at-2026-08-21"`

  - `"compact-2026-09-04"`

  - `"inline-tools-2026-09-15"`

  - `"mcp-client-2026-09-15"`

  - `"ce-plugins-2026-09-01"`

  - `"spend-limit-reads-2026-09-26"`

  - `"telemetry-destinations-2026-08-11"`

  - `"webhooks-2026-10-07"`

  - `"admin-user-sign-out-2026-10-08"`

  - `"message-threads-2026-08-12"`

  - `"analytics-usage-cost-2026-08-24"`

  - `"experimental-claude-tag-2026-10-21"`

  - `"admin-ip-allowlist-2026-10-22"`

  - `"ce-claude-code-managed-settings-2026-10-06"`

  - `"ce-connectors-2026-09-16"`

  - `"ce-project-tags-2026-10-09"`

  - `"efs-2026-10-01"`

  - `"google-managed-data-controls-2026-09-01"`

  - `"mcp-client-2026-11-21"`

  - `"platform-efs-attestation-2026-11-05"`

  - `"resumption-2026-10-08"`

  - `"thinking-display-titles-2026-12-01"`

  - `"user-profiles-billing-2026-10-01"`

### Body parameters

- `endpoint_url: string`

  The base URL of your collector's OTLP/HTTP endpoint, for example `https://gateway.example.com`.

  The URL must use `https` and a hostname, not an IP address. The port, if given, must be 443. The URL must not contain a query string, a fragment, or a username and password. At most 2,048 characters.

  A path prefix, such as `/otlp`, is allowed. Don't include the per-signal path (`/v1/traces`), because the API appends it on delivery. If your collector takes traces on another path, also set `traces.endpoint_url`.

  minLength: 1, maxLength: 2048

- `workspaces: BetaTelemetryDestinationWorkspacesParams`

  Which of the organization's workspaces the destination covers.

  - `BetaTelemetryDestinationWorkspacesAllParams object`

    Cover every workspace of the organization. Doesn't take `workspace_ids`.

    An update that sets `all` empties the destination's workspace list.

    - `type: "all"`

  - `BetaTelemetryDestinationWorkspacesIncludeParams object`

    Cover only the workspaces on the list.

    - `type: "include"`

    - `workspace_ids: optional array of string`

      The IDs of the workspaces on the destination's list (`wrkspc_...`). At most 100 per request.

      On create, these workspaces become the destination's list. If you leave `workspace_ids` out, the list starts empty. If the API refuses one of the IDs, it doesn't create the destination.

      On update, `workspace_ids` replaces the whole list. A workspace that stays on the list keeps its entry and its `created_at`. An empty array empties the list. If you leave `workspace_ids` out and the type stays the same, the list doesn't change. If you leave it out and the type changes, the new list starts empty. After a change to `include` without `workspace_ids`, the destination doesn't cover any workspace until one is added. After a change to `exclude` without `workspace_ids`, it covers every workspace.

      An ID sent more than once is added once. An archived workspace can't be added to a list. An update can keep an archived workspace that is already on the list.

  - `BetaTelemetryDestinationWorkspacesExcludeParams object`

    Cover every workspace of the organization except the workspaces on the list.

    - `type: "exclude"`

    - `workspace_ids: optional array of string`

      The IDs of the workspaces on the destination's list (`wrkspc_...`). At most 100 per request.

      On create, these workspaces become the destination's list. If you leave `workspace_ids` out, the list starts empty. If the API refuses one of the IDs, it doesn't create the destination.

      On update, `workspace_ids` replaces the whole list. A workspace that stays on the list keeps its entry and its `created_at`. An empty array empties the list. If you leave `workspace_ids` out and the type stays the same, the list doesn't change. If you leave it out and the type changes, the new list starts empty. After a change to `include` without `workspace_ids`, the destination doesn't cover any workspace until one is added. After a change to `exclude` without `workspace_ids`, it covers every workspace.

      An ID sent more than once is added once. An archived workspace can't be added to a list. An update can keep an archived workspace that is already on the list.

- `display_name: optional string or null`

  Human-readable name for the destination. Optional. 1 to 255 characters.

- `headers: optional map[string]`

  Request headers that the API sends with every delivery, typically your collector's authentication header (for example `authorization`).

  The API never returns the values. Reads show only `header_names`.

  At most 20 headers. Names are at most 128 characters. Two names can't differ only in case. Values are printable ASCII, at most 4,096 characters, and can't begin or end with a space. Names and values together are at most 16,384 bytes.

  Reserved names are rejected, for example `host`, `cookie`, `user-agent`, and names that start with `content-`, `proxy-`, `x-forwarded-`, or `anthropic-`. For this check, `_` in a name counts as `-`.

- `traces: optional BetaTelemetryDestinationTracesParams or null`

  The settings for the traces that the destination receives. If you leave it out, every setting takes its default.

  - `content_mode: optional BetaTelemetryDestinationContentMode or null`

    What the exported spans contain. Defaults to `metadata_only` on create.

    On update, `null` sets `metadata_only`.

    - `"metadata_only"`

      The spans contain identifiers, timing, status, token counts, and similar metadata. They don't contain prompt text, completion text, or tool inputs and outputs.

    - `"content"`

      The spans contain the same metadata as `metadata_only`, plus message and tool content.

      An organization with a data-handling restriction, such as under HIPAA, can't choose this mode. The API exports only metadata for such an organization, even to a destination that already has `content`.

  - `enabled: optional boolean`

    Whether the destination receives traces. Defaults to true on create. It cannot be null.

  - `endpoint_url: optional string or null`

    The full URL of your collector's traces endpoint, for a collector that takes traces on a path other than `/v1/traces`. The API posts traces to it exactly as given and appends nothing.

    The same rules as for the destination's `endpoint_url` apply, except that any path is allowed. It must have the same scheme, host, and port as the destination's `endpoint_url`. At most 2,048 characters.

    On create, `null` is the same as leaving it out. On update, `null` removes it. The API then posts traces to the destination's `endpoint_url` with `/v1/traces` appended. A change of this URL alone keeps the registered headers.

    maxLength: 2048

  - `max_content_bytes: optional number or null`

    The most bytes of content that one exported span can contain, from 1 up to the API's maximum. `null` sets no bound, so only the API's maximum applies.

    On create, leaving it out is the same as `null`. The error for a value above the maximum states the maximum.

    format: int32

### Returns

- `BetaTelemetryDestination object`

  An OpenTelemetry destination: an OTLP/HTTP endpoint, the request headers sent with every delivery to it, what the exported spans contain, and which workspaces it covers. A destination belongs to an organization. A workspace's spans go to every enabled destination that covers it.

  - `type: "telemetry_destination"`

  - `id: string`

    The unique ID of the destination (`tdst_...`).

  - `created_at: string`

    Time the destination was created.

    format: date-time

  - `delivery_health: BetaTelemetryDestinationDeliveryHealth`

    The most recent delivery results for this destination.

    - `traces: BetaTelemetryDestinationSignalDeliveryHealth`

      The most recent results of the deliveries of spans to this destination.

      - `last_error: string or null`

        A message that describes the most recent failed delivery to the destination, or `null` if no delivery has failed yet.

        Examples are `temporary DNS failure`, `TLS failure`, `timeout`, `connection failure`, `invalid address`, `HTTP error (status 503)`, and `redirect (status 301)`. The message is `invalid address` both for a hostname that doesn't exist and for an address that isn't publicly routable. It never contains the endpoint's response body, a header value, a network address, or TLS details.

        `last_error` and `last_error_at` always change together. A later successful delivery doesn't clear them. If `last_success_at` is later than `last_error_at`, a delivery has succeeded since this failure.

        See the [OpenTelemetry export guide](https://platform.claude.com/docs/en/manage-claude/opentelemetry/api?sdk=http#delivery-errors) to learn the likely cause of each error.

      - `last_error_at: string or null`

        Time of the failure that `last_error` describes. Changes together with `last_error`. Null until a delivery first fails.

        format: date-time

      - `last_success_at: string or null`

        Time of the most recent successful delivery to the destination, or `null` if no delivery has succeeded yet.

        format: date-time

  - `display_name: string or null`

    Human-readable name for the destination. Null when none was set.

  - `endpoint_url: string`

    The base URL of the destination's OTLP/HTTP endpoint, exactly as registered.

    The API appends the per-signal path, such as `/v1/traces`, on delivery, unless `traces.endpoint_url` is set.

  - `header_names: array of string`

    Names of the registered request headers. Header values are write-only and are never returned.

  - `state: BetaTelemetryDestinationState`

    Whether the destination receives deliveries.

    - `BetaTelemetryDestinationStateEnabled object`

      The telemetry destination receives the spans of the workspaces that it covers.

      - `type: "enabled"`

    - `BetaTelemetryDestinationStateDisabled object`

      The API doesn't deliver anything to the telemetry destination.

      Spans produced while it is disabled aren't delivered later.

      - `type: "disabled"`

      - `reason: BetaTelemetryDestinationDisabledReason`

        Whether a caller or the API disabled the destination and, when the API did, why. Read-only.

        - `BetaTelemetryDestinationDisabledReasonCaller object`

          A caller disabled the destination with an update that set `state` to `disabled`.

          - `type: "caller"`

        - `BetaTelemetryDestinationDisabledReasonSustainedFailure object`

          The API disabled the destination because deliveries to it failed, with no successful delivery in between, for longer than a threshold that Anthropic configures and that is not part of this contract. The reason is `invalid_address` instead when the most recent failed delivery failed with an invalid address.

          - `type: "sustained_failure"`

        - `BetaTelemetryDestinationDisabledReasonInvalidAddress object`

          The API disabled the destination because deliveries to it failed for longer than the same threshold as for `sustained_failure`, and the most recent failed delivery failed with an invalid address: the DNS answer says that the endpoint's hostname doesn't exist or doesn't have an address, or the address that the API would connect to isn't publicly routable or is reserved, for example a loopback, link-local, private-network, or cloud-metadata address. The API doesn't connect to such an address, and retries the delivery a bounded number of times as it does after a timeout. A timeout or a server failure of the DNS lookup is a temporary DNS failure instead, not an invalid address.

          - `type: "invalid_address"`

        - `BetaTelemetryDestinationDisabledReasonRedirect object`

          The API disabled the destination because the endpoint answered a delivery with a 3xx status. Redirects are never followed, and one such answer disables the destination at once.

          - `type: "redirect"`

  - `traces: BetaTelemetryDestinationTraces`

    The destination's settings for the traces it receives.

    - `content_mode: BetaTelemetryDestinationContentMode`

      What the exported spans contain.

      - `"metadata_only"`

        The spans contain identifiers, timing, status, token counts, and similar metadata. They don't contain prompt text, completion text, or tool inputs and outputs.

      - `"content"`

        The spans contain the same metadata as `metadata_only`, plus message and tool content.

        An organization with a data-handling restriction, such as under HIPAA, can't choose this mode. The API exports only metadata for such an organization, even to a destination that already has `content`.

    - `enabled: boolean`

      Whether the destination receives traces. A destination whose `enabled` is false keeps its other settings.

    - `endpoint_url: string or null`

      The full URL that the API posts traces to, exactly as registered, or `null` if the destination doesn't have one.

      When it is `null`, the API posts traces to the destination's `endpoint_url` with `/v1/traces` appended.

    - `max_content_bytes: number or null`

      The most bytes of content that one exported span can contain, or `null` if only the API's maximum applies.

      Content means model prompts and responses, and tool inputs and outputs. The API shortens longer content to this size before it delivers the span. A destination whose `content_mode` is `metadata_only` keeps this value. It applies once `content_mode` is `content`.

      format: int32

  - `updated_at: string`

    Time of the last change to the destination's configuration or state. Changes to `delivery_health` don't change it.

    An update that sets a header value always changes it, even when the value is the same as before. Adding or removing a single workspace on the destination's list doesn't change it. An update that changes the list does.

    format: date-time

  - `workspaces: BetaTelemetryDestinationWorkspaces`

    Which of the organization's workspaces the destination covers.

    - `BetaTelemetryDestinationWorkspacesAll object`

      The destination covers every workspace of the organization, including the default workspace, archived workspaces, and workspaces created later. It doesn't have a list.

      - `type: "all"`

    - `BetaTelemetryDestinationWorkspacesInclude object`

      The destination covers the workspaces on its list, and no others.

      - `type: "include"`

    - `BetaTelemetryDestinationWorkspacesExclude object`

      The destination covers every workspace of the organization except the workspaces on its list. A workspace created later is covered until it is added to the list.

      - `type: "exclude"`

### Example

```bash
curl https://api.anthropic.com/v1/organizations/telemetry_destinations \
    -H 'Content-Type: application/json' \
    -H 'anthropic-version: 2026-10-21' \
    -H "Authorization: Bearer $ANTHROPIC_API_KEY" \
    -d '{
          "endpoint_url": "https://gateway.example.com",
          "workspaces": {
            "type": "all"
          }
        }'
```

#### Response (200)

```json
{
  "id": "id",
  "created_at": "2019-12-27T18:11:19.117Z",
  "delivery_health": {
    "traces": {
      "last_error": "last_error",
      "last_error_at": "2019-12-27T18:11:19.117Z",
      "last_success_at": "2019-12-27T18:11:19.117Z"
    }
  },
  "display_name": "display_name",
  "endpoint_url": "endpoint_url",
  "header_names": [
    "string"
  ],
  "state": {
    "type": "enabled"
  },
  "traces": {
    "content_mode": "metadata_only",
    "enabled": true,
    "endpoint_url": "endpoint_url",
    "max_content_bytes": 0
  },
  "type": "telemetry_destination",
  "updated_at": "2019-12-27T18:11:19.117Z",
  "workspaces": {
    "type": "all"
  }
}
```

### Example (Claude Platform on AWS)

```bash
curl https://aws-external-anthropic.$AWS_REGION.api.aws/v1/organizations/telemetry_destinations \
    -H 'Content-Type: application/json' \
    -H 'anthropic-version: 2026-10-21' \
    --aws-sigv4 "aws:amz:$AWS_REGION:aws-external-anthropic" \
    --user "$AWS_ACCESS_KEY_ID:$AWS_SECRET_ACCESS_KEY" \
    -H "x-amz-security-token: $AWS_SESSION_TOKEN" \
    -H "anthropic-workspace-id: $ANTHROPIC_AWS_WORKSPACE_ID" \
    -d '{
          "endpoint_url": "https://gateway.example.com",
          "workspaces": {
            "type": "all"
          }
        }'
```

### Example (Google Cloud, Anthropic managed)

```bash
curl https://claude.googleapis.com/v1/projects/$ANTHROPIC_GOOGLE_CLOUD_PROJECT/locations/global/claudeOrganization/invoke/v1/organizations/telemetry_destinations \
    -H 'Content-Type: application/json' \
    -H 'anthropic-version: 2026-10-21' \
    -H "Authorization: Bearer $(gcloud auth application-default print-access-token)" \
    -d '{
          "endpoint_url": "https://gateway.example.com",
          "workspaces": {
            "type": "all"
          }
        }'
```

## List Telemetry Destinations

**GET** `/v1/organizations/telemetry_destinations`

List the organization's destinations, newest first, optionally only those that cover given workspaces.

See the [OpenTelemetry export guide](https://platform.claude.com/docs/en/manage-claude/opentelemetry/api?sdk=http) to learn more about destinations.

### Query parameters

- `limit: optional number`

  Number of destinations to return per page, between 1 and 1,000. Defaults to 20.

  format: int32

- `page: optional string`

  Opaque cursor from a previous response's `next_page`. Leave it out to get the first page.

- `"workspace_ids[]": optional array of string`

  Return only the destinations that cover at least one of these workspaces (`wrkspc_...`).

  Send at most 100 IDs, as `workspace_ids[]`. A destination covers a workspace when its `workspaces.type` is `all`, when its `include` list has the workspace, or when its `exclude` list doesn't have it. Destinations in either state can match. An ID that isn't the ID of one of the organization's workspaces doesn't match any destination, not even one whose type is `all`.

### Headers

- `"anthropic-version": optional string`

  The version of the Claude API you want to use.

  Read more about versioning and our version history [here](https://platform.claude.com/docs/en/api/versioning?sdk=http).

- `"anthropic-beta": optional array of AnthropicBeta`

  Optional header to specify the beta version(s) you want to use.

  - `string`

  - `"computer-use-2024-10-22"`

  - `"computer-use-2025-01-24"`

  - `"output-128k-2025-02-19"`

  - `"mcp-client-2025-04-04"`

  - `"mcp-client-2025-11-20"`

  - `"dev-full-thinking-2025-05-14"`

  - `"interleaved-thinking-2025-05-14"`

  - `"code-execution-2025-05-22"`

  - `"context-1m-2025-08-07"`

  - `"context-management-2025-06-27"`

  - `"model-context-window-exceeded-2025-08-26"`

  - `"fast-mode-2026-02-01"`

  - `"output-300k-2026-03-24"`

  - `"user-profiles-2026-03-24"`

  - `"user-profiles-2026-08-18"`

  - `"user-profiles-2026-09-04"`

  - `"advisor-tool-2026-03-01"`

  - `"managed-agents-2026-04-01"`

  - `"dreaming-2026-04-21"`

  - `"thinking-token-count-2026-05-13"`

  - `"server-side-fallback-2026-06-01"`

  - `"server-side-fallback-2026-07-01"`

  - `"fallback-credit-2026-06-01"`

  - `"fallback-credit-2026-07-01"`

  - `"agent-memory-2026-07-22"`

  - `"mid-conversation-tool-changes-2026-07-01"`

  - `"compact-2026-01-12"`

  - `"computer-use-2025-11-24"`

  - `"mcp-tunnels-2026-06-22"`

  - `"structured-outputs-2025-11-13"`

  - `"task-budgets-2026-03-13"`

  - `"thinking-display-updates-2026-08-18"`

  - `"mid-conversation-output-config-2026-07-01"`

  - `"thinking-binding-controls-2026-08-01"`

  - `"mid-conversation-system-clear-at-2026-08-21"`

  - `"compact-2026-09-04"`

  - `"inline-tools-2026-09-15"`

  - `"mcp-client-2026-09-15"`

  - `"ce-plugins-2026-09-01"`

  - `"spend-limit-reads-2026-09-26"`

  - `"telemetry-destinations-2026-08-11"`

  - `"webhooks-2026-10-07"`

  - `"admin-user-sign-out-2026-10-08"`

  - `"message-threads-2026-08-12"`

  - `"analytics-usage-cost-2026-08-24"`

  - `"experimental-claude-tag-2026-10-21"`

  - `"admin-ip-allowlist-2026-10-22"`

  - `"ce-claude-code-managed-settings-2026-10-06"`

  - `"ce-connectors-2026-09-16"`

  - `"ce-project-tags-2026-10-09"`

  - `"efs-2026-10-01"`

  - `"google-managed-data-controls-2026-09-01"`

  - `"mcp-client-2026-11-21"`

  - `"platform-efs-attestation-2026-11-05"`

  - `"resumption-2026-10-08"`

  - `"thinking-display-titles-2026-12-01"`

  - `"user-profiles-billing-2026-10-01"`

### Returns

- `data: array of BetaTelemetryDestination`

  Destinations on this page, newest first.

  - `type: "telemetry_destination"`

  - `id: string`

    The unique ID of the destination (`tdst_...`).

  - `created_at: string`

    Time the destination was created.

    format: date-time

  - `delivery_health: BetaTelemetryDestinationDeliveryHealth`

    The most recent delivery results for this destination.

    - `traces: BetaTelemetryDestinationSignalDeliveryHealth`

      The most recent results of the deliveries of spans to this destination.

      - `last_error: string or null`

        A message that describes the most recent failed delivery to the destination, or `null` if no delivery has failed yet.

        Examples are `temporary DNS failure`, `TLS failure`, `timeout`, `connection failure`, `invalid address`, `HTTP error (status 503)`, and `redirect (status 301)`. The message is `invalid address` both for a hostname that doesn't exist and for an address that isn't publicly routable. It never contains the endpoint's response body, a header value, a network address, or TLS details.

        `last_error` and `last_error_at` always change together. A later successful delivery doesn't clear them. If `last_success_at` is later than `last_error_at`, a delivery has succeeded since this failure.

        See the [OpenTelemetry export guide](https://platform.claude.com/docs/en/manage-claude/opentelemetry/api?sdk=http#delivery-errors) to learn the likely cause of each error.

      - `last_error_at: string or null`

        Time of the failure that `last_error` describes. Changes together with `last_error`. Null until a delivery first fails.

        format: date-time

      - `last_success_at: string or null`

        Time of the most recent successful delivery to the destination, or `null` if no delivery has succeeded yet.

        format: date-time

  - `display_name: string or null`

    Human-readable name for the destination. Null when none was set.

  - `endpoint_url: string`

    The base URL of the destination's OTLP/HTTP endpoint, exactly as registered.

    The API appends the per-signal path, such as `/v1/traces`, on delivery, unless `traces.endpoint_url` is set.

  - `header_names: array of string`

    Names of the registered request headers. Header values are write-only and are never returned.

  - `state: BetaTelemetryDestinationState`

    Whether the destination receives deliveries.

    - `BetaTelemetryDestinationStateEnabled object`

      The telemetry destination receives the spans of the workspaces that it covers.

      - `type: "enabled"`

    - `BetaTelemetryDestinationStateDisabled object`

      The API doesn't deliver anything to the telemetry destination.

      Spans produced while it is disabled aren't delivered later.

      - `type: "disabled"`

      - `reason: BetaTelemetryDestinationDisabledReason`

        Whether a caller or the API disabled the destination and, when the API did, why. Read-only.

        - `BetaTelemetryDestinationDisabledReasonCaller object`

          A caller disabled the destination with an update that set `state` to `disabled`.

          - `type: "caller"`

        - `BetaTelemetryDestinationDisabledReasonSustainedFailure object`

          The API disabled the destination because deliveries to it failed, with no successful delivery in between, for longer than a threshold that Anthropic configures and that is not part of this contract. The reason is `invalid_address` instead when the most recent failed delivery failed with an invalid address.

          - `type: "sustained_failure"`

        - `BetaTelemetryDestinationDisabledReasonInvalidAddress object`

          The API disabled the destination because deliveries to it failed for longer than the same threshold as for `sustained_failure`, and the most recent failed delivery failed with an invalid address: the DNS answer says that the endpoint's hostname doesn't exist or doesn't have an address, or the address that the API would connect to isn't publicly routable or is reserved, for example a loopback, link-local, private-network, or cloud-metadata address. The API doesn't connect to such an address, and retries the delivery a bounded number of times as it does after a timeout. A timeout or a server failure of the DNS lookup is a temporary DNS failure instead, not an invalid address.

          - `type: "invalid_address"`

        - `BetaTelemetryDestinationDisabledReasonRedirect object`

          The API disabled the destination because the endpoint answered a delivery with a 3xx status. Redirects are never followed, and one such answer disables the destination at once.

          - `type: "redirect"`

  - `traces: BetaTelemetryDestinationTraces`

    The destination's settings for the traces it receives.

    - `content_mode: BetaTelemetryDestinationContentMode`

      What the exported spans contain.

      - `"metadata_only"`

        The spans contain identifiers, timing, status, token counts, and similar metadata. They don't contain prompt text, completion text, or tool inputs and outputs.

      - `"content"`

        The spans contain the same metadata as `metadata_only`, plus message and tool content.

        An organization with a data-handling restriction, such as under HIPAA, can't choose this mode. The API exports only metadata for such an organization, even to a destination that already has `content`.

    - `enabled: boolean`

      Whether the destination receives traces. A destination whose `enabled` is false keeps its other settings.

    - `endpoint_url: string or null`

      The full URL that the API posts traces to, exactly as registered, or `null` if the destination doesn't have one.

      When it is `null`, the API posts traces to the destination's `endpoint_url` with `/v1/traces` appended.

    - `max_content_bytes: number or null`

      The most bytes of content that one exported span can contain, or `null` if only the API's maximum applies.

      Content means model prompts and responses, and tool inputs and outputs. The API shortens longer content to this size before it delivers the span. A destination whose `content_mode` is `metadata_only` keeps this value. It applies once `content_mode` is `content`.

      format: int32

  - `updated_at: string`

    Time of the last change to the destination's configuration or state. Changes to `delivery_health` don't change it.

    An update that sets a header value always changes it, even when the value is the same as before. Adding or removing a single workspace on the destination's list doesn't change it. An update that changes the list does.

    format: date-time

  - `workspaces: BetaTelemetryDestinationWorkspaces`

    Which of the organization's workspaces the destination covers.

    - `BetaTelemetryDestinationWorkspacesAll object`

      The destination covers every workspace of the organization, including the default workspace, archived workspaces, and workspaces created later. It doesn't have a list.

      - `type: "all"`

    - `BetaTelemetryDestinationWorkspacesInclude object`

      The destination covers the workspaces on its list, and no others.

      - `type: "include"`

    - `BetaTelemetryDestinationWorkspacesExclude object`

      The destination covers every workspace of the organization except the workspaces on its list. A workspace created later is covered until it is added to the list.

      - `type: "exclude"`

- `next_page: string or null`

  Cursor for the next page. Null on the last page.

### Example

```bash
curl https://api.anthropic.com/v1/organizations/telemetry_destinations \
    -H 'anthropic-version: 2026-10-21' \
    -H "Authorization: Bearer $ANTHROPIC_API_KEY"
```

#### Response (200)

```json
{
  "data": [
    {
      "id": "id",
      "created_at": "2019-12-27T18:11:19.117Z",
      "delivery_health": {
        "traces": {
          "last_error": "last_error",
          "last_error_at": "2019-12-27T18:11:19.117Z",
          "last_success_at": "2019-12-27T18:11:19.117Z"
        }
      },
      "display_name": "display_name",
      "endpoint_url": "endpoint_url",
      "header_names": [
        "string"
      ],
      "state": {
        "type": "enabled"
      },
      "traces": {
        "content_mode": "metadata_only",
        "enabled": true,
        "endpoint_url": "endpoint_url",
        "max_content_bytes": 0
      },
      "type": "telemetry_destination",
      "updated_at": "2019-12-27T18:11:19.117Z",
      "workspaces": {
        "type": "all"
      }
    }
  ],
  "next_page": "next_page"
}
```

### Example (Claude Platform on AWS)

```bash
curl https://aws-external-anthropic.$AWS_REGION.api.aws/v1/organizations/telemetry_destinations \
    -H 'anthropic-version: 2026-10-21' \
    --aws-sigv4 "aws:amz:$AWS_REGION:aws-external-anthropic" \
    --user "$AWS_ACCESS_KEY_ID:$AWS_SECRET_ACCESS_KEY" \
    -H "x-amz-security-token: $AWS_SESSION_TOKEN" \
    -H "anthropic-workspace-id: $ANTHROPIC_AWS_WORKSPACE_ID"
```

### Example (Google Cloud, Anthropic managed)

```bash
curl https://claude.googleapis.com/v1/projects/$ANTHROPIC_GOOGLE_CLOUD_PROJECT/locations/global/claudeOrganization/invoke/v1/organizations/telemetry_destinations \
    -H 'anthropic-version: 2026-10-21' \
    -H "Authorization: Bearer $(gcloud auth application-default print-access-token)"
```

## Retrieve a Telemetry Destination

**GET** `/v1/organizations/telemetry_destinations/{destination_id}`

Read a destination's configuration, state, and most recent delivery results.

See the [OpenTelemetry export guide](https://platform.claude.com/docs/en/manage-claude/opentelemetry/api?sdk=http#delivery-and-health) to learn how the API delivers spans and when it disables a destination.

### Path parameters

- `destination_id: string`

  ID of the destination (`tdst_...`).

### Headers

- `"anthropic-version": optional string`

  The version of the Claude API you want to use.

  Read more about versioning and our version history [here](https://platform.claude.com/docs/en/api/versioning?sdk=http).

- `"anthropic-beta": optional array of AnthropicBeta`

  Optional header to specify the beta version(s) you want to use.

  - `string`

  - `"computer-use-2024-10-22"`

  - `"computer-use-2025-01-24"`

  - `"output-128k-2025-02-19"`

  - `"mcp-client-2025-04-04"`

  - `"mcp-client-2025-11-20"`

  - `"dev-full-thinking-2025-05-14"`

  - `"interleaved-thinking-2025-05-14"`

  - `"code-execution-2025-05-22"`

  - `"context-1m-2025-08-07"`

  - `"context-management-2025-06-27"`

  - `"model-context-window-exceeded-2025-08-26"`

  - `"fast-mode-2026-02-01"`

  - `"output-300k-2026-03-24"`

  - `"user-profiles-2026-03-24"`

  - `"user-profiles-2026-08-18"`

  - `"user-profiles-2026-09-04"`

  - `"advisor-tool-2026-03-01"`

  - `"managed-agents-2026-04-01"`

  - `"dreaming-2026-04-21"`

  - `"thinking-token-count-2026-05-13"`

  - `"server-side-fallback-2026-06-01"`

  - `"server-side-fallback-2026-07-01"`

  - `"fallback-credit-2026-06-01"`

  - `"fallback-credit-2026-07-01"`

  - `"agent-memory-2026-07-22"`

  - `"mid-conversation-tool-changes-2026-07-01"`

  - `"compact-2026-01-12"`

  - `"computer-use-2025-11-24"`

  - `"mcp-tunnels-2026-06-22"`

  - `"structured-outputs-2025-11-13"`

  - `"task-budgets-2026-03-13"`

  - `"thinking-display-updates-2026-08-18"`

  - `"mid-conversation-output-config-2026-07-01"`

  - `"thinking-binding-controls-2026-08-01"`

  - `"mid-conversation-system-clear-at-2026-08-21"`

  - `"compact-2026-09-04"`

  - `"inline-tools-2026-09-15"`

  - `"mcp-client-2026-09-15"`

  - `"ce-plugins-2026-09-01"`

  - `"spend-limit-reads-2026-09-26"`

  - `"telemetry-destinations-2026-08-11"`

  - `"webhooks-2026-10-07"`

  - `"admin-user-sign-out-2026-10-08"`

  - `"message-threads-2026-08-12"`

  - `"analytics-usage-cost-2026-08-24"`

  - `"experimental-claude-tag-2026-10-21"`

  - `"admin-ip-allowlist-2026-10-22"`

  - `"ce-claude-code-managed-settings-2026-10-06"`

  - `"ce-connectors-2026-09-16"`

  - `"ce-project-tags-2026-10-09"`

  - `"efs-2026-10-01"`

  - `"google-managed-data-controls-2026-09-01"`

  - `"mcp-client-2026-11-21"`

  - `"platform-efs-attestation-2026-11-05"`

  - `"resumption-2026-10-08"`

  - `"thinking-display-titles-2026-12-01"`

  - `"user-profiles-billing-2026-10-01"`

### Returns

- `BetaTelemetryDestination object`

  An OpenTelemetry destination: an OTLP/HTTP endpoint, the request headers sent with every delivery to it, what the exported spans contain, and which workspaces it covers. A destination belongs to an organization. A workspace's spans go to every enabled destination that covers it.

  - `type: "telemetry_destination"`

  - `id: string`

    The unique ID of the destination (`tdst_...`).

  - `created_at: string`

    Time the destination was created.

    format: date-time

  - `delivery_health: BetaTelemetryDestinationDeliveryHealth`

    The most recent delivery results for this destination.

    - `traces: BetaTelemetryDestinationSignalDeliveryHealth`

      The most recent results of the deliveries of spans to this destination.

      - `last_error: string or null`

        A message that describes the most recent failed delivery to the destination, or `null` if no delivery has failed yet.

        Examples are `temporary DNS failure`, `TLS failure`, `timeout`, `connection failure`, `invalid address`, `HTTP error (status 503)`, and `redirect (status 301)`. The message is `invalid address` both for a hostname that doesn't exist and for an address that isn't publicly routable. It never contains the endpoint's response body, a header value, a network address, or TLS details.

        `last_error` and `last_error_at` always change together. A later successful delivery doesn't clear them. If `last_success_at` is later than `last_error_at`, a delivery has succeeded since this failure.

        See the [OpenTelemetry export guide](https://platform.claude.com/docs/en/manage-claude/opentelemetry/api?sdk=http#delivery-errors) to learn the likely cause of each error.

      - `last_error_at: string or null`

        Time of the failure that `last_error` describes. Changes together with `last_error`. Null until a delivery first fails.

        format: date-time

      - `last_success_at: string or null`

        Time of the most recent successful delivery to the destination, or `null` if no delivery has succeeded yet.

        format: date-time

  - `display_name: string or null`

    Human-readable name for the destination. Null when none was set.

  - `endpoint_url: string`

    The base URL of the destination's OTLP/HTTP endpoint, exactly as registered.

    The API appends the per-signal path, such as `/v1/traces`, on delivery, unless `traces.endpoint_url` is set.

  - `header_names: array of string`

    Names of the registered request headers. Header values are write-only and are never returned.

  - `state: BetaTelemetryDestinationState`

    Whether the destination receives deliveries.

    - `BetaTelemetryDestinationStateEnabled object`

      The telemetry destination receives the spans of the workspaces that it covers.

      - `type: "enabled"`

    - `BetaTelemetryDestinationStateDisabled object`

      The API doesn't deliver anything to the telemetry destination.

      Spans produced while it is disabled aren't delivered later.

      - `type: "disabled"`

      - `reason: BetaTelemetryDestinationDisabledReason`

        Whether a caller or the API disabled the destination and, when the API did, why. Read-only.

        - `BetaTelemetryDestinationDisabledReasonCaller object`

          A caller disabled the destination with an update that set `state` to `disabled`.

          - `type: "caller"`

        - `BetaTelemetryDestinationDisabledReasonSustainedFailure object`

          The API disabled the destination because deliveries to it failed, with no successful delivery in between, for longer than a threshold that Anthropic configures and that is not part of this contract. The reason is `invalid_address` instead when the most recent failed delivery failed with an invalid address.

          - `type: "sustained_failure"`

        - `BetaTelemetryDestinationDisabledReasonInvalidAddress object`

          The API disabled the destination because deliveries to it failed for longer than the same threshold as for `sustained_failure`, and the most recent failed delivery failed with an invalid address: the DNS answer says that the endpoint's hostname doesn't exist or doesn't have an address, or the address that the API would connect to isn't publicly routable or is reserved, for example a loopback, link-local, private-network, or cloud-metadata address. The API doesn't connect to such an address, and retries the delivery a bounded number of times as it does after a timeout. A timeout or a server failure of the DNS lookup is a temporary DNS failure instead, not an invalid address.

          - `type: "invalid_address"`

        - `BetaTelemetryDestinationDisabledReasonRedirect object`

          The API disabled the destination because the endpoint answered a delivery with a 3xx status. Redirects are never followed, and one such answer disables the destination at once.

          - `type: "redirect"`

  - `traces: BetaTelemetryDestinationTraces`

    The destination's settings for the traces it receives.

    - `content_mode: BetaTelemetryDestinationContentMode`

      What the exported spans contain.

      - `"metadata_only"`

        The spans contain identifiers, timing, status, token counts, and similar metadata. They don't contain prompt text, completion text, or tool inputs and outputs.

      - `"content"`

        The spans contain the same metadata as `metadata_only`, plus message and tool content.

        An organization with a data-handling restriction, such as under HIPAA, can't choose this mode. The API exports only metadata for such an organization, even to a destination that already has `content`.

    - `enabled: boolean`

      Whether the destination receives traces. A destination whose `enabled` is false keeps its other settings.

    - `endpoint_url: string or null`

      The full URL that the API posts traces to, exactly as registered, or `null` if the destination doesn't have one.

      When it is `null`, the API posts traces to the destination's `endpoint_url` with `/v1/traces` appended.

    - `max_content_bytes: number or null`

      The most bytes of content that one exported span can contain, or `null` if only the API's maximum applies.

      Content means model prompts and responses, and tool inputs and outputs. The API shortens longer content to this size before it delivers the span. A destination whose `content_mode` is `metadata_only` keeps this value. It applies once `content_mode` is `content`.

      format: int32

  - `updated_at: string`

    Time of the last change to the destination's configuration or state. Changes to `delivery_health` don't change it.

    An update that sets a header value always changes it, even when the value is the same as before. Adding or removing a single workspace on the destination's list doesn't change it. An update that changes the list does.

    format: date-time

  - `workspaces: BetaTelemetryDestinationWorkspaces`

    Which of the organization's workspaces the destination covers.

    - `BetaTelemetryDestinationWorkspacesAll object`

      The destination covers every workspace of the organization, including the default workspace, archived workspaces, and workspaces created later. It doesn't have a list.

      - `type: "all"`

    - `BetaTelemetryDestinationWorkspacesInclude object`

      The destination covers the workspaces on its list, and no others.

      - `type: "include"`

    - `BetaTelemetryDestinationWorkspacesExclude object`

      The destination covers every workspace of the organization except the workspaces on its list. A workspace created later is covered until it is added to the list.

      - `type: "exclude"`

### Example

```bash
curl https://api.anthropic.com/v1/organizations/telemetry_destinations/$DESTINATION_ID \
    -H 'anthropic-version: 2026-10-21' \
    -H "Authorization: Bearer $ANTHROPIC_API_KEY"
```

#### Response (200)

```json
{
  "id": "id",
  "created_at": "2019-12-27T18:11:19.117Z",
  "delivery_health": {
    "traces": {
      "last_error": "last_error",
      "last_error_at": "2019-12-27T18:11:19.117Z",
      "last_success_at": "2019-12-27T18:11:19.117Z"
    }
  },
  "display_name": "display_name",
  "endpoint_url": "endpoint_url",
  "header_names": [
    "string"
  ],
  "state": {
    "type": "enabled"
  },
  "traces": {
    "content_mode": "metadata_only",
    "enabled": true,
    "endpoint_url": "endpoint_url",
    "max_content_bytes": 0
  },
  "type": "telemetry_destination",
  "updated_at": "2019-12-27T18:11:19.117Z",
  "workspaces": {
    "type": "all"
  }
}
```

### Example (Claude Platform on AWS)

```bash
curl https://aws-external-anthropic.$AWS_REGION.api.aws/v1/organizations/telemetry_destinations/$DESTINATION_ID \
    -H 'anthropic-version: 2026-10-21' \
    --aws-sigv4 "aws:amz:$AWS_REGION:aws-external-anthropic" \
    --user "$AWS_ACCESS_KEY_ID:$AWS_SECRET_ACCESS_KEY" \
    -H "x-amz-security-token: $AWS_SESSION_TOKEN" \
    -H "anthropic-workspace-id: $ANTHROPIC_AWS_WORKSPACE_ID"
```

### Example (Google Cloud, Anthropic managed)

```bash
curl https://claude.googleapis.com/v1/projects/$ANTHROPIC_GOOGLE_CLOUD_PROJECT/locations/global/claudeOrganization/invoke/v1/organizations/telemetry_destinations/$DESTINATION_ID \
    -H 'anthropic-version: 2026-10-21' \
    -H "Authorization: Bearer $(gcloud auth application-default print-access-token)"
```

## Update a Telemetry Destination

**POST** `/v1/organizations/telemetry_destinations/{destination_id}`

Change a telemetry destination's settings, its state, or which workspaces it covers.

Send at least one field. Omitted fields keep their stored values, except the registered headers, which a change of the endpoint's hostname or port removes. Only `display_name`, `traces`, `traces.endpoint_url`, `traces.content_mode`, `traces.max_content_bytes`, and individual `headers` values accept `null`.

If another request changes the destination while the update runs, the API returns a 409 `conflict_error`. Read the destination again, then retry the update.

See the [OpenTelemetry export guide](https://platform.claude.com/docs/en/manage-claude/opentelemetry/api?sdk=http#delivery-and-health) to learn more about changing a destination.

### Path parameters

- `destination_id: string`

  ID of the destination (`tdst_...`).

### Headers

- `"anthropic-version": optional string`

  The version of the Claude API you want to use.

  Read more about versioning and our version history [here](https://platform.claude.com/docs/en/api/versioning?sdk=http).

- `"anthropic-beta": optional array of AnthropicBeta`

  Optional header to specify the beta version(s) you want to use.

  - `string`

  - `"computer-use-2024-10-22"`

  - `"computer-use-2025-01-24"`

  - `"output-128k-2025-02-19"`

  - `"mcp-client-2025-04-04"`

  - `"mcp-client-2025-11-20"`

  - `"dev-full-thinking-2025-05-14"`

  - `"interleaved-thinking-2025-05-14"`

  - `"code-execution-2025-05-22"`

  - `"context-1m-2025-08-07"`

  - `"context-management-2025-06-27"`

  - `"model-context-window-exceeded-2025-08-26"`

  - `"fast-mode-2026-02-01"`

  - `"output-300k-2026-03-24"`

  - `"user-profiles-2026-03-24"`

  - `"user-profiles-2026-08-18"`

  - `"user-profiles-2026-09-04"`

  - `"advisor-tool-2026-03-01"`

  - `"managed-agents-2026-04-01"`

  - `"dreaming-2026-04-21"`

  - `"thinking-token-count-2026-05-13"`

  - `"server-side-fallback-2026-06-01"`

  - `"server-side-fallback-2026-07-01"`

  - `"fallback-credit-2026-06-01"`

  - `"fallback-credit-2026-07-01"`

  - `"agent-memory-2026-07-22"`

  - `"mid-conversation-tool-changes-2026-07-01"`

  - `"compact-2026-01-12"`

  - `"computer-use-2025-11-24"`

  - `"mcp-tunnels-2026-06-22"`

  - `"structured-outputs-2025-11-13"`

  - `"task-budgets-2026-03-13"`

  - `"thinking-display-updates-2026-08-18"`

  - `"mid-conversation-output-config-2026-07-01"`

  - `"thinking-binding-controls-2026-08-01"`

  - `"mid-conversation-system-clear-at-2026-08-21"`

  - `"compact-2026-09-04"`

  - `"inline-tools-2026-09-15"`

  - `"mcp-client-2026-09-15"`

  - `"ce-plugins-2026-09-01"`

  - `"spend-limit-reads-2026-09-26"`

  - `"telemetry-destinations-2026-08-11"`

  - `"webhooks-2026-10-07"`

  - `"admin-user-sign-out-2026-10-08"`

  - `"message-threads-2026-08-12"`

  - `"analytics-usage-cost-2026-08-24"`

  - `"experimental-claude-tag-2026-10-21"`

  - `"admin-ip-allowlist-2026-10-22"`

  - `"ce-claude-code-managed-settings-2026-10-06"`

  - `"ce-connectors-2026-09-16"`

  - `"ce-project-tags-2026-10-09"`

  - `"efs-2026-10-01"`

  - `"google-managed-data-controls-2026-09-01"`

  - `"mcp-client-2026-11-21"`

  - `"platform-efs-attestation-2026-11-05"`

  - `"resumption-2026-10-08"`

  - `"thinking-display-titles-2026-12-01"`

  - `"user-profiles-billing-2026-10-01"`

### Body parameters

- `display_name: optional string or null`

  New human-readable name, 1 to 255 characters. Null clears it.

- `endpoint_url: optional string`

  The new base URL of the destination's OTLP/HTTP endpoint. The same rules as on create apply.

  A change of hostname or port first removes every registered header, so send the headers for the new endpoint in the same request. When the destination has a `traces.endpoint_url`, such a change must also set `traces.endpoint_url` to a URL with the new hostname and port, or to `null`. A change of the path alone keeps the headers.

  maxLength: 2048

- `headers: optional map[string] or null`

  Headers to set or remove. The API merges them into the destination's headers by name.

  Names compare case-insensitively. A string value sets or replaces that header. A `null` value removes it. Headers that you omit don't change. The field itself can't be `null`.

  A request that sets a header value must also include `endpoint_url`. The current URL is accepted.

  The resulting set must stay within the same limits as on create. When the request sets a value, each stored value that it doesn't set counts as 4,096 bytes toward the 16,384-byte limit, because you can't read its real length. So to change one header of a destination that has four or more other headers, send the values of the others again in the same request.

- `state: optional BetaTelemetryDestinationStateParams`

  Whether the destination receives deliveries after the update. The field can't be `null`.

  - `BetaTelemetryDestinationStateEnabledParams object`

    Start deliveries to the telemetry destination again.

    This doesn't reset `delivery_health`.

    - `type: "enabled"`

  - `BetaTelemetryDestinationStateDisabledParams object`

    Stop deliveries to the telemetry destination.

    Spans produced while it is disabled aren't delivered later. A destination that is already disabled keeps its `reason`.

    - `type: "disabled"`

- `traces: optional BetaTelemetryDestinationTracesParams or null`

  The traces settings to change. Omitted settings keep their stored values.

  `null` sets every traces setting to its create default.

  - `content_mode: optional BetaTelemetryDestinationContentMode or null`

    What the exported spans contain. Defaults to `metadata_only` on create.

    On update, `null` sets `metadata_only`.

    - `"metadata_only"`

      The spans contain identifiers, timing, status, token counts, and similar metadata. They don't contain prompt text, completion text, or tool inputs and outputs.

    - `"content"`

      The spans contain the same metadata as `metadata_only`, plus message and tool content.

      An organization with a data-handling restriction, such as under HIPAA, can't choose this mode. The API exports only metadata for such an organization, even to a destination that already has `content`.

  - `enabled: optional boolean`

    Whether the destination receives traces. Defaults to true on create. It cannot be null.

  - `endpoint_url: optional string or null`

    The full URL of your collector's traces endpoint, for a collector that takes traces on a path other than `/v1/traces`. The API posts traces to it exactly as given and appends nothing.

    The same rules as for the destination's `endpoint_url` apply, except that any path is allowed. It must have the same scheme, host, and port as the destination's `endpoint_url`. At most 2,048 characters.

    On create, `null` is the same as leaving it out. On update, `null` removes it. The API then posts traces to the destination's `endpoint_url` with `/v1/traces` appended. A change of this URL alone keeps the registered headers.

    maxLength: 2048

  - `max_content_bytes: optional number or null`

    The most bytes of content that one exported span can contain, from 1 up to the API's maximum. `null` sets no bound, so only the API's maximum applies.

    On create, leaving it out is the same as `null`. The error for a value above the maximum states the maximum.

    format: int32

- `workspaces: optional BetaTelemetryDestinationWorkspacesParams`

  The new workspace scope, in the same form as on create. The field can't be `null`.

  The API refuses an update that changes the type or sends `workspace_ids` while the destination's list has more than 750 workspaces.

  - `BetaTelemetryDestinationWorkspacesAllParams object`

    Cover every workspace of the organization. Doesn't take `workspace_ids`.

    An update that sets `all` empties the destination's workspace list.

    - `type: "all"`

  - `BetaTelemetryDestinationWorkspacesIncludeParams object`

    Cover only the workspaces on the list.

    - `type: "include"`

    - `workspace_ids: optional array of string`

      The IDs of the workspaces on the destination's list (`wrkspc_...`). At most 100 per request.

      On create, these workspaces become the destination's list. If you leave `workspace_ids` out, the list starts empty. If the API refuses one of the IDs, it doesn't create the destination.

      On update, `workspace_ids` replaces the whole list. A workspace that stays on the list keeps its entry and its `created_at`. An empty array empties the list. If you leave `workspace_ids` out and the type stays the same, the list doesn't change. If you leave it out and the type changes, the new list starts empty. After a change to `include` without `workspace_ids`, the destination doesn't cover any workspace until one is added. After a change to `exclude` without `workspace_ids`, it covers every workspace.

      An ID sent more than once is added once. An archived workspace can't be added to a list. An update can keep an archived workspace that is already on the list.

  - `BetaTelemetryDestinationWorkspacesExcludeParams object`

    Cover every workspace of the organization except the workspaces on the list.

    - `type: "exclude"`

    - `workspace_ids: optional array of string`

      The IDs of the workspaces on the destination's list (`wrkspc_...`). At most 100 per request.

      On create, these workspaces become the destination's list. If you leave `workspace_ids` out, the list starts empty. If the API refuses one of the IDs, it doesn't create the destination.

      On update, `workspace_ids` replaces the whole list. A workspace that stays on the list keeps its entry and its `created_at`. An empty array empties the list. If you leave `workspace_ids` out and the type stays the same, the list doesn't change. If you leave it out and the type changes, the new list starts empty. After a change to `include` without `workspace_ids`, the destination doesn't cover any workspace until one is added. After a change to `exclude` without `workspace_ids`, it covers every workspace.

      An ID sent more than once is added once. An archived workspace can't be added to a list. An update can keep an archived workspace that is already on the list.

### Returns

- `BetaTelemetryDestination object`

  An OpenTelemetry destination: an OTLP/HTTP endpoint, the request headers sent with every delivery to it, what the exported spans contain, and which workspaces it covers. A destination belongs to an organization. A workspace's spans go to every enabled destination that covers it.

  - `type: "telemetry_destination"`

  - `id: string`

    The unique ID of the destination (`tdst_...`).

  - `created_at: string`

    Time the destination was created.

    format: date-time

  - `delivery_health: BetaTelemetryDestinationDeliveryHealth`

    The most recent delivery results for this destination.

    - `traces: BetaTelemetryDestinationSignalDeliveryHealth`

      The most recent results of the deliveries of spans to this destination.

      - `last_error: string or null`

        A message that describes the most recent failed delivery to the destination, or `null` if no delivery has failed yet.

        Examples are `temporary DNS failure`, `TLS failure`, `timeout`, `connection failure`, `invalid address`, `HTTP error (status 503)`, and `redirect (status 301)`. The message is `invalid address` both for a hostname that doesn't exist and for an address that isn't publicly routable. It never contains the endpoint's response body, a header value, a network address, or TLS details.

        `last_error` and `last_error_at` always change together. A later successful delivery doesn't clear them. If `last_success_at` is later than `last_error_at`, a delivery has succeeded since this failure.

        See the [OpenTelemetry export guide](https://platform.claude.com/docs/en/manage-claude/opentelemetry/api?sdk=http#delivery-errors) to learn the likely cause of each error.

      - `last_error_at: string or null`

        Time of the failure that `last_error` describes. Changes together with `last_error`. Null until a delivery first fails.

        format: date-time

      - `last_success_at: string or null`

        Time of the most recent successful delivery to the destination, or `null` if no delivery has succeeded yet.

        format: date-time

  - `display_name: string or null`

    Human-readable name for the destination. Null when none was set.

  - `endpoint_url: string`

    The base URL of the destination's OTLP/HTTP endpoint, exactly as registered.

    The API appends the per-signal path, such as `/v1/traces`, on delivery, unless `traces.endpoint_url` is set.

  - `header_names: array of string`

    Names of the registered request headers. Header values are write-only and are never returned.

  - `state: BetaTelemetryDestinationState`

    Whether the destination receives deliveries.

    - `BetaTelemetryDestinationStateEnabled object`

      The telemetry destination receives the spans of the workspaces that it covers.

      - `type: "enabled"`

    - `BetaTelemetryDestinationStateDisabled object`

      The API doesn't deliver anything to the telemetry destination.

      Spans produced while it is disabled aren't delivered later.

      - `type: "disabled"`

      - `reason: BetaTelemetryDestinationDisabledReason`

        Whether a caller or the API disabled the destination and, when the API did, why. Read-only.

        - `BetaTelemetryDestinationDisabledReasonCaller object`

          A caller disabled the destination with an update that set `state` to `disabled`.

          - `type: "caller"`

        - `BetaTelemetryDestinationDisabledReasonSustainedFailure object`

          The API disabled the destination because deliveries to it failed, with no successful delivery in between, for longer than a threshold that Anthropic configures and that is not part of this contract. The reason is `invalid_address` instead when the most recent failed delivery failed with an invalid address.

          - `type: "sustained_failure"`

        - `BetaTelemetryDestinationDisabledReasonInvalidAddress object`

          The API disabled the destination because deliveries to it failed for longer than the same threshold as for `sustained_failure`, and the most recent failed delivery failed with an invalid address: the DNS answer says that the endpoint's hostname doesn't exist or doesn't have an address, or the address that the API would connect to isn't publicly routable or is reserved, for example a loopback, link-local, private-network, or cloud-metadata address. The API doesn't connect to such an address, and retries the delivery a bounded number of times as it does after a timeout. A timeout or a server failure of the DNS lookup is a temporary DNS failure instead, not an invalid address.

          - `type: "invalid_address"`

        - `BetaTelemetryDestinationDisabledReasonRedirect object`

          The API disabled the destination because the endpoint answered a delivery with a 3xx status. Redirects are never followed, and one such answer disables the destination at once.

          - `type: "redirect"`

  - `traces: BetaTelemetryDestinationTraces`

    The destination's settings for the traces it receives.

    - `content_mode: BetaTelemetryDestinationContentMode`

      What the exported spans contain.

      - `"metadata_only"`

        The spans contain identifiers, timing, status, token counts, and similar metadata. They don't contain prompt text, completion text, or tool inputs and outputs.

      - `"content"`

        The spans contain the same metadata as `metadata_only`, plus message and tool content.

        An organization with a data-handling restriction, such as under HIPAA, can't choose this mode. The API exports only metadata for such an organization, even to a destination that already has `content`.

    - `enabled: boolean`

      Whether the destination receives traces. A destination whose `enabled` is false keeps its other settings.

    - `endpoint_url: string or null`

      The full URL that the API posts traces to, exactly as registered, or `null` if the destination doesn't have one.

      When it is `null`, the API posts traces to the destination's `endpoint_url` with `/v1/traces` appended.

    - `max_content_bytes: number or null`

      The most bytes of content that one exported span can contain, or `null` if only the API's maximum applies.

      Content means model prompts and responses, and tool inputs and outputs. The API shortens longer content to this size before it delivers the span. A destination whose `content_mode` is `metadata_only` keeps this value. It applies once `content_mode` is `content`.

      format: int32

  - `updated_at: string`

    Time of the last change to the destination's configuration or state. Changes to `delivery_health` don't change it.

    An update that sets a header value always changes it, even when the value is the same as before. Adding or removing a single workspace on the destination's list doesn't change it. An update that changes the list does.

    format: date-time

  - `workspaces: BetaTelemetryDestinationWorkspaces`

    Which of the organization's workspaces the destination covers.

    - `BetaTelemetryDestinationWorkspacesAll object`

      The destination covers every workspace of the organization, including the default workspace, archived workspaces, and workspaces created later. It doesn't have a list.

      - `type: "all"`

    - `BetaTelemetryDestinationWorkspacesInclude object`

      The destination covers the workspaces on its list, and no others.

      - `type: "include"`

    - `BetaTelemetryDestinationWorkspacesExclude object`

      The destination covers every workspace of the organization except the workspaces on its list. A workspace created later is covered until it is added to the list.

      - `type: "exclude"`

### Example

```bash
curl https://api.anthropic.com/v1/organizations/telemetry_destinations/$DESTINATION_ID \
    -H 'Content-Type: application/json' \
    -H 'anthropic-version: 2026-10-21' \
    -H "Authorization: Bearer $ANTHROPIC_API_KEY" \
    -d '{}'
```

#### Response (200)

```json
{
  "id": "id",
  "created_at": "2019-12-27T18:11:19.117Z",
  "delivery_health": {
    "traces": {
      "last_error": "last_error",
      "last_error_at": "2019-12-27T18:11:19.117Z",
      "last_success_at": "2019-12-27T18:11:19.117Z"
    }
  },
  "display_name": "display_name",
  "endpoint_url": "endpoint_url",
  "header_names": [
    "string"
  ],
  "state": {
    "type": "enabled"
  },
  "traces": {
    "content_mode": "metadata_only",
    "enabled": true,
    "endpoint_url": "endpoint_url",
    "max_content_bytes": 0
  },
  "type": "telemetry_destination",
  "updated_at": "2019-12-27T18:11:19.117Z",
  "workspaces": {
    "type": "all"
  }
}
```

### Example (Claude Platform on AWS)

```bash
curl https://aws-external-anthropic.$AWS_REGION.api.aws/v1/organizations/telemetry_destinations/$DESTINATION_ID \
    -H 'Content-Type: application/json' \
    -H 'anthropic-version: 2026-10-21' \
    --aws-sigv4 "aws:amz:$AWS_REGION:aws-external-anthropic" \
    --user "$AWS_ACCESS_KEY_ID:$AWS_SECRET_ACCESS_KEY" \
    -H "x-amz-security-token: $AWS_SESSION_TOKEN" \
    -H "anthropic-workspace-id: $ANTHROPIC_AWS_WORKSPACE_ID" \
    -d '{}'
```

### Example (Google Cloud, Anthropic managed)

```bash
curl https://claude.googleapis.com/v1/projects/$ANTHROPIC_GOOGLE_CLOUD_PROJECT/locations/global/claudeOrganization/invoke/v1/organizations/telemetry_destinations/$DESTINATION_ID \
    -H 'Content-Type: application/json' \
    -H 'anthropic-version: 2026-10-21' \
    -H "Authorization: Bearer $(gcloud auth application-default print-access-token)" \
    -d '{}'
```

## Delete a Telemetry Destination

**DELETE** `/v1/organizations/telemetry_destinations/{destination_id}`

Delete a destination and its workspace list.

The API stops sending spans to the destination. The spans of the workspaces it covered still go to the other destinations that cover them. A deleted destination can't be read, listed, or restored.

See the [OpenTelemetry export guide](https://platform.claude.com/docs/en/manage-claude/opentelemetry/api?sdk=http#delivery-and-health) to learn more about managing a destination.

### Path parameters

- `destination_id: string`

  ID of the destination (`tdst_...`).

### Headers

- `"anthropic-version": optional string`

  The version of the Claude API you want to use.

  Read more about versioning and our version history [here](https://platform.claude.com/docs/en/api/versioning?sdk=http).

- `"anthropic-beta": optional array of AnthropicBeta`

  Optional header to specify the beta version(s) you want to use.

  - `string`

  - `"computer-use-2024-10-22"`

  - `"computer-use-2025-01-24"`

  - `"output-128k-2025-02-19"`

  - `"mcp-client-2025-04-04"`

  - `"mcp-client-2025-11-20"`

  - `"dev-full-thinking-2025-05-14"`

  - `"interleaved-thinking-2025-05-14"`

  - `"code-execution-2025-05-22"`

  - `"context-1m-2025-08-07"`

  - `"context-management-2025-06-27"`

  - `"model-context-window-exceeded-2025-08-26"`

  - `"fast-mode-2026-02-01"`

  - `"output-300k-2026-03-24"`

  - `"user-profiles-2026-03-24"`

  - `"user-profiles-2026-08-18"`

  - `"user-profiles-2026-09-04"`

  - `"advisor-tool-2026-03-01"`

  - `"managed-agents-2026-04-01"`

  - `"dreaming-2026-04-21"`

  - `"thinking-token-count-2026-05-13"`

  - `"server-side-fallback-2026-06-01"`

  - `"server-side-fallback-2026-07-01"`

  - `"fallback-credit-2026-06-01"`

  - `"fallback-credit-2026-07-01"`

  - `"agent-memory-2026-07-22"`

  - `"mid-conversation-tool-changes-2026-07-01"`

  - `"compact-2026-01-12"`

  - `"computer-use-2025-11-24"`

  - `"mcp-tunnels-2026-06-22"`

  - `"structured-outputs-2025-11-13"`

  - `"task-budgets-2026-03-13"`

  - `"thinking-display-updates-2026-08-18"`

  - `"mid-conversation-output-config-2026-07-01"`

  - `"thinking-binding-controls-2026-08-01"`

  - `"mid-conversation-system-clear-at-2026-08-21"`

  - `"compact-2026-09-04"`

  - `"inline-tools-2026-09-15"`

  - `"mcp-client-2026-09-15"`

  - `"ce-plugins-2026-09-01"`

  - `"spend-limit-reads-2026-09-26"`

  - `"telemetry-destinations-2026-08-11"`

  - `"webhooks-2026-10-07"`

  - `"admin-user-sign-out-2026-10-08"`

  - `"message-threads-2026-08-12"`

  - `"analytics-usage-cost-2026-08-24"`

  - `"experimental-claude-tag-2026-10-21"`

  - `"admin-ip-allowlist-2026-10-22"`

  - `"ce-claude-code-managed-settings-2026-10-06"`

  - `"ce-connectors-2026-09-16"`

  - `"ce-project-tags-2026-10-09"`

  - `"efs-2026-10-01"`

  - `"google-managed-data-controls-2026-09-01"`

  - `"mcp-client-2026-11-21"`

  - `"platform-efs-attestation-2026-11-05"`

  - `"resumption-2026-10-08"`

  - `"thinking-display-titles-2026-12-01"`

  - `"user-profiles-billing-2026-10-01"`

### Returns

- `BetaDeletedTelemetryDestination object`

  Confirmation that a destination was deleted.

  - `type: "telemetry_destination_deleted"`

  - `telemetry_destination_id: string`

    ID of the deleted destination (`tdst_...`).

### Example

```bash
curl https://api.anthropic.com/v1/organizations/telemetry_destinations/$DESTINATION_ID \
    -X DELETE \
    -H 'anthropic-version: 2026-10-21' \
    -H "Authorization: Bearer $ANTHROPIC_API_KEY"
```

#### Response (200)

```json
{
  "telemetry_destination_id": "telemetry_destination_id",
  "type": "telemetry_destination_deleted"
}
```

### Example (Claude Platform on AWS)

```bash
curl https://aws-external-anthropic.$AWS_REGION.api.aws/v1/organizations/telemetry_destinations/$DESTINATION_ID \
    -X DELETE \
    -H 'anthropic-version: 2026-10-21' \
    --aws-sigv4 "aws:amz:$AWS_REGION:aws-external-anthropic" \
    --user "$AWS_ACCESS_KEY_ID:$AWS_SECRET_ACCESS_KEY" \
    -H "x-amz-security-token: $AWS_SESSION_TOKEN" \
    -H "anthropic-workspace-id: $ANTHROPIC_AWS_WORKSPACE_ID"
```

### Example (Google Cloud, Anthropic managed)

```bash
curl https://claude.googleapis.com/v1/projects/$ANTHROPIC_GOOGLE_CLOUD_PROJECT/locations/global/claudeOrganization/invoke/v1/organizations/telemetry_destinations/$DESTINATION_ID \
    -X DELETE \
    -H 'anthropic-version: 2026-10-21' \
    -H "Authorization: Bearer $(gcloud auth application-default print-access-token)"
```

## Test a Telemetry Destination

**POST** `/v1/organizations/telemetry_destinations/{destination_id}/test`

Send one test span, named `anthropic.test`, to the destination with its registered headers, once and without retries, and report the destination's answer. The response is 200 whether or not the destination answered with a 2xx status: its `result` has the type `success`, or the type `failure` and the reason in `error`. The destination's configuration, `state` and `delivery_health` do not change. A disabled destination can be tested too. Wait 10 seconds between tests of one destination; a request that comes sooner may be answered with status 429.

### Path parameters

- `destination_id: string`

  ID of the destination to test (starts with `tdst_`).

### Headers

- `"anthropic-version": optional string`

  The version of the Claude API you want to use.

  Read more about versioning and our version history [here](https://platform.claude.com/docs/en/api/versioning?sdk=http).

- `"anthropic-beta": optional array of AnthropicBeta`

  Optional header to specify the beta version(s) you want to use.

  - `string`

  - `"computer-use-2024-10-22"`

  - `"computer-use-2025-01-24"`

  - `"output-128k-2025-02-19"`

  - `"mcp-client-2025-04-04"`

  - `"mcp-client-2025-11-20"`

  - `"dev-full-thinking-2025-05-14"`

  - `"interleaved-thinking-2025-05-14"`

  - `"code-execution-2025-05-22"`

  - `"context-1m-2025-08-07"`

  - `"context-management-2025-06-27"`

  - `"model-context-window-exceeded-2025-08-26"`

  - `"fast-mode-2026-02-01"`

  - `"output-300k-2026-03-24"`

  - `"user-profiles-2026-03-24"`

  - `"user-profiles-2026-08-18"`

  - `"user-profiles-2026-09-04"`

  - `"advisor-tool-2026-03-01"`

  - `"managed-agents-2026-04-01"`

  - `"dreaming-2026-04-21"`

  - `"thinking-token-count-2026-05-13"`

  - `"server-side-fallback-2026-06-01"`

  - `"server-side-fallback-2026-07-01"`

  - `"fallback-credit-2026-06-01"`

  - `"fallback-credit-2026-07-01"`

  - `"agent-memory-2026-07-22"`

  - `"mid-conversation-tool-changes-2026-07-01"`

  - `"compact-2026-01-12"`

  - `"computer-use-2025-11-24"`

  - `"mcp-tunnels-2026-06-22"`

  - `"structured-outputs-2025-11-13"`

  - `"task-budgets-2026-03-13"`

  - `"thinking-display-updates-2026-08-18"`

  - `"mid-conversation-output-config-2026-07-01"`

  - `"thinking-binding-controls-2026-08-01"`

  - `"mid-conversation-system-clear-at-2026-08-21"`

  - `"compact-2026-09-04"`

  - `"inline-tools-2026-09-15"`

  - `"mcp-client-2026-09-15"`

  - `"ce-plugins-2026-09-01"`

  - `"spend-limit-reads-2026-09-26"`

  - `"telemetry-destinations-2026-08-11"`

  - `"webhooks-2026-10-07"`

  - `"admin-user-sign-out-2026-10-08"`

  - `"message-threads-2026-08-12"`

  - `"analytics-usage-cost-2026-08-24"`

  - `"experimental-claude-tag-2026-10-21"`

  - `"admin-ip-allowlist-2026-10-22"`

  - `"ce-claude-code-managed-settings-2026-10-06"`

  - `"ce-connectors-2026-09-16"`

  - `"ce-project-tags-2026-10-09"`

  - `"efs-2026-10-01"`

  - `"google-managed-data-controls-2026-09-01"`

  - `"mcp-client-2026-11-21"`

  - `"platform-efs-attestation-2026-11-05"`

  - `"resumption-2026-10-08"`

  - `"thinking-display-titles-2026-12-01"`

  - `"user-profiles-billing-2026-10-01"`

### Returns

- `BetaTelemetryDestinationTestResponse object`

  The result of one test span sent to a destination.

  - `type: "telemetry_destination_test"`

  - `result: BetaTelemetryDestinationTestResult`

    How the test went: `success` when the destination answered with a 2xx status, else `failure` with the reason.

    - `BetaTelemetryDestinationTestSuccess object`

      The destination answered the test span with a 2xx status.

      - `type: "success"`

    - `BetaTelemetryDestinationTestFailure object`

      The test span was not delivered.

      - `type: "failure"`

      - `error: string`

        A message that describes why the test span was not delivered, including the HTTP status code when the destination returned one. Examples: `HTTP error (status 403)`, `timeout`, `TLS failure`. It has the same form as the destination's `delivery_health.last_error` and never contains the destination's response body, any header value, a network address, or TLS details.

### Example

```bash
curl https://api.anthropic.com/v1/organizations/telemetry_destinations/$DESTINATION_ID/test \
    -X POST \
    -H 'Content-Length: 0' \
    -H 'anthropic-version: 2026-10-21' \
    -H "Authorization: Bearer $ANTHROPIC_API_KEY"
```

#### Response (200)

```json
{
  "result": {
    "type": "success"
  },
  "type": "telemetry_destination_test"
}
```

### Example (Claude Platform on AWS)

```bash
curl https://aws-external-anthropic.$AWS_REGION.api.aws/v1/organizations/telemetry_destinations/$DESTINATION_ID/test \
    -X POST \
    -H 'anthropic-version: 2026-10-21' \
    --aws-sigv4 "aws:amz:$AWS_REGION:aws-external-anthropic" \
    --user "$AWS_ACCESS_KEY_ID:$AWS_SECRET_ACCESS_KEY" \
    -H "x-amz-security-token: $AWS_SESSION_TOKEN" \
    -H "anthropic-workspace-id: $ANTHROPIC_AWS_WORKSPACE_ID"
```

### Example (Google Cloud, Anthropic managed)

```bash
curl https://claude.googleapis.com/v1/projects/$ANTHROPIC_GOOGLE_CLOUD_PROJECT/locations/global/claudeOrganization/invoke/v1/organizations/telemetry_destinations/$DESTINATION_ID/test \
    -X POST \
    -H 'Content-Length: 0' \
    -H 'anthropic-version: 2026-10-21' \
    -H "Authorization: Bearer $(gcloud auth application-default print-access-token)"
```

## Domain types

### Beta Deleted Telemetry Destination

- `BetaDeletedTelemetryDestination object`

  Confirmation that a destination was deleted.

  - `type: "telemetry_destination_deleted"`

  - `telemetry_destination_id: string`

    ID of the deleted destination (`tdst_...`).

### Beta Telemetry Destination

- `BetaTelemetryDestination object`

  An OpenTelemetry destination: an OTLP/HTTP endpoint, the request headers sent with every delivery to it, what the exported spans contain, and which workspaces it covers. A destination belongs to an organization. A workspace's spans go to every enabled destination that covers it.

  - `type: "telemetry_destination"`

  - `id: string`

    The unique ID of the destination (`tdst_...`).

  - `created_at: string`

    Time the destination was created.

    format: date-time

  - `delivery_health: BetaTelemetryDestinationDeliveryHealth`

    The most recent delivery results for this destination.

    - `traces: BetaTelemetryDestinationSignalDeliveryHealth`

      The most recent results of the deliveries of spans to this destination.

      - `last_error: string or null`

        A message that describes the most recent failed delivery to the destination, or `null` if no delivery has failed yet.

        Examples are `temporary DNS failure`, `TLS failure`, `timeout`, `connection failure`, `invalid address`, `HTTP error (status 503)`, and `redirect (status 301)`. The message is `invalid address` both for a hostname that doesn't exist and for an address that isn't publicly routable. It never contains the endpoint's response body, a header value, a network address, or TLS details.

        `last_error` and `last_error_at` always change together. A later successful delivery doesn't clear them. If `last_success_at` is later than `last_error_at`, a delivery has succeeded since this failure.

        See the [OpenTelemetry export guide](https://platform.claude.com/docs/en/manage-claude/opentelemetry/api?sdk=http#delivery-errors) to learn the likely cause of each error.

      - `last_error_at: string or null`

        Time of the failure that `last_error` describes. Changes together with `last_error`. Null until a delivery first fails.

        format: date-time

      - `last_success_at: string or null`

        Time of the most recent successful delivery to the destination, or `null` if no delivery has succeeded yet.

        format: date-time

  - `display_name: string or null`

    Human-readable name for the destination. Null when none was set.

  - `endpoint_url: string`

    The base URL of the destination's OTLP/HTTP endpoint, exactly as registered.

    The API appends the per-signal path, such as `/v1/traces`, on delivery, unless `traces.endpoint_url` is set.

  - `header_names: array of string`

    Names of the registered request headers. Header values are write-only and are never returned.

  - `state: BetaTelemetryDestinationState`

    Whether the destination receives deliveries.

    - `BetaTelemetryDestinationStateEnabled object`

      The telemetry destination receives the spans of the workspaces that it covers.

      - `type: "enabled"`

    - `BetaTelemetryDestinationStateDisabled object`

      The API doesn't deliver anything to the telemetry destination.

      Spans produced while it is disabled aren't delivered later.

      - `type: "disabled"`

      - `reason: BetaTelemetryDestinationDisabledReason`

        Whether a caller or the API disabled the destination and, when the API did, why. Read-only.

        - `BetaTelemetryDestinationDisabledReasonCaller object`

          A caller disabled the destination with an update that set `state` to `disabled`.

          - `type: "caller"`

        - `BetaTelemetryDestinationDisabledReasonSustainedFailure object`

          The API disabled the destination because deliveries to it failed, with no successful delivery in between, for longer than a threshold that Anthropic configures and that is not part of this contract. The reason is `invalid_address` instead when the most recent failed delivery failed with an invalid address.

          - `type: "sustained_failure"`

        - `BetaTelemetryDestinationDisabledReasonInvalidAddress object`

          The API disabled the destination because deliveries to it failed for longer than the same threshold as for `sustained_failure`, and the most recent failed delivery failed with an invalid address: the DNS answer says that the endpoint's hostname doesn't exist or doesn't have an address, or the address that the API would connect to isn't publicly routable or is reserved, for example a loopback, link-local, private-network, or cloud-metadata address. The API doesn't connect to such an address, and retries the delivery a bounded number of times as it does after a timeout. A timeout or a server failure of the DNS lookup is a temporary DNS failure instead, not an invalid address.

          - `type: "invalid_address"`

        - `BetaTelemetryDestinationDisabledReasonRedirect object`

          The API disabled the destination because the endpoint answered a delivery with a 3xx status. Redirects are never followed, and one such answer disables the destination at once.

          - `type: "redirect"`

  - `traces: BetaTelemetryDestinationTraces`

    The destination's settings for the traces it receives.

    - `content_mode: BetaTelemetryDestinationContentMode`

      What the exported spans contain.

      - `"metadata_only"`

        The spans contain identifiers, timing, status, token counts, and similar metadata. They don't contain prompt text, completion text, or tool inputs and outputs.

      - `"content"`

        The spans contain the same metadata as `metadata_only`, plus message and tool content.

        An organization with a data-handling restriction, such as under HIPAA, can't choose this mode. The API exports only metadata for such an organization, even to a destination that already has `content`.

    - `enabled: boolean`

      Whether the destination receives traces. A destination whose `enabled` is false keeps its other settings.

    - `endpoint_url: string or null`

      The full URL that the API posts traces to, exactly as registered, or `null` if the destination doesn't have one.

      When it is `null`, the API posts traces to the destination's `endpoint_url` with `/v1/traces` appended.

    - `max_content_bytes: number or null`

      The most bytes of content that one exported span can contain, or `null` if only the API's maximum applies.

      Content means model prompts and responses, and tool inputs and outputs. The API shortens longer content to this size before it delivers the span. A destination whose `content_mode` is `metadata_only` keeps this value. It applies once `content_mode` is `content`.

      format: int32

  - `updated_at: string`

    Time of the last change to the destination's configuration or state. Changes to `delivery_health` don't change it.

    An update that sets a header value always changes it, even when the value is the same as before. Adding or removing a single workspace on the destination's list doesn't change it. An update that changes the list does.

    format: date-time

  - `workspaces: BetaTelemetryDestinationWorkspaces`

    Which of the organization's workspaces the destination covers.

    - `BetaTelemetryDestinationWorkspacesAll object`

      The destination covers every workspace of the organization, including the default workspace, archived workspaces, and workspaces created later. It doesn't have a list.

      - `type: "all"`

    - `BetaTelemetryDestinationWorkspacesInclude object`

      The destination covers the workspaces on its list, and no others.

      - `type: "include"`

    - `BetaTelemetryDestinationWorkspacesExclude object`

      The destination covers every workspace of the organization except the workspaces on its list. A workspace created later is covered until it is added to the list.

      - `type: "exclude"`

### Beta Telemetry Destination Content Mode

- `BetaTelemetryDestinationContentMode = "metadata_only" or "content"`

  What the spans that the API exports to a telemetry destination contain.

  See the [OpenTelemetry export guide](https://platform.claude.com/docs/en/manage-claude/opentelemetry?sdk=http#choose-a-content-mode) to learn what the spans contain in each content mode.

  - `"metadata_only"`

    The spans contain identifiers, timing, status, token counts, and similar metadata. They don't contain prompt text, completion text, or tool inputs and outputs.

  - `"content"`

    The spans contain the same metadata as `metadata_only`, plus message and tool content.

    An organization with a data-handling restriction, such as under HIPAA, can't choose this mode. The API exports only metadata for such an organization, even to a destination that already has `content`.

### Beta Telemetry Destination Delivery Health

- `BetaTelemetryDestinationDeliveryHealth object`

  The most recent delivery results that the API records for a telemetry destination.

  Changes to the destination's configuration or state don't reset these fields. Changes to these fields don't change `updated_at`. The values can lag behind the latest deliveries.

  See the [OpenTelemetry export guide](https://platform.claude.com/docs/en/manage-claude/opentelemetry/api?sdk=http#delivery-and-health) to learn how the API delivers spans and when it disables a destination.

  - `traces: BetaTelemetryDestinationSignalDeliveryHealth`

    The most recent results of the deliveries of spans to this destination.

    - `last_error: string or null`

      A message that describes the most recent failed delivery to the destination, or `null` if no delivery has failed yet.

      Examples are `temporary DNS failure`, `TLS failure`, `timeout`, `connection failure`, `invalid address`, `HTTP error (status 503)`, and `redirect (status 301)`. The message is `invalid address` both for a hostname that doesn't exist and for an address that isn't publicly routable. It never contains the endpoint's response body, a header value, a network address, or TLS details.

      `last_error` and `last_error_at` always change together. A later successful delivery doesn't clear them. If `last_success_at` is later than `last_error_at`, a delivery has succeeded since this failure.

      See the [OpenTelemetry export guide](https://platform.claude.com/docs/en/manage-claude/opentelemetry/api?sdk=http#delivery-errors) to learn the likely cause of each error.

    - `last_error_at: string or null`

      Time of the failure that `last_error` describes. Changes together with `last_error`. Null until a delivery first fails.

      format: date-time

    - `last_success_at: string or null`

      Time of the most recent successful delivery to the destination, or `null` if no delivery has succeeded yet.

      format: date-time

### Beta Telemetry Destination Disabled Reason

- `BetaTelemetryDestinationDisabledReason = BetaTelemetryDestinationDisabledReasonCaller or BetaTelemetryDestinationDisabledReasonSustainedFailure or BetaTelemetryDestinationDisabledReasonInvalidAddress or BetaTelemetryDestinationDisabledReasonRedirect`

  Why the destination is disabled: `caller` when a caller disabled it, or the reason the API disabled it automatically (`sustained_failure`, `invalid_address`, or `redirect`). Every automatic disable is reversible with an update that sets `state` to `enabled`. An update that sets `disabled` on a destination that is already disabled keeps its reason.

  - `BetaTelemetryDestinationDisabledReasonCaller object`

    A caller disabled the destination with an update that set `state` to `disabled`.

    - `type: "caller"`

  - `BetaTelemetryDestinationDisabledReasonSustainedFailure object`

    The API disabled the destination because deliveries to it failed, with no successful delivery in between, for longer than a threshold that Anthropic configures and that is not part of this contract. The reason is `invalid_address` instead when the most recent failed delivery failed with an invalid address.

    - `type: "sustained_failure"`

  - `BetaTelemetryDestinationDisabledReasonInvalidAddress object`

    The API disabled the destination because deliveries to it failed for longer than the same threshold as for `sustained_failure`, and the most recent failed delivery failed with an invalid address: the DNS answer says that the endpoint's hostname doesn't exist or doesn't have an address, or the address that the API would connect to isn't publicly routable or is reserved, for example a loopback, link-local, private-network, or cloud-metadata address. The API doesn't connect to such an address, and retries the delivery a bounded number of times as it does after a timeout. A timeout or a server failure of the DNS lookup is a temporary DNS failure instead, not an invalid address.

    - `type: "invalid_address"`

  - `BetaTelemetryDestinationDisabledReasonRedirect object`

    The API disabled the destination because the endpoint answered a delivery with a 3xx status. Redirects are never followed, and one such answer disables the destination at once.

    - `type: "redirect"`

### Beta Telemetry Destination Disabled Reason Caller

- `BetaTelemetryDestinationDisabledReasonCaller object`

  A caller disabled the destination with an update that set `state` to `disabled`.

  - `type: "caller"`

### Beta Telemetry Destination Disabled Reason Invalid Address

- `BetaTelemetryDestinationDisabledReasonInvalidAddress object`

  The API disabled the destination because deliveries to it failed for longer than the same threshold as for `sustained_failure`, and the most recent failed delivery failed with an invalid address: the DNS answer says that the endpoint's hostname doesn't exist or doesn't have an address, or the address that the API would connect to isn't publicly routable or is reserved, for example a loopback, link-local, private-network, or cloud-metadata address. The API doesn't connect to such an address, and retries the delivery a bounded number of times as it does after a timeout. A timeout or a server failure of the DNS lookup is a temporary DNS failure instead, not an invalid address.

  - `type: "invalid_address"`

### Beta Telemetry Destination Disabled Reason Redirect

- `BetaTelemetryDestinationDisabledReasonRedirect object`

  The API disabled the destination because the endpoint answered a delivery with a 3xx status. Redirects are never followed, and one such answer disables the destination at once.

  - `type: "redirect"`

### Beta Telemetry Destination Disabled Reason Sustained Failure

- `BetaTelemetryDestinationDisabledReasonSustainedFailure object`

  The API disabled the destination because deliveries to it failed, with no successful delivery in between, for longer than a threshold that Anthropic configures and that is not part of this contract. The reason is `invalid_address` instead when the most recent failed delivery failed with an invalid address.

  - `type: "sustained_failure"`

### Beta Telemetry Destination Signal Delivery Health

- `BetaTelemetryDestinationSignalDeliveryHealth object`

  The most recent delivery results that the API records for one signal of a telemetry destination.

  Changes to the destination's configuration or state don't reset these fields. Changes to these fields don't change `updated_at`. The values can lag behind the latest deliveries.

  See the [OpenTelemetry export guide](https://platform.claude.com/docs/en/manage-claude/opentelemetry/api?sdk=http#delivery-and-health) to learn how the API delivers data and when it disables a destination.

  - `last_error: string or null`

    A message that describes the most recent failed delivery to the destination, or `null` if no delivery has failed yet.

    Examples are `temporary DNS failure`, `TLS failure`, `timeout`, `connection failure`, `invalid address`, `HTTP error (status 503)`, and `redirect (status 301)`. The message is `invalid address` both for a hostname that doesn't exist and for an address that isn't publicly routable. It never contains the endpoint's response body, a header value, a network address, or TLS details.

    `last_error` and `last_error_at` always change together. A later successful delivery doesn't clear them. If `last_success_at` is later than `last_error_at`, a delivery has succeeded since this failure.

    See the [OpenTelemetry export guide](https://platform.claude.com/docs/en/manage-claude/opentelemetry/api?sdk=http#delivery-errors) to learn the likely cause of each error.

  - `last_error_at: string or null`

    Time of the failure that `last_error` describes. Changes together with `last_error`. Null until a delivery first fails.

    format: date-time

  - `last_success_at: string or null`

    Time of the most recent successful delivery to the destination, or `null` if no delivery has succeeded yet.

    format: date-time

### Beta Telemetry Destination State

- `BetaTelemetryDestinationState = BetaTelemetryDestinationStateEnabled or BetaTelemetryDestinationStateDisabled`

  Whether a telemetry destination receives deliveries.

  A caller can set either state. The API also disables an enabled destination on its own in some cases. The `reason` of the disabled state says whether a caller or the API disabled the destination and, when the API did, why.

  See the [OpenTelemetry export guide](https://platform.claude.com/docs/en/manage-claude/opentelemetry/api?sdk=http#delivery-and-health) to learn when the API disables a destination.

  - `BetaTelemetryDestinationStateEnabled object`

    The telemetry destination receives the spans of the workspaces that it covers.

    - `type: "enabled"`

  - `BetaTelemetryDestinationStateDisabled object`

    The API doesn't deliver anything to the telemetry destination.

    Spans produced while it is disabled aren't delivered later.

    - `type: "disabled"`

    - `reason: BetaTelemetryDestinationDisabledReason`

      Whether a caller or the API disabled the destination and, when the API did, why. Read-only.

      - `BetaTelemetryDestinationDisabledReasonCaller object`

        A caller disabled the destination with an update that set `state` to `disabled`.

        - `type: "caller"`

      - `BetaTelemetryDestinationDisabledReasonSustainedFailure object`

        The API disabled the destination because deliveries to it failed, with no successful delivery in between, for longer than a threshold that Anthropic configures and that is not part of this contract. The reason is `invalid_address` instead when the most recent failed delivery failed with an invalid address.

        - `type: "sustained_failure"`

      - `BetaTelemetryDestinationDisabledReasonInvalidAddress object`

        The API disabled the destination because deliveries to it failed for longer than the same threshold as for `sustained_failure`, and the most recent failed delivery failed with an invalid address: the DNS answer says that the endpoint's hostname doesn't exist or doesn't have an address, or the address that the API would connect to isn't publicly routable or is reserved, for example a loopback, link-local, private-network, or cloud-metadata address. The API doesn't connect to such an address, and retries the delivery a bounded number of times as it does after a timeout. A timeout or a server failure of the DNS lookup is a temporary DNS failure instead, not an invalid address.

        - `type: "invalid_address"`

      - `BetaTelemetryDestinationDisabledReasonRedirect object`

        The API disabled the destination because the endpoint answered a delivery with a 3xx status. Redirects are never followed, and one such answer disables the destination at once.

        - `type: "redirect"`

### Beta Telemetry Destination State Disabled

- `BetaTelemetryDestinationStateDisabled object`

  The API doesn't deliver anything to the telemetry destination.

  Spans produced while it is disabled aren't delivered later.

  - `type: "disabled"`

  - `reason: BetaTelemetryDestinationDisabledReason`

    Whether a caller or the API disabled the destination and, when the API did, why. Read-only.

    - `BetaTelemetryDestinationDisabledReasonCaller object`

      A caller disabled the destination with an update that set `state` to `disabled`.

      - `type: "caller"`

    - `BetaTelemetryDestinationDisabledReasonSustainedFailure object`

      The API disabled the destination because deliveries to it failed, with no successful delivery in between, for longer than a threshold that Anthropic configures and that is not part of this contract. The reason is `invalid_address` instead when the most recent failed delivery failed with an invalid address.

      - `type: "sustained_failure"`

    - `BetaTelemetryDestinationDisabledReasonInvalidAddress object`

      The API disabled the destination because deliveries to it failed for longer than the same threshold as for `sustained_failure`, and the most recent failed delivery failed with an invalid address: the DNS answer says that the endpoint's hostname doesn't exist or doesn't have an address, or the address that the API would connect to isn't publicly routable or is reserved, for example a loopback, link-local, private-network, or cloud-metadata address. The API doesn't connect to such an address, and retries the delivery a bounded number of times as it does after a timeout. A timeout or a server failure of the DNS lookup is a temporary DNS failure instead, not an invalid address.

      - `type: "invalid_address"`

    - `BetaTelemetryDestinationDisabledReasonRedirect object`

      The API disabled the destination because the endpoint answered a delivery with a 3xx status. Redirects are never followed, and one such answer disables the destination at once.

      - `type: "redirect"`

### Beta Telemetry Destination State Disabled Params

- `BetaTelemetryDestinationStateDisabledParams object`

  Stop deliveries to the telemetry destination.

  Spans produced while it is disabled aren't delivered later. A destination that is already disabled keeps its `reason`.

  - `type: "disabled"`

### Beta Telemetry Destination State Enabled

- `BetaTelemetryDestinationStateEnabled object`

  The telemetry destination receives the spans of the workspaces that it covers.

  - `type: "enabled"`

### Beta Telemetry Destination State Enabled Params

- `BetaTelemetryDestinationStateEnabledParams object`

  Start deliveries to the telemetry destination again.

  This doesn't reset `delivery_health`.

  - `type: "enabled"`

### Beta Telemetry Destination State Params

- `BetaTelemetryDestinationStateParams = BetaTelemetryDestinationStateEnabledParams or BetaTelemetryDestinationStateDisabledParams`

  The state to set on a telemetry destination, by `type` alone.

  A caller can't set the `reason` of a disabled state. Only the API sets it.

  - `BetaTelemetryDestinationStateEnabledParams object`

    Start deliveries to the telemetry destination again.

    This doesn't reset `delivery_health`.

    - `type: "enabled"`

  - `BetaTelemetryDestinationStateDisabledParams object`

    Stop deliveries to the telemetry destination.

    Spans produced while it is disabled aren't delivered later. A destination that is already disabled keeps its `reason`.

    - `type: "disabled"`

### Beta Telemetry Destination Test Failure

- `BetaTelemetryDestinationTestFailure object`

  The test span was not delivered.

  - `type: "failure"`

  - `error: string`

    A message that describes why the test span was not delivered, including the HTTP status code when the destination returned one. Examples: `HTTP error (status 403)`, `timeout`, `TLS failure`. It has the same form as the destination's `delivery_health.last_error` and never contains the destination's response body, any header value, a network address, or TLS details.

### Beta Telemetry Destination Test Response

- `BetaTelemetryDestinationTestResponse object`

  The result of one test span sent to a destination.

  - `type: "telemetry_destination_test"`

  - `result: BetaTelemetryDestinationTestResult`

    How the test went: `success` when the destination answered with a 2xx status, else `failure` with the reason.

    - `BetaTelemetryDestinationTestSuccess object`

      The destination answered the test span with a 2xx status.

      - `type: "success"`

    - `BetaTelemetryDestinationTestFailure object`

      The test span was not delivered.

      - `type: "failure"`

      - `error: string`

        A message that describes why the test span was not delivered, including the HTTP status code when the destination returned one. Examples: `HTTP error (status 403)`, `timeout`, `TLS failure`. It has the same form as the destination's `delivery_health.last_error` and never contains the destination's response body, any header value, a network address, or TLS details.

### Beta Telemetry Destination Test Result

- `BetaTelemetryDestinationTestResult = BetaTelemetryDestinationTestSuccess or BetaTelemetryDestinationTestFailure`

  The outcome of a test: `success`, or `failure` with the reason.

  - `BetaTelemetryDestinationTestSuccess object`

    The destination answered the test span with a 2xx status.

    - `type: "success"`

  - `BetaTelemetryDestinationTestFailure object`

    The test span was not delivered.

    - `type: "failure"`

    - `error: string`

      A message that describes why the test span was not delivered, including the HTTP status code when the destination returned one. Examples: `HTTP error (status 403)`, `timeout`, `TLS failure`. It has the same form as the destination's `delivery_health.last_error` and never contains the destination's response body, any header value, a network address, or TLS details.

### Beta Telemetry Destination Test Success

- `BetaTelemetryDestinationTestSuccess object`

  The destination answered the test span with a 2xx status.

  - `type: "success"`

### Beta Telemetry Destination Traces

- `BetaTelemetryDestinationTraces object`

  A telemetry destination's settings for the traces it receives.

  - `content_mode: BetaTelemetryDestinationContentMode`

    What the exported spans contain.

    - `"metadata_only"`

      The spans contain identifiers, timing, status, token counts, and similar metadata. They don't contain prompt text, completion text, or tool inputs and outputs.

    - `"content"`

      The spans contain the same metadata as `metadata_only`, plus message and tool content.

      An organization with a data-handling restriction, such as under HIPAA, can't choose this mode. The API exports only metadata for such an organization, even to a destination that already has `content`.

  - `enabled: boolean`

    Whether the destination receives traces. A destination whose `enabled` is false keeps its other settings.

  - `endpoint_url: string or null`

    The full URL that the API posts traces to, exactly as registered, or `null` if the destination doesn't have one.

    When it is `null`, the API posts traces to the destination's `endpoint_url` with `/v1/traces` appended.

  - `max_content_bytes: number or null`

    The most bytes of content that one exported span can contain, or `null` if only the API's maximum applies.

    Content means model prompts and responses, and tool inputs and outputs. The API shortens longer content to this size before it delivers the span. A destination whose `content_mode` is `metadata_only` keeps this value. It applies once `content_mode` is `content`.

    format: int32

### Beta Telemetry Destination Traces Params

- `BetaTelemetryDestinationTracesParams object`

  The settings for the traces that a telemetry destination receives, as a create or update request sets them. An omitted field takes its default on create and keeps its stored value on update.

  - `content_mode: optional BetaTelemetryDestinationContentMode or null`

    What the exported spans contain. Defaults to `metadata_only` on create.

    On update, `null` sets `metadata_only`.

    - `"metadata_only"`

      The spans contain identifiers, timing, status, token counts, and similar metadata. They don't contain prompt text, completion text, or tool inputs and outputs.

    - `"content"`

      The spans contain the same metadata as `metadata_only`, plus message and tool content.

      An organization with a data-handling restriction, such as under HIPAA, can't choose this mode. The API exports only metadata for such an organization, even to a destination that already has `content`.

  - `enabled: optional boolean`

    Whether the destination receives traces. Defaults to true on create. It cannot be null.

  - `endpoint_url: optional string or null`

    The full URL of your collector's traces endpoint, for a collector that takes traces on a path other than `/v1/traces`. The API posts traces to it exactly as given and appends nothing.

    The same rules as for the destination's `endpoint_url` apply, except that any path is allowed. It must have the same scheme, host, and port as the destination's `endpoint_url`. At most 2,048 characters.

    On create, `null` is the same as leaving it out. On update, `null` removes it. The API then posts traces to the destination's `endpoint_url` with `/v1/traces` appended. A change of this URL alone keeps the registered headers.

    maxLength: 2048

  - `max_content_bytes: optional number or null`

    The most bytes of content that one exported span can contain, from 1 up to the API's maximum. `null` sets no bound, so only the API's maximum applies.

    On create, leaving it out is the same as `null`. The error for a value above the maximum states the maximum.

    format: int32

### Beta Telemetry Destination Workspaces

- `BetaTelemetryDestinationWorkspaces = BetaTelemetryDestinationWorkspacesAll or BetaTelemetryDestinationWorkspacesInclude or BetaTelemetryDestinationWorkspacesExclude`

  Which of the organization's workspaces a telemetry destination covers.

  Several destinations can cover the same workspace. Each of them receives the workspace's spans while it is enabled.

  The workspace list of an `include` or `exclude` destination isn't part of the destination object. List the destination's workspaces to read it. Add or remove one workspace at a time, or replace the whole list with an update. A list holds at most 1,000 workspaces.

  - `BetaTelemetryDestinationWorkspacesAll object`

    The destination covers every workspace of the organization, including the default workspace, archived workspaces, and workspaces created later. It doesn't have a list.

    - `type: "all"`

  - `BetaTelemetryDestinationWorkspacesInclude object`

    The destination covers the workspaces on its list, and no others.

    - `type: "include"`

  - `BetaTelemetryDestinationWorkspacesExclude object`

    The destination covers every workspace of the organization except the workspaces on its list. A workspace created later is covered until it is added to the list.

    - `type: "exclude"`

### Beta Telemetry Destination Workspaces All

- `BetaTelemetryDestinationWorkspacesAll object`

  The destination covers every workspace of the organization, including the default workspace, archived workspaces, and workspaces created later. It doesn't have a list.

  - `type: "all"`

### Beta Telemetry Destination Workspaces All Params

- `BetaTelemetryDestinationWorkspacesAllParams object`

  Cover every workspace of the organization. Doesn't take `workspace_ids`.

  An update that sets `all` empties the destination's workspace list.

  - `type: "all"`

### Beta Telemetry Destination Workspaces Exclude

- `BetaTelemetryDestinationWorkspacesExclude object`

  The destination covers every workspace of the organization except the workspaces on its list. A workspace created later is covered until it is added to the list.

  - `type: "exclude"`

### Beta Telemetry Destination Workspaces Exclude Params

- `BetaTelemetryDestinationWorkspacesExcludeParams object`

  Cover every workspace of the organization except the workspaces on the list.

  - `type: "exclude"`

  - `workspace_ids: optional array of string`

    The IDs of the workspaces on the destination's list (`wrkspc_...`). At most 100 per request.

    On create, these workspaces become the destination's list. If you leave `workspace_ids` out, the list starts empty. If the API refuses one of the IDs, it doesn't create the destination.

    On update, `workspace_ids` replaces the whole list. A workspace that stays on the list keeps its entry and its `created_at`. An empty array empties the list. If you leave `workspace_ids` out and the type stays the same, the list doesn't change. If you leave it out and the type changes, the new list starts empty. After a change to `include` without `workspace_ids`, the destination doesn't cover any workspace until one is added. After a change to `exclude` without `workspace_ids`, it covers every workspace.

    An ID sent more than once is added once. An archived workspace can't be added to a list. An update can keep an archived workspace that is already on the list.

### Beta Telemetry Destination Workspaces Include

- `BetaTelemetryDestinationWorkspacesInclude object`

  The destination covers the workspaces on its list, and no others.

  - `type: "include"`

### Beta Telemetry Destination Workspaces Include Params

- `BetaTelemetryDestinationWorkspacesIncludeParams object`

  Cover only the workspaces on the list.

  - `type: "include"`

  - `workspace_ids: optional array of string`

    The IDs of the workspaces on the destination's list (`wrkspc_...`). At most 100 per request.

    On create, these workspaces become the destination's list. If you leave `workspace_ids` out, the list starts empty. If the API refuses one of the IDs, it doesn't create the destination.

    On update, `workspace_ids` replaces the whole list. A workspace that stays on the list keeps its entry and its `created_at`. An empty array empties the list. If you leave `workspace_ids` out and the type stays the same, the list doesn't change. If you leave it out and the type changes, the new list starts empty. After a change to `include` without `workspace_ids`, the destination doesn't cover any workspace until one is added. After a change to `exclude` without `workspace_ids`, it covers every workspace.

    An ID sent more than once is added once. An archived workspace can't be added to a list. An update can keep an archived workspace that is already on the list.

### Beta Telemetry Destination Workspaces Params

- `BetaTelemetryDestinationWorkspacesParams = BetaTelemetryDestinationWorkspacesAllParams or BetaTelemetryDestinationWorkspacesIncludeParams or BetaTelemetryDestinationWorkspacesExcludeParams`

  Which of the organization's workspaces a telemetry destination covers, as a create or update request sets it.

  - `BetaTelemetryDestinationWorkspacesAllParams object`

    Cover every workspace of the organization. Doesn't take `workspace_ids`.

    An update that sets `all` empties the destination's workspace list.

    - `type: "all"`

  - `BetaTelemetryDestinationWorkspacesIncludeParams object`

    Cover only the workspaces on the list.

    - `type: "include"`

    - `workspace_ids: optional array of string`

      The IDs of the workspaces on the destination's list (`wrkspc_...`). At most 100 per request.

      On create, these workspaces become the destination's list. If you leave `workspace_ids` out, the list starts empty. If the API refuses one of the IDs, it doesn't create the destination.

      On update, `workspace_ids` replaces the whole list. A workspace that stays on the list keeps its entry and its `created_at`. An empty array empties the list. If you leave `workspace_ids` out and the type stays the same, the list doesn't change. If you leave it out and the type changes, the new list starts empty. After a change to `include` without `workspace_ids`, the destination doesn't cover any workspace until one is added. After a change to `exclude` without `workspace_ids`, it covers every workspace.

      An ID sent more than once is added once. An archived workspace can't be added to a list. An update can keep an archived workspace that is already on the list.

  - `BetaTelemetryDestinationWorkspacesExcludeParams object`

    Cover every workspace of the organization except the workspaces on the list.

    - `type: "exclude"`

    - `workspace_ids: optional array of string`

      The IDs of the workspaces on the destination's list (`wrkspc_...`). At most 100 per request.

      On create, these workspaces become the destination's list. If you leave `workspace_ids` out, the list starts empty. If the API refuses one of the IDs, it doesn't create the destination.

      On update, `workspace_ids` replaces the whole list. A workspace that stays on the list keeps its entry and its `created_at`. An empty array empties the list. If you leave `workspace_ids` out and the type stays the same, the list doesn't change. If you leave it out and the type changes, the new list starts empty. After a change to `include` without `workspace_ids`, the destination doesn't cover any workspace until one is added. After a change to `exclude` without `workspace_ids`, it covers every workspace.

      An ID sent more than once is added once. An archived workspace can't be added to a list. An update can keep an archived workspace that is already on the list.

## Telemetry Destinations › Workspaces

### List Telemetry Destination Workspaces

**GET** `/v1/organizations/telemetry_destinations/{destination_id}/workspaces`

List the workspaces on a destination's workspace list, newest entry first.

A destination whose `workspaces.type` is `all` doesn't have a list, so its page is empty. The list includes archived workspaces.

See the [OpenTelemetry export guide](https://platform.claude.com/docs/en/manage-claude/opentelemetry/api?sdk=http#choose-workspaces-for-a-destination) to learn more about choosing the workspaces of a destination.

#### Path parameters

- `destination_id: string`

  ID of the destination (`tdst_...`).

#### Query parameters

- `limit: optional number`

  Number of entries to return per page, between 1 and 1,000. Defaults to 20.

  format: int32

- `page: optional string`

  Opaque cursor from a previous response's `next_page`. Leave it out to get the first page.

#### Headers

- `"anthropic-version": optional string`

  The version of the Claude API you want to use.

  Read more about versioning and our version history [here](https://platform.claude.com/docs/en/api/versioning?sdk=http).

- `"anthropic-beta": optional array of AnthropicBeta`

  Optional header to specify the beta version(s) you want to use.

  - `string`

  - `"computer-use-2024-10-22"`

  - `"computer-use-2025-01-24"`

  - `"output-128k-2025-02-19"`

  - `"mcp-client-2025-04-04"`

  - `"mcp-client-2025-11-20"`

  - `"dev-full-thinking-2025-05-14"`

  - `"interleaved-thinking-2025-05-14"`

  - `"code-execution-2025-05-22"`

  - `"context-1m-2025-08-07"`

  - `"context-management-2025-06-27"`

  - `"model-context-window-exceeded-2025-08-26"`

  - `"fast-mode-2026-02-01"`

  - `"output-300k-2026-03-24"`

  - `"user-profiles-2026-03-24"`

  - `"user-profiles-2026-08-18"`

  - `"user-profiles-2026-09-04"`

  - `"advisor-tool-2026-03-01"`

  - `"managed-agents-2026-04-01"`

  - `"dreaming-2026-04-21"`

  - `"thinking-token-count-2026-05-13"`

  - `"server-side-fallback-2026-06-01"`

  - `"server-side-fallback-2026-07-01"`

  - `"fallback-credit-2026-06-01"`

  - `"fallback-credit-2026-07-01"`

  - `"agent-memory-2026-07-22"`

  - `"mid-conversation-tool-changes-2026-07-01"`

  - `"compact-2026-01-12"`

  - `"computer-use-2025-11-24"`

  - `"mcp-tunnels-2026-06-22"`

  - `"structured-outputs-2025-11-13"`

  - `"task-budgets-2026-03-13"`

  - `"thinking-display-updates-2026-08-18"`

  - `"mid-conversation-output-config-2026-07-01"`

  - `"thinking-binding-controls-2026-08-01"`

  - `"mid-conversation-system-clear-at-2026-08-21"`

  - `"compact-2026-09-04"`

  - `"inline-tools-2026-09-15"`

  - `"mcp-client-2026-09-15"`

  - `"ce-plugins-2026-09-01"`

  - `"spend-limit-reads-2026-09-26"`

  - `"telemetry-destinations-2026-08-11"`

  - `"webhooks-2026-10-07"`

  - `"admin-user-sign-out-2026-10-08"`

  - `"message-threads-2026-08-12"`

  - `"analytics-usage-cost-2026-08-24"`

  - `"experimental-claude-tag-2026-10-21"`

  - `"admin-ip-allowlist-2026-10-22"`

  - `"ce-claude-code-managed-settings-2026-10-06"`

  - `"ce-connectors-2026-09-16"`

  - `"ce-project-tags-2026-10-09"`

  - `"efs-2026-10-01"`

  - `"google-managed-data-controls-2026-09-01"`

  - `"mcp-client-2026-11-21"`

  - `"platform-efs-attestation-2026-11-05"`

  - `"resumption-2026-10-08"`

  - `"thinking-display-titles-2026-12-01"`

  - `"user-profiles-billing-2026-10-01"`

#### Returns

- `data: array of BetaTelemetryDestinationWorkspace`

  Entries on this page, newest first.

  - `type: "telemetry_destination_workspace"`

  - `created_at: string`

    Time the workspace was added to the list.

    format: date-time

  - `telemetry_destination_id: string`

    ID of the telemetry destination (`tdst_...`).

  - `workspace_id: string`

    ID of the workspace (`wrkspc_...`).

- `next_page: string or null`

  Cursor for the next page. Null on the last page.

#### Example

```bash
curl https://api.anthropic.com/v1/organizations/telemetry_destinations/$DESTINATION_ID/workspaces \
    -H 'anthropic-version: 2026-10-21' \
    -H "Authorization: Bearer $ANTHROPIC_API_KEY"
```

##### Response (200)

```json
{
  "data": [
    {
      "created_at": "2019-12-27T18:11:19.117Z",
      "telemetry_destination_id": "telemetry_destination_id",
      "type": "telemetry_destination_workspace",
      "workspace_id": "workspace_id"
    }
  ],
  "next_page": "next_page"
}
```

#### Example (Claude Platform on AWS)

```bash
curl https://aws-external-anthropic.$AWS_REGION.api.aws/v1/organizations/telemetry_destinations/$DESTINATION_ID/workspaces \
    -H 'anthropic-version: 2026-10-21' \
    --aws-sigv4 "aws:amz:$AWS_REGION:aws-external-anthropic" \
    --user "$AWS_ACCESS_KEY_ID:$AWS_SECRET_ACCESS_KEY" \
    -H "x-amz-security-token: $AWS_SESSION_TOKEN" \
    -H "anthropic-workspace-id: $ANTHROPIC_AWS_WORKSPACE_ID"
```

#### Example (Google Cloud, Anthropic managed)

```bash
curl https://claude.googleapis.com/v1/projects/$ANTHROPIC_GOOGLE_CLOUD_PROJECT/locations/global/claudeOrganization/invoke/v1/organizations/telemetry_destinations/$DESTINATION_ID/workspaces \
    -H 'anthropic-version: 2026-10-21' \
    -H "Authorization: Bearer $(gcloud auth application-default print-access-token)"
```

### Add a Telemetry Destination Workspace

**POST** `/v1/organizations/telemetry_destinations/{destination_id}/workspaces/{workspace_id}`

Add one workspace to a destination's workspace list.

Under `include` the workspace's spans start going to the destination. Under `exclude` they stop. A list holds at most 1,000 workspaces.

Adding a workspace that is already on the list changes nothing and returns the existing entry. An archived workspace that isn't on the list yet can't be added. A destination whose `workspaces.type` is `all` doesn't have a list, so the API returns 400. To change which workspaces such a destination covers, update its `workspaces`.

See the [OpenTelemetry export guide](https://platform.claude.com/docs/en/manage-claude/opentelemetry/api?sdk=http#choose-workspaces-for-a-destination) to learn more about choosing the workspaces of a destination.

#### Path parameters

- `destination_id: string`

  ID of the destination (`tdst_...`).

- `workspace_id: string`

  ID of the workspace to add (`wrkspc_...`).

#### Headers

- `"anthropic-version": optional string`

  The version of the Claude API you want to use.

  Read more about versioning and our version history [here](https://platform.claude.com/docs/en/api/versioning?sdk=http).

- `"anthropic-beta": optional array of AnthropicBeta`

  Optional header to specify the beta version(s) you want to use.

  - `string`

  - `"computer-use-2024-10-22"`

  - `"computer-use-2025-01-24"`

  - `"output-128k-2025-02-19"`

  - `"mcp-client-2025-04-04"`

  - `"mcp-client-2025-11-20"`

  - `"dev-full-thinking-2025-05-14"`

  - `"interleaved-thinking-2025-05-14"`

  - `"code-execution-2025-05-22"`

  - `"context-1m-2025-08-07"`

  - `"context-management-2025-06-27"`

  - `"model-context-window-exceeded-2025-08-26"`

  - `"fast-mode-2026-02-01"`

  - `"output-300k-2026-03-24"`

  - `"user-profiles-2026-03-24"`

  - `"user-profiles-2026-08-18"`

  - `"user-profiles-2026-09-04"`

  - `"advisor-tool-2026-03-01"`

  - `"managed-agents-2026-04-01"`

  - `"dreaming-2026-04-21"`

  - `"thinking-token-count-2026-05-13"`

  - `"server-side-fallback-2026-06-01"`

  - `"server-side-fallback-2026-07-01"`

  - `"fallback-credit-2026-06-01"`

  - `"fallback-credit-2026-07-01"`

  - `"agent-memory-2026-07-22"`

  - `"mid-conversation-tool-changes-2026-07-01"`

  - `"compact-2026-01-12"`

  - `"computer-use-2025-11-24"`

  - `"mcp-tunnels-2026-06-22"`

  - `"structured-outputs-2025-11-13"`

  - `"task-budgets-2026-03-13"`

  - `"thinking-display-updates-2026-08-18"`

  - `"mid-conversation-output-config-2026-07-01"`

  - `"thinking-binding-controls-2026-08-01"`

  - `"mid-conversation-system-clear-at-2026-08-21"`

  - `"compact-2026-09-04"`

  - `"inline-tools-2026-09-15"`

  - `"mcp-client-2026-09-15"`

  - `"ce-plugins-2026-09-01"`

  - `"spend-limit-reads-2026-09-26"`

  - `"telemetry-destinations-2026-08-11"`

  - `"webhooks-2026-10-07"`

  - `"admin-user-sign-out-2026-10-08"`

  - `"message-threads-2026-08-12"`

  - `"analytics-usage-cost-2026-08-24"`

  - `"experimental-claude-tag-2026-10-21"`

  - `"admin-ip-allowlist-2026-10-22"`

  - `"ce-claude-code-managed-settings-2026-10-06"`

  - `"ce-connectors-2026-09-16"`

  - `"ce-project-tags-2026-10-09"`

  - `"efs-2026-10-01"`

  - `"google-managed-data-controls-2026-09-01"`

  - `"mcp-client-2026-11-21"`

  - `"platform-efs-attestation-2026-11-05"`

  - `"resumption-2026-10-08"`

  - `"thinking-display-titles-2026-12-01"`

  - `"user-profiles-billing-2026-10-01"`

#### Returns

- `BetaTelemetryDestinationWorkspace object`

  A workspace on a telemetry destination's workspace list.

  Under `include`, the destination covers the workspace. Under `exclude`, the destination covers every workspace except this one. The entry doesn't have an `id`. Its `telemetry_destination_id` and `workspace_id` together identify it.

  - `type: "telemetry_destination_workspace"`

  - `created_at: string`

    Time the workspace was added to the list.

    format: date-time

  - `telemetry_destination_id: string`

    ID of the telemetry destination (`tdst_...`).

  - `workspace_id: string`

    ID of the workspace (`wrkspc_...`).

#### Example

```bash
curl https://api.anthropic.com/v1/organizations/telemetry_destinations/$DESTINATION_ID/workspaces/$WORKSPACE_ID \
    -X POST \
    -H 'Content-Length: 0' \
    -H 'anthropic-version: 2026-10-21' \
    -H "Authorization: Bearer $ANTHROPIC_API_KEY"
```

##### Response (200)

```json
{
  "created_at": "2019-12-27T18:11:19.117Z",
  "telemetry_destination_id": "telemetry_destination_id",
  "type": "telemetry_destination_workspace",
  "workspace_id": "workspace_id"
}
```

#### Example (Claude Platform on AWS)

```bash
curl https://aws-external-anthropic.$AWS_REGION.api.aws/v1/organizations/telemetry_destinations/$DESTINATION_ID/workspaces/$WORKSPACE_ID \
    -X POST \
    -H 'anthropic-version: 2026-10-21' \
    --aws-sigv4 "aws:amz:$AWS_REGION:aws-external-anthropic" \
    --user "$AWS_ACCESS_KEY_ID:$AWS_SECRET_ACCESS_KEY" \
    -H "x-amz-security-token: $AWS_SESSION_TOKEN" \
    -H "anthropic-workspace-id: $ANTHROPIC_AWS_WORKSPACE_ID"
```

#### Example (Google Cloud, Anthropic managed)

```bash
curl https://claude.googleapis.com/v1/projects/$ANTHROPIC_GOOGLE_CLOUD_PROJECT/locations/global/claudeOrganization/invoke/v1/organizations/telemetry_destinations/$DESTINATION_ID/workspaces/$WORKSPACE_ID \
    -X POST \
    -H 'Content-Length: 0' \
    -H 'anthropic-version: 2026-10-21' \
    -H "Authorization: Bearer $(gcloud auth application-default print-access-token)"
```

### Remove a Telemetry Destination Workspace

**DELETE** `/v1/organizations/telemetry_destinations/{destination_id}/workspaces/{workspace_id}`

Remove one workspace from a destination's workspace list.

Under `include` the workspace's spans stop going to the destination. Under `exclude` they start. An archived workspace can be removed too.

The API returns 404 when the workspace isn't on the list. A destination whose `workspaces.type` is `all` doesn't have a list, so the API returns 400.

See the [OpenTelemetry export guide](https://platform.claude.com/docs/en/manage-claude/opentelemetry/api?sdk=http#choose-workspaces-for-a-destination) to learn more about choosing the workspaces of a destination.

#### Path parameters

- `destination_id: string`

  ID of the destination (`tdst_...`).

- `workspace_id: string`

  ID of the workspace to remove (`wrkspc_...`).

#### Headers

- `"anthropic-version": optional string`

  The version of the Claude API you want to use.

  Read more about versioning and our version history [here](https://platform.claude.com/docs/en/api/versioning?sdk=http).

- `"anthropic-beta": optional array of AnthropicBeta`

  Optional header to specify the beta version(s) you want to use.

  - `string`

  - `"computer-use-2024-10-22"`

  - `"computer-use-2025-01-24"`

  - `"output-128k-2025-02-19"`

  - `"mcp-client-2025-04-04"`

  - `"mcp-client-2025-11-20"`

  - `"dev-full-thinking-2025-05-14"`

  - `"interleaved-thinking-2025-05-14"`

  - `"code-execution-2025-05-22"`

  - `"context-1m-2025-08-07"`

  - `"context-management-2025-06-27"`

  - `"model-context-window-exceeded-2025-08-26"`

  - `"fast-mode-2026-02-01"`

  - `"output-300k-2026-03-24"`

  - `"user-profiles-2026-03-24"`

  - `"user-profiles-2026-08-18"`

  - `"user-profiles-2026-09-04"`

  - `"advisor-tool-2026-03-01"`

  - `"managed-agents-2026-04-01"`

  - `"dreaming-2026-04-21"`

  - `"thinking-token-count-2026-05-13"`

  - `"server-side-fallback-2026-06-01"`

  - `"server-side-fallback-2026-07-01"`

  - `"fallback-credit-2026-06-01"`

  - `"fallback-credit-2026-07-01"`

  - `"agent-memory-2026-07-22"`

  - `"mid-conversation-tool-changes-2026-07-01"`

  - `"compact-2026-01-12"`

  - `"computer-use-2025-11-24"`

  - `"mcp-tunnels-2026-06-22"`

  - `"structured-outputs-2025-11-13"`

  - `"task-budgets-2026-03-13"`

  - `"thinking-display-updates-2026-08-18"`

  - `"mid-conversation-output-config-2026-07-01"`

  - `"thinking-binding-controls-2026-08-01"`

  - `"mid-conversation-system-clear-at-2026-08-21"`

  - `"compact-2026-09-04"`

  - `"inline-tools-2026-09-15"`

  - `"mcp-client-2026-09-15"`

  - `"ce-plugins-2026-09-01"`

  - `"spend-limit-reads-2026-09-26"`

  - `"telemetry-destinations-2026-08-11"`

  - `"webhooks-2026-10-07"`

  - `"admin-user-sign-out-2026-10-08"`

  - `"message-threads-2026-08-12"`

  - `"analytics-usage-cost-2026-08-24"`

  - `"experimental-claude-tag-2026-10-21"`

  - `"admin-ip-allowlist-2026-10-22"`

  - `"ce-claude-code-managed-settings-2026-10-06"`

  - `"ce-connectors-2026-09-16"`

  - `"ce-project-tags-2026-10-09"`

  - `"efs-2026-10-01"`

  - `"google-managed-data-controls-2026-09-01"`

  - `"mcp-client-2026-11-21"`

  - `"platform-efs-attestation-2026-11-05"`

  - `"resumption-2026-10-08"`

  - `"thinking-display-titles-2026-12-01"`

  - `"user-profiles-billing-2026-10-01"`

#### Returns

- `BetaDeletedTelemetryDestinationWorkspace object`

  Confirmation that a workspace was removed from a destination's list.

  - `type: "telemetry_destination_workspace_deleted"`

  - `telemetry_destination_id: string`

    ID of the telemetry destination (`tdst_...`).

  - `workspace_id: string`

    ID of the workspace that was removed (`wrkspc_...`).

#### Example

```bash
curl https://api.anthropic.com/v1/organizations/telemetry_destinations/$DESTINATION_ID/workspaces/$WORKSPACE_ID \
    -X DELETE \
    -H 'anthropic-version: 2026-10-21' \
    -H "Authorization: Bearer $ANTHROPIC_API_KEY"
```

##### Response (200)

```json
{
  "telemetry_destination_id": "telemetry_destination_id",
  "type": "telemetry_destination_workspace_deleted",
  "workspace_id": "workspace_id"
}
```

#### Example (Claude Platform on AWS)

```bash
curl https://aws-external-anthropic.$AWS_REGION.api.aws/v1/organizations/telemetry_destinations/$DESTINATION_ID/workspaces/$WORKSPACE_ID \
    -X DELETE \
    -H 'anthropic-version: 2026-10-21' \
    --aws-sigv4 "aws:amz:$AWS_REGION:aws-external-anthropic" \
    --user "$AWS_ACCESS_KEY_ID:$AWS_SECRET_ACCESS_KEY" \
    -H "x-amz-security-token: $AWS_SESSION_TOKEN" \
    -H "anthropic-workspace-id: $ANTHROPIC_AWS_WORKSPACE_ID"
```

#### Example (Google Cloud, Anthropic managed)

```bash
curl https://claude.googleapis.com/v1/projects/$ANTHROPIC_GOOGLE_CLOUD_PROJECT/locations/global/claudeOrganization/invoke/v1/organizations/telemetry_destinations/$DESTINATION_ID/workspaces/$WORKSPACE_ID \
    -X DELETE \
    -H 'anthropic-version: 2026-10-21' \
    -H "Authorization: Bearer $(gcloud auth application-default print-access-token)"
```