---
title: Test a Telemetry Destination
url: https://platform.claude.com/docs/en/api/beta/organization/telemetry_destinations/test
---

# Test a Telemetry Destination

**POST** `/v1/organizations/telemetry_destinations/{destination_id}/test`

Send one test span, named `anthropic.test`, to the destination with its registered headers, once and without retries, and report the destination's answer. The response is 200 whether or not the destination answered with a 2xx status: its `result` has the type `success`, or the type `failure` and the reason in `error`. The destination's configuration, `state` and `delivery_health` do not change. A disabled destination can be tested too. Wait 10 seconds between tests of one destination; a request that comes sooner may be answered with status 429.

## Path parameters

- `destination_id: string`

  ID of the destination to test (starts with `tdst_`).

## Headers

- `"anthropic-version": optional string`

  The version of the Claude API you want to use.

  Read more about versioning and our version history [here](https://platform.claude.com/docs/en/api/versioning?sdk=http).

- `"anthropic-beta": optional array of AnthropicBeta`

  Optional header to specify the beta version(s) you want to use.

  - `string`

  - `"computer-use-2024-10-22"`

  - `"computer-use-2025-01-24"`

  - `"output-128k-2025-02-19"`

  - `"mcp-client-2025-04-04"`

  - `"mcp-client-2025-11-20"`

  - `"dev-full-thinking-2025-05-14"`

  - `"interleaved-thinking-2025-05-14"`

  - `"code-execution-2025-05-22"`

  - `"context-1m-2025-08-07"`

  - `"context-management-2025-06-27"`

  - `"model-context-window-exceeded-2025-08-26"`

  - `"fast-mode-2026-02-01"`

  - `"output-300k-2026-03-24"`

  - `"user-profiles-2026-03-24"`

  - `"user-profiles-2026-08-18"`

  - `"user-profiles-2026-09-04"`

  - `"advisor-tool-2026-03-01"`

  - `"managed-agents-2026-04-01"`

  - `"dreaming-2026-04-21"`

  - `"thinking-token-count-2026-05-13"`

  - `"server-side-fallback-2026-06-01"`

  - `"server-side-fallback-2026-07-01"`

  - `"fallback-credit-2026-06-01"`

  - `"fallback-credit-2026-07-01"`

  - `"agent-memory-2026-07-22"`

  - `"mid-conversation-tool-changes-2026-07-01"`

  - `"compact-2026-01-12"`

  - `"computer-use-2025-11-24"`

  - `"mcp-tunnels-2026-06-22"`

  - `"structured-outputs-2025-11-13"`

  - `"task-budgets-2026-03-13"`

  - `"thinking-display-updates-2026-08-18"`

  - `"mid-conversation-output-config-2026-07-01"`

  - `"thinking-binding-controls-2026-08-01"`

  - `"mid-conversation-system-clear-at-2026-08-21"`

  - `"compact-2026-09-04"`

  - `"inline-tools-2026-09-15"`

  - `"mcp-client-2026-09-15"`

  - `"ce-plugins-2026-09-01"`

  - `"spend-limit-reads-2026-09-26"`

  - `"telemetry-destinations-2026-08-11"`

  - `"webhooks-2026-10-07"`

  - `"admin-user-sign-out-2026-10-08"`

  - `"message-threads-2026-08-12"`

  - `"analytics-usage-cost-2026-08-24"`

  - `"experimental-claude-tag-2026-10-21"`

  - `"admin-ip-allowlist-2026-10-22"`

  - `"ce-claude-code-managed-settings-2026-10-06"`

  - `"ce-connectors-2026-09-16"`

  - `"ce-project-tags-2026-10-09"`

  - `"efs-2026-10-01"`

  - `"google-managed-data-controls-2026-09-01"`

  - `"mcp-client-2026-11-21"`

  - `"platform-efs-attestation-2026-11-05"`

  - `"resumption-2026-10-08"`

  - `"thinking-display-titles-2026-12-01"`

  - `"user-profiles-billing-2026-10-01"`

## Returns

- `BetaTelemetryDestinationTestResponse object`

  The result of one test span sent to a destination.

  - `type: "telemetry_destination_test"`

  - `result: BetaTelemetryDestinationTestResult`

    How the test went: `success` when the destination answered with a 2xx status, else `failure` with the reason.

    - `BetaTelemetryDestinationTestSuccess object`

      The destination answered the test span with a 2xx status.

      - `type: "success"`

    - `BetaTelemetryDestinationTestFailure object`

      The test span was not delivered.

      - `type: "failure"`

      - `error: string`

        A message that describes why the test span was not delivered, including the HTTP status code when the destination returned one. Examples: `HTTP error (status 403)`, `timeout`, `TLS failure`. It has the same form as the destination's `delivery_health.last_error` and never contains the destination's response body, any header value, a network address, or TLS details.

## Example

```bash
curl https://api.anthropic.com/v1/organizations/telemetry_destinations/$DESTINATION_ID/test \
    -X POST \
    -H 'Content-Length: 0' \
    -H 'anthropic-version: 2026-10-21' \
    -H "Authorization: Bearer $ANTHROPIC_API_KEY"
```

### Response (200)

```json
{
  "result": {
    "type": "success"
  },
  "type": "telemetry_destination_test"
}
```

## Example (Claude Platform on AWS)

```bash
curl https://aws-external-anthropic.$AWS_REGION.api.aws/v1/organizations/telemetry_destinations/$DESTINATION_ID/test \
    -X POST \
    -H 'anthropic-version: 2026-10-21' \
    --aws-sigv4 "aws:amz:$AWS_REGION:aws-external-anthropic" \
    --user "$AWS_ACCESS_KEY_ID:$AWS_SECRET_ACCESS_KEY" \
    -H "x-amz-security-token: $AWS_SESSION_TOKEN" \
    -H "anthropic-workspace-id: $ANTHROPIC_AWS_WORKSPACE_ID"
```

## Example (Google Cloud, Anthropic managed)

```bash
curl https://claude.googleapis.com/v1/projects/$ANTHROPIC_GOOGLE_CLOUD_PROJECT/locations/global/claudeOrganization/invoke/v1/organizations/telemetry_destinations/$DESTINATION_ID/test \
    -X POST \
    -H 'Content-Length: 0' \
    -H 'anthropic-version: 2026-10-21' \
    -H "Authorization: Bearer $(gcloud auth application-default print-access-token)"
```