---
title: Threads (Amazon Bedrock)
url: https://platform.claude.com/docs/en/api/beta/bedrock/sessions/threads
---

# Threads (Amazon Bedrock)

## List Session Threads

**GET** `/anthropic/v1/sessions/{session_id}/threads`

List Session Threads

### Path parameters

- `session_id: string`

  Session ID to list threads for.

### Query parameters

- `limit: optional number`

  Maximum results per page, from 1 to 1000. The default is not fixed, so send this field if you need a known page size.

  format: int32, maximum: 1000

- `page: optional string`

  Opaque pagination cursor from a previous response's `next_page`. Forward-only.

### Headers

- `"anthropic-version": optional string`

  The version of the Claude API you want to use.

  Read more about versioning and our version history [here](https://platform.claude.com/docs/en/api/versioning?sdk=http).

- `"anthropic-beta": optional array of AnthropicBeta`

  This endpoint is in beta: requests must send `managed-agents-2026-04-01` in this header.

  - `string`

  - `"computer-use-2024-10-22"`

  - `"computer-use-2025-01-24"`

  - `"output-128k-2025-02-19"`

  - `"mcp-client-2025-04-04"`

  - `"mcp-client-2025-11-20"`

  - `"dev-full-thinking-2025-05-14"`

  - `"interleaved-thinking-2025-05-14"`

  - `"code-execution-2025-05-22"`

  - `"context-1m-2025-08-07"`

  - `"context-management-2025-06-27"`

  - `"model-context-window-exceeded-2025-08-26"`

  - `"fast-mode-2026-02-01"`

  - `"output-300k-2026-03-24"`

  - `"user-profiles-2026-03-24"`

  - `"user-profiles-2026-08-18"`

  - `"user-profiles-2026-09-04"`

  - `"advisor-tool-2026-03-01"`

  - `"managed-agents-2026-04-01"`

  - `"dreaming-2026-04-21"`

  - `"thinking-token-count-2026-05-13"`

  - `"server-side-fallback-2026-06-01"`

  - `"server-side-fallback-2026-07-01"`

  - `"fallback-credit-2026-06-01"`

  - `"fallback-credit-2026-07-01"`

  - `"agent-memory-2026-07-22"`

  - `"mid-conversation-tool-changes-2026-07-01"`

  - `"compact-2026-01-12"`

  - `"computer-use-2025-11-24"`

  - `"mcp-tunnels-2026-06-22"`

  - `"structured-outputs-2025-11-13"`

  - `"task-budgets-2026-03-13"`

  - `"thinking-display-updates-2026-08-18"`

  - `"mid-conversation-output-config-2026-07-01"`

  - `"thinking-binding-controls-2026-08-01"`

  - `"mid-conversation-system-clear-at-2026-08-21"`

  - `"compact-2026-09-04"`

  - `"inline-tools-2026-09-15"`

  - `"mcp-client-2026-09-15"`

  - `"ce-plugins-2026-09-01"`

  - `"spend-limit-reads-2026-09-26"`

  - `"telemetry-destinations-2026-08-11"`

  - `"webhooks-2026-10-07"`

  - `"admin-user-sign-out-2026-10-08"`

  - `"message-threads-2026-08-12"`

  - `"analytics-usage-cost-2026-08-24"`

  - `"experimental-claude-tag-2026-10-21"`

  - `"admin-ip-allowlist-2026-10-22"`

  - `"ce-claude-code-managed-settings-2026-10-06"`

  - `"ce-connectors-2026-09-16"`

  - `"ce-project-tags-2026-10-09"`

  - `"efs-2026-10-01"`

  - `"google-managed-data-controls-2026-09-01"`

  - `"mcp-client-2026-11-21"`

  - `"platform-efs-attestation-2026-11-05"`

  - `"resumption-2026-10-08"`

  - `"thinking-display-titles-2026-12-01"`

  - `"user-profiles-billing-2026-10-01"`

### Returns

- `data: array of BetaManagedAgentsBedrockSessionThread`

  Threads in the session, primary first then children in spawn order.

  - `type: "session_thread"`

  - `id: string`

    Unique identifier for this thread.

    pattern: ^sthr_(local_)?01[1-9A-HJ-NP-Za-km-z]{22}$

  - `agent: BetaManagedAgentsBedrockSessionThreadAgentEntry`

    Resolved agent definition for this thread. Snapshot of the agent at thread creation time.

    - `BetaManagedAgentsBedrockSessionThreadAgent object`

      Resolved `agent` definition for a single `session_thread` on Amazon Bedrock. Snapshot of the agent at thread creation time. The multiagent roster is not repeated here; read it from the session's `agent`.

      - `type: "agent"`

      - `id: string`

        Unique identifier of the agent.

      - `description: string or null`

        Description of what the agent does. Null if unset.

      - `mcp_servers: array of BetaManagedAgentsGatewayMCPServer`

        MCP servers the agent connects to.

        - `BetaManagedAgentsAWSAgentCoreGatewayMCPServer object`

          MCP server connection through an Amazon Bedrock AgentCore gateway as returned in API responses.

          - `type: "aws_agentcore_gateway"`

          - `gateway_arn: string`

            ARN of the gateway.

          - `name: string`

            Unique name of this server, referenced by mcp_toolset configurations.

      - `model: BetaManagedAgentsModelConfig`

        Model the agent uses.

        - `id: BetaManagedAgentsModel`

          The model that will power your agent.

          See [models](https://docs.anthropic.com/en/docs/models-overview) for additional details and options.

          - `"claude-opus-5-6"`

            Powerful intelligence for coding, knowledge work, and long-running agents

          - `"claude-sonnet-5-6"`

            Efficient model for coding and agents

          - `"claude-fable-5-2"`

            Built for the most ambitious work in coding, enterprise workflows, and the sciences

          - `"claude-haiku-5-5"`

            Fastest model for high-volume, real-time tasks

          - `"claude-sonnet-5-5"`

            Efficient model for coding and agents

          - `"claude-opus-5-5"`

            Powerful intelligence for coding, knowledge work, and long-running agents

          - `"claude-fable-5-1"`

            Frontier intelligence for ambitious tasks across coding, scientific discovery, and enterprise workflows

          - `"claude-sonnet-5"`

            Efficient model for coding and agents

          - `"claude-fable-5"`

            Next generation of intelligence for the hardest knowledge work and coding problems

          - `"claude-opus-5"`

            Powerful intelligence for long-running agents and coding

          - `"claude-opus-4-8"`

            Powerful intelligence for long-running agents and coding

          - `"claude-opus-4-7"`

            Powerful intelligence for long-running agents and coding

          - `"claude-opus-4-6"`

            Powerful intelligence for long-running agents and coding

          - `"claude-sonnet-4-6"`

            Best combination of speed and intelligence

          - `"claude-haiku-4-5"`

          - `"claude-haiku-4-5-20251001"`

          - `"claude-opus-4-5"`

            **Deprecated**: Will reach end-of-life on January 22, 2027. Please migrate to claude-opus-5-5. Visit https://docs.anthropic.com/en/docs/resources/model-deprecations for more information.

            Powerful intelligence for long-running agents and coding

          - `"claude-opus-4-5-20251101"`

            **Deprecated**: Will reach end-of-life on January 22, 2027. Please migrate to claude-opus-5-5. Visit https://docs.anthropic.com/en/docs/resources/model-deprecations for more information.

            Powerful intelligence for long-running agents and coding

          - `string`

        - `effort: optional BetaManagedAgentsEffortLow or BetaManagedAgentsEffortMedium or BetaManagedAgentsEffortHigh or 2 more`

          How hard Claude works on each inference call. One of `low`, `medium`, `high`, `xhigh`, `max`. Always present; resolved to the per-model default at save time when not supplied.

          - `BetaManagedAgentsEffortLow object`

            Low effort. Favors latency over reasoning depth.

            - `type: "low"`

          - `BetaManagedAgentsEffortMedium object`

            Medium effort. Balances latency and reasoning depth.

            - `type: "medium"`

          - `BetaManagedAgentsEffortHigh object`

            High effort. Favors reasoning depth.

            - `type: "high"`

          - `BetaManagedAgentsEffortXHigh object`

            Extra-high effort. Not all models accept this level.

            - `type: "xhigh"`

          - `BetaManagedAgentsEffortMax object`

            Maximum effort. Favors reasoning depth over latency.

            - `type: "max"`

        - `inference_geo: optional string`

          Geographic region for model inference. When unset, requests fall through to the workspace's default_inference_geo.

        - `speed: optional "standard" or "fast"`

          Inference speed mode. `fast` provides significantly faster output token generation at premium pricing. Defaults to `standard`. Not all models support `fast`; invalid combinations are rejected at create time.

          - `"standard"`

          - `"fast"`

      - `name: string`

        Human-readable name of the agent.

      - `skills: array of BetaManagedAgentsSandboxSkill`

        Folders of skills available to the agent, with `{session_id}` filled in.

        - `BetaManagedAgentsSandboxPathSkill object`

          A folder in the session's sandbox that contains skills, as returned in API responses.

          - `type: "sandbox_path"`

          - `path: string`

            Absolute path of the folder.

        - `BetaManagedAgentsS3MountSkill object`

          An S3 folder that contains skills, as returned in API responses.

          - `type: "s3_mount"`

          - `mount_path: string`

            Where the folder is mounted in the sandbox.

          - `region: string`

            AWS Region of the bucket.

          - `s3_uri: string`

            The S3 folder, with exactly one trailing `/`. `{session_id}` is returned as written.

      - `system: string or null`

        System prompt. Null if unset.

      - `tools: array of BetaManagedAgentsBedrockAgentTool`

        Tool configurations available to the agent.

        - `BetaManagedAgentsAgentToolset20260401 object`

          - `type: "agent_toolset_20260401"`

          - `configs: array of BetaManagedAgentsAgentToolConfig`

            - `BetaManagedAgentsBashToolConfig object`

              Configuration for the bash tool.

              - `type: "bash"`

              - `enabled: boolean`

              - `name: "bash"`

              - `permission_policy: BetaManagedAgentsAlwaysAllowPolicy or BetaManagedAgentsAlwaysAskPolicy or BetaManagedAgentsAutoPolicy`

                Permission policy for tool execution.

                - `BetaManagedAgentsAlwaysAllowPolicy object`

                  Tool calls are automatically approved without user confirmation.

                  - `type: "always_allow"`

                - `BetaManagedAgentsAlwaysAskPolicy object`

                  Tool calls require user confirmation before execution.

                  - `type: "always_ask"`

                - `BetaManagedAgentsAutoPolicy object`

                  The server decides each tool call individually: it judges, from the tool, its input, and the session content so far, whether the call is safe to execute or high-risk, and evaluates it to allow when judged safe and to deny when judged high-risk. A call the server cannot reach a judgement on evaluates to ask, or for some causes to deny, for example when the organization is out of credits or has reached a spend limit.

                  - `type: "auto"`

            - `BetaManagedAgentsEditToolConfig object`

              Configuration for the edit tool.

              - `type: "edit"`

              - `enabled: boolean`

              - `name: "edit"`

              - `permission_policy: BetaManagedAgentsAlwaysAllowPolicy or BetaManagedAgentsAlwaysAskPolicy or BetaManagedAgentsAutoPolicy`

                Permission policy for tool execution.

                - `BetaManagedAgentsAlwaysAllowPolicy object`

                  Tool calls are automatically approved without user confirmation.

                - `BetaManagedAgentsAlwaysAskPolicy object`

                  Tool calls require user confirmation before execution.

                - `BetaManagedAgentsAutoPolicy object`

                  The server decides each tool call individually: it judges, from the tool, its input, and the session content so far, whether the call is safe to execute or high-risk, and evaluates it to allow when judged safe and to deny when judged high-risk. A call the server cannot reach a judgement on evaluates to ask, or for some causes to deny, for example when the organization is out of credits or has reached a spend limit.

            - `BetaManagedAgentsReadToolConfig object`

              Configuration for the read tool.

              - `type: "read"`

              - `enabled: boolean`

              - `name: "read"`

              - `permission_policy: BetaManagedAgentsAlwaysAllowPolicy or BetaManagedAgentsAlwaysAskPolicy or BetaManagedAgentsAutoPolicy`

                Permission policy for tool execution.

                - `BetaManagedAgentsAlwaysAllowPolicy object`

                  Tool calls are automatically approved without user confirmation.

                - `BetaManagedAgentsAlwaysAskPolicy object`

                  Tool calls require user confirmation before execution.

                - `BetaManagedAgentsAutoPolicy object`

                  The server decides each tool call individually: it judges, from the tool, its input, and the session content so far, whether the call is safe to execute or high-risk, and evaluates it to allow when judged safe and to deny when judged high-risk. A call the server cannot reach a judgement on evaluates to ask, or for some causes to deny, for example when the organization is out of credits or has reached a spend limit.

            - `BetaManagedAgentsWriteToolConfig object`

              Configuration for the write tool.

              - `type: "write"`

              - `enabled: boolean`

              - `name: "write"`

              - `permission_policy: BetaManagedAgentsAlwaysAllowPolicy or BetaManagedAgentsAlwaysAskPolicy or BetaManagedAgentsAutoPolicy`

                Permission policy for tool execution.

                - `BetaManagedAgentsAlwaysAllowPolicy object`

                  Tool calls are automatically approved without user confirmation.

                - `BetaManagedAgentsAlwaysAskPolicy object`

                  Tool calls require user confirmation before execution.

                - `BetaManagedAgentsAutoPolicy object`

                  The server decides each tool call individually: it judges, from the tool, its input, and the session content so far, whether the call is safe to execute or high-risk, and evaluates it to allow when judged safe and to deny when judged high-risk. A call the server cannot reach a judgement on evaluates to ask, or for some causes to deny, for example when the organization is out of credits or has reached a spend limit.

            - `BetaManagedAgentsGlobToolConfig object`

              Configuration for the glob tool.

              - `type: "glob"`

              - `enabled: boolean`

              - `name: "glob"`

              - `permission_policy: BetaManagedAgentsAlwaysAllowPolicy or BetaManagedAgentsAlwaysAskPolicy or BetaManagedAgentsAutoPolicy`

                Permission policy for tool execution.

                - `BetaManagedAgentsAlwaysAllowPolicy object`

                  Tool calls are automatically approved without user confirmation.

                - `BetaManagedAgentsAlwaysAskPolicy object`

                  Tool calls require user confirmation before execution.

                - `BetaManagedAgentsAutoPolicy object`

                  The server decides each tool call individually: it judges, from the tool, its input, and the session content so far, whether the call is safe to execute or high-risk, and evaluates it to allow when judged safe and to deny when judged high-risk. A call the server cannot reach a judgement on evaluates to ask, or for some causes to deny, for example when the organization is out of credits or has reached a spend limit.

            - `BetaManagedAgentsGrepToolConfig object`

              Configuration for the grep tool.

              - `type: "grep"`

              - `enabled: boolean`

              - `name: "grep"`

              - `permission_policy: BetaManagedAgentsAlwaysAllowPolicy or BetaManagedAgentsAlwaysAskPolicy or BetaManagedAgentsAutoPolicy`

                Permission policy for tool execution.

                - `BetaManagedAgentsAlwaysAllowPolicy object`

                  Tool calls are automatically approved without user confirmation.

                - `BetaManagedAgentsAlwaysAskPolicy object`

                  Tool calls require user confirmation before execution.

                - `BetaManagedAgentsAutoPolicy object`

                  The server decides each tool call individually: it judges, from the tool, its input, and the session content so far, whether the call is safe to execute or high-risk, and evaluates it to allow when judged safe and to deny when judged high-risk. A call the server cannot reach a judgement on evaluates to ask, or for some causes to deny, for example when the organization is out of credits or has reached a spend limit.

            - `BetaManagedAgentsWebFetchToolConfig object`

              Configuration for the web_fetch tool.

              - `type: "web_fetch"`

              - `enabled: boolean`

              - `name: "web_fetch"`

              - `permission_policy: BetaManagedAgentsAlwaysAllowPolicy or BetaManagedAgentsAlwaysAskPolicy or BetaManagedAgentsAutoPolicy`

                Permission policy for tool execution.

                - `BetaManagedAgentsAlwaysAllowPolicy object`

                  Tool calls are automatically approved without user confirmation.

                - `BetaManagedAgentsAlwaysAskPolicy object`

                  Tool calls require user confirmation before execution.

                - `BetaManagedAgentsAutoPolicy object`

                  The server decides each tool call individually: it judges, from the tool, its input, and the session content so far, whether the call is safe to execute or high-risk, and evaluates it to allow when judged safe and to deny when judged high-risk. A call the server cannot reach a judgement on evaluates to ask, or for some causes to deny, for example when the organization is out of credits or has reached a spend limit.

              - `url_sources: BetaManagedAgentsWebFetchURLSources or null`

                Which sources contribute URLs the tool may fetch, always in the object form. Null when not set, which allows every source.

                - `client_tool_results: BetaManagedAgentsWebFetchURLSourceToolFilter or null`

                  Which custom tools' results contribute URLs that may be fetched. Null when not set, which allows every custom tool's results.

                  - `BetaManagedAgentsWebFetchURLSourceAll object`

                    Every URL from this source may be fetched. This is the default.

                    - `type: "all"`

                  - `BetaManagedAgentsWebFetchURLSourceNone object`

                    This source contributes no URLs that may be fetched.

                    - `type: "none"`

                  - `BetaManagedAgentsWebFetchURLSourceOnly object`

                    Only the named tools' results contribute URLs that may be fetched.

                    - `type: "only"`

                    - `tools: array of BetaManagedAgentsWebFetchURLSourceToolReference`

                      The tools whose results contribute. Between 1 and 128 entries, each with a different name. An empty list is rejected; use "none" to allow no tool's results.

                      - `type: "tool_reference"`

                        Must be "tool_reference".

                      - `name: string`

                        Name of the tool. Compared exactly, so upper and lower case letters are different.

                        minLength: 1, maxLength: 128

                  - `BetaManagedAgentsWebFetchURLSourceExcept object`

                    Every tool's results contribute URLs that may be fetched, except the named tools' results.

                    - `type: "except"`

                    - `tools: array of BetaManagedAgentsWebFetchURLSourceToolReference`

                      The tools whose results do not contribute. Between 1 and 128 entries, each with a different name. An empty list is rejected; use "all" to leave out no tool's results.

                      - `type: "tool_reference"`

                        Must be "tool_reference".

                      - `name: string`

                        Name of the tool. Compared exactly, so upper and lower case letters are different.

                        minLength: 1, maxLength: 128

                - `server_tool_results: BetaManagedAgentsWebFetchURLSourceToolFilter or null`

                  Which of the web_search and web_fetch tools' results contribute URLs that may be fetched. Null when not set, which allows both.

                - `user_input: BetaManagedAgentsWebFetchURLSourceUserInput or null`

                  Whether URLs in the text of user messages may be fetched. Null when not set, which allows them.

                  - `BetaManagedAgentsWebFetchURLSourceAll object`

                    Every URL from this source may be fetched. This is the default.

                  - `BetaManagedAgentsWebFetchURLSourceNone object`

                    This source contributes no URLs that may be fetched.

              - `allowed_domains: optional array of string`

              - `blocked_domains: optional array of string`

              - `max_content_tokens: optional number or null`

                format: int32

            - `BetaManagedAgentsWebSearchToolConfig object`

              Configuration for the web_search tool.

              - `type: "web_search"`

              - `enabled: boolean`

              - `name: "web_search"`

              - `permission_policy: BetaManagedAgentsAlwaysAllowPolicy or BetaManagedAgentsAlwaysAskPolicy or BetaManagedAgentsAutoPolicy`

                Permission policy for tool execution.

                - `BetaManagedAgentsAlwaysAllowPolicy object`

                  Tool calls are automatically approved without user confirmation.

                - `BetaManagedAgentsAlwaysAskPolicy object`

                  Tool calls require user confirmation before execution.

                - `BetaManagedAgentsAutoPolicy object`

                  The server decides each tool call individually: it judges, from the tool, its input, and the session content so far, whether the call is safe to execute or high-risk, and evaluates it to allow when judged safe and to deny when judged high-risk. A call the server cannot reach a judgement on evaluates to ask, or for some causes to deny, for example when the organization is out of credits or has reached a spend limit.

              - `allowed_domains: optional array of string`

              - `blocked_domains: optional array of string`

              - `user_location: optional BetaManagedAgentsUserLocation or null`

                Approximate user location for search result localization.

                - `type: "approximate"`

                  Location precision. Only "approximate" is supported.

                - `city: optional string or null`

                  City name.

                  minLength: 1, maxLength: 255

                - `country: optional string or null`

                  Two-letter ISO 3166-1 country code, uppercase.

                  pattern: ^[A-Z]{2}$

                - `region: optional string or null`

                  Region or state name.

                  minLength: 1, maxLength: 255

                - `timezone: optional string or null`

                  IANA timezone identifier, e.g. "America/Los_Angeles".

                  minLength: 1, maxLength: 255

          - `default_config: BetaManagedAgentsAgentToolsetDefaultConfig`

            Resolved default configuration for agent tools.

            - `enabled: boolean`

            - `permission_policy: BetaManagedAgentsAlwaysAllowPolicy or BetaManagedAgentsAlwaysAskPolicy or BetaManagedAgentsAutoPolicy`

              Permission policy for tool execution.

              - `BetaManagedAgentsAlwaysAllowPolicy object`

                Tool calls are automatically approved without user confirmation.

              - `BetaManagedAgentsAlwaysAskPolicy object`

                Tool calls require user confirmation before execution.

              - `BetaManagedAgentsAutoPolicy object`

                The server decides each tool call individually: it judges, from the tool, its input, and the session content so far, whether the call is safe to execute or high-risk, and evaluates it to allow when judged safe and to deny when judged high-risk. A call the server cannot reach a judgement on evaluates to ask, or for some causes to deny, for example when the organization is out of credits or has reached a spend limit.

        - `BetaManagedAgentsMCPToolset object`

          - `type: "mcp_toolset"`

          - `configs: array of BetaManagedAgentsMCPToolConfig`

            - `enabled: boolean`

            - `name: string`

            - `permission_policy: BetaManagedAgentsAlwaysAllowPolicy or BetaManagedAgentsAlwaysAskPolicy or BetaManagedAgentsAutoPolicy`

              Permission policy for tool execution.

              - `BetaManagedAgentsAlwaysAllowPolicy object`

                Tool calls are automatically approved without user confirmation.

              - `BetaManagedAgentsAlwaysAskPolicy object`

                Tool calls require user confirmation before execution.

              - `BetaManagedAgentsAutoPolicy object`

                The server decides each tool call individually: it judges, from the tool, its input, and the session content so far, whether the call is safe to execute or high-risk, and evaluates it to allow when judged safe and to deny when judged high-risk. A call the server cannot reach a judgement on evaluates to ask, or for some causes to deny, for example when the organization is out of credits or has reached a spend limit.

          - `default_config: BetaManagedAgentsMCPToolsetDefaultConfig`

            Resolved default configuration for all tools from an MCP server.

            - `enabled: boolean`

            - `permission_policy: BetaManagedAgentsAlwaysAllowPolicy or BetaManagedAgentsAlwaysAskPolicy or BetaManagedAgentsAutoPolicy`

              Permission policy for tool execution.

              - `BetaManagedAgentsAlwaysAllowPolicy object`

                Tool calls are automatically approved without user confirmation.

              - `BetaManagedAgentsAlwaysAskPolicy object`

                Tool calls require user confirmation before execution.

              - `BetaManagedAgentsAutoPolicy object`

                The server decides each tool call individually: it judges, from the tool, its input, and the session content so far, whether the call is safe to execute or high-risk, and evaluates it to allow when judged safe and to deny when judged high-risk. A call the server cannot reach a judgement on evaluates to ask, or for some causes to deny, for example when the organization is out of credits or has reached a spend limit.

          - `mcp_server_name: string`

        - `BetaManagedAgentsCustomTool object`

          A custom tool as returned in API responses.

          - `type: "custom"`

          - `description: string`

          - `input_schema: BetaManagedAgentsCustomToolInputSchema`

            JSON Schema for custom tool input parameters.

            - `type: "object"`

            - `properties: optional map[unknown] or null`

            - `required: optional array of string or null`

          - `name: string`

          - `permission_policy: optional BetaManagedAgentsAlwaysAllowPolicy or BetaManagedAgentsAlwaysAskPolicy or BetaManagedAgentsAutoPolicy`

            Permission policy for this tool. Can be absent when none was set, which means always_allow.

            - `BetaManagedAgentsAlwaysAllowPolicy object`

              Tool calls are automatically approved without user confirmation.

            - `BetaManagedAgentsAlwaysAskPolicy object`

              Tool calls require user confirmation before execution.

            - `BetaManagedAgentsAutoPolicy object`

              The server decides each tool call individually: it judges, from the tool, its input, and the session content so far, whether the call is safe to execute or high-risk, and evaluates it to allow when judged safe and to deny when judged high-risk. A call the server cannot reach a judgement on evaluates to ask, or for some causes to deny, for example when the organization is out of credits or has reached a spend limit.

        - `BetaManagedAgentsMemoryToolset20261030 object`

          The memory toolset of an agent, with every default filled in.

          - `type: "memory_toolset_20261030"`

          - `configs: array of BetaManagedAgentsMemoryToolConfig`

            The entries the request sent, in its order. Empty if it sent none.

            - `type: BetaManagedAgentsMemoryToolName`

              The same value as `name`.

              - `"memory_list"`

              - `"memory_read"`

              - `"memory_search"`

              - `"memory_write"`

              - `"memory_str_replace"`

              - `"memory_append"`

              - `"memory_delete"`

            - `enabled: boolean`

            - `name: BetaManagedAgentsMemoryToolName`

              Memory tool identifier. `memory_list`, `memory_read` and `memory_search` read. `memory_write`, `memory_str_replace`, `memory_append` and `memory_delete` write.

            - `permission_policy: BetaManagedAgentsAlwaysAllowPolicy or BetaManagedAgentsAlwaysAskPolicy or BetaManagedAgentsAutoPolicy`

              Permission policy for tool execution.

              - `BetaManagedAgentsAlwaysAllowPolicy object`

                Tool calls are automatically approved without user confirmation.

              - `BetaManagedAgentsAlwaysAskPolicy object`

                Tool calls require user confirmation before execution.

              - `BetaManagedAgentsAutoPolicy object`

                The server decides each tool call individually: it judges, from the tool, its input, and the session content so far, whether the call is safe to execute or high-risk, and evaluates it to allow when judged safe and to deny when judged high-risk. A call the server cannot reach a judgement on evaluates to ask, or for some causes to deny, for example when the organization is out of credits or has reached a spend limit.

          - `default_config: BetaManagedAgentsAgentToolsetDefaultConfig`

            Resolved default configuration for agent tools.

      - `version: number`

        Version of the agent the snapshot was taken from.

        format: int32

  - `archived_at: string or null`

    When the thread was archived. Null if not archived.

    format: date-time

  - `created_at: string`

    When the thread was created.

    format: date-time

  - `parent_thread_id: string or null`

    Parent thread that spawned this thread. Null for the primary thread.

    pattern: ^sthr_(local_)?01[1-9A-HJ-NP-Za-km-z]{22}$

  - `session_id: string`

    The session this thread belongs to.

  - `stats: BetaManagedAgentsSessionThreadStats or null`

    Timing statistics for this thread. Null until the thread first runs.

    - `active_seconds: optional number`

      Cumulative time in seconds the thread spent actively running. Excludes idle time.

      format: double

    - `duration_seconds: optional number`

      Elapsed time since thread creation in seconds. For archived threads, frozen at the final update.

      format: double

    - `startup_seconds: optional number`

      Time in seconds for the thread to begin running. Zero for child threads, which start immediately.

      format: double

  - `status: BetaManagedAgentsSessionThreadStatus`

    Current execution status of the thread.

    - `"running"`

    - `"idle"`

    - `"rescheduling"`

    - `"terminated"`

  - `updated_at: string`

    When the thread was last updated.

    format: date-time

  - `usage: BetaManagedAgentsSessionThreadUsage or null`

    Cumulative token usage for this thread. Null until the thread first runs.

    - `active_seconds: optional number`

      Cumulative time in seconds this thread spent in running status. Equal to `stats.active_seconds`; surfaced here so a thread's usage carries every quantity its cost is priced on.

      format: double

    - `cache_creation: optional BetaManagedAgentsCacheCreationUsage`

      Tokens used to create prompt cache entries, broken down by cache TTL.

      - `ephemeral_1h_input_tokens: optional number`

        Tokens used to create 1-hour ephemeral cache entries.

        format: int64

      - `ephemeral_5m_input_tokens: optional number`

        Tokens used to create 5-minute ephemeral cache entries.

        format: int64

    - `cache_read_input_tokens: optional number`

      Total tokens read from prompt cache.

      format: int64

    - `input_tokens: optional number`

      Total input tokens consumed across all turns.

      format: int64

    - `list_cost: optional BetaMonetaryAmount or null`

      Cumulative list cost of this thread across all turns, priced at public list rates. Absent until cost tracking is available for the thread. Each figure is rounded to the nearest cent independently and the session's aggregate `usage.list_cost` additionally includes session runtime, so per-thread costs do not sum exactly to the session figure; the session figure is authoritative and is what a budget is enforced against.

      - `amount: string`

        Amount in minor units of the currency, as an integer decimal string with no leading zeros: "2500" is $25.00 and "50" is fifty cents. A string rather than a number so no float rounding is ever applied.

        maxLength: 19, pattern: ^(0|[1-9]\d*)$

      - `currency: BetaCurrency`

        Uppercase ISO-4217 currency code. `USD` is the only currency currently supported; the accepted set is closed and grows only when a new currency is priced.

    - `output_tokens: optional number`

      Total output tokens generated across all turns.

      format: int64

    - `server_tool_use: optional BetaManagedAgentsServerToolUsage or null`

      Cumulative server-executed tool usage across all turns of this thread. Absent until server-tool tracking is available for the thread.

      - `web_fetch_requests: optional number`

        Number of server-executed web fetch requests.

        format: int32

      - `web_search_requests: optional number`

        Number of server-executed web search requests.

        format: int32

- `next_page: optional string`

  Opaque cursor for the next page. Omitted when there are no more results.

  pattern: ^page_[A-Za-z0-9_-]+$

### Example

```bash
curl https://bedrock.$AWS_REGION.amazonaws.com/anthropic/v1/sessions/$SESSION_ID/threads \
    -H 'anthropic-version: 2026-10-21' \
    -H 'anthropic-beta: managed-agents-2026-04-01' \
    --aws-sigv4 "aws:amz:$AWS_REGION:bedrock" \
    --user "$AWS_ACCESS_KEY_ID:$AWS_SECRET_ACCESS_KEY" \
    -H "x-amz-security-token: $AWS_SESSION_TOKEN"
```

#### Response (200)

```json
{
  "data": [
    {
      "id": "sthr_011CZkZVWa6oJjw1rgXZpnBt",
      "agent": {
        "id": "agent_011CZkYqphY8vELVzwCUpqiQ",
        "description": "A focused research subagent.",
        "mcp_servers": [],
        "model": {
          "id": "us.anthropic.claude-sonnet-5-5",
          "effort": {
            "type": "low"
          },
          "inference_geo": "inference_geo",
          "speed": "standard"
        },
        "name": "Researcher",
        "skills": [],
        "system": "You are a research subagent that gathers and summarises sources for the coordinating agent.",
        "tools": [
          {
            "configs": [],
            "default_config": {
              "enabled": true,
              "permission_policy": {
                "type": "always_ask"
              }
            },
            "type": "agent_toolset_20260401"
          }
        ],
        "type": "agent",
        "version": 1
      },
      "archived_at": null,
      "created_at": "2026-03-15T10:00:00Z",
      "parent_thread_id": null,
      "session_id": "sesn_011CZkZAtmR3yMPDzynEDxu7",
      "stats": {
        "active_seconds": 0,
        "duration_seconds": 0,
        "startup_seconds": 0
      },
      "status": "idle",
      "type": "session_thread",
      "updated_at": "2026-03-15T10:00:00Z",
      "usage": {
        "active_seconds": 0,
        "cache_creation": {
          "ephemeral_1h_input_tokens": 0,
          "ephemeral_5m_input_tokens": 0
        },
        "cache_read_input_tokens": 0,
        "input_tokens": 0,
        "list_cost": {
          "amount": "2500",
          "currency": "USD"
        },
        "output_tokens": 0,
        "server_tool_use": {
          "web_fetch_requests": 0,
          "web_search_requests": 3
        }
      }
    }
  ],
  "next_page": "page_N"
}
```

## Get Session Thread

**GET** `/anthropic/v1/sessions/{session_id}/threads/{thread_id}`

Get Session Thread

### Path parameters

- `session_id: string`

  Unique identifier of the session the thread belongs to.

- `thread_id: string`

  Unique identifier of the thread to retrieve.

### Headers

- `"anthropic-version": optional string`

  The version of the Claude API you want to use.

  Read more about versioning and our version history [here](https://platform.claude.com/docs/en/api/versioning?sdk=http).

- `"anthropic-beta": optional array of AnthropicBeta`

  This endpoint is in beta: requests must send `managed-agents-2026-04-01` in this header.

  - `string`

  - `"computer-use-2024-10-22"`

  - `"computer-use-2025-01-24"`

  - `"output-128k-2025-02-19"`

  - `"mcp-client-2025-04-04"`

  - `"mcp-client-2025-11-20"`

  - `"dev-full-thinking-2025-05-14"`

  - `"interleaved-thinking-2025-05-14"`

  - `"code-execution-2025-05-22"`

  - `"context-1m-2025-08-07"`

  - `"context-management-2025-06-27"`

  - `"model-context-window-exceeded-2025-08-26"`

  - `"fast-mode-2026-02-01"`

  - `"output-300k-2026-03-24"`

  - `"user-profiles-2026-03-24"`

  - `"user-profiles-2026-08-18"`

  - `"user-profiles-2026-09-04"`

  - `"advisor-tool-2026-03-01"`

  - `"managed-agents-2026-04-01"`

  - `"dreaming-2026-04-21"`

  - `"thinking-token-count-2026-05-13"`

  - `"server-side-fallback-2026-06-01"`

  - `"server-side-fallback-2026-07-01"`

  - `"fallback-credit-2026-06-01"`

  - `"fallback-credit-2026-07-01"`

  - `"agent-memory-2026-07-22"`

  - `"mid-conversation-tool-changes-2026-07-01"`

  - `"compact-2026-01-12"`

  - `"computer-use-2025-11-24"`

  - `"mcp-tunnels-2026-06-22"`

  - `"structured-outputs-2025-11-13"`

  - `"task-budgets-2026-03-13"`

  - `"thinking-display-updates-2026-08-18"`

  - `"mid-conversation-output-config-2026-07-01"`

  - `"thinking-binding-controls-2026-08-01"`

  - `"mid-conversation-system-clear-at-2026-08-21"`

  - `"compact-2026-09-04"`

  - `"inline-tools-2026-09-15"`

  - `"mcp-client-2026-09-15"`

  - `"ce-plugins-2026-09-01"`

  - `"spend-limit-reads-2026-09-26"`

  - `"telemetry-destinations-2026-08-11"`

  - `"webhooks-2026-10-07"`

  - `"admin-user-sign-out-2026-10-08"`

  - `"message-threads-2026-08-12"`

  - `"analytics-usage-cost-2026-08-24"`

  - `"experimental-claude-tag-2026-10-21"`

  - `"admin-ip-allowlist-2026-10-22"`

  - `"ce-claude-code-managed-settings-2026-10-06"`

  - `"ce-connectors-2026-09-16"`

  - `"ce-project-tags-2026-10-09"`

  - `"efs-2026-10-01"`

  - `"google-managed-data-controls-2026-09-01"`

  - `"mcp-client-2026-11-21"`

  - `"platform-efs-attestation-2026-11-05"`

  - `"resumption-2026-10-08"`

  - `"thinking-display-titles-2026-12-01"`

  - `"user-profiles-billing-2026-10-01"`

### Returns

- `BetaManagedAgentsBedrockSessionThread object`

  An execution thread within a `session` on Amazon Bedrock. Each session has one primary thread plus zero or more child threads.

  - `type: "session_thread"`

  - `id: string`

    Unique identifier for this thread.

    pattern: ^sthr_(local_)?01[1-9A-HJ-NP-Za-km-z]{22}$

  - `agent: BetaManagedAgentsBedrockSessionThreadAgentEntry`

    Resolved agent definition for this thread. Snapshot of the agent at thread creation time.

    - `BetaManagedAgentsBedrockSessionThreadAgent object`

      Resolved `agent` definition for a single `session_thread` on Amazon Bedrock. Snapshot of the agent at thread creation time. The multiagent roster is not repeated here; read it from the session's `agent`.

      - `type: "agent"`

      - `id: string`

        Unique identifier of the agent.

      - `description: string or null`

        Description of what the agent does. Null if unset.

      - `mcp_servers: array of BetaManagedAgentsGatewayMCPServer`

        MCP servers the agent connects to.

        - `BetaManagedAgentsAWSAgentCoreGatewayMCPServer object`

          MCP server connection through an Amazon Bedrock AgentCore gateway as returned in API responses.

          - `type: "aws_agentcore_gateway"`

          - `gateway_arn: string`

            ARN of the gateway.

          - `name: string`

            Unique name of this server, referenced by mcp_toolset configurations.

      - `model: BetaManagedAgentsModelConfig`

        Model the agent uses.

        - `id: BetaManagedAgentsModel`

          The model that will power your agent.

          See [models](https://docs.anthropic.com/en/docs/models-overview) for additional details and options.

          - `"claude-opus-5-6"`

            Powerful intelligence for coding, knowledge work, and long-running agents

          - `"claude-sonnet-5-6"`

            Efficient model for coding and agents

          - `"claude-fable-5-2"`

            Built for the most ambitious work in coding, enterprise workflows, and the sciences

          - `"claude-haiku-5-5"`

            Fastest model for high-volume, real-time tasks

          - `"claude-sonnet-5-5"`

            Efficient model for coding and agents

          - `"claude-opus-5-5"`

            Powerful intelligence for coding, knowledge work, and long-running agents

          - `"claude-fable-5-1"`

            Frontier intelligence for ambitious tasks across coding, scientific discovery, and enterprise workflows

          - `"claude-sonnet-5"`

            Efficient model for coding and agents

          - `"claude-fable-5"`

            Next generation of intelligence for the hardest knowledge work and coding problems

          - `"claude-opus-5"`

            Powerful intelligence for long-running agents and coding

          - `"claude-opus-4-8"`

            Powerful intelligence for long-running agents and coding

          - `"claude-opus-4-7"`

            Powerful intelligence for long-running agents and coding

          - `"claude-opus-4-6"`

            Powerful intelligence for long-running agents and coding

          - `"claude-sonnet-4-6"`

            Best combination of speed and intelligence

          - `"claude-haiku-4-5"`

          - `"claude-haiku-4-5-20251001"`

          - `"claude-opus-4-5"`

            **Deprecated**: Will reach end-of-life on January 22, 2027. Please migrate to claude-opus-5-5. Visit https://docs.anthropic.com/en/docs/resources/model-deprecations for more information.

            Powerful intelligence for long-running agents and coding

          - `"claude-opus-4-5-20251101"`

            **Deprecated**: Will reach end-of-life on January 22, 2027. Please migrate to claude-opus-5-5. Visit https://docs.anthropic.com/en/docs/resources/model-deprecations for more information.

            Powerful intelligence for long-running agents and coding

          - `string`

        - `effort: optional BetaManagedAgentsEffortLow or BetaManagedAgentsEffortMedium or BetaManagedAgentsEffortHigh or 2 more`

          How hard Claude works on each inference call. One of `low`, `medium`, `high`, `xhigh`, `max`. Always present; resolved to the per-model default at save time when not supplied.

          - `BetaManagedAgentsEffortLow object`

            Low effort. Favors latency over reasoning depth.

            - `type: "low"`

          - `BetaManagedAgentsEffortMedium object`

            Medium effort. Balances latency and reasoning depth.

            - `type: "medium"`

          - `BetaManagedAgentsEffortHigh object`

            High effort. Favors reasoning depth.

            - `type: "high"`

          - `BetaManagedAgentsEffortXHigh object`

            Extra-high effort. Not all models accept this level.

            - `type: "xhigh"`

          - `BetaManagedAgentsEffortMax object`

            Maximum effort. Favors reasoning depth over latency.

            - `type: "max"`

        - `inference_geo: optional string`

          Geographic region for model inference. When unset, requests fall through to the workspace's default_inference_geo.

        - `speed: optional "standard" or "fast"`

          Inference speed mode. `fast` provides significantly faster output token generation at premium pricing. Defaults to `standard`. Not all models support `fast`; invalid combinations are rejected at create time.

          - `"standard"`

          - `"fast"`

      - `name: string`

        Human-readable name of the agent.

      - `skills: array of BetaManagedAgentsSandboxSkill`

        Folders of skills available to the agent, with `{session_id}` filled in.

        - `BetaManagedAgentsSandboxPathSkill object`

          A folder in the session's sandbox that contains skills, as returned in API responses.

          - `type: "sandbox_path"`

          - `path: string`

            Absolute path of the folder.

        - `BetaManagedAgentsS3MountSkill object`

          An S3 folder that contains skills, as returned in API responses.

          - `type: "s3_mount"`

          - `mount_path: string`

            Where the folder is mounted in the sandbox.

          - `region: string`

            AWS Region of the bucket.

          - `s3_uri: string`

            The S3 folder, with exactly one trailing `/`. `{session_id}` is returned as written.

      - `system: string or null`

        System prompt. Null if unset.

      - `tools: array of BetaManagedAgentsBedrockAgentTool`

        Tool configurations available to the agent.

        - `BetaManagedAgentsAgentToolset20260401 object`

          - `type: "agent_toolset_20260401"`

          - `configs: array of BetaManagedAgentsAgentToolConfig`

            - `BetaManagedAgentsBashToolConfig object`

              Configuration for the bash tool.

              - `type: "bash"`

              - `enabled: boolean`

              - `name: "bash"`

              - `permission_policy: BetaManagedAgentsAlwaysAllowPolicy or BetaManagedAgentsAlwaysAskPolicy or BetaManagedAgentsAutoPolicy`

                Permission policy for tool execution.

                - `BetaManagedAgentsAlwaysAllowPolicy object`

                  Tool calls are automatically approved without user confirmation.

                  - `type: "always_allow"`

                - `BetaManagedAgentsAlwaysAskPolicy object`

                  Tool calls require user confirmation before execution.

                  - `type: "always_ask"`

                - `BetaManagedAgentsAutoPolicy object`

                  The server decides each tool call individually: it judges, from the tool, its input, and the session content so far, whether the call is safe to execute or high-risk, and evaluates it to allow when judged safe and to deny when judged high-risk. A call the server cannot reach a judgement on evaluates to ask, or for some causes to deny, for example when the organization is out of credits or has reached a spend limit.

                  - `type: "auto"`

            - `BetaManagedAgentsEditToolConfig object`

              Configuration for the edit tool.

              - `type: "edit"`

              - `enabled: boolean`

              - `name: "edit"`

              - `permission_policy: BetaManagedAgentsAlwaysAllowPolicy or BetaManagedAgentsAlwaysAskPolicy or BetaManagedAgentsAutoPolicy`

                Permission policy for tool execution.

                - `BetaManagedAgentsAlwaysAllowPolicy object`

                  Tool calls are automatically approved without user confirmation.

                - `BetaManagedAgentsAlwaysAskPolicy object`

                  Tool calls require user confirmation before execution.

                - `BetaManagedAgentsAutoPolicy object`

                  The server decides each tool call individually: it judges, from the tool, its input, and the session content so far, whether the call is safe to execute or high-risk, and evaluates it to allow when judged safe and to deny when judged high-risk. A call the server cannot reach a judgement on evaluates to ask, or for some causes to deny, for example when the organization is out of credits or has reached a spend limit.

            - `BetaManagedAgentsReadToolConfig object`

              Configuration for the read tool.

              - `type: "read"`

              - `enabled: boolean`

              - `name: "read"`

              - `permission_policy: BetaManagedAgentsAlwaysAllowPolicy or BetaManagedAgentsAlwaysAskPolicy or BetaManagedAgentsAutoPolicy`

                Permission policy for tool execution.

                - `BetaManagedAgentsAlwaysAllowPolicy object`

                  Tool calls are automatically approved without user confirmation.

                - `BetaManagedAgentsAlwaysAskPolicy object`

                  Tool calls require user confirmation before execution.

                - `BetaManagedAgentsAutoPolicy object`

                  The server decides each tool call individually: it judges, from the tool, its input, and the session content so far, whether the call is safe to execute or high-risk, and evaluates it to allow when judged safe and to deny when judged high-risk. A call the server cannot reach a judgement on evaluates to ask, or for some causes to deny, for example when the organization is out of credits or has reached a spend limit.

            - `BetaManagedAgentsWriteToolConfig object`

              Configuration for the write tool.

              - `type: "write"`

              - `enabled: boolean`

              - `name: "write"`

              - `permission_policy: BetaManagedAgentsAlwaysAllowPolicy or BetaManagedAgentsAlwaysAskPolicy or BetaManagedAgentsAutoPolicy`

                Permission policy for tool execution.

                - `BetaManagedAgentsAlwaysAllowPolicy object`

                  Tool calls are automatically approved without user confirmation.

                - `BetaManagedAgentsAlwaysAskPolicy object`

                  Tool calls require user confirmation before execution.

                - `BetaManagedAgentsAutoPolicy object`

                  The server decides each tool call individually: it judges, from the tool, its input, and the session content so far, whether the call is safe to execute or high-risk, and evaluates it to allow when judged safe and to deny when judged high-risk. A call the server cannot reach a judgement on evaluates to ask, or for some causes to deny, for example when the organization is out of credits or has reached a spend limit.

            - `BetaManagedAgentsGlobToolConfig object`

              Configuration for the glob tool.

              - `type: "glob"`

              - `enabled: boolean`

              - `name: "glob"`

              - `permission_policy: BetaManagedAgentsAlwaysAllowPolicy or BetaManagedAgentsAlwaysAskPolicy or BetaManagedAgentsAutoPolicy`

                Permission policy for tool execution.

                - `BetaManagedAgentsAlwaysAllowPolicy object`

                  Tool calls are automatically approved without user confirmation.

                - `BetaManagedAgentsAlwaysAskPolicy object`

                  Tool calls require user confirmation before execution.

                - `BetaManagedAgentsAutoPolicy object`

                  The server decides each tool call individually: it judges, from the tool, its input, and the session content so far, whether the call is safe to execute or high-risk, and evaluates it to allow when judged safe and to deny when judged high-risk. A call the server cannot reach a judgement on evaluates to ask, or for some causes to deny, for example when the organization is out of credits or has reached a spend limit.

            - `BetaManagedAgentsGrepToolConfig object`

              Configuration for the grep tool.

              - `type: "grep"`

              - `enabled: boolean`

              - `name: "grep"`

              - `permission_policy: BetaManagedAgentsAlwaysAllowPolicy or BetaManagedAgentsAlwaysAskPolicy or BetaManagedAgentsAutoPolicy`

                Permission policy for tool execution.

                - `BetaManagedAgentsAlwaysAllowPolicy object`

                  Tool calls are automatically approved without user confirmation.

                - `BetaManagedAgentsAlwaysAskPolicy object`

                  Tool calls require user confirmation before execution.

                - `BetaManagedAgentsAutoPolicy object`

                  The server decides each tool call individually: it judges, from the tool, its input, and the session content so far, whether the call is safe to execute or high-risk, and evaluates it to allow when judged safe and to deny when judged high-risk. A call the server cannot reach a judgement on evaluates to ask, or for some causes to deny, for example when the organization is out of credits or has reached a spend limit.

            - `BetaManagedAgentsWebFetchToolConfig object`

              Configuration for the web_fetch tool.

              - `type: "web_fetch"`

              - `enabled: boolean`

              - `name: "web_fetch"`

              - `permission_policy: BetaManagedAgentsAlwaysAllowPolicy or BetaManagedAgentsAlwaysAskPolicy or BetaManagedAgentsAutoPolicy`

                Permission policy for tool execution.

                - `BetaManagedAgentsAlwaysAllowPolicy object`

                  Tool calls are automatically approved without user confirmation.

                - `BetaManagedAgentsAlwaysAskPolicy object`

                  Tool calls require user confirmation before execution.

                - `BetaManagedAgentsAutoPolicy object`

                  The server decides each tool call individually: it judges, from the tool, its input, and the session content so far, whether the call is safe to execute or high-risk, and evaluates it to allow when judged safe and to deny when judged high-risk. A call the server cannot reach a judgement on evaluates to ask, or for some causes to deny, for example when the organization is out of credits or has reached a spend limit.

              - `url_sources: BetaManagedAgentsWebFetchURLSources or null`

                Which sources contribute URLs the tool may fetch, always in the object form. Null when not set, which allows every source.

                - `client_tool_results: BetaManagedAgentsWebFetchURLSourceToolFilter or null`

                  Which custom tools' results contribute URLs that may be fetched. Null when not set, which allows every custom tool's results.

                  - `BetaManagedAgentsWebFetchURLSourceAll object`

                    Every URL from this source may be fetched. This is the default.

                    - `type: "all"`

                  - `BetaManagedAgentsWebFetchURLSourceNone object`

                    This source contributes no URLs that may be fetched.

                    - `type: "none"`

                  - `BetaManagedAgentsWebFetchURLSourceOnly object`

                    Only the named tools' results contribute URLs that may be fetched.

                    - `type: "only"`

                    - `tools: array of BetaManagedAgentsWebFetchURLSourceToolReference`

                      The tools whose results contribute. Between 1 and 128 entries, each with a different name. An empty list is rejected; use "none" to allow no tool's results.

                      - `type: "tool_reference"`

                        Must be "tool_reference".

                      - `name: string`

                        Name of the tool. Compared exactly, so upper and lower case letters are different.

                        minLength: 1, maxLength: 128

                  - `BetaManagedAgentsWebFetchURLSourceExcept object`

                    Every tool's results contribute URLs that may be fetched, except the named tools' results.

                    - `type: "except"`

                    - `tools: array of BetaManagedAgentsWebFetchURLSourceToolReference`

                      The tools whose results do not contribute. Between 1 and 128 entries, each with a different name. An empty list is rejected; use "all" to leave out no tool's results.

                      - `type: "tool_reference"`

                        Must be "tool_reference".

                      - `name: string`

                        Name of the tool. Compared exactly, so upper and lower case letters are different.

                        minLength: 1, maxLength: 128

                - `server_tool_results: BetaManagedAgentsWebFetchURLSourceToolFilter or null`

                  Which of the web_search and web_fetch tools' results contribute URLs that may be fetched. Null when not set, which allows both.

                - `user_input: BetaManagedAgentsWebFetchURLSourceUserInput or null`

                  Whether URLs in the text of user messages may be fetched. Null when not set, which allows them.

                  - `BetaManagedAgentsWebFetchURLSourceAll object`

                    Every URL from this source may be fetched. This is the default.

                  - `BetaManagedAgentsWebFetchURLSourceNone object`

                    This source contributes no URLs that may be fetched.

              - `allowed_domains: optional array of string`

              - `blocked_domains: optional array of string`

              - `max_content_tokens: optional number or null`

                format: int32

            - `BetaManagedAgentsWebSearchToolConfig object`

              Configuration for the web_search tool.

              - `type: "web_search"`

              - `enabled: boolean`

              - `name: "web_search"`

              - `permission_policy: BetaManagedAgentsAlwaysAllowPolicy or BetaManagedAgentsAlwaysAskPolicy or BetaManagedAgentsAutoPolicy`

                Permission policy for tool execution.

                - `BetaManagedAgentsAlwaysAllowPolicy object`

                  Tool calls are automatically approved without user confirmation.

                - `BetaManagedAgentsAlwaysAskPolicy object`

                  Tool calls require user confirmation before execution.

                - `BetaManagedAgentsAutoPolicy object`

                  The server decides each tool call individually: it judges, from the tool, its input, and the session content so far, whether the call is safe to execute or high-risk, and evaluates it to allow when judged safe and to deny when judged high-risk. A call the server cannot reach a judgement on evaluates to ask, or for some causes to deny, for example when the organization is out of credits or has reached a spend limit.

              - `allowed_domains: optional array of string`

              - `blocked_domains: optional array of string`

              - `user_location: optional BetaManagedAgentsUserLocation or null`

                Approximate user location for search result localization.

                - `type: "approximate"`

                  Location precision. Only "approximate" is supported.

                - `city: optional string or null`

                  City name.

                  minLength: 1, maxLength: 255

                - `country: optional string or null`

                  Two-letter ISO 3166-1 country code, uppercase.

                  pattern: ^[A-Z]{2}$

                - `region: optional string or null`

                  Region or state name.

                  minLength: 1, maxLength: 255

                - `timezone: optional string or null`

                  IANA timezone identifier, e.g. "America/Los_Angeles".

                  minLength: 1, maxLength: 255

          - `default_config: BetaManagedAgentsAgentToolsetDefaultConfig`

            Resolved default configuration for agent tools.

            - `enabled: boolean`

            - `permission_policy: BetaManagedAgentsAlwaysAllowPolicy or BetaManagedAgentsAlwaysAskPolicy or BetaManagedAgentsAutoPolicy`

              Permission policy for tool execution.

              - `BetaManagedAgentsAlwaysAllowPolicy object`

                Tool calls are automatically approved without user confirmation.

              - `BetaManagedAgentsAlwaysAskPolicy object`

                Tool calls require user confirmation before execution.

              - `BetaManagedAgentsAutoPolicy object`

                The server decides each tool call individually: it judges, from the tool, its input, and the session content so far, whether the call is safe to execute or high-risk, and evaluates it to allow when judged safe and to deny when judged high-risk. A call the server cannot reach a judgement on evaluates to ask, or for some causes to deny, for example when the organization is out of credits or has reached a spend limit.

        - `BetaManagedAgentsMCPToolset object`

          - `type: "mcp_toolset"`

          - `configs: array of BetaManagedAgentsMCPToolConfig`

            - `enabled: boolean`

            - `name: string`

            - `permission_policy: BetaManagedAgentsAlwaysAllowPolicy or BetaManagedAgentsAlwaysAskPolicy or BetaManagedAgentsAutoPolicy`

              Permission policy for tool execution.

              - `BetaManagedAgentsAlwaysAllowPolicy object`

                Tool calls are automatically approved without user confirmation.

              - `BetaManagedAgentsAlwaysAskPolicy object`

                Tool calls require user confirmation before execution.

              - `BetaManagedAgentsAutoPolicy object`

                The server decides each tool call individually: it judges, from the tool, its input, and the session content so far, whether the call is safe to execute or high-risk, and evaluates it to allow when judged safe and to deny when judged high-risk. A call the server cannot reach a judgement on evaluates to ask, or for some causes to deny, for example when the organization is out of credits or has reached a spend limit.

          - `default_config: BetaManagedAgentsMCPToolsetDefaultConfig`

            Resolved default configuration for all tools from an MCP server.

            - `enabled: boolean`

            - `permission_policy: BetaManagedAgentsAlwaysAllowPolicy or BetaManagedAgentsAlwaysAskPolicy or BetaManagedAgentsAutoPolicy`

              Permission policy for tool execution.

              - `BetaManagedAgentsAlwaysAllowPolicy object`

                Tool calls are automatically approved without user confirmation.

              - `BetaManagedAgentsAlwaysAskPolicy object`

                Tool calls require user confirmation before execution.

              - `BetaManagedAgentsAutoPolicy object`

                The server decides each tool call individually: it judges, from the tool, its input, and the session content so far, whether the call is safe to execute or high-risk, and evaluates it to allow when judged safe and to deny when judged high-risk. A call the server cannot reach a judgement on evaluates to ask, or for some causes to deny, for example when the organization is out of credits or has reached a spend limit.

          - `mcp_server_name: string`

        - `BetaManagedAgentsCustomTool object`

          A custom tool as returned in API responses.

          - `type: "custom"`

          - `description: string`

          - `input_schema: BetaManagedAgentsCustomToolInputSchema`

            JSON Schema for custom tool input parameters.

            - `type: "object"`

            - `properties: optional map[unknown] or null`

            - `required: optional array of string or null`

          - `name: string`

          - `permission_policy: optional BetaManagedAgentsAlwaysAllowPolicy or BetaManagedAgentsAlwaysAskPolicy or BetaManagedAgentsAutoPolicy`

            Permission policy for this tool. Can be absent when none was set, which means always_allow.

            - `BetaManagedAgentsAlwaysAllowPolicy object`

              Tool calls are automatically approved without user confirmation.

            - `BetaManagedAgentsAlwaysAskPolicy object`

              Tool calls require user confirmation before execution.

            - `BetaManagedAgentsAutoPolicy object`

              The server decides each tool call individually: it judges, from the tool, its input, and the session content so far, whether the call is safe to execute or high-risk, and evaluates it to allow when judged safe and to deny when judged high-risk. A call the server cannot reach a judgement on evaluates to ask, or for some causes to deny, for example when the organization is out of credits or has reached a spend limit.

        - `BetaManagedAgentsMemoryToolset20261030 object`

          The memory toolset of an agent, with every default filled in.

          - `type: "memory_toolset_20261030"`

          - `configs: array of BetaManagedAgentsMemoryToolConfig`

            The entries the request sent, in its order. Empty if it sent none.

            - `type: BetaManagedAgentsMemoryToolName`

              The same value as `name`.

              - `"memory_list"`

              - `"memory_read"`

              - `"memory_search"`

              - `"memory_write"`

              - `"memory_str_replace"`

              - `"memory_append"`

              - `"memory_delete"`

            - `enabled: boolean`

            - `name: BetaManagedAgentsMemoryToolName`

              Memory tool identifier. `memory_list`, `memory_read` and `memory_search` read. `memory_write`, `memory_str_replace`, `memory_append` and `memory_delete` write.

            - `permission_policy: BetaManagedAgentsAlwaysAllowPolicy or BetaManagedAgentsAlwaysAskPolicy or BetaManagedAgentsAutoPolicy`

              Permission policy for tool execution.

              - `BetaManagedAgentsAlwaysAllowPolicy object`

                Tool calls are automatically approved without user confirmation.

              - `BetaManagedAgentsAlwaysAskPolicy object`

                Tool calls require user confirmation before execution.

              - `BetaManagedAgentsAutoPolicy object`

                The server decides each tool call individually: it judges, from the tool, its input, and the session content so far, whether the call is safe to execute or high-risk, and evaluates it to allow when judged safe and to deny when judged high-risk. A call the server cannot reach a judgement on evaluates to ask, or for some causes to deny, for example when the organization is out of credits or has reached a spend limit.

          - `default_config: BetaManagedAgentsAgentToolsetDefaultConfig`

            Resolved default configuration for agent tools.

      - `version: number`

        Version of the agent the snapshot was taken from.

        format: int32

  - `archived_at: string or null`

    When the thread was archived. Null if not archived.

    format: date-time

  - `created_at: string`

    When the thread was created.

    format: date-time

  - `parent_thread_id: string or null`

    Parent thread that spawned this thread. Null for the primary thread.

    pattern: ^sthr_(local_)?01[1-9A-HJ-NP-Za-km-z]{22}$

  - `session_id: string`

    The session this thread belongs to.

  - `stats: BetaManagedAgentsSessionThreadStats or null`

    Timing statistics for this thread. Null until the thread first runs.

    - `active_seconds: optional number`

      Cumulative time in seconds the thread spent actively running. Excludes idle time.

      format: double

    - `duration_seconds: optional number`

      Elapsed time since thread creation in seconds. For archived threads, frozen at the final update.

      format: double

    - `startup_seconds: optional number`

      Time in seconds for the thread to begin running. Zero for child threads, which start immediately.

      format: double

  - `status: BetaManagedAgentsSessionThreadStatus`

    Current execution status of the thread.

    - `"running"`

    - `"idle"`

    - `"rescheduling"`

    - `"terminated"`

  - `updated_at: string`

    When the thread was last updated.

    format: date-time

  - `usage: BetaManagedAgentsSessionThreadUsage or null`

    Cumulative token usage for this thread. Null until the thread first runs.

    - `active_seconds: optional number`

      Cumulative time in seconds this thread spent in running status. Equal to `stats.active_seconds`; surfaced here so a thread's usage carries every quantity its cost is priced on.

      format: double

    - `cache_creation: optional BetaManagedAgentsCacheCreationUsage`

      Tokens used to create prompt cache entries, broken down by cache TTL.

      - `ephemeral_1h_input_tokens: optional number`

        Tokens used to create 1-hour ephemeral cache entries.

        format: int64

      - `ephemeral_5m_input_tokens: optional number`

        Tokens used to create 5-minute ephemeral cache entries.

        format: int64

    - `cache_read_input_tokens: optional number`

      Total tokens read from prompt cache.

      format: int64

    - `input_tokens: optional number`

      Total input tokens consumed across all turns.

      format: int64

    - `list_cost: optional BetaMonetaryAmount or null`

      Cumulative list cost of this thread across all turns, priced at public list rates. Absent until cost tracking is available for the thread. Each figure is rounded to the nearest cent independently and the session's aggregate `usage.list_cost` additionally includes session runtime, so per-thread costs do not sum exactly to the session figure; the session figure is authoritative and is what a budget is enforced against.

      - `amount: string`

        Amount in minor units of the currency, as an integer decimal string with no leading zeros: "2500" is $25.00 and "50" is fifty cents. A string rather than a number so no float rounding is ever applied.

        maxLength: 19, pattern: ^(0|[1-9]\d*)$

      - `currency: BetaCurrency`

        Uppercase ISO-4217 currency code. `USD` is the only currency currently supported; the accepted set is closed and grows only when a new currency is priced.

    - `output_tokens: optional number`

      Total output tokens generated across all turns.

      format: int64

    - `server_tool_use: optional BetaManagedAgentsServerToolUsage or null`

      Cumulative server-executed tool usage across all turns of this thread. Absent until server-tool tracking is available for the thread.

      - `web_fetch_requests: optional number`

        Number of server-executed web fetch requests.

        format: int32

      - `web_search_requests: optional number`

        Number of server-executed web search requests.

        format: int32

### Example

```bash
curl https://bedrock.$AWS_REGION.amazonaws.com/anthropic/v1/sessions/$SESSION_ID/threads/$THREAD_ID \
    -H 'anthropic-version: 2026-10-21' \
    -H 'anthropic-beta: managed-agents-2026-04-01' \
    --aws-sigv4 "aws:amz:$AWS_REGION:bedrock" \
    --user "$AWS_ACCESS_KEY_ID:$AWS_SECRET_ACCESS_KEY" \
    -H "x-amz-security-token: $AWS_SESSION_TOKEN"
```

#### Response (200)

```json
{
  "id": "sthr_011CZkZVWa6oJjw1rgXZpnBt",
  "agent": {
    "id": "agent_011CZkYqphY8vELVzwCUpqiQ",
    "description": "A focused research subagent.",
    "mcp_servers": [],
    "model": {
      "id": "us.anthropic.claude-sonnet-5-5",
      "effort": {
        "type": "low"
      },
      "inference_geo": "inference_geo",
      "speed": "standard"
    },
    "name": "Researcher",
    "skills": [],
    "system": "You are a research subagent that gathers and summarises sources for the coordinating agent.",
    "tools": [
      {
        "configs": [],
        "default_config": {
          "enabled": true,
          "permission_policy": {
            "type": "always_ask"
          }
        },
        "type": "agent_toolset_20260401"
      }
    ],
    "type": "agent",
    "version": 1
  },
  "archived_at": null,
  "created_at": "2026-03-15T10:00:00Z",
  "parent_thread_id": null,
  "session_id": "sesn_011CZkZAtmR3yMPDzynEDxu7",
  "stats": {
    "active_seconds": 0,
    "duration_seconds": 0,
    "startup_seconds": 0
  },
  "status": "idle",
  "type": "session_thread",
  "updated_at": "2026-03-15T10:00:00Z",
  "usage": {
    "active_seconds": 0,
    "cache_creation": {
      "ephemeral_1h_input_tokens": 0,
      "ephemeral_5m_input_tokens": 0
    },
    "cache_read_input_tokens": 0,
    "input_tokens": 0,
    "list_cost": {
      "amount": "2500",
      "currency": "USD"
    },
    "output_tokens": 0,
    "server_tool_use": {
      "web_fetch_requests": 0,
      "web_search_requests": 3
    }
  }
}
```

## Archive Session Thread

**POST** `/anthropic/v1/sessions/{session_id}/threads/{thread_id}/archive`

Archive Session Thread

### Path parameters

- `session_id: string`

  Unique identifier of the session the thread belongs to.

- `thread_id: string`

  Unique identifier of the thread to archive.

### Headers

- `"anthropic-version": optional string`

  The version of the Claude API you want to use.

  Read more about versioning and our version history [here](https://platform.claude.com/docs/en/api/versioning?sdk=http).

- `"anthropic-beta": optional array of AnthropicBeta`

  This endpoint is in beta: requests must send `managed-agents-2026-04-01` in this header.

  - `string`

  - `"computer-use-2024-10-22"`

  - `"computer-use-2025-01-24"`

  - `"output-128k-2025-02-19"`

  - `"mcp-client-2025-04-04"`

  - `"mcp-client-2025-11-20"`

  - `"dev-full-thinking-2025-05-14"`

  - `"interleaved-thinking-2025-05-14"`

  - `"code-execution-2025-05-22"`

  - `"context-1m-2025-08-07"`

  - `"context-management-2025-06-27"`

  - `"model-context-window-exceeded-2025-08-26"`

  - `"fast-mode-2026-02-01"`

  - `"output-300k-2026-03-24"`

  - `"user-profiles-2026-03-24"`

  - `"user-profiles-2026-08-18"`

  - `"user-profiles-2026-09-04"`

  - `"advisor-tool-2026-03-01"`

  - `"managed-agents-2026-04-01"`

  - `"dreaming-2026-04-21"`

  - `"thinking-token-count-2026-05-13"`

  - `"server-side-fallback-2026-06-01"`

  - `"server-side-fallback-2026-07-01"`

  - `"fallback-credit-2026-06-01"`

  - `"fallback-credit-2026-07-01"`

  - `"agent-memory-2026-07-22"`

  - `"mid-conversation-tool-changes-2026-07-01"`

  - `"compact-2026-01-12"`

  - `"computer-use-2025-11-24"`

  - `"mcp-tunnels-2026-06-22"`

  - `"structured-outputs-2025-11-13"`

  - `"task-budgets-2026-03-13"`

  - `"thinking-display-updates-2026-08-18"`

  - `"mid-conversation-output-config-2026-07-01"`

  - `"thinking-binding-controls-2026-08-01"`

  - `"mid-conversation-system-clear-at-2026-08-21"`

  - `"compact-2026-09-04"`

  - `"inline-tools-2026-09-15"`

  - `"mcp-client-2026-09-15"`

  - `"ce-plugins-2026-09-01"`

  - `"spend-limit-reads-2026-09-26"`

  - `"telemetry-destinations-2026-08-11"`

  - `"webhooks-2026-10-07"`

  - `"admin-user-sign-out-2026-10-08"`

  - `"message-threads-2026-08-12"`

  - `"analytics-usage-cost-2026-08-24"`

  - `"experimental-claude-tag-2026-10-21"`

  - `"admin-ip-allowlist-2026-10-22"`

  - `"ce-claude-code-managed-settings-2026-10-06"`

  - `"ce-connectors-2026-09-16"`

  - `"ce-project-tags-2026-10-09"`

  - `"efs-2026-10-01"`

  - `"google-managed-data-controls-2026-09-01"`

  - `"mcp-client-2026-11-21"`

  - `"platform-efs-attestation-2026-11-05"`

  - `"resumption-2026-10-08"`

  - `"thinking-display-titles-2026-12-01"`

  - `"user-profiles-billing-2026-10-01"`

### Returns

- `BetaManagedAgentsBedrockSessionThread object`

  An execution thread within a `session` on Amazon Bedrock. Each session has one primary thread plus zero or more child threads.

  - `type: "session_thread"`

  - `id: string`

    Unique identifier for this thread.

    pattern: ^sthr_(local_)?01[1-9A-HJ-NP-Za-km-z]{22}$

  - `agent: BetaManagedAgentsBedrockSessionThreadAgentEntry`

    Resolved agent definition for this thread. Snapshot of the agent at thread creation time.

    - `BetaManagedAgentsBedrockSessionThreadAgent object`

      Resolved `agent` definition for a single `session_thread` on Amazon Bedrock. Snapshot of the agent at thread creation time. The multiagent roster is not repeated here; read it from the session's `agent`.

      - `type: "agent"`

      - `id: string`

        Unique identifier of the agent.

      - `description: string or null`

        Description of what the agent does. Null if unset.

      - `mcp_servers: array of BetaManagedAgentsGatewayMCPServer`

        MCP servers the agent connects to.

        - `BetaManagedAgentsAWSAgentCoreGatewayMCPServer object`

          MCP server connection through an Amazon Bedrock AgentCore gateway as returned in API responses.

          - `type: "aws_agentcore_gateway"`

          - `gateway_arn: string`

            ARN of the gateway.

          - `name: string`

            Unique name of this server, referenced by mcp_toolset configurations.

      - `model: BetaManagedAgentsModelConfig`

        Model the agent uses.

        - `id: BetaManagedAgentsModel`

          The model that will power your agent.

          See [models](https://docs.anthropic.com/en/docs/models-overview) for additional details and options.

          - `"claude-opus-5-6"`

            Powerful intelligence for coding, knowledge work, and long-running agents

          - `"claude-sonnet-5-6"`

            Efficient model for coding and agents

          - `"claude-fable-5-2"`

            Built for the most ambitious work in coding, enterprise workflows, and the sciences

          - `"claude-haiku-5-5"`

            Fastest model for high-volume, real-time tasks

          - `"claude-sonnet-5-5"`

            Efficient model for coding and agents

          - `"claude-opus-5-5"`

            Powerful intelligence for coding, knowledge work, and long-running agents

          - `"claude-fable-5-1"`

            Frontier intelligence for ambitious tasks across coding, scientific discovery, and enterprise workflows

          - `"claude-sonnet-5"`

            Efficient model for coding and agents

          - `"claude-fable-5"`

            Next generation of intelligence for the hardest knowledge work and coding problems

          - `"claude-opus-5"`

            Powerful intelligence for long-running agents and coding

          - `"claude-opus-4-8"`

            Powerful intelligence for long-running agents and coding

          - `"claude-opus-4-7"`

            Powerful intelligence for long-running agents and coding

          - `"claude-opus-4-6"`

            Powerful intelligence for long-running agents and coding

          - `"claude-sonnet-4-6"`

            Best combination of speed and intelligence

          - `"claude-haiku-4-5"`

          - `"claude-haiku-4-5-20251001"`

          - `"claude-opus-4-5"`

            **Deprecated**: Will reach end-of-life on January 22, 2027. Please migrate to claude-opus-5-5. Visit https://docs.anthropic.com/en/docs/resources/model-deprecations for more information.

            Powerful intelligence for long-running agents and coding

          - `"claude-opus-4-5-20251101"`

            **Deprecated**: Will reach end-of-life on January 22, 2027. Please migrate to claude-opus-5-5. Visit https://docs.anthropic.com/en/docs/resources/model-deprecations for more information.

            Powerful intelligence for long-running agents and coding

          - `string`

        - `effort: optional BetaManagedAgentsEffortLow or BetaManagedAgentsEffortMedium or BetaManagedAgentsEffortHigh or 2 more`

          How hard Claude works on each inference call. One of `low`, `medium`, `high`, `xhigh`, `max`. Always present; resolved to the per-model default at save time when not supplied.

          - `BetaManagedAgentsEffortLow object`

            Low effort. Favors latency over reasoning depth.

            - `type: "low"`

          - `BetaManagedAgentsEffortMedium object`

            Medium effort. Balances latency and reasoning depth.

            - `type: "medium"`

          - `BetaManagedAgentsEffortHigh object`

            High effort. Favors reasoning depth.

            - `type: "high"`

          - `BetaManagedAgentsEffortXHigh object`

            Extra-high effort. Not all models accept this level.

            - `type: "xhigh"`

          - `BetaManagedAgentsEffortMax object`

            Maximum effort. Favors reasoning depth over latency.

            - `type: "max"`

        - `inference_geo: optional string`

          Geographic region for model inference. When unset, requests fall through to the workspace's default_inference_geo.

        - `speed: optional "standard" or "fast"`

          Inference speed mode. `fast` provides significantly faster output token generation at premium pricing. Defaults to `standard`. Not all models support `fast`; invalid combinations are rejected at create time.

          - `"standard"`

          - `"fast"`

      - `name: string`

        Human-readable name of the agent.

      - `skills: array of BetaManagedAgentsSandboxSkill`

        Folders of skills available to the agent, with `{session_id}` filled in.

        - `BetaManagedAgentsSandboxPathSkill object`

          A folder in the session's sandbox that contains skills, as returned in API responses.

          - `type: "sandbox_path"`

          - `path: string`

            Absolute path of the folder.

        - `BetaManagedAgentsS3MountSkill object`

          An S3 folder that contains skills, as returned in API responses.

          - `type: "s3_mount"`

          - `mount_path: string`

            Where the folder is mounted in the sandbox.

          - `region: string`

            AWS Region of the bucket.

          - `s3_uri: string`

            The S3 folder, with exactly one trailing `/`. `{session_id}` is returned as written.

      - `system: string or null`

        System prompt. Null if unset.

      - `tools: array of BetaManagedAgentsBedrockAgentTool`

        Tool configurations available to the agent.

        - `BetaManagedAgentsAgentToolset20260401 object`

          - `type: "agent_toolset_20260401"`

          - `configs: array of BetaManagedAgentsAgentToolConfig`

            - `BetaManagedAgentsBashToolConfig object`

              Configuration for the bash tool.

              - `type: "bash"`

              - `enabled: boolean`

              - `name: "bash"`

              - `permission_policy: BetaManagedAgentsAlwaysAllowPolicy or BetaManagedAgentsAlwaysAskPolicy or BetaManagedAgentsAutoPolicy`

                Permission policy for tool execution.

                - `BetaManagedAgentsAlwaysAllowPolicy object`

                  Tool calls are automatically approved without user confirmation.

                  - `type: "always_allow"`

                - `BetaManagedAgentsAlwaysAskPolicy object`

                  Tool calls require user confirmation before execution.

                  - `type: "always_ask"`

                - `BetaManagedAgentsAutoPolicy object`

                  The server decides each tool call individually: it judges, from the tool, its input, and the session content so far, whether the call is safe to execute or high-risk, and evaluates it to allow when judged safe and to deny when judged high-risk. A call the server cannot reach a judgement on evaluates to ask, or for some causes to deny, for example when the organization is out of credits or has reached a spend limit.

                  - `type: "auto"`

            - `BetaManagedAgentsEditToolConfig object`

              Configuration for the edit tool.

              - `type: "edit"`

              - `enabled: boolean`

              - `name: "edit"`

              - `permission_policy: BetaManagedAgentsAlwaysAllowPolicy or BetaManagedAgentsAlwaysAskPolicy or BetaManagedAgentsAutoPolicy`

                Permission policy for tool execution.

                - `BetaManagedAgentsAlwaysAllowPolicy object`

                  Tool calls are automatically approved without user confirmation.

                - `BetaManagedAgentsAlwaysAskPolicy object`

                  Tool calls require user confirmation before execution.

                - `BetaManagedAgentsAutoPolicy object`

                  The server decides each tool call individually: it judges, from the tool, its input, and the session content so far, whether the call is safe to execute or high-risk, and evaluates it to allow when judged safe and to deny when judged high-risk. A call the server cannot reach a judgement on evaluates to ask, or for some causes to deny, for example when the organization is out of credits or has reached a spend limit.

            - `BetaManagedAgentsReadToolConfig object`

              Configuration for the read tool.

              - `type: "read"`

              - `enabled: boolean`

              - `name: "read"`

              - `permission_policy: BetaManagedAgentsAlwaysAllowPolicy or BetaManagedAgentsAlwaysAskPolicy or BetaManagedAgentsAutoPolicy`

                Permission policy for tool execution.

                - `BetaManagedAgentsAlwaysAllowPolicy object`

                  Tool calls are automatically approved without user confirmation.

                - `BetaManagedAgentsAlwaysAskPolicy object`

                  Tool calls require user confirmation before execution.

                - `BetaManagedAgentsAutoPolicy object`

                  The server decides each tool call individually: it judges, from the tool, its input, and the session content so far, whether the call is safe to execute or high-risk, and evaluates it to allow when judged safe and to deny when judged high-risk. A call the server cannot reach a judgement on evaluates to ask, or for some causes to deny, for example when the organization is out of credits or has reached a spend limit.

            - `BetaManagedAgentsWriteToolConfig object`

              Configuration for the write tool.

              - `type: "write"`

              - `enabled: boolean`

              - `name: "write"`

              - `permission_policy: BetaManagedAgentsAlwaysAllowPolicy or BetaManagedAgentsAlwaysAskPolicy or BetaManagedAgentsAutoPolicy`

                Permission policy for tool execution.

                - `BetaManagedAgentsAlwaysAllowPolicy object`

                  Tool calls are automatically approved without user confirmation.

                - `BetaManagedAgentsAlwaysAskPolicy object`

                  Tool calls require user confirmation before execution.

                - `BetaManagedAgentsAutoPolicy object`

                  The server decides each tool call individually: it judges, from the tool, its input, and the session content so far, whether the call is safe to execute or high-risk, and evaluates it to allow when judged safe and to deny when judged high-risk. A call the server cannot reach a judgement on evaluates to ask, or for some causes to deny, for example when the organization is out of credits or has reached a spend limit.

            - `BetaManagedAgentsGlobToolConfig object`

              Configuration for the glob tool.

              - `type: "glob"`

              - `enabled: boolean`

              - `name: "glob"`

              - `permission_policy: BetaManagedAgentsAlwaysAllowPolicy or BetaManagedAgentsAlwaysAskPolicy or BetaManagedAgentsAutoPolicy`

                Permission policy for tool execution.

                - `BetaManagedAgentsAlwaysAllowPolicy object`

                  Tool calls are automatically approved without user confirmation.

                - `BetaManagedAgentsAlwaysAskPolicy object`

                  Tool calls require user confirmation before execution.

                - `BetaManagedAgentsAutoPolicy object`

                  The server decides each tool call individually: it judges, from the tool, its input, and the session content so far, whether the call is safe to execute or high-risk, and evaluates it to allow when judged safe and to deny when judged high-risk. A call the server cannot reach a judgement on evaluates to ask, or for some causes to deny, for example when the organization is out of credits or has reached a spend limit.

            - `BetaManagedAgentsGrepToolConfig object`

              Configuration for the grep tool.

              - `type: "grep"`

              - `enabled: boolean`

              - `name: "grep"`

              - `permission_policy: BetaManagedAgentsAlwaysAllowPolicy or BetaManagedAgentsAlwaysAskPolicy or BetaManagedAgentsAutoPolicy`

                Permission policy for tool execution.

                - `BetaManagedAgentsAlwaysAllowPolicy object`

                  Tool calls are automatically approved without user confirmation.

                - `BetaManagedAgentsAlwaysAskPolicy object`

                  Tool calls require user confirmation before execution.

                - `BetaManagedAgentsAutoPolicy object`

                  The server decides each tool call individually: it judges, from the tool, its input, and the session content so far, whether the call is safe to execute or high-risk, and evaluates it to allow when judged safe and to deny when judged high-risk. A call the server cannot reach a judgement on evaluates to ask, or for some causes to deny, for example when the organization is out of credits or has reached a spend limit.

            - `BetaManagedAgentsWebFetchToolConfig object`

              Configuration for the web_fetch tool.

              - `type: "web_fetch"`

              - `enabled: boolean`

              - `name: "web_fetch"`

              - `permission_policy: BetaManagedAgentsAlwaysAllowPolicy or BetaManagedAgentsAlwaysAskPolicy or BetaManagedAgentsAutoPolicy`

                Permission policy for tool execution.

                - `BetaManagedAgentsAlwaysAllowPolicy object`

                  Tool calls are automatically approved without user confirmation.

                - `BetaManagedAgentsAlwaysAskPolicy object`

                  Tool calls require user confirmation before execution.

                - `BetaManagedAgentsAutoPolicy object`

                  The server decides each tool call individually: it judges, from the tool, its input, and the session content so far, whether the call is safe to execute or high-risk, and evaluates it to allow when judged safe and to deny when judged high-risk. A call the server cannot reach a judgement on evaluates to ask, or for some causes to deny, for example when the organization is out of credits or has reached a spend limit.

              - `url_sources: BetaManagedAgentsWebFetchURLSources or null`

                Which sources contribute URLs the tool may fetch, always in the object form. Null when not set, which allows every source.

                - `client_tool_results: BetaManagedAgentsWebFetchURLSourceToolFilter or null`

                  Which custom tools' results contribute URLs that may be fetched. Null when not set, which allows every custom tool's results.

                  - `BetaManagedAgentsWebFetchURLSourceAll object`

                    Every URL from this source may be fetched. This is the default.

                    - `type: "all"`

                  - `BetaManagedAgentsWebFetchURLSourceNone object`

                    This source contributes no URLs that may be fetched.

                    - `type: "none"`

                  - `BetaManagedAgentsWebFetchURLSourceOnly object`

                    Only the named tools' results contribute URLs that may be fetched.

                    - `type: "only"`

                    - `tools: array of BetaManagedAgentsWebFetchURLSourceToolReference`

                      The tools whose results contribute. Between 1 and 128 entries, each with a different name. An empty list is rejected; use "none" to allow no tool's results.

                      - `type: "tool_reference"`

                        Must be "tool_reference".

                      - `name: string`

                        Name of the tool. Compared exactly, so upper and lower case letters are different.

                        minLength: 1, maxLength: 128

                  - `BetaManagedAgentsWebFetchURLSourceExcept object`

                    Every tool's results contribute URLs that may be fetched, except the named tools' results.

                    - `type: "except"`

                    - `tools: array of BetaManagedAgentsWebFetchURLSourceToolReference`

                      The tools whose results do not contribute. Between 1 and 128 entries, each with a different name. An empty list is rejected; use "all" to leave out no tool's results.

                      - `type: "tool_reference"`

                        Must be "tool_reference".

                      - `name: string`

                        Name of the tool. Compared exactly, so upper and lower case letters are different.

                        minLength: 1, maxLength: 128

                - `server_tool_results: BetaManagedAgentsWebFetchURLSourceToolFilter or null`

                  Which of the web_search and web_fetch tools' results contribute URLs that may be fetched. Null when not set, which allows both.

                - `user_input: BetaManagedAgentsWebFetchURLSourceUserInput or null`

                  Whether URLs in the text of user messages may be fetched. Null when not set, which allows them.

                  - `BetaManagedAgentsWebFetchURLSourceAll object`

                    Every URL from this source may be fetched. This is the default.

                  - `BetaManagedAgentsWebFetchURLSourceNone object`

                    This source contributes no URLs that may be fetched.

              - `allowed_domains: optional array of string`

              - `blocked_domains: optional array of string`

              - `max_content_tokens: optional number or null`

                format: int32

            - `BetaManagedAgentsWebSearchToolConfig object`

              Configuration for the web_search tool.

              - `type: "web_search"`

              - `enabled: boolean`

              - `name: "web_search"`

              - `permission_policy: BetaManagedAgentsAlwaysAllowPolicy or BetaManagedAgentsAlwaysAskPolicy or BetaManagedAgentsAutoPolicy`

                Permission policy for tool execution.

                - `BetaManagedAgentsAlwaysAllowPolicy object`

                  Tool calls are automatically approved without user confirmation.

                - `BetaManagedAgentsAlwaysAskPolicy object`

                  Tool calls require user confirmation before execution.

                - `BetaManagedAgentsAutoPolicy object`

                  The server decides each tool call individually: it judges, from the tool, its input, and the session content so far, whether the call is safe to execute or high-risk, and evaluates it to allow when judged safe and to deny when judged high-risk. A call the server cannot reach a judgement on evaluates to ask, or for some causes to deny, for example when the organization is out of credits or has reached a spend limit.

              - `allowed_domains: optional array of string`

              - `blocked_domains: optional array of string`

              - `user_location: optional BetaManagedAgentsUserLocation or null`

                Approximate user location for search result localization.

                - `type: "approximate"`

                  Location precision. Only "approximate" is supported.

                - `city: optional string or null`

                  City name.

                  minLength: 1, maxLength: 255

                - `country: optional string or null`

                  Two-letter ISO 3166-1 country code, uppercase.

                  pattern: ^[A-Z]{2}$

                - `region: optional string or null`

                  Region or state name.

                  minLength: 1, maxLength: 255

                - `timezone: optional string or null`

                  IANA timezone identifier, e.g. "America/Los_Angeles".

                  minLength: 1, maxLength: 255

          - `default_config: BetaManagedAgentsAgentToolsetDefaultConfig`

            Resolved default configuration for agent tools.

            - `enabled: boolean`

            - `permission_policy: BetaManagedAgentsAlwaysAllowPolicy or BetaManagedAgentsAlwaysAskPolicy or BetaManagedAgentsAutoPolicy`

              Permission policy for tool execution.

              - `BetaManagedAgentsAlwaysAllowPolicy object`

                Tool calls are automatically approved without user confirmation.

              - `BetaManagedAgentsAlwaysAskPolicy object`

                Tool calls require user confirmation before execution.

              - `BetaManagedAgentsAutoPolicy object`

                The server decides each tool call individually: it judges, from the tool, its input, and the session content so far, whether the call is safe to execute or high-risk, and evaluates it to allow when judged safe and to deny when judged high-risk. A call the server cannot reach a judgement on evaluates to ask, or for some causes to deny, for example when the organization is out of credits or has reached a spend limit.

        - `BetaManagedAgentsMCPToolset object`

          - `type: "mcp_toolset"`

          - `configs: array of BetaManagedAgentsMCPToolConfig`

            - `enabled: boolean`

            - `name: string`

            - `permission_policy: BetaManagedAgentsAlwaysAllowPolicy or BetaManagedAgentsAlwaysAskPolicy or BetaManagedAgentsAutoPolicy`

              Permission policy for tool execution.

              - `BetaManagedAgentsAlwaysAllowPolicy object`

                Tool calls are automatically approved without user confirmation.

              - `BetaManagedAgentsAlwaysAskPolicy object`

                Tool calls require user confirmation before execution.

              - `BetaManagedAgentsAutoPolicy object`

                The server decides each tool call individually: it judges, from the tool, its input, and the session content so far, whether the call is safe to execute or high-risk, and evaluates it to allow when judged safe and to deny when judged high-risk. A call the server cannot reach a judgement on evaluates to ask, or for some causes to deny, for example when the organization is out of credits or has reached a spend limit.

          - `default_config: BetaManagedAgentsMCPToolsetDefaultConfig`

            Resolved default configuration for all tools from an MCP server.

            - `enabled: boolean`

            - `permission_policy: BetaManagedAgentsAlwaysAllowPolicy or BetaManagedAgentsAlwaysAskPolicy or BetaManagedAgentsAutoPolicy`

              Permission policy for tool execution.

              - `BetaManagedAgentsAlwaysAllowPolicy object`

                Tool calls are automatically approved without user confirmation.

              - `BetaManagedAgentsAlwaysAskPolicy object`

                Tool calls require user confirmation before execution.

              - `BetaManagedAgentsAutoPolicy object`

                The server decides each tool call individually: it judges, from the tool, its input, and the session content so far, whether the call is safe to execute or high-risk, and evaluates it to allow when judged safe and to deny when judged high-risk. A call the server cannot reach a judgement on evaluates to ask, or for some causes to deny, for example when the organization is out of credits or has reached a spend limit.

          - `mcp_server_name: string`

        - `BetaManagedAgentsCustomTool object`

          A custom tool as returned in API responses.

          - `type: "custom"`

          - `description: string`

          - `input_schema: BetaManagedAgentsCustomToolInputSchema`

            JSON Schema for custom tool input parameters.

            - `type: "object"`

            - `properties: optional map[unknown] or null`

            - `required: optional array of string or null`

          - `name: string`

          - `permission_policy: optional BetaManagedAgentsAlwaysAllowPolicy or BetaManagedAgentsAlwaysAskPolicy or BetaManagedAgentsAutoPolicy`

            Permission policy for this tool. Can be absent when none was set, which means always_allow.

            - `BetaManagedAgentsAlwaysAllowPolicy object`

              Tool calls are automatically approved without user confirmation.

            - `BetaManagedAgentsAlwaysAskPolicy object`

              Tool calls require user confirmation before execution.

            - `BetaManagedAgentsAutoPolicy object`

              The server decides each tool call individually: it judges, from the tool, its input, and the session content so far, whether the call is safe to execute or high-risk, and evaluates it to allow when judged safe and to deny when judged high-risk. A call the server cannot reach a judgement on evaluates to ask, or for some causes to deny, for example when the organization is out of credits or has reached a spend limit.

        - `BetaManagedAgentsMemoryToolset20261030 object`

          The memory toolset of an agent, with every default filled in.

          - `type: "memory_toolset_20261030"`

          - `configs: array of BetaManagedAgentsMemoryToolConfig`

            The entries the request sent, in its order. Empty if it sent none.

            - `type: BetaManagedAgentsMemoryToolName`

              The same value as `name`.

              - `"memory_list"`

              - `"memory_read"`

              - `"memory_search"`

              - `"memory_write"`

              - `"memory_str_replace"`

              - `"memory_append"`

              - `"memory_delete"`

            - `enabled: boolean`

            - `name: BetaManagedAgentsMemoryToolName`

              Memory tool identifier. `memory_list`, `memory_read` and `memory_search` read. `memory_write`, `memory_str_replace`, `memory_append` and `memory_delete` write.

            - `permission_policy: BetaManagedAgentsAlwaysAllowPolicy or BetaManagedAgentsAlwaysAskPolicy or BetaManagedAgentsAutoPolicy`

              Permission policy for tool execution.

              - `BetaManagedAgentsAlwaysAllowPolicy object`

                Tool calls are automatically approved without user confirmation.

              - `BetaManagedAgentsAlwaysAskPolicy object`

                Tool calls require user confirmation before execution.

              - `BetaManagedAgentsAutoPolicy object`

                The server decides each tool call individually: it judges, from the tool, its input, and the session content so far, whether the call is safe to execute or high-risk, and evaluates it to allow when judged safe and to deny when judged high-risk. A call the server cannot reach a judgement on evaluates to ask, or for some causes to deny, for example when the organization is out of credits or has reached a spend limit.

          - `default_config: BetaManagedAgentsAgentToolsetDefaultConfig`

            Resolved default configuration for agent tools.

      - `version: number`

        Version of the agent the snapshot was taken from.

        format: int32

  - `archived_at: string or null`

    When the thread was archived. Null if not archived.

    format: date-time

  - `created_at: string`

    When the thread was created.

    format: date-time

  - `parent_thread_id: string or null`

    Parent thread that spawned this thread. Null for the primary thread.

    pattern: ^sthr_(local_)?01[1-9A-HJ-NP-Za-km-z]{22}$

  - `session_id: string`

    The session this thread belongs to.

  - `stats: BetaManagedAgentsSessionThreadStats or null`

    Timing statistics for this thread. Null until the thread first runs.

    - `active_seconds: optional number`

      Cumulative time in seconds the thread spent actively running. Excludes idle time.

      format: double

    - `duration_seconds: optional number`

      Elapsed time since thread creation in seconds. For archived threads, frozen at the final update.

      format: double

    - `startup_seconds: optional number`

      Time in seconds for the thread to begin running. Zero for child threads, which start immediately.

      format: double

  - `status: BetaManagedAgentsSessionThreadStatus`

    Current execution status of the thread.

    - `"running"`

    - `"idle"`

    - `"rescheduling"`

    - `"terminated"`

  - `updated_at: string`

    When the thread was last updated.

    format: date-time

  - `usage: BetaManagedAgentsSessionThreadUsage or null`

    Cumulative token usage for this thread. Null until the thread first runs.

    - `active_seconds: optional number`

      Cumulative time in seconds this thread spent in running status. Equal to `stats.active_seconds`; surfaced here so a thread's usage carries every quantity its cost is priced on.

      format: double

    - `cache_creation: optional BetaManagedAgentsCacheCreationUsage`

      Tokens used to create prompt cache entries, broken down by cache TTL.

      - `ephemeral_1h_input_tokens: optional number`

        Tokens used to create 1-hour ephemeral cache entries.

        format: int64

      - `ephemeral_5m_input_tokens: optional number`

        Tokens used to create 5-minute ephemeral cache entries.

        format: int64

    - `cache_read_input_tokens: optional number`

      Total tokens read from prompt cache.

      format: int64

    - `input_tokens: optional number`

      Total input tokens consumed across all turns.

      format: int64

    - `list_cost: optional BetaMonetaryAmount or null`

      Cumulative list cost of this thread across all turns, priced at public list rates. Absent until cost tracking is available for the thread. Each figure is rounded to the nearest cent independently and the session's aggregate `usage.list_cost` additionally includes session runtime, so per-thread costs do not sum exactly to the session figure; the session figure is authoritative and is what a budget is enforced against.

      - `amount: string`

        Amount in minor units of the currency, as an integer decimal string with no leading zeros: "2500" is $25.00 and "50" is fifty cents. A string rather than a number so no float rounding is ever applied.

        maxLength: 19, pattern: ^(0|[1-9]\d*)$

      - `currency: BetaCurrency`

        Uppercase ISO-4217 currency code. `USD` is the only currency currently supported; the accepted set is closed and grows only when a new currency is priced.

    - `output_tokens: optional number`

      Total output tokens generated across all turns.

      format: int64

    - `server_tool_use: optional BetaManagedAgentsServerToolUsage or null`

      Cumulative server-executed tool usage across all turns of this thread. Absent until server-tool tracking is available for the thread.

      - `web_fetch_requests: optional number`

        Number of server-executed web fetch requests.

        format: int32

      - `web_search_requests: optional number`

        Number of server-executed web search requests.

        format: int32

### Example

```bash
curl https://bedrock.$AWS_REGION.amazonaws.com/anthropic/v1/sessions/$SESSION_ID/threads/$THREAD_ID/archive \
    -X POST \
    -H 'anthropic-version: 2026-10-21' \
    -H 'anthropic-beta: managed-agents-2026-04-01' \
    --aws-sigv4 "aws:amz:$AWS_REGION:bedrock" \
    --user "$AWS_ACCESS_KEY_ID:$AWS_SECRET_ACCESS_KEY" \
    -H "x-amz-security-token: $AWS_SESSION_TOKEN"
```

#### Response (200)

```json
{
  "id": "sthr_011CZkZVWa6oJjw1rgXZpnBt",
  "agent": {
    "id": "agent_011CZkYqphY8vELVzwCUpqiQ",
    "description": "A focused research subagent.",
    "mcp_servers": [],
    "model": {
      "id": "us.anthropic.claude-sonnet-5-5",
      "effort": {
        "type": "low"
      },
      "inference_geo": "inference_geo",
      "speed": "standard"
    },
    "name": "Researcher",
    "skills": [],
    "system": "You are a research subagent that gathers and summarises sources for the coordinating agent.",
    "tools": [
      {
        "configs": [],
        "default_config": {
          "enabled": true,
          "permission_policy": {
            "type": "always_ask"
          }
        },
        "type": "agent_toolset_20260401"
      }
    ],
    "type": "agent",
    "version": 1
  },
  "archived_at": null,
  "created_at": "2026-03-15T10:00:00Z",
  "parent_thread_id": null,
  "session_id": "sesn_011CZkZAtmR3yMPDzynEDxu7",
  "stats": {
    "active_seconds": 0,
    "duration_seconds": 0,
    "startup_seconds": 0
  },
  "status": "idle",
  "type": "session_thread",
  "updated_at": "2026-03-15T10:00:00Z",
  "usage": {
    "active_seconds": 0,
    "cache_creation": {
      "ephemeral_1h_input_tokens": 0,
      "ephemeral_5m_input_tokens": 0
    },
    "cache_read_input_tokens": 0,
    "input_tokens": 0,
    "list_cost": {
      "amount": "2500",
      "currency": "USD"
    },
    "output_tokens": 0,
    "server_tool_use": {
      "web_fetch_requests": 0,
      "web_search_requests": 3
    }
  }
}
```

## Domain types

### Beta Managed Agents Bedrock Session Thread

- `BetaManagedAgentsBedrockSessionThread object`

  An execution thread within a `session` on Amazon Bedrock. Each session has one primary thread plus zero or more child threads.

  - `type: "session_thread"`

  - `id: string`

    Unique identifier for this thread.

    pattern: ^sthr_(local_)?01[1-9A-HJ-NP-Za-km-z]{22}$

  - `agent: BetaManagedAgentsBedrockSessionThreadAgentEntry`

    Resolved agent definition for this thread. Snapshot of the agent at thread creation time.

    - `BetaManagedAgentsBedrockSessionThreadAgent object`

      Resolved `agent` definition for a single `session_thread` on Amazon Bedrock. Snapshot of the agent at thread creation time. The multiagent roster is not repeated here; read it from the session's `agent`.

      - `type: "agent"`

      - `id: string`

        Unique identifier of the agent.

      - `description: string or null`

        Description of what the agent does. Null if unset.

      - `mcp_servers: array of BetaManagedAgentsGatewayMCPServer`

        MCP servers the agent connects to.

        - `BetaManagedAgentsAWSAgentCoreGatewayMCPServer object`

          MCP server connection through an Amazon Bedrock AgentCore gateway as returned in API responses.

          - `type: "aws_agentcore_gateway"`

          - `gateway_arn: string`

            ARN of the gateway.

          - `name: string`

            Unique name of this server, referenced by mcp_toolset configurations.

      - `model: BetaManagedAgentsModelConfig`

        Model the agent uses.

        - `id: BetaManagedAgentsModel`

          The model that will power your agent.

          See [models](https://docs.anthropic.com/en/docs/models-overview) for additional details and options.

          - `"claude-opus-5-6"`

            Powerful intelligence for coding, knowledge work, and long-running agents

          - `"claude-sonnet-5-6"`

            Efficient model for coding and agents

          - `"claude-fable-5-2"`

            Built for the most ambitious work in coding, enterprise workflows, and the sciences

          - `"claude-haiku-5-5"`

            Fastest model for high-volume, real-time tasks

          - `"claude-sonnet-5-5"`

            Efficient model for coding and agents

          - `"claude-opus-5-5"`

            Powerful intelligence for coding, knowledge work, and long-running agents

          - `"claude-fable-5-1"`

            Frontier intelligence for ambitious tasks across coding, scientific discovery, and enterprise workflows

          - `"claude-sonnet-5"`

            Efficient model for coding and agents

          - `"claude-fable-5"`

            Next generation of intelligence for the hardest knowledge work and coding problems

          - `"claude-opus-5"`

            Powerful intelligence for long-running agents and coding

          - `"claude-opus-4-8"`

            Powerful intelligence for long-running agents and coding

          - `"claude-opus-4-7"`

            Powerful intelligence for long-running agents and coding

          - `"claude-opus-4-6"`

            Powerful intelligence for long-running agents and coding

          - `"claude-sonnet-4-6"`

            Best combination of speed and intelligence

          - `"claude-haiku-4-5"`

          - `"claude-haiku-4-5-20251001"`

          - `"claude-opus-4-5"`

            **Deprecated**: Will reach end-of-life on January 22, 2027. Please migrate to claude-opus-5-5. Visit https://docs.anthropic.com/en/docs/resources/model-deprecations for more information.

            Powerful intelligence for long-running agents and coding

          - `"claude-opus-4-5-20251101"`

            **Deprecated**: Will reach end-of-life on January 22, 2027. Please migrate to claude-opus-5-5. Visit https://docs.anthropic.com/en/docs/resources/model-deprecations for more information.

            Powerful intelligence for long-running agents and coding

          - `string`

        - `effort: optional BetaManagedAgentsEffortLow or BetaManagedAgentsEffortMedium or BetaManagedAgentsEffortHigh or 2 more`

          How hard Claude works on each inference call. One of `low`, `medium`, `high`, `xhigh`, `max`. Always present; resolved to the per-model default at save time when not supplied.

          - `BetaManagedAgentsEffortLow object`

            Low effort. Favors latency over reasoning depth.

            - `type: "low"`

          - `BetaManagedAgentsEffortMedium object`

            Medium effort. Balances latency and reasoning depth.

            - `type: "medium"`

          - `BetaManagedAgentsEffortHigh object`

            High effort. Favors reasoning depth.

            - `type: "high"`

          - `BetaManagedAgentsEffortXHigh object`

            Extra-high effort. Not all models accept this level.

            - `type: "xhigh"`

          - `BetaManagedAgentsEffortMax object`

            Maximum effort. Favors reasoning depth over latency.

            - `type: "max"`

        - `inference_geo: optional string`

          Geographic region for model inference. When unset, requests fall through to the workspace's default_inference_geo.

        - `speed: optional "standard" or "fast"`

          Inference speed mode. `fast` provides significantly faster output token generation at premium pricing. Defaults to `standard`. Not all models support `fast`; invalid combinations are rejected at create time.

          - `"standard"`

          - `"fast"`

      - `name: string`

        Human-readable name of the agent.

      - `skills: array of BetaManagedAgentsSandboxSkill`

        Folders of skills available to the agent, with `{session_id}` filled in.

        - `BetaManagedAgentsSandboxPathSkill object`

          A folder in the session's sandbox that contains skills, as returned in API responses.

          - `type: "sandbox_path"`

          - `path: string`

            Absolute path of the folder.

        - `BetaManagedAgentsS3MountSkill object`

          An S3 folder that contains skills, as returned in API responses.

          - `type: "s3_mount"`

          - `mount_path: string`

            Where the folder is mounted in the sandbox.

          - `region: string`

            AWS Region of the bucket.

          - `s3_uri: string`

            The S3 folder, with exactly one trailing `/`. `{session_id}` is returned as written.

      - `system: string or null`

        System prompt. Null if unset.

      - `tools: array of BetaManagedAgentsBedrockAgentTool`

        Tool configurations available to the agent.

        - `BetaManagedAgentsAgentToolset20260401 object`

          - `type: "agent_toolset_20260401"`

          - `configs: array of BetaManagedAgentsAgentToolConfig`

            - `BetaManagedAgentsBashToolConfig object`

              Configuration for the bash tool.

              - `type: "bash"`

              - `enabled: boolean`

              - `name: "bash"`

              - `permission_policy: BetaManagedAgentsAlwaysAllowPolicy or BetaManagedAgentsAlwaysAskPolicy or BetaManagedAgentsAutoPolicy`

                Permission policy for tool execution.

                - `BetaManagedAgentsAlwaysAllowPolicy object`

                  Tool calls are automatically approved without user confirmation.

                  - `type: "always_allow"`

                - `BetaManagedAgentsAlwaysAskPolicy object`

                  Tool calls require user confirmation before execution.

                  - `type: "always_ask"`

                - `BetaManagedAgentsAutoPolicy object`

                  The server decides each tool call individually: it judges, from the tool, its input, and the session content so far, whether the call is safe to execute or high-risk, and evaluates it to allow when judged safe and to deny when judged high-risk. A call the server cannot reach a judgement on evaluates to ask, or for some causes to deny, for example when the organization is out of credits or has reached a spend limit.

                  - `type: "auto"`

            - `BetaManagedAgentsEditToolConfig object`

              Configuration for the edit tool.

              - `type: "edit"`

              - `enabled: boolean`

              - `name: "edit"`

              - `permission_policy: BetaManagedAgentsAlwaysAllowPolicy or BetaManagedAgentsAlwaysAskPolicy or BetaManagedAgentsAutoPolicy`

                Permission policy for tool execution.

                - `BetaManagedAgentsAlwaysAllowPolicy object`

                  Tool calls are automatically approved without user confirmation.

                - `BetaManagedAgentsAlwaysAskPolicy object`

                  Tool calls require user confirmation before execution.

                - `BetaManagedAgentsAutoPolicy object`

                  The server decides each tool call individually: it judges, from the tool, its input, and the session content so far, whether the call is safe to execute or high-risk, and evaluates it to allow when judged safe and to deny when judged high-risk. A call the server cannot reach a judgement on evaluates to ask, or for some causes to deny, for example when the organization is out of credits or has reached a spend limit.

            - `BetaManagedAgentsReadToolConfig object`

              Configuration for the read tool.

              - `type: "read"`

              - `enabled: boolean`

              - `name: "read"`

              - `permission_policy: BetaManagedAgentsAlwaysAllowPolicy or BetaManagedAgentsAlwaysAskPolicy or BetaManagedAgentsAutoPolicy`

                Permission policy for tool execution.

                - `BetaManagedAgentsAlwaysAllowPolicy object`

                  Tool calls are automatically approved without user confirmation.

                - `BetaManagedAgentsAlwaysAskPolicy object`

                  Tool calls require user confirmation before execution.

                - `BetaManagedAgentsAutoPolicy object`

                  The server decides each tool call individually: it judges, from the tool, its input, and the session content so far, whether the call is safe to execute or high-risk, and evaluates it to allow when judged safe and to deny when judged high-risk. A call the server cannot reach a judgement on evaluates to ask, or for some causes to deny, for example when the organization is out of credits or has reached a spend limit.

            - `BetaManagedAgentsWriteToolConfig object`

              Configuration for the write tool.

              - `type: "write"`

              - `enabled: boolean`

              - `name: "write"`

              - `permission_policy: BetaManagedAgentsAlwaysAllowPolicy or BetaManagedAgentsAlwaysAskPolicy or BetaManagedAgentsAutoPolicy`

                Permission policy for tool execution.

                - `BetaManagedAgentsAlwaysAllowPolicy object`

                  Tool calls are automatically approved without user confirmation.

                - `BetaManagedAgentsAlwaysAskPolicy object`

                  Tool calls require user confirmation before execution.

                - `BetaManagedAgentsAutoPolicy object`

                  The server decides each tool call individually: it judges, from the tool, its input, and the session content so far, whether the call is safe to execute or high-risk, and evaluates it to allow when judged safe and to deny when judged high-risk. A call the server cannot reach a judgement on evaluates to ask, or for some causes to deny, for example when the organization is out of credits or has reached a spend limit.

            - `BetaManagedAgentsGlobToolConfig object`

              Configuration for the glob tool.

              - `type: "glob"`

              - `enabled: boolean`

              - `name: "glob"`

              - `permission_policy: BetaManagedAgentsAlwaysAllowPolicy or BetaManagedAgentsAlwaysAskPolicy or BetaManagedAgentsAutoPolicy`

                Permission policy for tool execution.

                - `BetaManagedAgentsAlwaysAllowPolicy object`

                  Tool calls are automatically approved without user confirmation.

                - `BetaManagedAgentsAlwaysAskPolicy object`

                  Tool calls require user confirmation before execution.

                - `BetaManagedAgentsAutoPolicy object`

                  The server decides each tool call individually: it judges, from the tool, its input, and the session content so far, whether the call is safe to execute or high-risk, and evaluates it to allow when judged safe and to deny when judged high-risk. A call the server cannot reach a judgement on evaluates to ask, or for some causes to deny, for example when the organization is out of credits or has reached a spend limit.

            - `BetaManagedAgentsGrepToolConfig object`

              Configuration for the grep tool.

              - `type: "grep"`

              - `enabled: boolean`

              - `name: "grep"`

              - `permission_policy: BetaManagedAgentsAlwaysAllowPolicy or BetaManagedAgentsAlwaysAskPolicy or BetaManagedAgentsAutoPolicy`

                Permission policy for tool execution.

                - `BetaManagedAgentsAlwaysAllowPolicy object`

                  Tool calls are automatically approved without user confirmation.

                - `BetaManagedAgentsAlwaysAskPolicy object`

                  Tool calls require user confirmation before execution.

                - `BetaManagedAgentsAutoPolicy object`

                  The server decides each tool call individually: it judges, from the tool, its input, and the session content so far, whether the call is safe to execute or high-risk, and evaluates it to allow when judged safe and to deny when judged high-risk. A call the server cannot reach a judgement on evaluates to ask, or for some causes to deny, for example when the organization is out of credits or has reached a spend limit.

            - `BetaManagedAgentsWebFetchToolConfig object`

              Configuration for the web_fetch tool.

              - `type: "web_fetch"`

              - `enabled: boolean`

              - `name: "web_fetch"`

              - `permission_policy: BetaManagedAgentsAlwaysAllowPolicy or BetaManagedAgentsAlwaysAskPolicy or BetaManagedAgentsAutoPolicy`

                Permission policy for tool execution.

                - `BetaManagedAgentsAlwaysAllowPolicy object`

                  Tool calls are automatically approved without user confirmation.

                - `BetaManagedAgentsAlwaysAskPolicy object`

                  Tool calls require user confirmation before execution.

                - `BetaManagedAgentsAutoPolicy object`

                  The server decides each tool call individually: it judges, from the tool, its input, and the session content so far, whether the call is safe to execute or high-risk, and evaluates it to allow when judged safe and to deny when judged high-risk. A call the server cannot reach a judgement on evaluates to ask, or for some causes to deny, for example when the organization is out of credits or has reached a spend limit.

              - `url_sources: BetaManagedAgentsWebFetchURLSources or null`

                Which sources contribute URLs the tool may fetch, always in the object form. Null when not set, which allows every source.

                - `client_tool_results: BetaManagedAgentsWebFetchURLSourceToolFilter or null`

                  Which custom tools' results contribute URLs that may be fetched. Null when not set, which allows every custom tool's results.

                  - `BetaManagedAgentsWebFetchURLSourceAll object`

                    Every URL from this source may be fetched. This is the default.

                    - `type: "all"`

                  - `BetaManagedAgentsWebFetchURLSourceNone object`

                    This source contributes no URLs that may be fetched.

                    - `type: "none"`

                  - `BetaManagedAgentsWebFetchURLSourceOnly object`

                    Only the named tools' results contribute URLs that may be fetched.

                    - `type: "only"`

                    - `tools: array of BetaManagedAgentsWebFetchURLSourceToolReference`

                      The tools whose results contribute. Between 1 and 128 entries, each with a different name. An empty list is rejected; use "none" to allow no tool's results.

                      - `type: "tool_reference"`

                        Must be "tool_reference".

                      - `name: string`

                        Name of the tool. Compared exactly, so upper and lower case letters are different.

                        minLength: 1, maxLength: 128

                  - `BetaManagedAgentsWebFetchURLSourceExcept object`

                    Every tool's results contribute URLs that may be fetched, except the named tools' results.

                    - `type: "except"`

                    - `tools: array of BetaManagedAgentsWebFetchURLSourceToolReference`

                      The tools whose results do not contribute. Between 1 and 128 entries, each with a different name. An empty list is rejected; use "all" to leave out no tool's results.

                      - `type: "tool_reference"`

                        Must be "tool_reference".

                      - `name: string`

                        Name of the tool. Compared exactly, so upper and lower case letters are different.

                        minLength: 1, maxLength: 128

                - `server_tool_results: BetaManagedAgentsWebFetchURLSourceToolFilter or null`

                  Which of the web_search and web_fetch tools' results contribute URLs that may be fetched. Null when not set, which allows both.

                - `user_input: BetaManagedAgentsWebFetchURLSourceUserInput or null`

                  Whether URLs in the text of user messages may be fetched. Null when not set, which allows them.

                  - `BetaManagedAgentsWebFetchURLSourceAll object`

                    Every URL from this source may be fetched. This is the default.

                  - `BetaManagedAgentsWebFetchURLSourceNone object`

                    This source contributes no URLs that may be fetched.

              - `allowed_domains: optional array of string`

              - `blocked_domains: optional array of string`

              - `max_content_tokens: optional number or null`

                format: int32

            - `BetaManagedAgentsWebSearchToolConfig object`

              Configuration for the web_search tool.

              - `type: "web_search"`

              - `enabled: boolean`

              - `name: "web_search"`

              - `permission_policy: BetaManagedAgentsAlwaysAllowPolicy or BetaManagedAgentsAlwaysAskPolicy or BetaManagedAgentsAutoPolicy`

                Permission policy for tool execution.

                - `BetaManagedAgentsAlwaysAllowPolicy object`

                  Tool calls are automatically approved without user confirmation.

                - `BetaManagedAgentsAlwaysAskPolicy object`

                  Tool calls require user confirmation before execution.

                - `BetaManagedAgentsAutoPolicy object`

                  The server decides each tool call individually: it judges, from the tool, its input, and the session content so far, whether the call is safe to execute or high-risk, and evaluates it to allow when judged safe and to deny when judged high-risk. A call the server cannot reach a judgement on evaluates to ask, or for some causes to deny, for example when the organization is out of credits or has reached a spend limit.

              - `allowed_domains: optional array of string`

              - `blocked_domains: optional array of string`

              - `user_location: optional BetaManagedAgentsUserLocation or null`

                Approximate user location for search result localization.

                - `type: "approximate"`

                  Location precision. Only "approximate" is supported.

                - `city: optional string or null`

                  City name.

                  minLength: 1, maxLength: 255

                - `country: optional string or null`

                  Two-letter ISO 3166-1 country code, uppercase.

                  pattern: ^[A-Z]{2}$

                - `region: optional string or null`

                  Region or state name.

                  minLength: 1, maxLength: 255

                - `timezone: optional string or null`

                  IANA timezone identifier, e.g. "America/Los_Angeles".

                  minLength: 1, maxLength: 255

          - `default_config: BetaManagedAgentsAgentToolsetDefaultConfig`

            Resolved default configuration for agent tools.

            - `enabled: boolean`

            - `permission_policy: BetaManagedAgentsAlwaysAllowPolicy or BetaManagedAgentsAlwaysAskPolicy or BetaManagedAgentsAutoPolicy`

              Permission policy for tool execution.

              - `BetaManagedAgentsAlwaysAllowPolicy object`

                Tool calls are automatically approved without user confirmation.

              - `BetaManagedAgentsAlwaysAskPolicy object`

                Tool calls require user confirmation before execution.

              - `BetaManagedAgentsAutoPolicy object`

                The server decides each tool call individually: it judges, from the tool, its input, and the session content so far, whether the call is safe to execute or high-risk, and evaluates it to allow when judged safe and to deny when judged high-risk. A call the server cannot reach a judgement on evaluates to ask, or for some causes to deny, for example when the organization is out of credits or has reached a spend limit.

        - `BetaManagedAgentsMCPToolset object`

          - `type: "mcp_toolset"`

          - `configs: array of BetaManagedAgentsMCPToolConfig`

            - `enabled: boolean`

            - `name: string`

            - `permission_policy: BetaManagedAgentsAlwaysAllowPolicy or BetaManagedAgentsAlwaysAskPolicy or BetaManagedAgentsAutoPolicy`

              Permission policy for tool execution.

              - `BetaManagedAgentsAlwaysAllowPolicy object`

                Tool calls are automatically approved without user confirmation.

              - `BetaManagedAgentsAlwaysAskPolicy object`

                Tool calls require user confirmation before execution.

              - `BetaManagedAgentsAutoPolicy object`

                The server decides each tool call individually: it judges, from the tool, its input, and the session content so far, whether the call is safe to execute or high-risk, and evaluates it to allow when judged safe and to deny when judged high-risk. A call the server cannot reach a judgement on evaluates to ask, or for some causes to deny, for example when the organization is out of credits or has reached a spend limit.

          - `default_config: BetaManagedAgentsMCPToolsetDefaultConfig`

            Resolved default configuration for all tools from an MCP server.

            - `enabled: boolean`

            - `permission_policy: BetaManagedAgentsAlwaysAllowPolicy or BetaManagedAgentsAlwaysAskPolicy or BetaManagedAgentsAutoPolicy`

              Permission policy for tool execution.

              - `BetaManagedAgentsAlwaysAllowPolicy object`

                Tool calls are automatically approved without user confirmation.

              - `BetaManagedAgentsAlwaysAskPolicy object`

                Tool calls require user confirmation before execution.

              - `BetaManagedAgentsAutoPolicy object`

                The server decides each tool call individually: it judges, from the tool, its input, and the session content so far, whether the call is safe to execute or high-risk, and evaluates it to allow when judged safe and to deny when judged high-risk. A call the server cannot reach a judgement on evaluates to ask, or for some causes to deny, for example when the organization is out of credits or has reached a spend limit.

          - `mcp_server_name: string`

        - `BetaManagedAgentsCustomTool object`

          A custom tool as returned in API responses.

          - `type: "custom"`

          - `description: string`

          - `input_schema: BetaManagedAgentsCustomToolInputSchema`

            JSON Schema for custom tool input parameters.

            - `type: "object"`

            - `properties: optional map[unknown] or null`

            - `required: optional array of string or null`

          - `name: string`

          - `permission_policy: optional BetaManagedAgentsAlwaysAllowPolicy or BetaManagedAgentsAlwaysAskPolicy or BetaManagedAgentsAutoPolicy`

            Permission policy for this tool. Can be absent when none was set, which means always_allow.

            - `BetaManagedAgentsAlwaysAllowPolicy object`

              Tool calls are automatically approved without user confirmation.

            - `BetaManagedAgentsAlwaysAskPolicy object`

              Tool calls require user confirmation before execution.

            - `BetaManagedAgentsAutoPolicy object`

              The server decides each tool call individually: it judges, from the tool, its input, and the session content so far, whether the call is safe to execute or high-risk, and evaluates it to allow when judged safe and to deny when judged high-risk. A call the server cannot reach a judgement on evaluates to ask, or for some causes to deny, for example when the organization is out of credits or has reached a spend limit.

        - `BetaManagedAgentsMemoryToolset20261030 object`

          The memory toolset of an agent, with every default filled in.

          - `type: "memory_toolset_20261030"`

          - `configs: array of BetaManagedAgentsMemoryToolConfig`

            The entries the request sent, in its order. Empty if it sent none.

            - `type: BetaManagedAgentsMemoryToolName`

              The same value as `name`.

              - `"memory_list"`

              - `"memory_read"`

              - `"memory_search"`

              - `"memory_write"`

              - `"memory_str_replace"`

              - `"memory_append"`

              - `"memory_delete"`

            - `enabled: boolean`

            - `name: BetaManagedAgentsMemoryToolName`

              Memory tool identifier. `memory_list`, `memory_read` and `memory_search` read. `memory_write`, `memory_str_replace`, `memory_append` and `memory_delete` write.

            - `permission_policy: BetaManagedAgentsAlwaysAllowPolicy or BetaManagedAgentsAlwaysAskPolicy or BetaManagedAgentsAutoPolicy`

              Permission policy for tool execution.

              - `BetaManagedAgentsAlwaysAllowPolicy object`

                Tool calls are automatically approved without user confirmation.

              - `BetaManagedAgentsAlwaysAskPolicy object`

                Tool calls require user confirmation before execution.

              - `BetaManagedAgentsAutoPolicy object`

                The server decides each tool call individually: it judges, from the tool, its input, and the session content so far, whether the call is safe to execute or high-risk, and evaluates it to allow when judged safe and to deny when judged high-risk. A call the server cannot reach a judgement on evaluates to ask, or for some causes to deny, for example when the organization is out of credits or has reached a spend limit.

          - `default_config: BetaManagedAgentsAgentToolsetDefaultConfig`

            Resolved default configuration for agent tools.

      - `version: number`

        Version of the agent the snapshot was taken from.

        format: int32

  - `archived_at: string or null`

    When the thread was archived. Null if not archived.

    format: date-time

  - `created_at: string`

    When the thread was created.

    format: date-time

  - `parent_thread_id: string or null`

    Parent thread that spawned this thread. Null for the primary thread.

    pattern: ^sthr_(local_)?01[1-9A-HJ-NP-Za-km-z]{22}$

  - `session_id: string`

    The session this thread belongs to.

  - `stats: BetaManagedAgentsSessionThreadStats or null`

    Timing statistics for this thread. Null until the thread first runs.

    - `active_seconds: optional number`

      Cumulative time in seconds the thread spent actively running. Excludes idle time.

      format: double

    - `duration_seconds: optional number`

      Elapsed time since thread creation in seconds. For archived threads, frozen at the final update.

      format: double

    - `startup_seconds: optional number`

      Time in seconds for the thread to begin running. Zero for child threads, which start immediately.

      format: double

  - `status: BetaManagedAgentsSessionThreadStatus`

    Current execution status of the thread.

    - `"running"`

    - `"idle"`

    - `"rescheduling"`

    - `"terminated"`

  - `updated_at: string`

    When the thread was last updated.

    format: date-time

  - `usage: BetaManagedAgentsSessionThreadUsage or null`

    Cumulative token usage for this thread. Null until the thread first runs.

    - `active_seconds: optional number`

      Cumulative time in seconds this thread spent in running status. Equal to `stats.active_seconds`; surfaced here so a thread's usage carries every quantity its cost is priced on.

      format: double

    - `cache_creation: optional BetaManagedAgentsCacheCreationUsage`

      Tokens used to create prompt cache entries, broken down by cache TTL.

      - `ephemeral_1h_input_tokens: optional number`

        Tokens used to create 1-hour ephemeral cache entries.

        format: int64

      - `ephemeral_5m_input_tokens: optional number`

        Tokens used to create 5-minute ephemeral cache entries.

        format: int64

    - `cache_read_input_tokens: optional number`

      Total tokens read from prompt cache.

      format: int64

    - `input_tokens: optional number`

      Total input tokens consumed across all turns.

      format: int64

    - `list_cost: optional BetaMonetaryAmount or null`

      Cumulative list cost of this thread across all turns, priced at public list rates. Absent until cost tracking is available for the thread. Each figure is rounded to the nearest cent independently and the session's aggregate `usage.list_cost` additionally includes session runtime, so per-thread costs do not sum exactly to the session figure; the session figure is authoritative and is what a budget is enforced against.

      - `amount: string`

        Amount in minor units of the currency, as an integer decimal string with no leading zeros: "2500" is $25.00 and "50" is fifty cents. A string rather than a number so no float rounding is ever applied.

        maxLength: 19, pattern: ^(0|[1-9]\d*)$

      - `currency: BetaCurrency`

        Uppercase ISO-4217 currency code. `USD` is the only currency currently supported; the accepted set is closed and grows only when a new currency is priced.

    - `output_tokens: optional number`

      Total output tokens generated across all turns.

      format: int64

    - `server_tool_use: optional BetaManagedAgentsServerToolUsage or null`

      Cumulative server-executed tool usage across all turns of this thread. Absent until server-tool tracking is available for the thread.

      - `web_fetch_requests: optional number`

        Number of server-executed web fetch requests.

        format: int32

      - `web_search_requests: optional number`

        Number of server-executed web search requests.

        format: int32

### Beta Managed Agents Bedrock Session Thread Agent Entry

- `BetaManagedAgentsBedrockSessionThreadAgentEntry = BetaManagedAgentsBedrockSessionThreadAgent`

  The resolved agent a `session_thread` runs.

  - `BetaManagedAgentsBedrockSessionThreadAgent object`

    Resolved `agent` definition for a single `session_thread` on Amazon Bedrock. Snapshot of the agent at thread creation time. The multiagent roster is not repeated here; read it from the session's `agent`.

    - `type: "agent"`

    - `id: string`

      Unique identifier of the agent.

    - `description: string or null`

      Description of what the agent does. Null if unset.

    - `mcp_servers: array of BetaManagedAgentsGatewayMCPServer`

      MCP servers the agent connects to.

      - `BetaManagedAgentsAWSAgentCoreGatewayMCPServer object`

        MCP server connection through an Amazon Bedrock AgentCore gateway as returned in API responses.

        - `type: "aws_agentcore_gateway"`

        - `gateway_arn: string`

          ARN of the gateway.

        - `name: string`

          Unique name of this server, referenced by mcp_toolset configurations.

    - `model: BetaManagedAgentsModelConfig`

      Model the agent uses.

      - `id: BetaManagedAgentsModel`

        The model that will power your agent.

        See [models](https://docs.anthropic.com/en/docs/models-overview) for additional details and options.

        - `"claude-opus-5-6"`

          Powerful intelligence for coding, knowledge work, and long-running agents

        - `"claude-sonnet-5-6"`

          Efficient model for coding and agents

        - `"claude-fable-5-2"`

          Built for the most ambitious work in coding, enterprise workflows, and the sciences

        - `"claude-haiku-5-5"`

          Fastest model for high-volume, real-time tasks

        - `"claude-sonnet-5-5"`

          Efficient model for coding and agents

        - `"claude-opus-5-5"`

          Powerful intelligence for coding, knowledge work, and long-running agents

        - `"claude-fable-5-1"`

          Frontier intelligence for ambitious tasks across coding, scientific discovery, and enterprise workflows

        - `"claude-sonnet-5"`

          Efficient model for coding and agents

        - `"claude-fable-5"`

          Next generation of intelligence for the hardest knowledge work and coding problems

        - `"claude-opus-5"`

          Powerful intelligence for long-running agents and coding

        - `"claude-opus-4-8"`

          Powerful intelligence for long-running agents and coding

        - `"claude-opus-4-7"`

          Powerful intelligence for long-running agents and coding

        - `"claude-opus-4-6"`

          Powerful intelligence for long-running agents and coding

        - `"claude-sonnet-4-6"`

          Best combination of speed and intelligence

        - `"claude-haiku-4-5"`

        - `"claude-haiku-4-5-20251001"`

        - `"claude-opus-4-5"`

          **Deprecated**: Will reach end-of-life on January 22, 2027. Please migrate to claude-opus-5-5. Visit https://docs.anthropic.com/en/docs/resources/model-deprecations for more information.

          Powerful intelligence for long-running agents and coding

        - `"claude-opus-4-5-20251101"`

          **Deprecated**: Will reach end-of-life on January 22, 2027. Please migrate to claude-opus-5-5. Visit https://docs.anthropic.com/en/docs/resources/model-deprecations for more information.

          Powerful intelligence for long-running agents and coding

        - `string`

      - `effort: optional BetaManagedAgentsEffortLow or BetaManagedAgentsEffortMedium or BetaManagedAgentsEffortHigh or 2 more`

        How hard Claude works on each inference call. One of `low`, `medium`, `high`, `xhigh`, `max`. Always present; resolved to the per-model default at save time when not supplied.

        - `BetaManagedAgentsEffortLow object`

          Low effort. Favors latency over reasoning depth.

          - `type: "low"`

        - `BetaManagedAgentsEffortMedium object`

          Medium effort. Balances latency and reasoning depth.

          - `type: "medium"`

        - `BetaManagedAgentsEffortHigh object`

          High effort. Favors reasoning depth.

          - `type: "high"`

        - `BetaManagedAgentsEffortXHigh object`

          Extra-high effort. Not all models accept this level.

          - `type: "xhigh"`

        - `BetaManagedAgentsEffortMax object`

          Maximum effort. Favors reasoning depth over latency.

          - `type: "max"`

      - `inference_geo: optional string`

        Geographic region for model inference. When unset, requests fall through to the workspace's default_inference_geo.

      - `speed: optional "standard" or "fast"`

        Inference speed mode. `fast` provides significantly faster output token generation at premium pricing. Defaults to `standard`. Not all models support `fast`; invalid combinations are rejected at create time.

        - `"standard"`

        - `"fast"`

    - `name: string`

      Human-readable name of the agent.

    - `skills: array of BetaManagedAgentsSandboxSkill`

      Folders of skills available to the agent, with `{session_id}` filled in.

      - `BetaManagedAgentsSandboxPathSkill object`

        A folder in the session's sandbox that contains skills, as returned in API responses.

        - `type: "sandbox_path"`

        - `path: string`

          Absolute path of the folder.

      - `BetaManagedAgentsS3MountSkill object`

        An S3 folder that contains skills, as returned in API responses.

        - `type: "s3_mount"`

        - `mount_path: string`

          Where the folder is mounted in the sandbox.

        - `region: string`

          AWS Region of the bucket.

        - `s3_uri: string`

          The S3 folder, with exactly one trailing `/`. `{session_id}` is returned as written.

    - `system: string or null`

      System prompt. Null if unset.

    - `tools: array of BetaManagedAgentsBedrockAgentTool`

      Tool configurations available to the agent.

      - `BetaManagedAgentsAgentToolset20260401 object`

        - `type: "agent_toolset_20260401"`

        - `configs: array of BetaManagedAgentsAgentToolConfig`

          - `BetaManagedAgentsBashToolConfig object`

            Configuration for the bash tool.

            - `type: "bash"`

            - `enabled: boolean`

            - `name: "bash"`

            - `permission_policy: BetaManagedAgentsAlwaysAllowPolicy or BetaManagedAgentsAlwaysAskPolicy or BetaManagedAgentsAutoPolicy`

              Permission policy for tool execution.

              - `BetaManagedAgentsAlwaysAllowPolicy object`

                Tool calls are automatically approved without user confirmation.

                - `type: "always_allow"`

              - `BetaManagedAgentsAlwaysAskPolicy object`

                Tool calls require user confirmation before execution.

                - `type: "always_ask"`

              - `BetaManagedAgentsAutoPolicy object`

                The server decides each tool call individually: it judges, from the tool, its input, and the session content so far, whether the call is safe to execute or high-risk, and evaluates it to allow when judged safe and to deny when judged high-risk. A call the server cannot reach a judgement on evaluates to ask, or for some causes to deny, for example when the organization is out of credits or has reached a spend limit.

                - `type: "auto"`

          - `BetaManagedAgentsEditToolConfig object`

            Configuration for the edit tool.

            - `type: "edit"`

            - `enabled: boolean`

            - `name: "edit"`

            - `permission_policy: BetaManagedAgentsAlwaysAllowPolicy or BetaManagedAgentsAlwaysAskPolicy or BetaManagedAgentsAutoPolicy`

              Permission policy for tool execution.

              - `BetaManagedAgentsAlwaysAllowPolicy object`

                Tool calls are automatically approved without user confirmation.

              - `BetaManagedAgentsAlwaysAskPolicy object`

                Tool calls require user confirmation before execution.

              - `BetaManagedAgentsAutoPolicy object`

                The server decides each tool call individually: it judges, from the tool, its input, and the session content so far, whether the call is safe to execute or high-risk, and evaluates it to allow when judged safe and to deny when judged high-risk. A call the server cannot reach a judgement on evaluates to ask, or for some causes to deny, for example when the organization is out of credits or has reached a spend limit.

          - `BetaManagedAgentsReadToolConfig object`

            Configuration for the read tool.

            - `type: "read"`

            - `enabled: boolean`

            - `name: "read"`

            - `permission_policy: BetaManagedAgentsAlwaysAllowPolicy or BetaManagedAgentsAlwaysAskPolicy or BetaManagedAgentsAutoPolicy`

              Permission policy for tool execution.

              - `BetaManagedAgentsAlwaysAllowPolicy object`

                Tool calls are automatically approved without user confirmation.

              - `BetaManagedAgentsAlwaysAskPolicy object`

                Tool calls require user confirmation before execution.

              - `BetaManagedAgentsAutoPolicy object`

                The server decides each tool call individually: it judges, from the tool, its input, and the session content so far, whether the call is safe to execute or high-risk, and evaluates it to allow when judged safe and to deny when judged high-risk. A call the server cannot reach a judgement on evaluates to ask, or for some causes to deny, for example when the organization is out of credits or has reached a spend limit.

          - `BetaManagedAgentsWriteToolConfig object`

            Configuration for the write tool.

            - `type: "write"`

            - `enabled: boolean`

            - `name: "write"`

            - `permission_policy: BetaManagedAgentsAlwaysAllowPolicy or BetaManagedAgentsAlwaysAskPolicy or BetaManagedAgentsAutoPolicy`

              Permission policy for tool execution.

              - `BetaManagedAgentsAlwaysAllowPolicy object`

                Tool calls are automatically approved without user confirmation.

              - `BetaManagedAgentsAlwaysAskPolicy object`

                Tool calls require user confirmation before execution.

              - `BetaManagedAgentsAutoPolicy object`

                The server decides each tool call individually: it judges, from the tool, its input, and the session content so far, whether the call is safe to execute or high-risk, and evaluates it to allow when judged safe and to deny when judged high-risk. A call the server cannot reach a judgement on evaluates to ask, or for some causes to deny, for example when the organization is out of credits or has reached a spend limit.

          - `BetaManagedAgentsGlobToolConfig object`

            Configuration for the glob tool.

            - `type: "glob"`

            - `enabled: boolean`

            - `name: "glob"`

            - `permission_policy: BetaManagedAgentsAlwaysAllowPolicy or BetaManagedAgentsAlwaysAskPolicy or BetaManagedAgentsAutoPolicy`

              Permission policy for tool execution.

              - `BetaManagedAgentsAlwaysAllowPolicy object`

                Tool calls are automatically approved without user confirmation.

              - `BetaManagedAgentsAlwaysAskPolicy object`

                Tool calls require user confirmation before execution.

              - `BetaManagedAgentsAutoPolicy object`

                The server decides each tool call individually: it judges, from the tool, its input, and the session content so far, whether the call is safe to execute or high-risk, and evaluates it to allow when judged safe and to deny when judged high-risk. A call the server cannot reach a judgement on evaluates to ask, or for some causes to deny, for example when the organization is out of credits or has reached a spend limit.

          - `BetaManagedAgentsGrepToolConfig object`

            Configuration for the grep tool.

            - `type: "grep"`

            - `enabled: boolean`

            - `name: "grep"`

            - `permission_policy: BetaManagedAgentsAlwaysAllowPolicy or BetaManagedAgentsAlwaysAskPolicy or BetaManagedAgentsAutoPolicy`

              Permission policy for tool execution.

              - `BetaManagedAgentsAlwaysAllowPolicy object`

                Tool calls are automatically approved without user confirmation.

              - `BetaManagedAgentsAlwaysAskPolicy object`

                Tool calls require user confirmation before execution.

              - `BetaManagedAgentsAutoPolicy object`

                The server decides each tool call individually: it judges, from the tool, its input, and the session content so far, whether the call is safe to execute or high-risk, and evaluates it to allow when judged safe and to deny when judged high-risk. A call the server cannot reach a judgement on evaluates to ask, or for some causes to deny, for example when the organization is out of credits or has reached a spend limit.

          - `BetaManagedAgentsWebFetchToolConfig object`

            Configuration for the web_fetch tool.

            - `type: "web_fetch"`

            - `enabled: boolean`

            - `name: "web_fetch"`

            - `permission_policy: BetaManagedAgentsAlwaysAllowPolicy or BetaManagedAgentsAlwaysAskPolicy or BetaManagedAgentsAutoPolicy`

              Permission policy for tool execution.

              - `BetaManagedAgentsAlwaysAllowPolicy object`

                Tool calls are automatically approved without user confirmation.

              - `BetaManagedAgentsAlwaysAskPolicy object`

                Tool calls require user confirmation before execution.

              - `BetaManagedAgentsAutoPolicy object`

                The server decides each tool call individually: it judges, from the tool, its input, and the session content so far, whether the call is safe to execute or high-risk, and evaluates it to allow when judged safe and to deny when judged high-risk. A call the server cannot reach a judgement on evaluates to ask, or for some causes to deny, for example when the organization is out of credits or has reached a spend limit.

            - `url_sources: BetaManagedAgentsWebFetchURLSources or null`

              Which sources contribute URLs the tool may fetch, always in the object form. Null when not set, which allows every source.

              - `client_tool_results: BetaManagedAgentsWebFetchURLSourceToolFilter or null`

                Which custom tools' results contribute URLs that may be fetched. Null when not set, which allows every custom tool's results.

                - `BetaManagedAgentsWebFetchURLSourceAll object`

                  Every URL from this source may be fetched. This is the default.

                  - `type: "all"`

                - `BetaManagedAgentsWebFetchURLSourceNone object`

                  This source contributes no URLs that may be fetched.

                  - `type: "none"`

                - `BetaManagedAgentsWebFetchURLSourceOnly object`

                  Only the named tools' results contribute URLs that may be fetched.

                  - `type: "only"`

                  - `tools: array of BetaManagedAgentsWebFetchURLSourceToolReference`

                    The tools whose results contribute. Between 1 and 128 entries, each with a different name. An empty list is rejected; use "none" to allow no tool's results.

                    - `type: "tool_reference"`

                      Must be "tool_reference".

                    - `name: string`

                      Name of the tool. Compared exactly, so upper and lower case letters are different.

                      minLength: 1, maxLength: 128

                - `BetaManagedAgentsWebFetchURLSourceExcept object`

                  Every tool's results contribute URLs that may be fetched, except the named tools' results.

                  - `type: "except"`

                  - `tools: array of BetaManagedAgentsWebFetchURLSourceToolReference`

                    The tools whose results do not contribute. Between 1 and 128 entries, each with a different name. An empty list is rejected; use "all" to leave out no tool's results.

                    - `type: "tool_reference"`

                      Must be "tool_reference".

                    - `name: string`

                      Name of the tool. Compared exactly, so upper and lower case letters are different.

                      minLength: 1, maxLength: 128

              - `server_tool_results: BetaManagedAgentsWebFetchURLSourceToolFilter or null`

                Which of the web_search and web_fetch tools' results contribute URLs that may be fetched. Null when not set, which allows both.

              - `user_input: BetaManagedAgentsWebFetchURLSourceUserInput or null`

                Whether URLs in the text of user messages may be fetched. Null when not set, which allows them.

                - `BetaManagedAgentsWebFetchURLSourceAll object`

                  Every URL from this source may be fetched. This is the default.

                - `BetaManagedAgentsWebFetchURLSourceNone object`

                  This source contributes no URLs that may be fetched.

            - `allowed_domains: optional array of string`

            - `blocked_domains: optional array of string`

            - `max_content_tokens: optional number or null`

              format: int32

          - `BetaManagedAgentsWebSearchToolConfig object`

            Configuration for the web_search tool.

            - `type: "web_search"`

            - `enabled: boolean`

            - `name: "web_search"`

            - `permission_policy: BetaManagedAgentsAlwaysAllowPolicy or BetaManagedAgentsAlwaysAskPolicy or BetaManagedAgentsAutoPolicy`

              Permission policy for tool execution.

              - `BetaManagedAgentsAlwaysAllowPolicy object`

                Tool calls are automatically approved without user confirmation.

              - `BetaManagedAgentsAlwaysAskPolicy object`

                Tool calls require user confirmation before execution.

              - `BetaManagedAgentsAutoPolicy object`

                The server decides each tool call individually: it judges, from the tool, its input, and the session content so far, whether the call is safe to execute or high-risk, and evaluates it to allow when judged safe and to deny when judged high-risk. A call the server cannot reach a judgement on evaluates to ask, or for some causes to deny, for example when the organization is out of credits or has reached a spend limit.

            - `allowed_domains: optional array of string`

            - `blocked_domains: optional array of string`

            - `user_location: optional BetaManagedAgentsUserLocation or null`

              Approximate user location for search result localization.

              - `type: "approximate"`

                Location precision. Only "approximate" is supported.

              - `city: optional string or null`

                City name.

                minLength: 1, maxLength: 255

              - `country: optional string or null`

                Two-letter ISO 3166-1 country code, uppercase.

                pattern: ^[A-Z]{2}$

              - `region: optional string or null`

                Region or state name.

                minLength: 1, maxLength: 255

              - `timezone: optional string or null`

                IANA timezone identifier, e.g. "America/Los_Angeles".

                minLength: 1, maxLength: 255

        - `default_config: BetaManagedAgentsAgentToolsetDefaultConfig`

          Resolved default configuration for agent tools.

          - `enabled: boolean`

          - `permission_policy: BetaManagedAgentsAlwaysAllowPolicy or BetaManagedAgentsAlwaysAskPolicy or BetaManagedAgentsAutoPolicy`

            Permission policy for tool execution.

            - `BetaManagedAgentsAlwaysAllowPolicy object`

              Tool calls are automatically approved without user confirmation.

            - `BetaManagedAgentsAlwaysAskPolicy object`

              Tool calls require user confirmation before execution.

            - `BetaManagedAgentsAutoPolicy object`

              The server decides each tool call individually: it judges, from the tool, its input, and the session content so far, whether the call is safe to execute or high-risk, and evaluates it to allow when judged safe and to deny when judged high-risk. A call the server cannot reach a judgement on evaluates to ask, or for some causes to deny, for example when the organization is out of credits or has reached a spend limit.

      - `BetaManagedAgentsMCPToolset object`

        - `type: "mcp_toolset"`

        - `configs: array of BetaManagedAgentsMCPToolConfig`

          - `enabled: boolean`

          - `name: string`

          - `permission_policy: BetaManagedAgentsAlwaysAllowPolicy or BetaManagedAgentsAlwaysAskPolicy or BetaManagedAgentsAutoPolicy`

            Permission policy for tool execution.

            - `BetaManagedAgentsAlwaysAllowPolicy object`

              Tool calls are automatically approved without user confirmation.

            - `BetaManagedAgentsAlwaysAskPolicy object`

              Tool calls require user confirmation before execution.

            - `BetaManagedAgentsAutoPolicy object`

              The server decides each tool call individually: it judges, from the tool, its input, and the session content so far, whether the call is safe to execute or high-risk, and evaluates it to allow when judged safe and to deny when judged high-risk. A call the server cannot reach a judgement on evaluates to ask, or for some causes to deny, for example when the organization is out of credits or has reached a spend limit.

        - `default_config: BetaManagedAgentsMCPToolsetDefaultConfig`

          Resolved default configuration for all tools from an MCP server.

          - `enabled: boolean`

          - `permission_policy: BetaManagedAgentsAlwaysAllowPolicy or BetaManagedAgentsAlwaysAskPolicy or BetaManagedAgentsAutoPolicy`

            Permission policy for tool execution.

            - `BetaManagedAgentsAlwaysAllowPolicy object`

              Tool calls are automatically approved without user confirmation.

            - `BetaManagedAgentsAlwaysAskPolicy object`

              Tool calls require user confirmation before execution.

            - `BetaManagedAgentsAutoPolicy object`

              The server decides each tool call individually: it judges, from the tool, its input, and the session content so far, whether the call is safe to execute or high-risk, and evaluates it to allow when judged safe and to deny when judged high-risk. A call the server cannot reach a judgement on evaluates to ask, or for some causes to deny, for example when the organization is out of credits or has reached a spend limit.

        - `mcp_server_name: string`

      - `BetaManagedAgentsCustomTool object`

        A custom tool as returned in API responses.

        - `type: "custom"`

        - `description: string`

        - `input_schema: BetaManagedAgentsCustomToolInputSchema`

          JSON Schema for custom tool input parameters.

          - `type: "object"`

          - `properties: optional map[unknown] or null`

          - `required: optional array of string or null`

        - `name: string`

        - `permission_policy: optional BetaManagedAgentsAlwaysAllowPolicy or BetaManagedAgentsAlwaysAskPolicy or BetaManagedAgentsAutoPolicy`

          Permission policy for this tool. Can be absent when none was set, which means always_allow.

          - `BetaManagedAgentsAlwaysAllowPolicy object`

            Tool calls are automatically approved without user confirmation.

          - `BetaManagedAgentsAlwaysAskPolicy object`

            Tool calls require user confirmation before execution.

          - `BetaManagedAgentsAutoPolicy object`

            The server decides each tool call individually: it judges, from the tool, its input, and the session content so far, whether the call is safe to execute or high-risk, and evaluates it to allow when judged safe and to deny when judged high-risk. A call the server cannot reach a judgement on evaluates to ask, or for some causes to deny, for example when the organization is out of credits or has reached a spend limit.

      - `BetaManagedAgentsMemoryToolset20261030 object`

        The memory toolset of an agent, with every default filled in.

        - `type: "memory_toolset_20261030"`

        - `configs: array of BetaManagedAgentsMemoryToolConfig`

          The entries the request sent, in its order. Empty if it sent none.

          - `type: BetaManagedAgentsMemoryToolName`

            The same value as `name`.

            - `"memory_list"`

            - `"memory_read"`

            - `"memory_search"`

            - `"memory_write"`

            - `"memory_str_replace"`

            - `"memory_append"`

            - `"memory_delete"`

          - `enabled: boolean`

          - `name: BetaManagedAgentsMemoryToolName`

            Memory tool identifier. `memory_list`, `memory_read` and `memory_search` read. `memory_write`, `memory_str_replace`, `memory_append` and `memory_delete` write.

          - `permission_policy: BetaManagedAgentsAlwaysAllowPolicy or BetaManagedAgentsAlwaysAskPolicy or BetaManagedAgentsAutoPolicy`

            Permission policy for tool execution.

            - `BetaManagedAgentsAlwaysAllowPolicy object`

              Tool calls are automatically approved without user confirmation.

            - `BetaManagedAgentsAlwaysAskPolicy object`

              Tool calls require user confirmation before execution.

            - `BetaManagedAgentsAutoPolicy object`

              The server decides each tool call individually: it judges, from the tool, its input, and the session content so far, whether the call is safe to execute or high-risk, and evaluates it to allow when judged safe and to deny when judged high-risk. A call the server cannot reach a judgement on evaluates to ask, or for some causes to deny, for example when the organization is out of credits or has reached a spend limit.

        - `default_config: BetaManagedAgentsAgentToolsetDefaultConfig`

          Resolved default configuration for agent tools.

    - `version: number`

      Version of the agent the snapshot was taken from.

      format: int32

### Beta Managed Agents Stream Bedrock Session Thread Events

- `BetaManagedAgentsStreamBedrockSessionThreadEvents = BetaManagedAgentsBedrockUserMessageEvent or BetaManagedAgentsBedrockUserInterruptEvent or BetaManagedAgentsBedrockUserToolConfirmationEvent or 36 more`

  Server-sent event in a single thread's stream.

  - `BetaManagedAgentsBedrockUserMessageEvent object`

    A user message event in the session conversation.

    - `type: "user.message"`

    - `id: string`

      Unique identifier for this event.

      pattern: ^sevt_(local_)?01[1-9A-HJ-NP-Za-km-z]{22}$

    - `content: array of BetaManagedAgentsTextBlock or BetaManagedAgentsImageBlock or BetaManagedAgentsDocumentBlock or BetaManagedAgentsRedactedBlock`

      Array of content blocks comprising the user message.

      - `BetaManagedAgentsTextBlock object`

        Regular text content.

        - `type: "text"`

        - `text: string`

          The text content.

          minLength: 1

      - `BetaManagedAgentsImageBlock object`

        Image content specified directly as base64 data or as a reference via a URL.

        - `type: "image"`

        - `source: BetaManagedAgentsBase64ImageSource or BetaManagedAgentsURLImageSource or BetaManagedAgentsFileImageSource`

          The source of the image data.

          - `BetaManagedAgentsBase64ImageSource object`

            Base64-encoded image data.

            - `type: "base64"`

            - `data: string`

              Base64-encoded image data.

              minLength: 1

            - `media_type: string`

              MIME type of the image (e.g., "image/png", "image/jpeg", "image/gif", "image/webp").

              minLength: 1

          - `BetaManagedAgentsURLImageSource object`

            Image referenced by URL.

            - `type: "url"`

            - `url: string`

              URL of the image to fetch.

              minLength: 1

          - `BetaManagedAgentsFileImageSource object`

            Image referenced by file ID.

            - `type: "file"`

            - `file_id: string`

              ID of a previously uploaded file.

              minLength: 1

      - `BetaManagedAgentsDocumentBlock object`

        Document content, either specified directly as base64 data, as text, or as a reference via a URL.

        - `type: "document"`

        - `source: BetaManagedAgentsBase64DocumentSource or BetaManagedAgentsPlainTextDocumentSource or BetaManagedAgentsURLDocumentSource or BetaManagedAgentsFileDocumentSource`

          The source of the document data.

          - `BetaManagedAgentsBase64DocumentSource object`

            Base64-encoded document data.

            - `type: "base64"`

            - `data: string`

              Base64-encoded document data.

              minLength: 1

            - `media_type: string`

              MIME type of the document (e.g., "application/pdf").

              minLength: 1

          - `BetaManagedAgentsPlainTextDocumentSource object`

            Plain text document content.

            - `type: "text"`

            - `data: string`

              The plain text content.

              minLength: 1

            - `media_type: "text/plain"`

              MIME type of the text content. Must be "text/plain".

          - `BetaManagedAgentsURLDocumentSource object`

            Document referenced by URL.

            - `type: "url"`

            - `url: string`

              URL of the document to fetch.

              minLength: 1

          - `BetaManagedAgentsFileDocumentSource object`

            Document referenced by file ID.

            - `type: "file"`

            - `file_id: string`

              ID of a previously uploaded file.

              minLength: 1

        - `context: optional string or null`

          Additional context about the document for the model.

        - `title: optional string or null`

          The title of the document.

      - `BetaManagedAgentsRedactedBlock object`

        Placeholder for content withheld by Anthropic model policy.

        - `type: "redacted"`

    - `sent_by: BetaManagedAgentsCallerIdentity or null`

      The caller that sent this event. Null when no sender was recorded.

      - `BetaManagedAgentsPersonActor object`

        A person who signed in through an identity provider.

        - `type: "person_actor"`

        - `issuer: string`

          The person's identity provider.

          maxLength: 512

        - `subject: string`

          The person's subject at that identity provider.

          maxLength: 1024

      - `BetaManagedAgentsRoleActor object`

        An IAM role.

        - `type: "role_actor"`

        - `arn: string`

          The IAM role's ARN.

          maxLength: 768

        - `role_id: string`

          The IAM role's unique ID.

          maxLength: 128

      - `BetaManagedAgentsIAMUserActor object`

        An IAM user.

        - `type: "iam_user_actor"`

        - `arn: string`

          The IAM user's ARN at the time of the request. Renaming the user changes its ARN and not its ID.

          maxLength: 768

        - `iam_user_id: string`

          The IAM user's unique ID.

          maxLength: 128

      - `BetaManagedAgentsRootUserActor object`

        The root user of an AWS account.

        - `type: "root_user_actor"`

        - `arn: string`

          The root user's ARN.

          maxLength: 768

    - `processed_at: optional string`

      Timestamp when the agent finished processing this message. Omitted while the event is queued.

      format: date-time

  - `BetaManagedAgentsBedrockUserInterruptEvent object`

    An interrupt event that pauses agent execution and returns control to the user.

    - `type: "user.interrupt"`

    - `id: string`

      Unique identifier for this event.

      pattern: ^sevt_(local_)?01[1-9A-HJ-NP-Za-km-z]{22}$

    - `sent_by: BetaManagedAgentsCallerIdentity or null`

      The caller that sent this event. Null when no sender was recorded.

    - `processed_at: optional string`

      Timestamp when the interrupt was processed. Omitted while the event is queued.

      format: date-time

    - `session_thread_id: optional string`

      If absent, interrupts every non-archived thread in a multiagent session (or the primary alone in a single-agent session). If present, interrupts only the named thread.

      pattern: ^sthr_(local_)?01[1-9A-HJ-NP-Za-km-z]{22}$

  - `BetaManagedAgentsBedrockUserToolConfirmationEvent object`

    A tool confirmation event that approves or denies a pending tool execution.

    - `type: "user.tool_confirmation"`

    - `id: string`

      Unique identifier for this event.

      pattern: ^sevt_(local_)?01[1-9A-HJ-NP-Za-km-z]{22}$

    - `result: "allow" or "deny"`

      The confirmation result: 'allow' or 'deny'.

      - `"allow"`

      - `"deny"`

    - `sent_by: BetaManagedAgentsCallerIdentity or null`

      The caller that sent this event. Null when no sender was recorded.

    - `tool_use_id: string`

      The id of the `agent.tool_use`, `agent.mcp_tool_use` or `agent.custom_tool_use` event this confirmation answers. That event has `evaluated_permission` `ask`. A `session.status_idle` event's `stop_reason.event_ids` field can also list the id, but that event can come much later, or never.

      pattern: ^(sevt_|toolu_)[A-Za-z0-9_-]+$

    - `deny_message: optional string`

      Message providing context for a 'deny' decision.

    - `processed_at: optional string`

      Timestamp when the confirmation was processed. Omitted while the event is queued.

      format: date-time

    - `session_thread_id: optional string`

      Set by the server to the subagent thread this confirmation was routed to. Omitted when it was routed to the primary thread.

      pattern: ^sthr_(local_)?01[1-9A-HJ-NP-Za-km-z]{22}$

  - `BetaManagedAgentsBedrockUserCustomToolResultEvent object`

    Event sent by the client providing the result of a custom tool execution.

    - `type: "user.custom_tool_result"`

    - `id: string`

      Unique identifier for this event.

      pattern: ^sevt_(local_)?01[1-9A-HJ-NP-Za-km-z]{22}$

    - `custom_tool_use_id: string`

      The id of the `agent.custom_tool_use` event this result corresponds to. A `session.status_idle` event's `stop_reason.event_ids` field can also list the id, but that event can come much later, or never.

    - `sent_by: BetaManagedAgentsCallerIdentity or null`

      The caller that sent this event. Null when no sender was recorded.

    - `content: optional array of BetaManagedAgentsTextBlock or BetaManagedAgentsImageBlock or BetaManagedAgentsDocumentBlock or BetaManagedAgentsSearchResultBlock`

      The result content returned by the tool.

      - `BetaManagedAgentsTextBlock object`

        Regular text content.

      - `BetaManagedAgentsImageBlock object`

        Image content specified directly as base64 data or as a reference via a URL.

      - `BetaManagedAgentsDocumentBlock object`

        Document content, either specified directly as base64 data, as text, or as a reference via a URL.

      - `BetaManagedAgentsSearchResultBlock object`

        A block containing a web search result.

        - `type: "search_result"`

        - `citations: BetaManagedAgentsSearchResultCitations`

          Citation settings for this search result.

          - `enabled: boolean`

            Whether citations are enabled for this search result.

        - `content: array of BetaManagedAgentsSearchResultContent`

          Array of text content blocks from the search result.

          - `type: "text"`

          - `text: string`

            The text content.

            minLength: 1

        - `source: string`

          The URL source of the search result.

          minLength: 1

        - `title: string`

          The title of the search result.

          minLength: 1

    - `is_error: optional boolean`

      Whether the tool execution resulted in an error.

    - `processed_at: optional string`

      Timestamp when this result was processed. Omitted while the event is queued.

      format: date-time

    - `session_thread_id: optional string`

      Set by the server to the subagent thread this result was routed to. Omitted when it was routed to the primary thread.

      pattern: ^sthr_(local_)?01[1-9A-HJ-NP-Za-km-z]{22}$

  - `BetaManagedAgentsBedrockUserDefineOutcomeEvent object`

    A stored `user.define_outcome` event. It holds the server-generated `outcome_id` that the `span.outcome_evaluation_*` events reference. Amazon Bedrock does not support outcomes: a request that sends this event fails with a 400 error. When the error has details, `error.details.error_code` is `feature_unsupported_on_platform`.

    - `type: "user.define_outcome"`

    - `id: string`

      Unique identifier for this event.

      pattern: ^sevt_(local_)?01[1-9A-HJ-NP-Za-km-z]{22}$

    - `description: string`

      What the agent should produce. Copied from the input event.

    - `max_iterations: number or null`

      Evaluate-then-revise cycles before giving up. Null when the input event set none.

      format: int32

    - `outcome_id: string`

      Server-generated `outc_` ID for this outcome. Referenced by `span.outcome_evaluation_*` events and the session's `outcome_evaluations` list.

      pattern: ^outc_(local_)?01[1-9A-HJ-NP-Za-km-z]{22}$

    - `processed_at: string`

      The arrival time while the outcome waits, then the time the server processed the event.

      format: date-time

    - `rubric: BetaManagedAgentsFileRubric or BetaManagedAgentsTextRubric`

      How to grade the outcome.

      - `BetaManagedAgentsFileRubric object`

        Rubric referenced by a file uploaded via the Files API.

        - `type: "file"`

        - `file_id: string`

          ID of the rubric file.

      - `BetaManagedAgentsTextRubric object`

        Rubric content provided inline as text.

        - `type: "text"`

        - `content: string`

          Rubric content. Plain text or markdown — the grader treats it as freeform text.

    - `sent_by: BetaManagedAgentsCallerIdentity or null`

      The caller that sent this event. Null when no sender was recorded.

  - `BetaManagedAgentsUserToolResultEvent object`

    Event sent by the client providing the result of an agent-toolset tool execution. Only valid on `self_hosted` environments, where sandbox-routed tools are executed by the client rather than the server.

    - `type: "user.tool_result"`

    - `id: string`

      Unique identifier for this event.

    - `tool_use_id: string`

      The id of the `agent.tool_use` event this result corresponds to, which can be found in the last `session.status_idle` [event's](https://platform.claude.com/docs/en/api/beta/sessions/events/list?sdk=http#beta_managed_agents_session_requires_action.event_ids) `stop_reason.event_ids` field. If the session has `async_tools` enabled, the session may never enter the idle state, so watch for `agent.tool_use` events and not session status. Run a call only if its `evaluated_permission` is `allow`, or after a `user.tool_confirmation` allows it.

    - `content: optional array of BetaManagedAgentsTextBlock or BetaManagedAgentsImageBlock or BetaManagedAgentsDocumentBlock or BetaManagedAgentsSearchResultBlock`

      The result content returned by the tool.

      - `BetaManagedAgentsTextBlock object`

        Regular text content.

      - `BetaManagedAgentsImageBlock object`

        Image content specified directly as base64 data or as a reference via a URL.

      - `BetaManagedAgentsDocumentBlock object`

        Document content, either specified directly as base64 data, as text, or as a reference via a URL.

      - `BetaManagedAgentsSearchResultBlock object`

        A block containing a web search result.

    - `is_error: optional boolean or null`

      Whether the tool execution resulted in an error.

    - `processed_at: optional string or null`

      Timestamp when this result was processed.

      format: date-time

    - `session_thread_id: optional string or null`

      Set by the server to the subagent thread this result was routed to. Omitted when it was routed to the primary thread.

  - `BetaManagedAgentsBedrockSystemMessageEvent object`

    A mid-conversation system message event. Carries system-role content that is appended to the session as a `role: "system"` turn.

    - `type: "system.message"`

    - `id: string`

      Unique identifier for this event.

      pattern: ^sevt_(local_)?01[1-9A-HJ-NP-Za-km-z]{22}$

    - `content: array of BetaManagedAgentsSystemContentBlock`

      System content blocks. Text-only.

      - `type: "text"`

      - `text: string`

        The text content.

        minLength: 1

    - `sent_by: BetaManagedAgentsCallerIdentity or null`

      The caller that sent this event. Null when no sender was recorded.

    - `processed_at: optional string`

      Timestamp when this system message was processed. Omitted while the event is queued.

      format: date-time

  - `BetaManagedAgentsAgentCustomToolUseEvent object`

    Event emitted when the agent calls a custom tool. When `evaluated_permission` is present, act on it as soon as this event arrives, without waiting for `session.status_idle`: on `allow`, run the tool and send `user.custom_tool_result`; on `ask`, send `user.tool_confirmation`; on `deny`, do not run the tool. The session stays `running` while it has other work to do, so an idle event for this call can come much later, or never. When `evaluated_permission` is absent, no decision is shown and the server may have refused the call: run it only once a `session.status_idle` lists its id in `stop_reason.event_ids`, even if that takes a long time or never happens. In either case, the server can close a call before the client answers it, for example at an interrupt: a result for this event's id that the client did not send then appears on the thread that made the call. The call is then over: do not start the tool, stop it if it is running, and send nothing more for this id.

    - `type: "agent.custom_tool_use"`

    - `id: string`

      Unique identifier for this event.

    - `input: map[unknown]`

      Input parameters for the tool call.

    - `name: string`

      Name of the custom tool being called.

    - `processed_at: string`

      Timestamp when this tool use was processed.

      format: date-time

    - `evaluated_permission: optional BetaManagedAgentsAgentEvaluatedPermission`

      The server's permission decision for this call. allow: the call waits for the client to run the tool and send `user.custom_tool_result`. ask: the call waits for a `user.tool_confirmation` naming this event's id; if the client allows the call, it then runs the tool and sends `user.custom_tool_result` for the same id, and no new `agent.custom_tool_use` event comes for it. deny: the call is not for the client to run; the server closes it with an error result itself, and any result the client sends for this id has no effect. Can be absent, for example on events recorded before custom tools carried a permission policy. An absent value is not a decision, and the server may have refused the call: run such a call only once a `session.status_idle` lists its id in `stop_reason.event_ids`. If `evaluated_permission` is present, do not wait for an idle event.

      - `"allow"`

      - `"ask"`

      - `"deny"`

    - `evaluation: optional BetaManagedAgentsAgentToolEvaluation`

      Which resolved permission_policy produced evaluated_permission: always_allow, always_ask, or auto (with the server's per-invocation judgement). Absent when evaluated_permission is absent, and when the server refused the call before any policy applied (for example, the tool was removed from the session); such a refusal has evaluated_permission deny.

      - `BetaManagedAgentsAgentToolEvaluationAlwaysAllow object`

        The resolved permission_policy was always_allow; accompanies evaluated_permission "allow".

        - `type: "always_allow"`

      - `BetaManagedAgentsAgentToolEvaluationAlwaysAsk object`

        The resolved permission_policy was always_ask; accompanies evaluated_permission "ask".

        - `type: "always_ask"`

      - `BetaManagedAgentsAgentToolEvaluationAuto object`

        The resolved permission_policy was auto: the server judged this invocation individually.

        - `type: "auto"`

        - `evaluated_permission: BetaManagedAgentsAgentAutoEvaluatedPermission`

          The server's judgement for this invocation.

          - `BetaManagedAgentsAgentAutoEvaluatedPermissionAllow object`

            The server judged the invocation safe to execute without client approval.

            - `type: "allow"`

          - `BetaManagedAgentsAgentAutoEvaluatedPermissionAsk object`

            The server reached no judgement; the invocation is held for client approval.

            - `type: "ask"`

            - `reason_code: string`

              The judgement's grounds in registry-bound terms, for client branching and audit rather than end-user display. Open registry; currently "indeterminate" (no judgement was reached). Clients must tolerate values outside this set.

              maxLength: 64

          - `BetaManagedAgentsAgentAutoEvaluatedPermissionDeny object`

            The server judged the invocation high-risk, or reached no judgement and did not hold it for client approval (for example, because the organization is out of credits or has reached a spend limit): it is not executed, and an error tool result is appended in its place.

            - `type: "deny"`

            - `reason_code: string`

              The judgement's grounds in registry-bound terms. Open registry; currently "high_risk" (judged high-risk; the call does not run) and "indeterminate" (no judgement was reached; the call does not run). Clients must tolerate values outside this set.

              maxLength: 64

    - `session_thread_id: optional string or null`

      When set, this event was cross-posted from a subagent's thread to surface its custom tool use on the primary thread's stream. Empty on the thread's own events. Informational only: the server routes the matching `user.custom_tool_result` by `custom_tool_use_id`, so clients do not send it back.

  - `BetaManagedAgentsAgentMessageEvent object`

    An agent response event in the session conversation.

    - `type: "agent.message"`

    - `id: string`

      Unique identifier for this event.

    - `content: array of BetaManagedAgentsTextBlock or BetaManagedAgentsRedactedBlock`

      Array of text blocks comprising the agent response.

      - `BetaManagedAgentsTextBlock object`

        Regular text content.

      - `BetaManagedAgentsRedactedBlock object`

        Placeholder for content withheld by Anthropic model policy.

    - `processed_at: string`

      Timestamp when this response was generated.

      format: date-time

  - `BetaManagedAgentsAgentThinkingEvent object`

    Indicates the agent is making forward progress via extended thinking. A progress signal, not a content carrier.

    - `type: "agent.thinking"`

    - `id: string`

      Unique identifier for this event.

    - `processed_at: string`

      Timestamp when this thinking was produced.

      format: date-time

  - `BetaManagedAgentsAgentMCPToolUseEvent object`

    Event emitted when the agent invokes a tool provided by an MCP server.

    - `type: "agent.mcp_tool_use"`

    - `id: string`

      Unique identifier for this event.

    - `input: map[unknown]`

      Input parameters for the tool call.

    - `mcp_server_name: string`

      Name of the MCP server providing the tool.

    - `name: string`

      Name of the MCP tool being used.

    - `processed_at: string`

      Timestamp when this event was processed.

      format: date-time

    - `evaluated_permission: optional BetaManagedAgentsAgentEvaluatedPermission`

      The evaluated permission policy for this tool invocation.

    - `evaluation: optional BetaManagedAgentsAgentToolEvaluation`

      Which resolved permission_policy produced evaluated_permission: always_allow, always_ask, or auto (with the server's per-invocation judgement). Absent only when the server refused the call before any policy applied (for example, the named tool is not enabled in the session); such a refusal has evaluated_permission deny. An event recorded before this field existed reads as the arm its evaluated_permission implies (always_allow for allow, always_ask for ask).

    - `session_thread_id: optional string or null`

      When set, this event was cross-posted from a subagent's thread to surface its permission request on the primary thread's stream. Empty on the thread's own events. Informational only: the server routes the matching `user.tool_confirmation` by `tool_use_id`, so clients do not send it back.

  - `BetaManagedAgentsBedrockAgentMCPToolResultEvent object`

    Event representing the result of an MCP tool execution.

    - `type: "agent.mcp_tool_result"`

    - `id: string`

      Unique identifier for this event.

      pattern: ^sevt_(local_)?01[1-9A-HJ-NP-Za-km-z]{22}$

    - `content: array of BetaManagedAgentsTextBlock or BetaManagedAgentsImageBlock or BetaManagedAgentsDocumentBlock or BetaManagedAgentsSearchResultBlock`

      The result content returned by the tool.

      - `BetaManagedAgentsTextBlock object`

        Regular text content.

      - `BetaManagedAgentsImageBlock object`

        Image content specified directly as base64 data or as a reference via a URL.

      - `BetaManagedAgentsDocumentBlock object`

        Document content, either specified directly as base64 data, as text, or as a reference via a URL.

      - `BetaManagedAgentsSearchResultBlock object`

        A block containing a web search result.

    - `is_error: boolean`

      Whether the tool execution resulted in an error.

    - `mcp_tool_use_id: string`

      The id of the `agent.mcp_tool_use` event this result corresponds to.

      pattern: ^sevt_(local_)?01[1-9A-HJ-NP-Za-km-z]{22}$

    - `processed_at: string or null`

      Timestamp when this event was processed. Null while the result is queued.

      format: date-time

  - `BetaManagedAgentsAgentToolUseEvent object`

    Event emitted when the agent invokes a built-in agent tool.

    - `type: "agent.tool_use"`

    - `id: string`

      Unique identifier for this event.

    - `input: map[unknown]`

      Input parameters for the tool call.

    - `name: string`

      Name of the agent tool being used.

    - `processed_at: string`

      Timestamp when this event was processed.

      format: date-time

    - `evaluated_permission: optional BetaManagedAgentsAgentEvaluatedPermission`

      The evaluated permission policy for this tool invocation.

    - `evaluation: optional BetaManagedAgentsAgentToolEvaluation`

      Which resolved permission_policy produced evaluated_permission: always_allow, always_ask, or auto (with the server's per-invocation judgement). Absent only when the server refused the call before any policy applied (for example, the named tool is not enabled in the session); such a refusal has evaluated_permission deny. An event recorded before this field existed reads as the arm its evaluated_permission implies (always_allow for allow, always_ask for ask).

    - `session_thread_id: optional string or null`

      When set, this event was cross-posted from a subagent's thread to surface its permission request on the primary thread's stream. Empty on the thread's own events. Informational only: the server routes the matching `user.tool_confirmation` or `user.tool_result` by `tool_use_id`, so clients do not send it back.

  - `BetaManagedAgentsBedrockAgentToolResultEvent object`

    The result of a tool call that the service ran or ended itself, such as a memory tool call, or a built-in tool call that was interrupted or denied. A call that goes to the sandbox normally gets a `user.tool_result` event instead, even when the sandbox does not start or stops answering. Clients cannot send either event.

    - `type: "agent.tool_result"`

    - `id: string`

      Unique identifier for this event.

      pattern: ^sevt_(local_)?01[1-9A-HJ-NP-Za-km-z]{22}$

    - `content: array of BetaManagedAgentsTextBlock or BetaManagedAgentsImageBlock or BetaManagedAgentsDocumentBlock or BetaManagedAgentsSearchResultBlock`

      The result content returned by the tool.

      - `BetaManagedAgentsTextBlock object`

        Regular text content.

      - `BetaManagedAgentsImageBlock object`

        Image content specified directly as base64 data or as a reference via a URL.

      - `BetaManagedAgentsDocumentBlock object`

        Document content, either specified directly as base64 data, as text, or as a reference via a URL.

      - `BetaManagedAgentsSearchResultBlock object`

        A block containing a web search result.

    - `is_error: boolean`

      Whether the tool execution resulted in an error.

    - `processed_at: string or null`

      Timestamp when this event was processed. Null while the result is queued.

      format: date-time

    - `tool_use_id: string`

      The id of the `agent.tool_use` event this result corresponds to.

      pattern: ^sevt_(local_)?01[1-9A-HJ-NP-Za-km-z]{22}$

  - `BetaManagedAgentsAgentThreadMessageReceivedEvent object`

    Delivery event written to the target thread's input stream when an agent-to-agent message arrives.

    - `type: "agent.thread_message_received"`

    - `id: string`

      Unique identifier for this event.

    - `content: array of BetaManagedAgentsTextBlock or BetaManagedAgentsImageBlock or BetaManagedAgentsDocumentBlock or BetaManagedAgentsRedactedBlock`

      Message content blocks.

      - `BetaManagedAgentsTextBlock object`

        Regular text content.

      - `BetaManagedAgentsImageBlock object`

        Image content specified directly as base64 data or as a reference via a URL.

      - `BetaManagedAgentsDocumentBlock object`

        Document content, either specified directly as base64 data, as text, or as a reference via a URL.

      - `BetaManagedAgentsRedactedBlock object`

        Placeholder for content withheld by Anthropic model policy.

    - `from_session_thread_id: string`

      Public `sthr_` ID of the thread that sent the message.

    - `processed_at: string`

      Timestamp when the message was received.

      format: date-time

    - `from_agent_name: optional string or null`

      Name of the callable agent this message came from. Absent when received from the primary agent.

  - `BetaManagedAgentsAgentThreadMessageSentEvent object`

    Observability event emitted to the sender's output stream when an agent-to-agent message is sent.

    - `type: "agent.thread_message_sent"`

    - `id: string`

      Unique identifier for this event.

    - `content: array of BetaManagedAgentsTextBlock or BetaManagedAgentsImageBlock or BetaManagedAgentsDocumentBlock or BetaManagedAgentsRedactedBlock`

      Message content blocks.

      - `BetaManagedAgentsTextBlock object`

        Regular text content.

      - `BetaManagedAgentsImageBlock object`

        Image content specified directly as base64 data or as a reference via a URL.

      - `BetaManagedAgentsDocumentBlock object`

        Document content, either specified directly as base64 data, as text, or as a reference via a URL.

      - `BetaManagedAgentsRedactedBlock object`

        Placeholder for content withheld by Anthropic model policy.

    - `processed_at: string`

      Timestamp when the message was sent.

      format: date-time

    - `to_session_thread_id: string`

      Public `sthr_` ID of the thread the message was sent to.

    - `to_agent_name: optional string or null`

      Name of the callable agent this message was sent to. Absent when sent to the primary agent.

  - `BetaManagedAgentsAgentThreadContextCompactedEvent object`

    Indicates that context compaction (summarization) occurred during the session.

    - `type: "agent.thread_context_compacted"`

    - `id: string`

      Unique identifier for this event.

    - `processed_at: string`

      Timestamp when compaction was processed.

      format: date-time

  - `BetaManagedAgentsBedrockSessionErrorEvent object`

    An error event indicating a problem occurred during session execution.

    - `type: "session.error"`

    - `id: string`

      Unique identifier for this event.

      pattern: ^sevt_(local_)?01[1-9A-HJ-NP-Za-km-z]{22}$

    - `error: BetaManagedAgentsUnknownErrorObject or BetaManagedAgentsModelOverloadedErrorObject or BetaManagedAgentsModelRateLimitedErrorObject or 11 more`

      - `BetaManagedAgentsUnknownErrorObject object`

        An unknown or unexpected error occurred during session execution. A fallback variant; clients that don't recognize a new error code can match on `retry_status` and `message` alone.

        - `type: "unknown_error"`

        - `message: string`

          Human-readable error description.

        - `retry_status: BetaManagedAgentsRetryStatusRetrying or BetaManagedAgentsRetryStatusExhausted or BetaManagedAgentsRetryStatusTerminal`

          What the client should do next.

          - `BetaManagedAgentsRetryStatusRetrying object`

            The server is retrying automatically. Client should wait; the same error type may fire again as retrying, then once as exhausted when the retry budget runs out.

            - `type: "retrying"`

          - `BetaManagedAgentsRetryStatusExhausted object`

            This turn is dead and the session returns to idle. Client may send a new prompt. User messages that the agent has not yet read stay queued for a later turn. If the session has `async_tools` enabled, it can stay `running` with no time limit. The client can send a new prompt before it goes idle, which can end open tool calls. It can also go idle with `requires_action` if a tool call still waits on the client.

            - `type: "exhausted"`

          - `BetaManagedAgentsRetryStatusTerminal object`

            The session encountered a terminal error and will transition to `terminated` state.

            - `type: "terminal"`

      - `BetaManagedAgentsModelOverloadedErrorObject object`

        The model is currently overloaded. Emitted after automatic retries are exhausted.

        - `type: "model_overloaded_error"`

        - `message: string`

          Human-readable error description.

        - `retry_status: BetaManagedAgentsRetryStatusRetrying or BetaManagedAgentsRetryStatusExhausted or BetaManagedAgentsRetryStatusTerminal`

          What the client should do next.

          - `BetaManagedAgentsRetryStatusRetrying object`

            The server is retrying automatically. Client should wait; the same error type may fire again as retrying, then once as exhausted when the retry budget runs out.

          - `BetaManagedAgentsRetryStatusExhausted object`

            This turn is dead and the session returns to idle. Client may send a new prompt. User messages that the agent has not yet read stay queued for a later turn. If the session has `async_tools` enabled, it can stay `running` with no time limit. The client can send a new prompt before it goes idle, which can end open tool calls. It can also go idle with `requires_action` if a tool call still waits on the client.

          - `BetaManagedAgentsRetryStatusTerminal object`

            The session encountered a terminal error and will transition to `terminated` state.

      - `BetaManagedAgentsModelRateLimitedErrorObject object`

        The model request was rate-limited.

        - `type: "model_rate_limited_error"`

        - `message: string`

          Human-readable error description.

        - `retry_status: BetaManagedAgentsRetryStatusRetrying or BetaManagedAgentsRetryStatusExhausted or BetaManagedAgentsRetryStatusTerminal`

          What the client should do next.

          - `BetaManagedAgentsRetryStatusRetrying object`

            The server is retrying automatically. Client should wait; the same error type may fire again as retrying, then once as exhausted when the retry budget runs out.

          - `BetaManagedAgentsRetryStatusExhausted object`

            This turn is dead and the session returns to idle. Client may send a new prompt. User messages that the agent has not yet read stay queued for a later turn. If the session has `async_tools` enabled, it can stay `running` with no time limit. The client can send a new prompt before it goes idle, which can end open tool calls. It can also go idle with `requires_action` if a tool call still waits on the client.

          - `BetaManagedAgentsRetryStatusTerminal object`

            The session encountered a terminal error and will transition to `terminated` state.

      - `BetaManagedAgentsModelRequestFailedErrorObject object`

        A model request failed for a reason other than overload or rate-limiting.

        - `type: "model_request_failed_error"`

        - `message: string`

          Human-readable error description.

        - `retry_status: BetaManagedAgentsRetryStatusRetrying or BetaManagedAgentsRetryStatusExhausted or BetaManagedAgentsRetryStatusTerminal`

          What the client should do next.

          - `BetaManagedAgentsRetryStatusRetrying object`

            The server is retrying automatically. Client should wait; the same error type may fire again as retrying, then once as exhausted when the retry budget runs out.

          - `BetaManagedAgentsRetryStatusExhausted object`

            This turn is dead and the session returns to idle. Client may send a new prompt. User messages that the agent has not yet read stay queued for a later turn. If the session has `async_tools` enabled, it can stay `running` with no time limit. The client can send a new prompt before it goes idle, which can end open tool calls. It can also go idle with `requires_action` if a tool call still waits on the client.

          - `BetaManagedAgentsRetryStatusTerminal object`

            The session encountered a terminal error and will transition to `terminated` state.

      - `BetaManagedAgentsMCPConnectionFailedErrorObject object`

        Failed to connect to an MCP server.

        - `type: "mcp_connection_failed_error"`

        - `mcp_server_name: string`

          Name of the MCP server that failed to connect.

        - `message: string`

          Human-readable error description.

        - `retry_status: BetaManagedAgentsRetryStatusRetrying or BetaManagedAgentsRetryStatusExhausted or BetaManagedAgentsRetryStatusTerminal`

          What the client should do next.

          - `BetaManagedAgentsRetryStatusRetrying object`

            The server is retrying automatically. Client should wait; the same error type may fire again as retrying, then once as exhausted when the retry budget runs out.

          - `BetaManagedAgentsRetryStatusExhausted object`

            This turn is dead and the session returns to idle. Client may send a new prompt. User messages that the agent has not yet read stay queued for a later turn. If the session has `async_tools` enabled, it can stay `running` with no time limit. The client can send a new prompt before it goes idle, which can end open tool calls. It can also go idle with `requires_action` if a tool call still waits on the client.

          - `BetaManagedAgentsRetryStatusTerminal object`

            The session encountered a terminal error and will transition to `terminated` state.

      - `BetaManagedAgentsMCPAuthenticationFailedErrorObject object`

        Authentication to an MCP server failed.

        - `type: "mcp_authentication_failed_error"`

        - `mcp_server_name: string`

          Name of the MCP server that failed authentication.

        - `message: string`

          Human-readable error description.

        - `retry_status: BetaManagedAgentsRetryStatusRetrying or BetaManagedAgentsRetryStatusExhausted or BetaManagedAgentsRetryStatusTerminal`

          What the client should do next.

          - `BetaManagedAgentsRetryStatusRetrying object`

            The server is retrying automatically. Client should wait; the same error type may fire again as retrying, then once as exhausted when the retry budget runs out.

          - `BetaManagedAgentsRetryStatusExhausted object`

            This turn is dead and the session returns to idle. Client may send a new prompt. User messages that the agent has not yet read stay queued for a later turn. If the session has `async_tools` enabled, it can stay `running` with no time limit. The client can send a new prompt before it goes idle, which can end open tool calls. It can also go idle with `requires_action` if a tool call still waits on the client.

          - `BetaManagedAgentsRetryStatusTerminal object`

            The session encountered a terminal error and will transition to `terminated` state.

      - `BetaManagedAgentsToolUseLimitReachedErrorObject object`

        The turn stopped at one of two limits on tool use, not because a request failed. One limit is on tool-use rounds (one model response that calls tools, plus running those tools, is one round). The other is on model responses in a row that each request a single tool call and are cut off by the model's output or context limit before the call is complete. None of those calls runs. `message` states the limit that applied. The thread goes idle with `stop_reason: retries_exhausted` (a child thread then terminates); the next `user.message` starts a new turn. If the session has `async_tools` enabled, the thread can stay `running` first. It can also go idle with `requires_action`, without terminating, if a tool call still waits on the client.

        - `type: "tool_use_limit_reached_error"`

        - `message: string`

          Human-readable error description.

        - `retry_status: BetaManagedAgentsRetryStatusRetrying or BetaManagedAgentsRetryStatusExhausted or BetaManagedAgentsRetryStatusTerminal`

          What the client should do next.

          - `BetaManagedAgentsRetryStatusRetrying object`

            The server is retrying automatically. Client should wait; the same error type may fire again as retrying, then once as exhausted when the retry budget runs out.

          - `BetaManagedAgentsRetryStatusExhausted object`

            This turn is dead and the session returns to idle. Client may send a new prompt. User messages that the agent has not yet read stay queued for a later turn. If the session has `async_tools` enabled, it can stay `running` with no time limit. The client can send a new prompt before it goes idle, which can end open tool calls. It can also go idle with `requires_action` if a tool call still waits on the client.

          - `BetaManagedAgentsRetryStatusTerminal object`

            The session encountered a terminal error and will transition to `terminated` state.

      - `BetaManagedAgentsCompactionLimitReachedErrorObject object`

        The turn stopped because the context was compacted the maximum number of times in a row without the model producing a message or a tool call, not because a request failed. The thread goes idle with `stop_reason: retries_exhausted` (a child thread then terminates); the next `user.message` starts a new turn. If the session has `async_tools` enabled, the thread can stay `running` first. It can also go idle with `requires_action`, without terminating, if a tool call still waits on the client.

        - `type: "compaction_limit_reached_error"`

        - `message: string`

          Human-readable error description.

        - `retry_status: BetaManagedAgentsRetryStatusRetrying or BetaManagedAgentsRetryStatusExhausted or BetaManagedAgentsRetryStatusTerminal`

          What the client should do next.

          - `BetaManagedAgentsRetryStatusRetrying object`

            The server is retrying automatically. Client should wait; the same error type may fire again as retrying, then once as exhausted when the retry budget runs out.

          - `BetaManagedAgentsRetryStatusExhausted object`

            This turn is dead and the session returns to idle. Client may send a new prompt. User messages that the agent has not yet read stay queued for a later turn. If the session has `async_tools` enabled, it can stay `running` with no time limit. The client can send a new prompt before it goes idle, which can end open tool calls. It can also go idle with `requires_action` if a tool call still waits on the client.

          - `BetaManagedAgentsRetryStatusTerminal object`

            The session encountered a terminal error and will transition to `terminated` state.

      - `BetaManagedAgentsS3AccessDeniedErrorObject object`

        S3 refused the sandbox's execution role, or the bucket does not belong to the account that created the session. No tool runs in the sandbox until it starts successfully.

        - `type: "s3_access_denied_error"`

        - `message: string`

          Human-readable error description.

        - `path: string or null`

          The `mount_path` of the entry that failed. Null when it could not be identified.

        - `retry_status: BetaManagedAgentsRetryStatusRetrying or BetaManagedAgentsRetryStatusExhausted or BetaManagedAgentsRetryStatusTerminal`

          What the client should do next. Always `exhausted`. Fix the cause before trying again. This error can end a running turn with the stop reason `retries_exhausted`. To retry, send a new message, which tries the mounts and copies again. Messages the session already accepted are kept, so do not send them again. If the session is already idle, it keeps its stop reason, and no `session.status_idle` event follows.

          - `BetaManagedAgentsRetryStatusRetrying object`

            The server is retrying automatically. Client should wait; the same error type may fire again as retrying, then once as exhausted when the retry budget runs out.

          - `BetaManagedAgentsRetryStatusExhausted object`

            This turn is dead and the session returns to idle. Client may send a new prompt. User messages that the agent has not yet read stay queued for a later turn. If the session has `async_tools` enabled, it can stay `running` with no time limit. The client can send a new prompt before it goes idle, which can end open tool calls. It can also go idle with `requires_action` if a tool call still waits on the client.

          - `BetaManagedAgentsRetryStatusTerminal object`

            The session encountered a terminal error and will transition to `terminated` state.

      - `BetaManagedAgentsS3NotFoundErrorObject object`

        The bucket of a mount, or the object of a copy, does not exist. No tool runs in the sandbox until it starts successfully.

        - `type: "s3_not_found_error"`

        - `message: string`

          Human-readable error description.

        - `path: string or null`

          The `mount_path` of the entry that failed. Null when it could not be identified.

        - `retry_status: BetaManagedAgentsRetryStatusRetrying or BetaManagedAgentsRetryStatusExhausted or BetaManagedAgentsRetryStatusTerminal`

          What the client should do next. Always `exhausted`. Fix the cause before trying again. This error can end a running turn with the stop reason `retries_exhausted`. To retry, send a new message, which tries the mounts and copies again. Messages the session already accepted are kept, so do not send them again. If the session is already idle, it keeps its stop reason, and no `session.status_idle` event follows.

          - `BetaManagedAgentsRetryStatusRetrying object`

            The server is retrying automatically. Client should wait; the same error type may fire again as retrying, then once as exhausted when the retry budget runs out.

          - `BetaManagedAgentsRetryStatusExhausted object`

            This turn is dead and the session returns to idle. Client may send a new prompt. User messages that the agent has not yet read stay queued for a later turn. If the session has `async_tools` enabled, it can stay `running` with no time limit. The client can send a new prompt before it goes idle, which can end open tool calls. It can also go idle with `requires_action` if a tool call still waits on the client.

          - `BetaManagedAgentsRetryStatusTerminal object`

            The session encountered a terminal error and will transition to `terminated` state.

      - `BetaManagedAgentsS3MountErrorObject object`

        A mount failed, and no more specific error type describes the cause. It can also be sent, with a null `path`, when the sandbox is not ready in time. No tool runs in the sandbox until it starts successfully.

        - `type: "s3_mount_error"`

        - `message: string`

          Human-readable error description.

        - `path: string or null`

          The `mount_path` of the entry that failed. Null when it could not be identified.

        - `retry_status: BetaManagedAgentsRetryStatusRetrying or BetaManagedAgentsRetryStatusExhausted or BetaManagedAgentsRetryStatusTerminal`

          What the client should do next. Always `exhausted`. Fix the cause, if there is one, before trying again. This error can end a running turn with the stop reason `retries_exhausted`. To retry, send a new message, which tries the mounts and copies again. Messages the session already accepted are kept, so do not send them again. If the session is already idle, it keeps its stop reason, and no `session.status_idle` event follows. If the sandbox stopped while a tool call was running and the retry fails too, create a new session.

          - `BetaManagedAgentsRetryStatusRetrying object`

            The server is retrying automatically. Client should wait; the same error type may fire again as retrying, then once as exhausted when the retry budget runs out.

          - `BetaManagedAgentsRetryStatusExhausted object`

            This turn is dead and the session returns to idle. Client may send a new prompt. User messages that the agent has not yet read stay queued for a later turn. If the session has `async_tools` enabled, it can stay `running` with no time limit. The client can send a new prompt before it goes idle, which can end open tool calls. It can also go idle with `requires_action` if a tool call still waits on the client.

          - `BetaManagedAgentsRetryStatusTerminal object`

            The session encountered a terminal error and will transition to `terminated` state.

      - `BetaManagedAgentsS3CopyErrorObject object`

        A copy failed, and no more specific error type describes the cause. An object over the `s3_object` size limits is one such cause. No tool runs in the sandbox until it starts successfully.

        - `type: "s3_copy_error"`

        - `message: string`

          Human-readable error description.

        - `path: string or null`

          The `mount_path` of the entry that failed. Null when it could not be identified.

        - `retry_status: BetaManagedAgentsRetryStatusRetrying or BetaManagedAgentsRetryStatusExhausted or BetaManagedAgentsRetryStatusTerminal`

          What the client should do next. Always `exhausted`. Fix the cause before trying again. This error can end a running turn with the stop reason `retries_exhausted`. To retry, send a new message, which tries the mounts and copies again. Messages the session already accepted are kept, so do not send them again. If the session is already idle, it keeps its stop reason, and no `session.status_idle` event follows.

          - `BetaManagedAgentsRetryStatusRetrying object`

            The server is retrying automatically. Client should wait; the same error type may fire again as retrying, then once as exhausted when the retry budget runs out.

          - `BetaManagedAgentsRetryStatusExhausted object`

            This turn is dead and the session returns to idle. Client may send a new prompt. User messages that the agent has not yet read stay queued for a later turn. If the session has `async_tools` enabled, it can stay `running` with no time limit. The client can send a new prompt before it goes idle, which can end open tool calls. It can also go idle with `requires_action` if a tool call still waits on the client.

          - `BetaManagedAgentsRetryStatusTerminal object`

            The session encountered a terminal error and will transition to `terminated` state.

      - `BetaManagedAgentsMountPathConflictErrorObject object`

        The `mount_path` of an `s3_mount` or `s3_object` is at, above, or under a mount the sandbox already holds. An `s3_object` under storage kept for this session alone, such as AgentCore session storage, is not a conflict. A retry cannot clear the conflict: create a new session with another path, or change the sandbox.

        - `type: "mount_path_conflict_error"`

        - `message: string`

          Human-readable error description.

        - `path: string or null`

          The `mount_path` of the entry that failed. Null when it could not be identified.

        - `retry_status: BetaManagedAgentsRetryStatusRetrying or BetaManagedAgentsRetryStatusExhausted or BetaManagedAgentsRetryStatusTerminal`

          What the client should do next. Always `exhausted`. Create a new session with another path, or change the sandbox. This error can end a running turn with the stop reason `retries_exhausted`. If the session is already idle, it keeps its stop reason, and no `session.status_idle` event follows.

          - `BetaManagedAgentsRetryStatusRetrying object`

            The server is retrying automatically. Client should wait; the same error type may fire again as retrying, then once as exhausted when the retry budget runs out.

          - `BetaManagedAgentsRetryStatusExhausted object`

            This turn is dead and the session returns to idle. Client may send a new prompt. User messages that the agent has not yet read stay queued for a later turn. If the session has `async_tools` enabled, it can stay `running` with no time limit. The client can send a new prompt before it goes idle, which can end open tool calls. It can also go idle with `requires_action` if a tool call still waits on the client.

          - `BetaManagedAgentsRetryStatusTerminal object`

            The session encountered a terminal error and will transition to `terminated` state.

      - `BetaManagedAgentsWorkingDirectoryErrorObject object`

        `working_directory` does not exist, and the user the session's tools run as may not create it. A retry cannot clear it: create a new session with another path, or change the sandbox.

        - `type: "working_directory_error"`

        - `message: string`

          Human-readable error description.

        - `path: string or null`

          The session's `working_directory`. Null when it could not be identified.

        - `retry_status: BetaManagedAgentsRetryStatusRetrying or BetaManagedAgentsRetryStatusExhausted or BetaManagedAgentsRetryStatusTerminal`

          What the client should do next. Always `exhausted`. Create a new session with another path, or change the sandbox. This error can end a running turn with the stop reason `retries_exhausted`. If the session is already idle, it keeps its stop reason, and no `session.status_idle` event follows.

          - `BetaManagedAgentsRetryStatusRetrying object`

            The server is retrying automatically. Client should wait; the same error type may fire again as retrying, then once as exhausted when the retry budget runs out.

          - `BetaManagedAgentsRetryStatusExhausted object`

            This turn is dead and the session returns to idle. Client may send a new prompt. User messages that the agent has not yet read stay queued for a later turn. If the session has `async_tools` enabled, it can stay `running` with no time limit. The client can send a new prompt before it goes idle, which can end open tool calls. It can also go idle with `requires_action` if a tool call still waits on the client.

          - `BetaManagedAgentsRetryStatusTerminal object`

            The session encountered a terminal error and will transition to `terminated` state.

    - `processed_at: string`

      Timestamp when the error occurred.

      format: date-time

  - `BetaManagedAgentsSessionStatusRescheduledEvent object`

    Indicates the session is recovering from an error state and is rescheduled for execution.

    - `type: "session.status_rescheduled"`

    - `id: string`

      Unique identifier for this event.

    - `processed_at: string`

      Timestamp of status change.

      format: date-time

  - `BetaManagedAgentsSessionStatusRunningEvent object`

    Indicates the session is actively running and the agent is working.

    - `type: "session.status_running"`

    - `id: string`

      Unique identifier for this event.

    - `processed_at: string`

      Timestamp of status change.

      format: date-time

  - `BetaManagedAgentsSessionStatusIdleEvent object`

    Indicates the agent has paused and is awaiting user input.

    - `type: "session.status_idle"`

    - `id: string`

      Unique identifier for this event.

    - `processed_at: string`

      Timestamp of status change.

      format: date-time

    - `stop_details: BetaManagedAgentsSessionRefusalStopDetails or null`

      Structured information about why the session stopped. `null` when there is nothing more to report.

      - `type: "refusal"`

      - `category: "cyber" or "bio" or "frontier_llm" or 3 more or null`

        The policy category that triggered the refusal, or `null` when there is no named category. New values can be added over time.

        - `"cyber"`

        - `"bio"`

        - `"frontier_llm"`

        - `"reasoning_extraction"`

        - `"general_harms"`

        - `"cryptanalysis"`

      - `explanation: string or null`

        Human-readable explanation of the refusal, or `null` when none is available. The wording can change, so do not parse it.

    - `stop_reason: BetaManagedAgentsSessionEndTurn or BetaManagedAgentsSessionRequiresAction or BetaManagedAgentsSessionRetriesExhausted or 2 more`

      - `BetaManagedAgentsSessionEndTurn object`

        The agent completed its turn naturally and is ready for the next user message.

        - `type: "end_turn"`

      - `BetaManagedAgentsSessionRequiresAction object`

        The agent is idle waiting on one or more blocking user-input events (tool confirmation, custom tool result, etc.). Resolving all of them transitions the session back to running. If the session has `async_tools` enabled, it can also go back to running after some of them are resolved, after an accepted `user.message`, or with no input from the client.

        - `type: "requires_action"`

        - `event_ids: array of string`

          The ids of events the agent is blocked on. Resolving fewer than all re-emits `session.status_idle` with the remainder. If the session has `async_tools` enabled, it can go to `running` first, and the next idle event can list other ids. Several idle events can list the same id, so execute each call only once.

      - `BetaManagedAgentsSessionRetriesExhausted object`

        The turn ended because repeated errors exhausted the retry budget or an error escalated to `retry_status: 'exhausted'`.

        - `type: "retries_exhausted"`

      - `BetaManagedAgentsSessionBudgetReached object`

        The agent stopped because the session's tracked list cost reached its budget, or because its usage includes a model with no list price (which the budget cannot measure). Raise the budget to continue — or, if raising is rejected because a model has no list price, remove the budget.

        - `type: "budget_reached"`

      - `BetaManagedAgentsSessionRefusal object`

        The turn ended because the model's response was refused, for example by a safety classifier.

        - `type: "refusal"`

  - `BetaManagedAgentsSessionStatusTerminatedEvent object`

    Indicates the session has terminated, either due to an error or completion.

    - `type: "session.status_terminated"`

    - `id: string`

      Unique identifier for this event.

    - `processed_at: string`

      Timestamp of status change.

      format: date-time

  - `BetaManagedAgentsSessionThreadCreatedEvent object`

    Emitted when a child thread is created. Written to the parent thread's output stream so clients observing the session see child creation.

    - `type: "session.thread_created"`

    - `id: string`

      Unique identifier for this event.

    - `agent_name: string`

      Name of the callable agent the thread runs.

    - `processed_at: string`

      Timestamp when the thread was created.

      format: date-time

    - `session_thread_id: string`

      Public `sthr_` ID of the newly created thread.

    - `workflow_run_id: string or null`

      Identifier of the workflow run that created the thread, or `null` for any other thread.

  - `BetaManagedAgentsSessionThreadStatusRunningEvent object`

    A session thread has begun executing. Emitted on the thread's own stream and cross-posted to the primary stream for child threads.

    - `type: "session.thread_status_running"`

    - `id: string`

      Unique identifier for this event.

    - `agent_name: string`

      Name of the agent the thread runs.

    - `processed_at: string`

      Timestamp of the status transition.

      format: date-time

    - `session_thread_id: string`

      Public sthr_ ID of the thread that started running.

  - `BetaManagedAgentsSessionThreadStatusIdleEvent object`

    A session thread has yielded and is awaiting input. Emitted on the thread's own stream and cross-posted to the primary stream for child threads.

    - `type: "session.thread_status_idle"`

    - `id: string`

      Unique identifier for this event.

    - `agent_name: string`

      Name of the agent the thread runs.

    - `processed_at: string`

      Timestamp of the status transition.

      format: date-time

    - `session_thread_id: string`

      Public sthr_ ID of the thread that went idle.

    - `stop_details: BetaManagedAgentsSessionRefusalStopDetails or null`

      Structured information about why the thread stopped. `null` when there is nothing more to report.

    - `stop_reason: BetaManagedAgentsSessionEndTurn or BetaManagedAgentsSessionRequiresAction or BetaManagedAgentsSessionRetriesExhausted or 2 more`

      - `BetaManagedAgentsSessionEndTurn object`

        The agent completed its turn naturally and is ready for the next user message.

      - `BetaManagedAgentsSessionRequiresAction object`

        The agent is idle waiting on one or more blocking user-input events (tool confirmation, custom tool result, etc.). Resolving all of them transitions the session back to running. If the session has `async_tools` enabled, it can also go back to running after some of them are resolved, after an accepted `user.message`, or with no input from the client.

      - `BetaManagedAgentsSessionRetriesExhausted object`

        The turn ended because repeated errors exhausted the retry budget or an error escalated to `retry_status: 'exhausted'`.

      - `BetaManagedAgentsSessionBudgetReached object`

        The agent stopped because the session's tracked list cost reached its budget, or because its usage includes a model with no list price (which the budget cannot measure). Raise the budget to continue — or, if raising is rejected because a model has no list price, remove the budget.

      - `BetaManagedAgentsSessionRefusal object`

        The turn ended because the model's response was refused, for example by a safety classifier.

  - `BetaManagedAgentsSessionThreadStatusTerminatedEvent object`

    A session thread has terminated and will accept no further input. Emitted on the thread's own stream and cross-posted to the primary stream for child threads.

    - `type: "session.thread_status_terminated"`

    - `id: string`

      Unique identifier for this event.

    - `agent_name: string`

      Name of the agent the thread runs.

    - `processed_at: string`

      Timestamp of the status transition.

      format: date-time

    - `session_thread_id: string`

      Public sthr_ ID of the thread that terminated.

  - `BetaManagedAgentsSessionThreadStatusRescheduledEvent object`

    A session thread hit a transient error and is retrying automatically. Emitted on the thread's own stream and cross-posted to the primary stream for child threads.

    - `type: "session.thread_status_rescheduled"`

    - `id: string`

      Unique identifier for this event.

    - `agent_name: string`

      Name of the agent the thread runs.

    - `processed_at: string`

      Timestamp of the status transition.

      format: date-time

    - `session_thread_id: string`

      Public sthr_ ID of the thread that is retrying.

  - `BetaManagedAgentsBedrockSessionUpdatedEvent object`

    Emitted when a session update changed at least one field. The new configuration applies from the next turn.

    - `type: "session.updated"`

    - `id: string`

      Unique identifier for this event.

      pattern: ^sevt_(local_)?01[1-9A-HJ-NP-Za-km-z]{22}$

    - `processed_at: string`

      Timestamp when the update was applied.

      format: date-time

    - `sent_by: BetaManagedAgentsCallerIdentity or null`

      The caller that made the update. Null when none was recorded.

    - `agent: optional BetaManagedAgentsBedrockSessionAgent`

      The session's effective agent configuration after the update. Present only when the update changed `agent` (tools or mcp_servers); when present it is the full materialised snapshot, not a diff.

      - `type: "agent"`

      - `id: string`

        Unique identifier of the agent.

      - `description: string or null`

        Description of what the agent does. Null if unset.

      - `mcp_servers: array of BetaManagedAgentsGatewayMCPServer`

        MCP servers the agent connects to.

        - `BetaManagedAgentsAWSAgentCoreGatewayMCPServer object`

          MCP server connection through an Amazon Bedrock AgentCore gateway as returned in API responses.

          - `type: "aws_agentcore_gateway"`

          - `gateway_arn: string`

            ARN of the gateway.

          - `name: string`

            Unique name of this server, referenced by mcp_toolset configurations.

      - `model: BetaManagedAgentsModelConfig`

        Model the agent uses.

        - `id: BetaManagedAgentsModel`

          The model that will power your agent.

          See [models](https://docs.anthropic.com/en/docs/models-overview) for additional details and options.

          - `"claude-opus-5-6"`

            Powerful intelligence for coding, knowledge work, and long-running agents

          - `"claude-sonnet-5-6"`

            Efficient model for coding and agents

          - `"claude-fable-5-2"`

            Built for the most ambitious work in coding, enterprise workflows, and the sciences

          - `"claude-haiku-5-5"`

            Fastest model for high-volume, real-time tasks

          - `"claude-sonnet-5-5"`

            Efficient model for coding and agents

          - `"claude-opus-5-5"`

            Powerful intelligence for coding, knowledge work, and long-running agents

          - `"claude-fable-5-1"`

            Frontier intelligence for ambitious tasks across coding, scientific discovery, and enterprise workflows

          - `"claude-sonnet-5"`

            Efficient model for coding and agents

          - `"claude-fable-5"`

            Next generation of intelligence for the hardest knowledge work and coding problems

          - `"claude-opus-5"`

            Powerful intelligence for long-running agents and coding

          - `"claude-opus-4-8"`

            Powerful intelligence for long-running agents and coding

          - `"claude-opus-4-7"`

            Powerful intelligence for long-running agents and coding

          - `"claude-opus-4-6"`

            Powerful intelligence for long-running agents and coding

          - `"claude-sonnet-4-6"`

            Best combination of speed and intelligence

          - `"claude-haiku-4-5"`

          - `"claude-haiku-4-5-20251001"`

          - `"claude-opus-4-5"`

            **Deprecated**: Will reach end-of-life on January 22, 2027. Please migrate to claude-opus-5-5. Visit https://docs.anthropic.com/en/docs/resources/model-deprecations for more information.

            Powerful intelligence for long-running agents and coding

          - `"claude-opus-4-5-20251101"`

            **Deprecated**: Will reach end-of-life on January 22, 2027. Please migrate to claude-opus-5-5. Visit https://docs.anthropic.com/en/docs/resources/model-deprecations for more information.

            Powerful intelligence for long-running agents and coding

          - `string`

        - `effort: optional BetaManagedAgentsEffortLow or BetaManagedAgentsEffortMedium or BetaManagedAgentsEffortHigh or 2 more`

          How hard Claude works on each inference call. One of `low`, `medium`, `high`, `xhigh`, `max`. Always present; resolved to the per-model default at save time when not supplied.

          - `BetaManagedAgentsEffortLow object`

            Low effort. Favors latency over reasoning depth.

            - `type: "low"`

          - `BetaManagedAgentsEffortMedium object`

            Medium effort. Balances latency and reasoning depth.

            - `type: "medium"`

          - `BetaManagedAgentsEffortHigh object`

            High effort. Favors reasoning depth.

            - `type: "high"`

          - `BetaManagedAgentsEffortXHigh object`

            Extra-high effort. Not all models accept this level.

            - `type: "xhigh"`

          - `BetaManagedAgentsEffortMax object`

            Maximum effort. Favors reasoning depth over latency.

            - `type: "max"`

        - `inference_geo: optional string`

          Geographic region for model inference. When unset, requests fall through to the workspace's default_inference_geo.

        - `speed: optional "standard" or "fast"`

          Inference speed mode. `fast` provides significantly faster output token generation at premium pricing. Defaults to `standard`. Not all models support `fast`; invalid combinations are rejected at create time.

          - `"standard"`

          - `"fast"`

      - `multiagent: BetaManagedAgentsBedrockSessionMultiagent or null`

        Resolved multiagent orchestration configuration. Null when the agent is single-threaded.

        - `BetaManagedAgentsBedrockSessionMultiagentCoordinator object`

          Resolved coordinator topology with full agent definitions for each roster member.

          - `type: "coordinator"`

          - `agents: array of BetaManagedAgentsBedrockSessionRosterEntry`

            Full `agent` definitions the coordinator may spawn as session threads.

            - `BetaManagedAgentsBedrockSessionThreadAgent object`

              Resolved `agent` definition for a single `session_thread` on Amazon Bedrock. Snapshot of the agent at thread creation time. The multiagent roster is not repeated here; read it from the session's `agent`.

              - `type: "agent"`

              - `id: string`

                Unique identifier of the agent.

              - `description: string or null`

                Description of what the agent does. Null if unset.

              - `mcp_servers: array of BetaManagedAgentsGatewayMCPServer`

                MCP servers the agent connects to.

                - `BetaManagedAgentsAWSAgentCoreGatewayMCPServer object`

                  MCP server connection through an Amazon Bedrock AgentCore gateway as returned in API responses.

              - `model: BetaManagedAgentsModelConfig`

                Model the agent uses.

              - `name: string`

                Human-readable name of the agent.

              - `skills: array of BetaManagedAgentsSandboxSkill`

                Folders of skills available to the agent, with `{session_id}` filled in.

                - `BetaManagedAgentsSandboxPathSkill object`

                  A folder in the session's sandbox that contains skills, as returned in API responses.

                  - `type: "sandbox_path"`

                  - `path: string`

                    Absolute path of the folder.

                - `BetaManagedAgentsS3MountSkill object`

                  An S3 folder that contains skills, as returned in API responses.

                  - `type: "s3_mount"`

                  - `mount_path: string`

                    Where the folder is mounted in the sandbox.

                  - `region: string`

                    AWS Region of the bucket.

                  - `s3_uri: string`

                    The S3 folder, with exactly one trailing `/`. `{session_id}` is returned as written.

              - `system: string or null`

                System prompt. Null if unset.

              - `tools: array of BetaManagedAgentsBedrockAgentTool`

                Tool configurations available to the agent.

                - `BetaManagedAgentsAgentToolset20260401 object`

                  - `type: "agent_toolset_20260401"`

                  - `configs: array of BetaManagedAgentsAgentToolConfig`

                    - `BetaManagedAgentsBashToolConfig object`

                      Configuration for the bash tool.

                      - `type: "bash"`

                      - `enabled: boolean`

                      - `name: "bash"`

                      - `permission_policy: BetaManagedAgentsAlwaysAllowPolicy or BetaManagedAgentsAlwaysAskPolicy or BetaManagedAgentsAutoPolicy`

                        Permission policy for tool execution.

                        - `BetaManagedAgentsAlwaysAllowPolicy object`

                          Tool calls are automatically approved without user confirmation.

                          - `type: "always_allow"`

                        - `BetaManagedAgentsAlwaysAskPolicy object`

                          Tool calls require user confirmation before execution.

                          - `type: "always_ask"`

                        - `BetaManagedAgentsAutoPolicy object`

                          The server decides each tool call individually: it judges, from the tool, its input, and the session content so far, whether the call is safe to execute or high-risk, and evaluates it to allow when judged safe and to deny when judged high-risk. A call the server cannot reach a judgement on evaluates to ask, or for some causes to deny, for example when the organization is out of credits or has reached a spend limit.

                          - `type: "auto"`

                    - `BetaManagedAgentsEditToolConfig object`

                      Configuration for the edit tool.

                      - `type: "edit"`

                      - `enabled: boolean`

                      - `name: "edit"`

                      - `permission_policy: BetaManagedAgentsAlwaysAllowPolicy or BetaManagedAgentsAlwaysAskPolicy or BetaManagedAgentsAutoPolicy`

                        Permission policy for tool execution.

                        - `BetaManagedAgentsAlwaysAllowPolicy object`

                          Tool calls are automatically approved without user confirmation.

                        - `BetaManagedAgentsAlwaysAskPolicy object`

                          Tool calls require user confirmation before execution.

                        - `BetaManagedAgentsAutoPolicy object`

                          The server decides each tool call individually: it judges, from the tool, its input, and the session content so far, whether the call is safe to execute or high-risk, and evaluates it to allow when judged safe and to deny when judged high-risk. A call the server cannot reach a judgement on evaluates to ask, or for some causes to deny, for example when the organization is out of credits or has reached a spend limit.

                    - `BetaManagedAgentsReadToolConfig object`

                      Configuration for the read tool.

                      - `type: "read"`

                      - `enabled: boolean`

                      - `name: "read"`

                      - `permission_policy: BetaManagedAgentsAlwaysAllowPolicy or BetaManagedAgentsAlwaysAskPolicy or BetaManagedAgentsAutoPolicy`

                        Permission policy for tool execution.

                        - `BetaManagedAgentsAlwaysAllowPolicy object`

                          Tool calls are automatically approved without user confirmation.

                        - `BetaManagedAgentsAlwaysAskPolicy object`

                          Tool calls require user confirmation before execution.

                        - `BetaManagedAgentsAutoPolicy object`

                          The server decides each tool call individually: it judges, from the tool, its input, and the session content so far, whether the call is safe to execute or high-risk, and evaluates it to allow when judged safe and to deny when judged high-risk. A call the server cannot reach a judgement on evaluates to ask, or for some causes to deny, for example when the organization is out of credits or has reached a spend limit.

                    - `BetaManagedAgentsWriteToolConfig object`

                      Configuration for the write tool.

                      - `type: "write"`

                      - `enabled: boolean`

                      - `name: "write"`

                      - `permission_policy: BetaManagedAgentsAlwaysAllowPolicy or BetaManagedAgentsAlwaysAskPolicy or BetaManagedAgentsAutoPolicy`

                        Permission policy for tool execution.

                        - `BetaManagedAgentsAlwaysAllowPolicy object`

                          Tool calls are automatically approved without user confirmation.

                        - `BetaManagedAgentsAlwaysAskPolicy object`

                          Tool calls require user confirmation before execution.

                        - `BetaManagedAgentsAutoPolicy object`

                          The server decides each tool call individually: it judges, from the tool, its input, and the session content so far, whether the call is safe to execute or high-risk, and evaluates it to allow when judged safe and to deny when judged high-risk. A call the server cannot reach a judgement on evaluates to ask, or for some causes to deny, for example when the organization is out of credits or has reached a spend limit.

                    - `BetaManagedAgentsGlobToolConfig object`

                      Configuration for the glob tool.

                      - `type: "glob"`

                      - `enabled: boolean`

                      - `name: "glob"`

                      - `permission_policy: BetaManagedAgentsAlwaysAllowPolicy or BetaManagedAgentsAlwaysAskPolicy or BetaManagedAgentsAutoPolicy`

                        Permission policy for tool execution.

                        - `BetaManagedAgentsAlwaysAllowPolicy object`

                          Tool calls are automatically approved without user confirmation.

                        - `BetaManagedAgentsAlwaysAskPolicy object`

                          Tool calls require user confirmation before execution.

                        - `BetaManagedAgentsAutoPolicy object`

                          The server decides each tool call individually: it judges, from the tool, its input, and the session content so far, whether the call is safe to execute or high-risk, and evaluates it to allow when judged safe and to deny when judged high-risk. A call the server cannot reach a judgement on evaluates to ask, or for some causes to deny, for example when the organization is out of credits or has reached a spend limit.

                    - `BetaManagedAgentsGrepToolConfig object`

                      Configuration for the grep tool.

                      - `type: "grep"`

                      - `enabled: boolean`

                      - `name: "grep"`

                      - `permission_policy: BetaManagedAgentsAlwaysAllowPolicy or BetaManagedAgentsAlwaysAskPolicy or BetaManagedAgentsAutoPolicy`

                        Permission policy for tool execution.

                        - `BetaManagedAgentsAlwaysAllowPolicy object`

                          Tool calls are automatically approved without user confirmation.

                        - `BetaManagedAgentsAlwaysAskPolicy object`

                          Tool calls require user confirmation before execution.

                        - `BetaManagedAgentsAutoPolicy object`

                          The server decides each tool call individually: it judges, from the tool, its input, and the session content so far, whether the call is safe to execute or high-risk, and evaluates it to allow when judged safe and to deny when judged high-risk. A call the server cannot reach a judgement on evaluates to ask, or for some causes to deny, for example when the organization is out of credits or has reached a spend limit.

                    - `BetaManagedAgentsWebFetchToolConfig object`

                      Configuration for the web_fetch tool.

                      - `type: "web_fetch"`

                      - `enabled: boolean`

                      - `name: "web_fetch"`

                      - `permission_policy: BetaManagedAgentsAlwaysAllowPolicy or BetaManagedAgentsAlwaysAskPolicy or BetaManagedAgentsAutoPolicy`

                        Permission policy for tool execution.

                        - `BetaManagedAgentsAlwaysAllowPolicy object`

                          Tool calls are automatically approved without user confirmation.

                        - `BetaManagedAgentsAlwaysAskPolicy object`

                          Tool calls require user confirmation before execution.

                        - `BetaManagedAgentsAutoPolicy object`

                          The server decides each tool call individually: it judges, from the tool, its input, and the session content so far, whether the call is safe to execute or high-risk, and evaluates it to allow when judged safe and to deny when judged high-risk. A call the server cannot reach a judgement on evaluates to ask, or for some causes to deny, for example when the organization is out of credits or has reached a spend limit.

                      - `url_sources: BetaManagedAgentsWebFetchURLSources or null`

                        Which sources contribute URLs the tool may fetch, always in the object form. Null when not set, which allows every source.

                        - `client_tool_results: BetaManagedAgentsWebFetchURLSourceToolFilter or null`

                          Which custom tools' results contribute URLs that may be fetched. Null when not set, which allows every custom tool's results.

                          - `BetaManagedAgentsWebFetchURLSourceAll object`

                            Every URL from this source may be fetched. This is the default.

                            - `type: "all"`

                          - `BetaManagedAgentsWebFetchURLSourceNone object`

                            This source contributes no URLs that may be fetched.

                            - `type: "none"`

                          - `BetaManagedAgentsWebFetchURLSourceOnly object`

                            Only the named tools' results contribute URLs that may be fetched.

                            - `type: "only"`

                            - `tools: array of BetaManagedAgentsWebFetchURLSourceToolReference`

                              The tools whose results contribute. Between 1 and 128 entries, each with a different name. An empty list is rejected; use "none" to allow no tool's results.

                              - `type: "tool_reference"`

                                Must be "tool_reference".

                              - `name: string`

                                Name of the tool. Compared exactly, so upper and lower case letters are different.

                                minLength: 1, maxLength: 128

                          - `BetaManagedAgentsWebFetchURLSourceExcept object`

                            Every tool's results contribute URLs that may be fetched, except the named tools' results.

                            - `type: "except"`

                            - `tools: array of BetaManagedAgentsWebFetchURLSourceToolReference`

                              The tools whose results do not contribute. Between 1 and 128 entries, each with a different name. An empty list is rejected; use "all" to leave out no tool's results.

                              - `type: "tool_reference"`

                                Must be "tool_reference".

                              - `name: string`

                                Name of the tool. Compared exactly, so upper and lower case letters are different.

                                minLength: 1, maxLength: 128

                        - `server_tool_results: BetaManagedAgentsWebFetchURLSourceToolFilter or null`

                          Which of the web_search and web_fetch tools' results contribute URLs that may be fetched. Null when not set, which allows both.

                        - `user_input: BetaManagedAgentsWebFetchURLSourceUserInput or null`

                          Whether URLs in the text of user messages may be fetched. Null when not set, which allows them.

                          - `BetaManagedAgentsWebFetchURLSourceAll object`

                            Every URL from this source may be fetched. This is the default.

                          - `BetaManagedAgentsWebFetchURLSourceNone object`

                            This source contributes no URLs that may be fetched.

                      - `allowed_domains: optional array of string`

                      - `blocked_domains: optional array of string`

                      - `max_content_tokens: optional number or null`

                        format: int32

                    - `BetaManagedAgentsWebSearchToolConfig object`

                      Configuration for the web_search tool.

                      - `type: "web_search"`

                      - `enabled: boolean`

                      - `name: "web_search"`

                      - `permission_policy: BetaManagedAgentsAlwaysAllowPolicy or BetaManagedAgentsAlwaysAskPolicy or BetaManagedAgentsAutoPolicy`

                        Permission policy for tool execution.

                        - `BetaManagedAgentsAlwaysAllowPolicy object`

                          Tool calls are automatically approved without user confirmation.

                        - `BetaManagedAgentsAlwaysAskPolicy object`

                          Tool calls require user confirmation before execution.

                        - `BetaManagedAgentsAutoPolicy object`

                          The server decides each tool call individually: it judges, from the tool, its input, and the session content so far, whether the call is safe to execute or high-risk, and evaluates it to allow when judged safe and to deny when judged high-risk. A call the server cannot reach a judgement on evaluates to ask, or for some causes to deny, for example when the organization is out of credits or has reached a spend limit.

                      - `allowed_domains: optional array of string`

                      - `blocked_domains: optional array of string`

                      - `user_location: optional BetaManagedAgentsUserLocation or null`

                        Approximate user location for search result localization.

                        - `type: "approximate"`

                          Location precision. Only "approximate" is supported.

                        - `city: optional string or null`

                          City name.

                          minLength: 1, maxLength: 255

                        - `country: optional string or null`

                          Two-letter ISO 3166-1 country code, uppercase.

                          pattern: ^[A-Z]{2}$

                        - `region: optional string or null`

                          Region or state name.

                          minLength: 1, maxLength: 255

                        - `timezone: optional string or null`

                          IANA timezone identifier, e.g. "America/Los_Angeles".

                          minLength: 1, maxLength: 255

                  - `default_config: BetaManagedAgentsAgentToolsetDefaultConfig`

                    Resolved default configuration for agent tools.

                    - `enabled: boolean`

                    - `permission_policy: BetaManagedAgentsAlwaysAllowPolicy or BetaManagedAgentsAlwaysAskPolicy or BetaManagedAgentsAutoPolicy`

                      Permission policy for tool execution.

                      - `BetaManagedAgentsAlwaysAllowPolicy object`

                        Tool calls are automatically approved without user confirmation.

                      - `BetaManagedAgentsAlwaysAskPolicy object`

                        Tool calls require user confirmation before execution.

                      - `BetaManagedAgentsAutoPolicy object`

                        The server decides each tool call individually: it judges, from the tool, its input, and the session content so far, whether the call is safe to execute or high-risk, and evaluates it to allow when judged safe and to deny when judged high-risk. A call the server cannot reach a judgement on evaluates to ask, or for some causes to deny, for example when the organization is out of credits or has reached a spend limit.

                - `BetaManagedAgentsMCPToolset object`

                  - `type: "mcp_toolset"`

                  - `configs: array of BetaManagedAgentsMCPToolConfig`

                    - `enabled: boolean`

                    - `name: string`

                    - `permission_policy: BetaManagedAgentsAlwaysAllowPolicy or BetaManagedAgentsAlwaysAskPolicy or BetaManagedAgentsAutoPolicy`

                      Permission policy for tool execution.

                      - `BetaManagedAgentsAlwaysAllowPolicy object`

                        Tool calls are automatically approved without user confirmation.

                      - `BetaManagedAgentsAlwaysAskPolicy object`

                        Tool calls require user confirmation before execution.

                      - `BetaManagedAgentsAutoPolicy object`

                        The server decides each tool call individually: it judges, from the tool, its input, and the session content so far, whether the call is safe to execute or high-risk, and evaluates it to allow when judged safe and to deny when judged high-risk. A call the server cannot reach a judgement on evaluates to ask, or for some causes to deny, for example when the organization is out of credits or has reached a spend limit.

                  - `default_config: BetaManagedAgentsMCPToolsetDefaultConfig`

                    Resolved default configuration for all tools from an MCP server.

                    - `enabled: boolean`

                    - `permission_policy: BetaManagedAgentsAlwaysAllowPolicy or BetaManagedAgentsAlwaysAskPolicy or BetaManagedAgentsAutoPolicy`

                      Permission policy for tool execution.

                      - `BetaManagedAgentsAlwaysAllowPolicy object`

                        Tool calls are automatically approved without user confirmation.

                      - `BetaManagedAgentsAlwaysAskPolicy object`

                        Tool calls require user confirmation before execution.

                      - `BetaManagedAgentsAutoPolicy object`

                        The server decides each tool call individually: it judges, from the tool, its input, and the session content so far, whether the call is safe to execute or high-risk, and evaluates it to allow when judged safe and to deny when judged high-risk. A call the server cannot reach a judgement on evaluates to ask, or for some causes to deny, for example when the organization is out of credits or has reached a spend limit.

                  - `mcp_server_name: string`

                - `BetaManagedAgentsCustomTool object`

                  A custom tool as returned in API responses.

                  - `type: "custom"`

                  - `description: string`

                  - `input_schema: BetaManagedAgentsCustomToolInputSchema`

                    JSON Schema for custom tool input parameters.

                    - `type: "object"`

                    - `properties: optional map[unknown] or null`

                    - `required: optional array of string or null`

                  - `name: string`

                  - `permission_policy: optional BetaManagedAgentsAlwaysAllowPolicy or BetaManagedAgentsAlwaysAskPolicy or BetaManagedAgentsAutoPolicy`

                    Permission policy for this tool. Can be absent when none was set, which means always_allow.

                    - `BetaManagedAgentsAlwaysAllowPolicy object`

                      Tool calls are automatically approved without user confirmation.

                    - `BetaManagedAgentsAlwaysAskPolicy object`

                      Tool calls require user confirmation before execution.

                    - `BetaManagedAgentsAutoPolicy object`

                      The server decides each tool call individually: it judges, from the tool, its input, and the session content so far, whether the call is safe to execute or high-risk, and evaluates it to allow when judged safe and to deny when judged high-risk. A call the server cannot reach a judgement on evaluates to ask, or for some causes to deny, for example when the organization is out of credits or has reached a spend limit.

                - `BetaManagedAgentsMemoryToolset20261030 object`

                  The memory toolset of an agent, with every default filled in.

                  - `type: "memory_toolset_20261030"`

                  - `configs: array of BetaManagedAgentsMemoryToolConfig`

                    The entries the request sent, in its order. Empty if it sent none.

                    - `type: BetaManagedAgentsMemoryToolName`

                      The same value as `name`.

                      - `"memory_list"`

                      - `"memory_read"`

                      - `"memory_search"`

                      - `"memory_write"`

                      - `"memory_str_replace"`

                      - `"memory_append"`

                      - `"memory_delete"`

                    - `enabled: boolean`

                    - `name: BetaManagedAgentsMemoryToolName`

                      Memory tool identifier. `memory_list`, `memory_read` and `memory_search` read. `memory_write`, `memory_str_replace`, `memory_append` and `memory_delete` write.

                    - `permission_policy: BetaManagedAgentsAlwaysAllowPolicy or BetaManagedAgentsAlwaysAskPolicy or BetaManagedAgentsAutoPolicy`

                      Permission policy for tool execution.

                      - `BetaManagedAgentsAlwaysAllowPolicy object`

                        Tool calls are automatically approved without user confirmation.

                      - `BetaManagedAgentsAlwaysAskPolicy object`

                        Tool calls require user confirmation before execution.

                      - `BetaManagedAgentsAutoPolicy object`

                        The server decides each tool call individually: it judges, from the tool, its input, and the session content so far, whether the call is safe to execute or high-risk, and evaluates it to allow when judged safe and to deny when judged high-risk. A call the server cannot reach a judgement on evaluates to ask, or for some causes to deny, for example when the organization is out of credits or has reached a spend limit.

                  - `default_config: BetaManagedAgentsAgentToolsetDefaultConfig`

                    Resolved default configuration for agent tools.

              - `version: number`

                Version of the agent the snapshot was taken from.

                format: int32

      - `name: string`

        Human-readable name of the agent.

      - `skills: array of BetaManagedAgentsSandboxSkill`

        Folders of skills available to the agent, with `{session_id}` filled in.

        - `BetaManagedAgentsSandboxPathSkill object`

          A folder in the session's sandbox that contains skills, as returned in API responses.

        - `BetaManagedAgentsS3MountSkill object`

          An S3 folder that contains skills, as returned in API responses.

      - `system: string or null`

        System prompt. Null if unset.

      - `tools: array of BetaManagedAgentsBedrockAgentTool`

        Tool configurations available to the agent.

        - `BetaManagedAgentsAgentToolset20260401 object`

        - `BetaManagedAgentsMCPToolset object`

        - `BetaManagedAgentsCustomTool object`

          A custom tool as returned in API responses.

        - `BetaManagedAgentsMemoryToolset20261030 object`

          The memory toolset of an agent, with every default filled in.

      - `version: number`

        Version of the agent the session was created from.

        format: int32

    - `budget: optional BetaManagedAgentsBudgetLimit or null`

      The session's budget after the update: the new budget when set or replaced, or null when the update removed it. Present only when the update changed the budget.

      - `type: "limit"`

      - `max_list_cost: BetaMonetaryAmount`

        Maximum list cost the session may accrue. List price is used regardless of any negotiated discount, so the cap fires at or before the actual charge.

        - `amount: string`

          Amount in minor units of the currency, as an integer decimal string with no leading zeros: "2500" is $25.00 and "50" is fifty cents. A string rather than a number so no float rounding is ever applied.

          maxLength: 19, pattern: ^(0|[1-9]\d*)$

        - `currency: BetaCurrency`

          Uppercase ISO-4217 currency code. `USD` is the only currency currently supported; the accepted set is closed and grows only when a new currency is priced.

    - `metadata: optional map[string]`

      The session's full metadata after the update, when this field has entries. If the field is absent or `{}`, the metadata did not change or was cleared. To get the metadata, read the session.

    - `title: optional string`

      The session's new title. Present only when the update changed it.

  - `BetaManagedAgentsSessionDeletedEvent object`

    Emitted when a session has been deleted. Terminates any active event stream — no further events will be emitted for this session.

    - `type: "session.deleted"`

    - `id: string`

      Unique identifier for this event.

    - `processed_at: string`

      Timestamp when the session was deleted.

      format: date-time

  - `BetaManagedAgentsSessionUsageEvent object`

    Periodic snapshot of the session's cumulative usage and tracked list cost.

    - `type: "session.usage"`

    - `id: string`

      Unique identifier for this event.

    - `processed_at: string`

      Timestamp when the snapshot was taken.

      format: date-time

    - `usage: BetaManagedAgentsSessionUsageSnapshot`

      The session's cumulative usage at the snapshot time.

      - `active_seconds: optional number`

        Cumulative time in seconds during which the session had at least one thread in running status. Overlapping activity from concurrent threads is counted once. This is the duration the session's runtime cost is priced on.

        format: double

      - `cache_creation: optional BetaManagedAgentsCacheCreationUsage`

        Tokens used to create prompt cache entries, broken down by cache TTL.

        - `ephemeral_1h_input_tokens: optional number`

          Tokens used to create 1-hour ephemeral cache entries.

          format: int64

        - `ephemeral_5m_input_tokens: optional number`

          Tokens used to create 5-minute ephemeral cache entries.

          format: int64

      - `cache_read_input_tokens: optional number`

        Total tokens read from prompt cache.

        format: int64

      - `input_tokens: optional number`

        Total input tokens consumed across all turns.

        format: int64

      - `list_cost: optional BetaMonetaryAmount`

        Cumulative list cost of the session across all turns, priced at public list rates.

      - `output_tokens: optional number`

        Total output tokens generated across all turns.

        format: int64

      - `server_tool_use: optional BetaManagedAgentsServerToolUsage`

        Cumulative server-executed tool usage across all turns.

        - `web_fetch_requests: optional number`

          Number of server-executed web fetch requests.

          format: int32

        - `web_search_requests: optional number`

          Number of server-executed web search requests.

          format: int32

    - `budget: optional BetaManagedAgentsBudgetLimit or null`

      The session's configured budget at the snapshot time, or null when the session has no budget.

  - `BetaManagedAgentsBedrockAgentMCPElicitationEvent object`

    An MCP server needs a person to act before it can finish a tool call, for example to sign in or give consent at a link. MCP calls this an elicitation. The person is the one who signed in through an identity provider and created the session: the `person_actor` in the session's `created_by`. The service sends this event only on a session that a person created and whose agent names a gateway that takes the person's token. On any other session, for example one whose `created_by` is a `role_actor`, a tool call whose MCP server asks ends with an error result.

    Show the request to the person, then send a `user.mcp_elicitation_response` event. Until then, or until a `user.interrupt` reaches the thread, the call waits. Such an interrupt ends the tool call with an error result, and the service applies no answer after it. The wait has no default answer and no time limit, but you can answer only while the session accepts events: a terminated or archived session accepts none. If the person needs a new link, send `accept`. A new link comes only if the MCP server asks again.

    Act on this event when it arrives. Do not wait for `session.status_idle`, which comes only when every thread is idle. The `session.thread_status_idle` event of the waiting thread has `stop_reason.type` `requires_action`, and its `stop_reason.event_ids` holds this event's id.

    - `type: "agent.mcp_elicitation"`

    - `id: string`

      Identifier for this event. A child thread's event has two copies, one in each stream, with the same id. A `user.mcp_elicitation_response` names it in `mcp_elicitation_id`.

      pattern: ^sevt_(local_)?01[1-9A-HJ-NP-Za-km-z]{22}$

    - `mcp_server_name: string`

      Name of the MCP server that asks. It is the same name as on the `agent.mcp_tool_use` event of the waiting call, and it names an entry of `mcp_servers` on the agent whose thread made the call.

    - `mcp_tool_use_id: string`

      The id of the `agent.mcp_tool_use` event of the waiting call. That event has the tool's name. If a child thread made the call, that event may be in the child thread's stream and not in the primary thread's stream. On the primary thread's copy of this event, `session_thread_id` names that thread.

      pattern: ^sevt_(local_)?01[1-9A-HJ-NP-Za-km-z]{22}$

    - `processed_at: string`

      Timestamp when this event was processed.

      format: date-time

    - `request: BetaManagedAgentsBedrockMCPElicitationRequest`

      What the MCP server asks the person to do.

      - `BetaManagedAgentsBedrockMCPElicitationURLRequest object`

        A link that the MCP server asks the person to open. The MCP server writes both the link and the message, and the service checks the form of the link and its host, not the page that it leads to. Every AWS account shares that host, so the host does not show who made the link or where it leads. Treat the link and the message as untrusted content from the MCP server. Show the person the whole link and which MCP server asks (`mcp_server_name` on the `agent.mcp_elicitation` event). Do not fetch or open the link until the person chooses to. Open it in a browser view that neither your application nor a model can read.

        - `type: "url"`

        - `message: string`

          Plain text from the MCP server, at most 10,000 characters. Empty when the MCP server gave none. The service takes the link out of this text: a word that holds the link's host reads `[link removed]`, and the whole text reads `[link removed]` when another word holds a part of the link that can be secret. Show it as plain text. Do not turn any address in it into a clickable link.

        - `url: string or null`

          The link, an `https` address of at most 8,192 bytes on the host `bedrock-agentcore.{region}.amazonaws.com`, where `{region}` is the AWS Region in the gateway's `gateway_arn`, with no port, user name or password. Only the person who created the session can read it. Every other caller gets null: to get the link, your application must read this event while signed in as that person.

    - `session_thread_id: string or null`

      The id of the child thread that made the call. It has a value only on the copy of this event in the primary thread's stream. Null on the child thread's own stream, and when the primary thread made the call. Both copies have the same `id`, so answer once.

      pattern: ^sthr_(local_)?01[1-9A-HJ-NP-Za-km-z]{22}$

  - `BetaManagedAgentsBedrockUserMCPElicitationResponseEvent object`

    An answer to an `agent.mcp_elicitation`, as the service returns it. The event list holds only the answer that the service applied. The response to your send-events request holds this event for every answer, even for an answer that the service did not apply.

    - `type: "user.mcp_elicitation_response"`

    - `id: string`

      Unique identifier for this event.

      pattern: ^sevt_(local_)?01[1-9A-HJ-NP-Za-km-z]{22}$

    - `mcp_elicitation_id: string`

      The id of the `agent.mcp_elicitation` event that this answers.

      pattern: ^sevt_(local_)?01[1-9A-HJ-NP-Za-km-z]{22}$

    - `processed_at: string or null`

      Timestamp when the service applied the answer. Null until then, so it is always null in the response to your send-events request.

      format: date-time

    - `response: BetaManagedAgentsBedrockMCPElicitationResponse`

      The answer. More types can be added: if you read a type that you do not recognize, treat the elicitation as answered.

      - `BetaManagedAgentsBedrockMCPElicitationAccept object`

        Send this in any of three cases: your application has completed the consent (see the parameters of `user.mcp_elicitation_response`), the person has already given the same consent at a different link, or the person needs a new link. The service then makes the tool call again with the same input, and writes no second `agent.mcp_tool_use` event. If the tool is by then removed or disabled, or the `mcp_servers` entry of that name has changed, the service does not make the call, and the tool call ends with an error result. If the first call already changed something, that change can happen twice. `accept` does not show that the consent succeeded: only the MCP server knows that, and it can ask again with a new `agent.mcp_elicitation`.

        - `type: "accept"`

      - `BetaManagedAgentsBedrockMCPElicitationDecline object`

        The person said no. The tool call ends with an error result.

        - `type: "decline"`

      - `BetaManagedAgentsBedrockMCPElicitationCancel object`

        The person left without choosing. The tool call ends with an error result.

        - `type: "cancel"`

    - `sent_by: BetaManagedAgentsCallerIdentity or null`

      The caller that sent this event. Null when no sender was recorded.

    - `session_thread_id: string or null`

      The id of the child thread that waited. Null if the primary thread made the call. It can also be null in the response to your send-events request, for an answer that the service did not apply. This event is in the primary thread's stream.

      pattern: ^sthr_(local_)?01[1-9A-HJ-NP-Za-km-z]{22}$

  - `BetaManagedAgentsSpanModelRequestStartEvent object`

    Emitted when a model request is initiated by the agent.

    - `type: "span.model_request_start"`

    - `id: string`

      Unique identifier for this event.

    - `processed_at: string`

      Timestamp when the model request started.

      format: date-time

  - `BetaManagedAgentsSpanModelRequestEndEvent object`

    Emitted when a model request completes.

    - `type: "span.model_request_end"`

    - `id: string`

      Unique identifier for this event.

    - `is_error: boolean or null`

      Whether the model request resulted in an error.

    - `model_request_start_id: string`

      The id of the corresponding `span.model_request_start` event.

    - `model_usage: BetaManagedAgentsSpanModelUsage`

      Token usage for this model request.

      - `cache_creation_input_tokens: number`

        Tokens used to create prompt cache in this request.

        format: int32

      - `cache_read_input_tokens: number`

        Tokens read from prompt cache in this request.

        format: int32

      - `input_tokens: number`

        Input tokens consumed by this request.

        format: int32

      - `output_tokens: number`

        Output tokens generated by this request.

        format: int32

      - `speed: optional "standard" or "fast" or null`

        Inference speed tier this request actually ran at. Mirrors `usage.speed` on /v1/messages. Only present when the fast-mode beta is active.

        - `"standard"`

        - `"fast"`

    - `processed_at: string`

      Timestamp when the model request completed.

      format: date-time

  - `BetaManagedAgentsSpanOutcomeEvaluationStartEvent object`

    Emitted when an outcome evaluation cycle begins.

    - `type: "span.outcome_evaluation_start"`

    - `id: string`

      Unique identifier for this event.

    - `iteration: number`

      0-indexed revision cycle. 0 is the first evaluation; 1 is the re-evaluation after the first revision; etc.

      format: int32

    - `outcome_id: string`

      The `outc_` ID of the outcome being evaluated.

    - `processed_at: string`

      Timestamp when outcome evaluation started.

      format: date-time

  - `BetaManagedAgentsSpanOutcomeEvaluationOngoingEvent object`

    Periodic heartbeat emitted while an outcome evaluation cycle is in progress. Distinguishes 'evaluation is actively running' from 'evaluation is stuck' between the corresponding `span.outcome_evaluation_start` and `span.outcome_evaluation_end` events.

    - `type: "span.outcome_evaluation_ongoing"`

    - `id: string`

      Unique identifier for this event.

    - `iteration: number`

      0-indexed revision cycle, matching the corresponding `span.outcome_evaluation_start`.

      format: int32

    - `outcome_id: string`

      The `outc_` ID of the outcome being evaluated.

    - `processed_at: string`

      Timestamp when this heartbeat was emitted.

      format: date-time

  - `BetaManagedAgentsSpanOutcomeEvaluationEndEvent object`

    Emitted when an outcome evaluation cycle completes. Carries the verdict and aggregate token usage. A verdict of `needs_revision` means another evaluation cycle follows; `satisfied`, `max_iterations_reached`, `failed`, or `interrupted` are terminal — no further evaluation cycles follow.

    - `type: "span.outcome_evaluation_end"`

    - `id: string`

      Unique identifier for this event.

    - `explanation: string`

      Human-readable explanation of the verdict. For `needs_revision`, describes which criteria failed and why.

    - `iteration: number`

      0-indexed revision cycle, matching the corresponding `span.outcome_evaluation_start`.

      format: int32

    - `outcome_evaluation_start_id: string`

      The id of the corresponding `span.outcome_evaluation_start` event.

    - `outcome_id: string`

      The `outc_` ID of the outcome being evaluated.

    - `processed_at: string`

      Timestamp when outcome evaluation ended.

      format: date-time

    - `result: string`

      Evaluation verdict. 'satisfied': criteria met, session goes idle. 'needs_revision': criteria not met, another revision cycle follows. 'max_iterations_reached': evaluation budget exhausted with criteria still unmet — one final acknowledgment turn follows before the session goes idle, but no further evaluation runs. 'failed': grader determined the rubric does not apply to the deliverables. 'interrupted': user sent an interrupt while evaluation was in progress.

    - `usage: BetaManagedAgentsSpanModelUsage`

      Aggregate token usage for this evaluation cycle. Sums across all grader model requests within the cycle.

  - `BetaManagedAgentsStartEvent object`

    Opens a preview of a buffered event. Carries the previewed event's type and id only. Followed by zero or more event_delta events with the same event id, normally concluded by the buffered event carrying that id. If the producing model request ends without that event (an error or interrupt mid-stream), its terminal span.model_request_end closes the preview. Only sent on stream connections that opt in via event_deltas; never appears in event history.

    - `type: "event_start"`

    - `event: BetaManagedAgentsStartEventPreview`

      The previewed event's type and id. The event type determines which delta types the preview's event_delta events carry: agent.message events stream content_delta fragments; agent.thinking previews are start-only — no deltas follow, and the buffered agent.thinking with the same id concludes them.

      - `BetaManagedAgentsAgentMessagePreview object`

        - `type: "agent.message"`

        - `id: string`

          The id the buffered agent.message will carry if it is emitted. Matches the event_id on this preview's event_delta events.

      - `BetaManagedAgentsAgentThinkingPreview object`

        - `type: "agent.thinking"`

        - `id: string`

          The id the buffered agent.thinking will carry if it is emitted. Start-only — no event_delta events follow.

  - `BetaManagedAgentsDeltaEvent object`

    An incremental update to an event that is still being streamed. Deltas are best-effort and may stop early; when the buffered event with id == event_id is produced it carries the complete content. A model request that ends early (an error or interrupt) produces no buffered event — its terminal span.model_request_end closes the preview. Only sent on stream connections that opt in via event_deltas; never appears in event history.

    - `type: "event_delta"`

    - `delta: BetaManagedAgentsDeltaContent`

      One fragment of the previewed event. The delta type is named for the previewed event's field it streams into: agent.message events stream content_delta fragments, each a partial element of the content array.

      - `type: "content_delta"`

      - `content: BetaManagedAgentsTextBlock`

        A partial element of the content array at index, typed like the element itself — the same shape the buffered agent.message carries in content.

      - `index: optional number`

        Which entry in the previewed event's content array this fragment lands in. Insert content as that entry when the index is new; append to the existing entry otherwise.

    - `event_id: string`

      The id of the event being previewed. Matches event.id on the corresponding event_start and the buffered event that reconciles the preview.

## Threads › Events

### List Session Thread Events

**GET** `/anthropic/v1/sessions/{session_id}/threads/{thread_id}/events`

Lists the thread's events. The result of a built-in tool call can be a `user.tool_result` event or an `agent.tool_result` event, so handle both.

#### Path parameters

- `session_id: string`

  Unique identifier of the session the thread belongs to.

- `thread_id: string`

  Thread ID to list events for.

#### Query parameters

- `limit: optional number`

  Maximum results per page. Default 1000, maximum 1000.

  format: int32, maximum: 1000

- `page: optional string`

  Opaque pagination cursor from a previous response's `next_page`. Forward-only.

#### Headers

- `"anthropic-version": optional string`

  The version of the Claude API you want to use.

  Read more about versioning and our version history [here](https://platform.claude.com/docs/en/api/versioning?sdk=http).

- `"anthropic-beta": optional array of AnthropicBeta`

  This endpoint is in beta: requests must send `managed-agents-2026-04-01` in this header.

  - `string`

  - `"computer-use-2024-10-22"`

  - `"computer-use-2025-01-24"`

  - `"output-128k-2025-02-19"`

  - `"mcp-client-2025-04-04"`

  - `"mcp-client-2025-11-20"`

  - `"dev-full-thinking-2025-05-14"`

  - `"interleaved-thinking-2025-05-14"`

  - `"code-execution-2025-05-22"`

  - `"context-1m-2025-08-07"`

  - `"context-management-2025-06-27"`

  - `"model-context-window-exceeded-2025-08-26"`

  - `"fast-mode-2026-02-01"`

  - `"output-300k-2026-03-24"`

  - `"user-profiles-2026-03-24"`

  - `"user-profiles-2026-08-18"`

  - `"user-profiles-2026-09-04"`

  - `"advisor-tool-2026-03-01"`

  - `"managed-agents-2026-04-01"`

  - `"dreaming-2026-04-21"`

  - `"thinking-token-count-2026-05-13"`

  - `"server-side-fallback-2026-06-01"`

  - `"server-side-fallback-2026-07-01"`

  - `"fallback-credit-2026-06-01"`

  - `"fallback-credit-2026-07-01"`

  - `"agent-memory-2026-07-22"`

  - `"mid-conversation-tool-changes-2026-07-01"`

  - `"compact-2026-01-12"`

  - `"computer-use-2025-11-24"`

  - `"mcp-tunnels-2026-06-22"`

  - `"structured-outputs-2025-11-13"`

  - `"task-budgets-2026-03-13"`

  - `"thinking-display-updates-2026-08-18"`

  - `"mid-conversation-output-config-2026-07-01"`

  - `"thinking-binding-controls-2026-08-01"`

  - `"mid-conversation-system-clear-at-2026-08-21"`

  - `"compact-2026-09-04"`

  - `"inline-tools-2026-09-15"`

  - `"mcp-client-2026-09-15"`

  - `"ce-plugins-2026-09-01"`

  - `"spend-limit-reads-2026-09-26"`

  - `"telemetry-destinations-2026-08-11"`

  - `"webhooks-2026-10-07"`

  - `"admin-user-sign-out-2026-10-08"`

  - `"message-threads-2026-08-12"`

  - `"analytics-usage-cost-2026-08-24"`

  - `"experimental-claude-tag-2026-10-21"`

  - `"admin-ip-allowlist-2026-10-22"`

  - `"ce-claude-code-managed-settings-2026-10-06"`

  - `"ce-connectors-2026-09-16"`

  - `"ce-project-tags-2026-10-09"`

  - `"efs-2026-10-01"`

  - `"google-managed-data-controls-2026-09-01"`

  - `"mcp-client-2026-11-21"`

  - `"platform-efs-attestation-2026-11-05"`

  - `"resumption-2026-10-08"`

  - `"thinking-display-titles-2026-12-01"`

  - `"user-profiles-billing-2026-10-01"`

#### Returns

- `data: array of BetaManagedAgentsBedrockSessionEvent`

  Events for the thread, ordered by `processed_at`.

  - `BetaManagedAgentsBedrockUserMessageEvent object`

    A user message event in the session conversation.

    - `type: "user.message"`

    - `id: string`

      Unique identifier for this event.

      pattern: ^sevt_(local_)?01[1-9A-HJ-NP-Za-km-z]{22}$

    - `content: array of BetaManagedAgentsTextBlock or BetaManagedAgentsImageBlock or BetaManagedAgentsDocumentBlock or BetaManagedAgentsRedactedBlock`

      Array of content blocks comprising the user message.

      - `BetaManagedAgentsTextBlock object`

        Regular text content.

        - `type: "text"`

        - `text: string`

          The text content.

          minLength: 1

      - `BetaManagedAgentsImageBlock object`

        Image content specified directly as base64 data or as a reference via a URL.

        - `type: "image"`

        - `source: BetaManagedAgentsBase64ImageSource or BetaManagedAgentsURLImageSource or BetaManagedAgentsFileImageSource`

          The source of the image data.

          - `BetaManagedAgentsBase64ImageSource object`

            Base64-encoded image data.

            - `type: "base64"`

            - `data: string`

              Base64-encoded image data.

              minLength: 1

            - `media_type: string`

              MIME type of the image (e.g., "image/png", "image/jpeg", "image/gif", "image/webp").

              minLength: 1

          - `BetaManagedAgentsURLImageSource object`

            Image referenced by URL.

            - `type: "url"`

            - `url: string`

              URL of the image to fetch.

              minLength: 1

          - `BetaManagedAgentsFileImageSource object`

            Image referenced by file ID.

            - `type: "file"`

            - `file_id: string`

              ID of a previously uploaded file.

              minLength: 1

      - `BetaManagedAgentsDocumentBlock object`

        Document content, either specified directly as base64 data, as text, or as a reference via a URL.

        - `type: "document"`

        - `source: BetaManagedAgentsBase64DocumentSource or BetaManagedAgentsPlainTextDocumentSource or BetaManagedAgentsURLDocumentSource or BetaManagedAgentsFileDocumentSource`

          The source of the document data.

          - `BetaManagedAgentsBase64DocumentSource object`

            Base64-encoded document data.

            - `type: "base64"`

            - `data: string`

              Base64-encoded document data.

              minLength: 1

            - `media_type: string`

              MIME type of the document (e.g., "application/pdf").

              minLength: 1

          - `BetaManagedAgentsPlainTextDocumentSource object`

            Plain text document content.

            - `type: "text"`

            - `data: string`

              The plain text content.

              minLength: 1

            - `media_type: "text/plain"`

              MIME type of the text content. Must be "text/plain".

          - `BetaManagedAgentsURLDocumentSource object`

            Document referenced by URL.

            - `type: "url"`

            - `url: string`

              URL of the document to fetch.

              minLength: 1

          - `BetaManagedAgentsFileDocumentSource object`

            Document referenced by file ID.

            - `type: "file"`

            - `file_id: string`

              ID of a previously uploaded file.

              minLength: 1

        - `context: optional string or null`

          Additional context about the document for the model.

        - `title: optional string or null`

          The title of the document.

      - `BetaManagedAgentsRedactedBlock object`

        Placeholder for content withheld by Anthropic model policy.

        - `type: "redacted"`

    - `sent_by: BetaManagedAgentsCallerIdentity or null`

      The caller that sent this event. Null when no sender was recorded.

      - `BetaManagedAgentsPersonActor object`

        A person who signed in through an identity provider.

        - `type: "person_actor"`

        - `issuer: string`

          The person's identity provider.

          maxLength: 512

        - `subject: string`

          The person's subject at that identity provider.

          maxLength: 1024

      - `BetaManagedAgentsRoleActor object`

        An IAM role.

        - `type: "role_actor"`

        - `arn: string`

          The IAM role's ARN.

          maxLength: 768

        - `role_id: string`

          The IAM role's unique ID.

          maxLength: 128

      - `BetaManagedAgentsIAMUserActor object`

        An IAM user.

        - `type: "iam_user_actor"`

        - `arn: string`

          The IAM user's ARN at the time of the request. Renaming the user changes its ARN and not its ID.

          maxLength: 768

        - `iam_user_id: string`

          The IAM user's unique ID.

          maxLength: 128

      - `BetaManagedAgentsRootUserActor object`

        The root user of an AWS account.

        - `type: "root_user_actor"`

        - `arn: string`

          The root user's ARN.

          maxLength: 768

    - `processed_at: optional string`

      Timestamp when the agent finished processing this message. Omitted while the event is queued.

      format: date-time

  - `BetaManagedAgentsBedrockUserInterruptEvent object`

    An interrupt event that pauses agent execution and returns control to the user.

    - `type: "user.interrupt"`

    - `id: string`

      Unique identifier for this event.

      pattern: ^sevt_(local_)?01[1-9A-HJ-NP-Za-km-z]{22}$

    - `sent_by: BetaManagedAgentsCallerIdentity or null`

      The caller that sent this event. Null when no sender was recorded.

    - `processed_at: optional string`

      Timestamp when the interrupt was processed. Omitted while the event is queued.

      format: date-time

    - `session_thread_id: optional string`

      If absent, interrupts every non-archived thread in a multiagent session (or the primary alone in a single-agent session). If present, interrupts only the named thread.

      pattern: ^sthr_(local_)?01[1-9A-HJ-NP-Za-km-z]{22}$

  - `BetaManagedAgentsBedrockUserToolConfirmationEvent object`

    A tool confirmation event that approves or denies a pending tool execution.

    - `type: "user.tool_confirmation"`

    - `id: string`

      Unique identifier for this event.

      pattern: ^sevt_(local_)?01[1-9A-HJ-NP-Za-km-z]{22}$

    - `result: "allow" or "deny"`

      The confirmation result: 'allow' or 'deny'.

      - `"allow"`

      - `"deny"`

    - `sent_by: BetaManagedAgentsCallerIdentity or null`

      The caller that sent this event. Null when no sender was recorded.

    - `tool_use_id: string`

      The id of the `agent.tool_use`, `agent.mcp_tool_use` or `agent.custom_tool_use` event this confirmation answers. That event has `evaluated_permission` `ask`. A `session.status_idle` event's `stop_reason.event_ids` field can also list the id, but that event can come much later, or never.

      pattern: ^(sevt_|toolu_)[A-Za-z0-9_-]+$

    - `deny_message: optional string`

      Message providing context for a 'deny' decision.

    - `processed_at: optional string`

      Timestamp when the confirmation was processed. Omitted while the event is queued.

      format: date-time

    - `session_thread_id: optional string`

      Set by the server to the subagent thread this confirmation was routed to. Omitted when it was routed to the primary thread.

      pattern: ^sthr_(local_)?01[1-9A-HJ-NP-Za-km-z]{22}$

  - `BetaManagedAgentsBedrockUserCustomToolResultEvent object`

    Event sent by the client providing the result of a custom tool execution.

    - `type: "user.custom_tool_result"`

    - `id: string`

      Unique identifier for this event.

      pattern: ^sevt_(local_)?01[1-9A-HJ-NP-Za-km-z]{22}$

    - `custom_tool_use_id: string`

      The id of the `agent.custom_tool_use` event this result corresponds to. A `session.status_idle` event's `stop_reason.event_ids` field can also list the id, but that event can come much later, or never.

    - `sent_by: BetaManagedAgentsCallerIdentity or null`

      The caller that sent this event. Null when no sender was recorded.

    - `content: optional array of BetaManagedAgentsTextBlock or BetaManagedAgentsImageBlock or BetaManagedAgentsDocumentBlock or BetaManagedAgentsSearchResultBlock`

      The result content returned by the tool.

      - `BetaManagedAgentsTextBlock object`

        Regular text content.

      - `BetaManagedAgentsImageBlock object`

        Image content specified directly as base64 data or as a reference via a URL.

      - `BetaManagedAgentsDocumentBlock object`

        Document content, either specified directly as base64 data, as text, or as a reference via a URL.

      - `BetaManagedAgentsSearchResultBlock object`

        A block containing a web search result.

        - `type: "search_result"`

        - `citations: BetaManagedAgentsSearchResultCitations`

          Citation settings for this search result.

          - `enabled: boolean`

            Whether citations are enabled for this search result.

        - `content: array of BetaManagedAgentsSearchResultContent`

          Array of text content blocks from the search result.

          - `type: "text"`

          - `text: string`

            The text content.

            minLength: 1

        - `source: string`

          The URL source of the search result.

          minLength: 1

        - `title: string`

          The title of the search result.

          minLength: 1

    - `is_error: optional boolean`

      Whether the tool execution resulted in an error.

    - `processed_at: optional string`

      Timestamp when this result was processed. Omitted while the event is queued.

      format: date-time

    - `session_thread_id: optional string`

      Set by the server to the subagent thread this result was routed to. Omitted when it was routed to the primary thread.

      pattern: ^sthr_(local_)?01[1-9A-HJ-NP-Za-km-z]{22}$

  - `BetaManagedAgentsBedrockUserDefineOutcomeEvent object`

    A stored `user.define_outcome` event. It holds the server-generated `outcome_id` that the `span.outcome_evaluation_*` events reference. Amazon Bedrock does not support outcomes: a request that sends this event fails with a 400 error. When the error has details, `error.details.error_code` is `feature_unsupported_on_platform`.

    - `type: "user.define_outcome"`

    - `id: string`

      Unique identifier for this event.

      pattern: ^sevt_(local_)?01[1-9A-HJ-NP-Za-km-z]{22}$

    - `description: string`

      What the agent should produce. Copied from the input event.

    - `max_iterations: number or null`

      Evaluate-then-revise cycles before giving up. Null when the input event set none.

      format: int32

    - `outcome_id: string`

      Server-generated `outc_` ID for this outcome. Referenced by `span.outcome_evaluation_*` events and the session's `outcome_evaluations` list.

      pattern: ^outc_(local_)?01[1-9A-HJ-NP-Za-km-z]{22}$

    - `processed_at: string`

      The arrival time while the outcome waits, then the time the server processed the event.

      format: date-time

    - `rubric: BetaManagedAgentsFileRubric or BetaManagedAgentsTextRubric`

      How to grade the outcome.

      - `BetaManagedAgentsFileRubric object`

        Rubric referenced by a file uploaded via the Files API.

        - `type: "file"`

        - `file_id: string`

          ID of the rubric file.

      - `BetaManagedAgentsTextRubric object`

        Rubric content provided inline as text.

        - `type: "text"`

        - `content: string`

          Rubric content. Plain text or markdown — the grader treats it as freeform text.

    - `sent_by: BetaManagedAgentsCallerIdentity or null`

      The caller that sent this event. Null when no sender was recorded.

  - `BetaManagedAgentsUserToolResultEvent object`

    Event sent by the client providing the result of an agent-toolset tool execution. Only valid on `self_hosted` environments, where sandbox-routed tools are executed by the client rather than the server.

    - `type: "user.tool_result"`

    - `id: string`

      Unique identifier for this event.

    - `tool_use_id: string`

      The id of the `agent.tool_use` event this result corresponds to, which can be found in the last `session.status_idle` [event's](https://platform.claude.com/docs/en/api/beta/sessions/events/list?sdk=http#beta_managed_agents_session_requires_action.event_ids) `stop_reason.event_ids` field. If the session has `async_tools` enabled, the session may never enter the idle state, so watch for `agent.tool_use` events and not session status. Run a call only if its `evaluated_permission` is `allow`, or after a `user.tool_confirmation` allows it.

    - `content: optional array of BetaManagedAgentsTextBlock or BetaManagedAgentsImageBlock or BetaManagedAgentsDocumentBlock or BetaManagedAgentsSearchResultBlock`

      The result content returned by the tool.

      - `BetaManagedAgentsTextBlock object`

        Regular text content.

      - `BetaManagedAgentsImageBlock object`

        Image content specified directly as base64 data or as a reference via a URL.

      - `BetaManagedAgentsDocumentBlock object`

        Document content, either specified directly as base64 data, as text, or as a reference via a URL.

      - `BetaManagedAgentsSearchResultBlock object`

        A block containing a web search result.

    - `is_error: optional boolean or null`

      Whether the tool execution resulted in an error.

    - `processed_at: optional string or null`

      Timestamp when this result was processed.

      format: date-time

    - `session_thread_id: optional string or null`

      Set by the server to the subagent thread this result was routed to. Omitted when it was routed to the primary thread.

  - `BetaManagedAgentsBedrockSystemMessageEvent object`

    A mid-conversation system message event. Carries system-role content that is appended to the session as a `role: "system"` turn.

    - `type: "system.message"`

    - `id: string`

      Unique identifier for this event.

      pattern: ^sevt_(local_)?01[1-9A-HJ-NP-Za-km-z]{22}$

    - `content: array of BetaManagedAgentsSystemContentBlock`

      System content blocks. Text-only.

      - `type: "text"`

      - `text: string`

        The text content.

        minLength: 1

    - `sent_by: BetaManagedAgentsCallerIdentity or null`

      The caller that sent this event. Null when no sender was recorded.

    - `processed_at: optional string`

      Timestamp when this system message was processed. Omitted while the event is queued.

      format: date-time

  - `BetaManagedAgentsAgentCustomToolUseEvent object`

    Event emitted when the agent calls a custom tool. When `evaluated_permission` is present, act on it as soon as this event arrives, without waiting for `session.status_idle`: on `allow`, run the tool and send `user.custom_tool_result`; on `ask`, send `user.tool_confirmation`; on `deny`, do not run the tool. The session stays `running` while it has other work to do, so an idle event for this call can come much later, or never. When `evaluated_permission` is absent, no decision is shown and the server may have refused the call: run it only once a `session.status_idle` lists its id in `stop_reason.event_ids`, even if that takes a long time or never happens. In either case, the server can close a call before the client answers it, for example at an interrupt: a result for this event's id that the client did not send then appears on the thread that made the call. The call is then over: do not start the tool, stop it if it is running, and send nothing more for this id.

    - `type: "agent.custom_tool_use"`

    - `id: string`

      Unique identifier for this event.

    - `input: map[unknown]`

      Input parameters for the tool call.

    - `name: string`

      Name of the custom tool being called.

    - `processed_at: string`

      Timestamp when this tool use was processed.

      format: date-time

    - `evaluated_permission: optional BetaManagedAgentsAgentEvaluatedPermission`

      The server's permission decision for this call. allow: the call waits for the client to run the tool and send `user.custom_tool_result`. ask: the call waits for a `user.tool_confirmation` naming this event's id; if the client allows the call, it then runs the tool and sends `user.custom_tool_result` for the same id, and no new `agent.custom_tool_use` event comes for it. deny: the call is not for the client to run; the server closes it with an error result itself, and any result the client sends for this id has no effect. Can be absent, for example on events recorded before custom tools carried a permission policy. An absent value is not a decision, and the server may have refused the call: run such a call only once a `session.status_idle` lists its id in `stop_reason.event_ids`. If `evaluated_permission` is present, do not wait for an idle event.

      - `"allow"`

      - `"ask"`

      - `"deny"`

    - `evaluation: optional BetaManagedAgentsAgentToolEvaluation`

      Which resolved permission_policy produced evaluated_permission: always_allow, always_ask, or auto (with the server's per-invocation judgement). Absent when evaluated_permission is absent, and when the server refused the call before any policy applied (for example, the tool was removed from the session); such a refusal has evaluated_permission deny.

      - `BetaManagedAgentsAgentToolEvaluationAlwaysAllow object`

        The resolved permission_policy was always_allow; accompanies evaluated_permission "allow".

        - `type: "always_allow"`

      - `BetaManagedAgentsAgentToolEvaluationAlwaysAsk object`

        The resolved permission_policy was always_ask; accompanies evaluated_permission "ask".

        - `type: "always_ask"`

      - `BetaManagedAgentsAgentToolEvaluationAuto object`

        The resolved permission_policy was auto: the server judged this invocation individually.

        - `type: "auto"`

        - `evaluated_permission: BetaManagedAgentsAgentAutoEvaluatedPermission`

          The server's judgement for this invocation.

          - `BetaManagedAgentsAgentAutoEvaluatedPermissionAllow object`

            The server judged the invocation safe to execute without client approval.

            - `type: "allow"`

          - `BetaManagedAgentsAgentAutoEvaluatedPermissionAsk object`

            The server reached no judgement; the invocation is held for client approval.

            - `type: "ask"`

            - `reason_code: string`

              The judgement's grounds in registry-bound terms, for client branching and audit rather than end-user display. Open registry; currently "indeterminate" (no judgement was reached). Clients must tolerate values outside this set.

              maxLength: 64

          - `BetaManagedAgentsAgentAutoEvaluatedPermissionDeny object`

            The server judged the invocation high-risk, or reached no judgement and did not hold it for client approval (for example, because the organization is out of credits or has reached a spend limit): it is not executed, and an error tool result is appended in its place.

            - `type: "deny"`

            - `reason_code: string`

              The judgement's grounds in registry-bound terms. Open registry; currently "high_risk" (judged high-risk; the call does not run) and "indeterminate" (no judgement was reached; the call does not run). Clients must tolerate values outside this set.

              maxLength: 64

    - `session_thread_id: optional string or null`

      When set, this event was cross-posted from a subagent's thread to surface its custom tool use on the primary thread's stream. Empty on the thread's own events. Informational only: the server routes the matching `user.custom_tool_result` by `custom_tool_use_id`, so clients do not send it back.

  - `BetaManagedAgentsAgentMessageEvent object`

    An agent response event in the session conversation.

    - `type: "agent.message"`

    - `id: string`

      Unique identifier for this event.

    - `content: array of BetaManagedAgentsTextBlock or BetaManagedAgentsRedactedBlock`

      Array of text blocks comprising the agent response.

      - `BetaManagedAgentsTextBlock object`

        Regular text content.

      - `BetaManagedAgentsRedactedBlock object`

        Placeholder for content withheld by Anthropic model policy.

    - `processed_at: string`

      Timestamp when this response was generated.

      format: date-time

  - `BetaManagedAgentsAgentThinkingEvent object`

    Indicates the agent is making forward progress via extended thinking. A progress signal, not a content carrier.

    - `type: "agent.thinking"`

    - `id: string`

      Unique identifier for this event.

    - `processed_at: string`

      Timestamp when this thinking was produced.

      format: date-time

  - `BetaManagedAgentsAgentMCPToolUseEvent object`

    Event emitted when the agent invokes a tool provided by an MCP server.

    - `type: "agent.mcp_tool_use"`

    - `id: string`

      Unique identifier for this event.

    - `input: map[unknown]`

      Input parameters for the tool call.

    - `mcp_server_name: string`

      Name of the MCP server providing the tool.

    - `name: string`

      Name of the MCP tool being used.

    - `processed_at: string`

      Timestamp when this event was processed.

      format: date-time

    - `evaluated_permission: optional BetaManagedAgentsAgentEvaluatedPermission`

      The evaluated permission policy for this tool invocation.

    - `evaluation: optional BetaManagedAgentsAgentToolEvaluation`

      Which resolved permission_policy produced evaluated_permission: always_allow, always_ask, or auto (with the server's per-invocation judgement). Absent only when the server refused the call before any policy applied (for example, the named tool is not enabled in the session); such a refusal has evaluated_permission deny. An event recorded before this field existed reads as the arm its evaluated_permission implies (always_allow for allow, always_ask for ask).

    - `session_thread_id: optional string or null`

      When set, this event was cross-posted from a subagent's thread to surface its permission request on the primary thread's stream. Empty on the thread's own events. Informational only: the server routes the matching `user.tool_confirmation` by `tool_use_id`, so clients do not send it back.

  - `BetaManagedAgentsBedrockAgentMCPToolResultEvent object`

    Event representing the result of an MCP tool execution.

    - `type: "agent.mcp_tool_result"`

    - `id: string`

      Unique identifier for this event.

      pattern: ^sevt_(local_)?01[1-9A-HJ-NP-Za-km-z]{22}$

    - `content: array of BetaManagedAgentsTextBlock or BetaManagedAgentsImageBlock or BetaManagedAgentsDocumentBlock or BetaManagedAgentsSearchResultBlock`

      The result content returned by the tool.

      - `BetaManagedAgentsTextBlock object`

        Regular text content.

      - `BetaManagedAgentsImageBlock object`

        Image content specified directly as base64 data or as a reference via a URL.

      - `BetaManagedAgentsDocumentBlock object`

        Document content, either specified directly as base64 data, as text, or as a reference via a URL.

      - `BetaManagedAgentsSearchResultBlock object`

        A block containing a web search result.

    - `is_error: boolean`

      Whether the tool execution resulted in an error.

    - `mcp_tool_use_id: string`

      The id of the `agent.mcp_tool_use` event this result corresponds to.

      pattern: ^sevt_(local_)?01[1-9A-HJ-NP-Za-km-z]{22}$

    - `processed_at: string or null`

      Timestamp when this event was processed. Null while the result is queued.

      format: date-time

  - `BetaManagedAgentsAgentToolUseEvent object`

    Event emitted when the agent invokes a built-in agent tool.

    - `type: "agent.tool_use"`

    - `id: string`

      Unique identifier for this event.

    - `input: map[unknown]`

      Input parameters for the tool call.

    - `name: string`

      Name of the agent tool being used.

    - `processed_at: string`

      Timestamp when this event was processed.

      format: date-time

    - `evaluated_permission: optional BetaManagedAgentsAgentEvaluatedPermission`

      The evaluated permission policy for this tool invocation.

    - `evaluation: optional BetaManagedAgentsAgentToolEvaluation`

      Which resolved permission_policy produced evaluated_permission: always_allow, always_ask, or auto (with the server's per-invocation judgement). Absent only when the server refused the call before any policy applied (for example, the named tool is not enabled in the session); such a refusal has evaluated_permission deny. An event recorded before this field existed reads as the arm its evaluated_permission implies (always_allow for allow, always_ask for ask).

    - `session_thread_id: optional string or null`

      When set, this event was cross-posted from a subagent's thread to surface its permission request on the primary thread's stream. Empty on the thread's own events. Informational only: the server routes the matching `user.tool_confirmation` or `user.tool_result` by `tool_use_id`, so clients do not send it back.

  - `BetaManagedAgentsBedrockAgentToolResultEvent object`

    The result of a tool call that the service ran or ended itself, such as a memory tool call, or a built-in tool call that was interrupted or denied. A call that goes to the sandbox normally gets a `user.tool_result` event instead, even when the sandbox does not start or stops answering. Clients cannot send either event.

    - `type: "agent.tool_result"`

    - `id: string`

      Unique identifier for this event.

      pattern: ^sevt_(local_)?01[1-9A-HJ-NP-Za-km-z]{22}$

    - `content: array of BetaManagedAgentsTextBlock or BetaManagedAgentsImageBlock or BetaManagedAgentsDocumentBlock or BetaManagedAgentsSearchResultBlock`

      The result content returned by the tool.

      - `BetaManagedAgentsTextBlock object`

        Regular text content.

      - `BetaManagedAgentsImageBlock object`

        Image content specified directly as base64 data or as a reference via a URL.

      - `BetaManagedAgentsDocumentBlock object`

        Document content, either specified directly as base64 data, as text, or as a reference via a URL.

      - `BetaManagedAgentsSearchResultBlock object`

        A block containing a web search result.

    - `is_error: boolean`

      Whether the tool execution resulted in an error.

    - `processed_at: string or null`

      Timestamp when this event was processed. Null while the result is queued.

      format: date-time

    - `tool_use_id: string`

      The id of the `agent.tool_use` event this result corresponds to.

      pattern: ^sevt_(local_)?01[1-9A-HJ-NP-Za-km-z]{22}$

  - `BetaManagedAgentsAgentThreadMessageReceivedEvent object`

    Delivery event written to the target thread's input stream when an agent-to-agent message arrives.

    - `type: "agent.thread_message_received"`

    - `id: string`

      Unique identifier for this event.

    - `content: array of BetaManagedAgentsTextBlock or BetaManagedAgentsImageBlock or BetaManagedAgentsDocumentBlock or BetaManagedAgentsRedactedBlock`

      Message content blocks.

      - `BetaManagedAgentsTextBlock object`

        Regular text content.

      - `BetaManagedAgentsImageBlock object`

        Image content specified directly as base64 data or as a reference via a URL.

      - `BetaManagedAgentsDocumentBlock object`

        Document content, either specified directly as base64 data, as text, or as a reference via a URL.

      - `BetaManagedAgentsRedactedBlock object`

        Placeholder for content withheld by Anthropic model policy.

    - `from_session_thread_id: string`

      Public `sthr_` ID of the thread that sent the message.

    - `processed_at: string`

      Timestamp when the message was received.

      format: date-time

    - `from_agent_name: optional string or null`

      Name of the callable agent this message came from. Absent when received from the primary agent.

  - `BetaManagedAgentsAgentThreadMessageSentEvent object`

    Observability event emitted to the sender's output stream when an agent-to-agent message is sent.

    - `type: "agent.thread_message_sent"`

    - `id: string`

      Unique identifier for this event.

    - `content: array of BetaManagedAgentsTextBlock or BetaManagedAgentsImageBlock or BetaManagedAgentsDocumentBlock or BetaManagedAgentsRedactedBlock`

      Message content blocks.

      - `BetaManagedAgentsTextBlock object`

        Regular text content.

      - `BetaManagedAgentsImageBlock object`

        Image content specified directly as base64 data or as a reference via a URL.

      - `BetaManagedAgentsDocumentBlock object`

        Document content, either specified directly as base64 data, as text, or as a reference via a URL.

      - `BetaManagedAgentsRedactedBlock object`

        Placeholder for content withheld by Anthropic model policy.

    - `processed_at: string`

      Timestamp when the message was sent.

      format: date-time

    - `to_session_thread_id: string`

      Public `sthr_` ID of the thread the message was sent to.

    - `to_agent_name: optional string or null`

      Name of the callable agent this message was sent to. Absent when sent to the primary agent.

  - `BetaManagedAgentsAgentThreadContextCompactedEvent object`

    Indicates that context compaction (summarization) occurred during the session.

    - `type: "agent.thread_context_compacted"`

    - `id: string`

      Unique identifier for this event.

    - `processed_at: string`

      Timestamp when compaction was processed.

      format: date-time

  - `BetaManagedAgentsBedrockSessionErrorEvent object`

    An error event indicating a problem occurred during session execution.

    - `type: "session.error"`

    - `id: string`

      Unique identifier for this event.

      pattern: ^sevt_(local_)?01[1-9A-HJ-NP-Za-km-z]{22}$

    - `error: BetaManagedAgentsUnknownErrorObject or BetaManagedAgentsModelOverloadedErrorObject or BetaManagedAgentsModelRateLimitedErrorObject or 11 more`

      - `BetaManagedAgentsUnknownErrorObject object`

        An unknown or unexpected error occurred during session execution. A fallback variant; clients that don't recognize a new error code can match on `retry_status` and `message` alone.

        - `type: "unknown_error"`

        - `message: string`

          Human-readable error description.

        - `retry_status: BetaManagedAgentsRetryStatusRetrying or BetaManagedAgentsRetryStatusExhausted or BetaManagedAgentsRetryStatusTerminal`

          What the client should do next.

          - `BetaManagedAgentsRetryStatusRetrying object`

            The server is retrying automatically. Client should wait; the same error type may fire again as retrying, then once as exhausted when the retry budget runs out.

            - `type: "retrying"`

          - `BetaManagedAgentsRetryStatusExhausted object`

            This turn is dead and the session returns to idle. Client may send a new prompt. User messages that the agent has not yet read stay queued for a later turn. If the session has `async_tools` enabled, it can stay `running` with no time limit. The client can send a new prompt before it goes idle, which can end open tool calls. It can also go idle with `requires_action` if a tool call still waits on the client.

            - `type: "exhausted"`

          - `BetaManagedAgentsRetryStatusTerminal object`

            The session encountered a terminal error and will transition to `terminated` state.

            - `type: "terminal"`

      - `BetaManagedAgentsModelOverloadedErrorObject object`

        The model is currently overloaded. Emitted after automatic retries are exhausted.

        - `type: "model_overloaded_error"`

        - `message: string`

          Human-readable error description.

        - `retry_status: BetaManagedAgentsRetryStatusRetrying or BetaManagedAgentsRetryStatusExhausted or BetaManagedAgentsRetryStatusTerminal`

          What the client should do next.

          - `BetaManagedAgentsRetryStatusRetrying object`

            The server is retrying automatically. Client should wait; the same error type may fire again as retrying, then once as exhausted when the retry budget runs out.

          - `BetaManagedAgentsRetryStatusExhausted object`

            This turn is dead and the session returns to idle. Client may send a new prompt. User messages that the agent has not yet read stay queued for a later turn. If the session has `async_tools` enabled, it can stay `running` with no time limit. The client can send a new prompt before it goes idle, which can end open tool calls. It can also go idle with `requires_action` if a tool call still waits on the client.

          - `BetaManagedAgentsRetryStatusTerminal object`

            The session encountered a terminal error and will transition to `terminated` state.

      - `BetaManagedAgentsModelRateLimitedErrorObject object`

        The model request was rate-limited.

        - `type: "model_rate_limited_error"`

        - `message: string`

          Human-readable error description.

        - `retry_status: BetaManagedAgentsRetryStatusRetrying or BetaManagedAgentsRetryStatusExhausted or BetaManagedAgentsRetryStatusTerminal`

          What the client should do next.

          - `BetaManagedAgentsRetryStatusRetrying object`

            The server is retrying automatically. Client should wait; the same error type may fire again as retrying, then once as exhausted when the retry budget runs out.

          - `BetaManagedAgentsRetryStatusExhausted object`

            This turn is dead and the session returns to idle. Client may send a new prompt. User messages that the agent has not yet read stay queued for a later turn. If the session has `async_tools` enabled, it can stay `running` with no time limit. The client can send a new prompt before it goes idle, which can end open tool calls. It can also go idle with `requires_action` if a tool call still waits on the client.

          - `BetaManagedAgentsRetryStatusTerminal object`

            The session encountered a terminal error and will transition to `terminated` state.

      - `BetaManagedAgentsModelRequestFailedErrorObject object`

        A model request failed for a reason other than overload or rate-limiting.

        - `type: "model_request_failed_error"`

        - `message: string`

          Human-readable error description.

        - `retry_status: BetaManagedAgentsRetryStatusRetrying or BetaManagedAgentsRetryStatusExhausted or BetaManagedAgentsRetryStatusTerminal`

          What the client should do next.

          - `BetaManagedAgentsRetryStatusRetrying object`

            The server is retrying automatically. Client should wait; the same error type may fire again as retrying, then once as exhausted when the retry budget runs out.

          - `BetaManagedAgentsRetryStatusExhausted object`

            This turn is dead and the session returns to idle. Client may send a new prompt. User messages that the agent has not yet read stay queued for a later turn. If the session has `async_tools` enabled, it can stay `running` with no time limit. The client can send a new prompt before it goes idle, which can end open tool calls. It can also go idle with `requires_action` if a tool call still waits on the client.

          - `BetaManagedAgentsRetryStatusTerminal object`

            The session encountered a terminal error and will transition to `terminated` state.

      - `BetaManagedAgentsMCPConnectionFailedErrorObject object`

        Failed to connect to an MCP server.

        - `type: "mcp_connection_failed_error"`

        - `mcp_server_name: string`

          Name of the MCP server that failed to connect.

        - `message: string`

          Human-readable error description.

        - `retry_status: BetaManagedAgentsRetryStatusRetrying or BetaManagedAgentsRetryStatusExhausted or BetaManagedAgentsRetryStatusTerminal`

          What the client should do next.

          - `BetaManagedAgentsRetryStatusRetrying object`

            The server is retrying automatically. Client should wait; the same error type may fire again as retrying, then once as exhausted when the retry budget runs out.

          - `BetaManagedAgentsRetryStatusExhausted object`

            This turn is dead and the session returns to idle. Client may send a new prompt. User messages that the agent has not yet read stay queued for a later turn. If the session has `async_tools` enabled, it can stay `running` with no time limit. The client can send a new prompt before it goes idle, which can end open tool calls. It can also go idle with `requires_action` if a tool call still waits on the client.

          - `BetaManagedAgentsRetryStatusTerminal object`

            The session encountered a terminal error and will transition to `terminated` state.

      - `BetaManagedAgentsMCPAuthenticationFailedErrorObject object`

        Authentication to an MCP server failed.

        - `type: "mcp_authentication_failed_error"`

        - `mcp_server_name: string`

          Name of the MCP server that failed authentication.

        - `message: string`

          Human-readable error description.

        - `retry_status: BetaManagedAgentsRetryStatusRetrying or BetaManagedAgentsRetryStatusExhausted or BetaManagedAgentsRetryStatusTerminal`

          What the client should do next.

          - `BetaManagedAgentsRetryStatusRetrying object`

            The server is retrying automatically. Client should wait; the same error type may fire again as retrying, then once as exhausted when the retry budget runs out.

          - `BetaManagedAgentsRetryStatusExhausted object`

            This turn is dead and the session returns to idle. Client may send a new prompt. User messages that the agent has not yet read stay queued for a later turn. If the session has `async_tools` enabled, it can stay `running` with no time limit. The client can send a new prompt before it goes idle, which can end open tool calls. It can also go idle with `requires_action` if a tool call still waits on the client.

          - `BetaManagedAgentsRetryStatusTerminal object`

            The session encountered a terminal error and will transition to `terminated` state.

      - `BetaManagedAgentsToolUseLimitReachedErrorObject object`

        The turn stopped at one of two limits on tool use, not because a request failed. One limit is on tool-use rounds (one model response that calls tools, plus running those tools, is one round). The other is on model responses in a row that each request a single tool call and are cut off by the model's output or context limit before the call is complete. None of those calls runs. `message` states the limit that applied. The thread goes idle with `stop_reason: retries_exhausted` (a child thread then terminates); the next `user.message` starts a new turn. If the session has `async_tools` enabled, the thread can stay `running` first. It can also go idle with `requires_action`, without terminating, if a tool call still waits on the client.

        - `type: "tool_use_limit_reached_error"`

        - `message: string`

          Human-readable error description.

        - `retry_status: BetaManagedAgentsRetryStatusRetrying or BetaManagedAgentsRetryStatusExhausted or BetaManagedAgentsRetryStatusTerminal`

          What the client should do next.

          - `BetaManagedAgentsRetryStatusRetrying object`

            The server is retrying automatically. Client should wait; the same error type may fire again as retrying, then once as exhausted when the retry budget runs out.

          - `BetaManagedAgentsRetryStatusExhausted object`

            This turn is dead and the session returns to idle. Client may send a new prompt. User messages that the agent has not yet read stay queued for a later turn. If the session has `async_tools` enabled, it can stay `running` with no time limit. The client can send a new prompt before it goes idle, which can end open tool calls. It can also go idle with `requires_action` if a tool call still waits on the client.

          - `BetaManagedAgentsRetryStatusTerminal object`

            The session encountered a terminal error and will transition to `terminated` state.

      - `BetaManagedAgentsCompactionLimitReachedErrorObject object`

        The turn stopped because the context was compacted the maximum number of times in a row without the model producing a message or a tool call, not because a request failed. The thread goes idle with `stop_reason: retries_exhausted` (a child thread then terminates); the next `user.message` starts a new turn. If the session has `async_tools` enabled, the thread can stay `running` first. It can also go idle with `requires_action`, without terminating, if a tool call still waits on the client.

        - `type: "compaction_limit_reached_error"`

        - `message: string`

          Human-readable error description.

        - `retry_status: BetaManagedAgentsRetryStatusRetrying or BetaManagedAgentsRetryStatusExhausted or BetaManagedAgentsRetryStatusTerminal`

          What the client should do next.

          - `BetaManagedAgentsRetryStatusRetrying object`

            The server is retrying automatically. Client should wait; the same error type may fire again as retrying, then once as exhausted when the retry budget runs out.

          - `BetaManagedAgentsRetryStatusExhausted object`

            This turn is dead and the session returns to idle. Client may send a new prompt. User messages that the agent has not yet read stay queued for a later turn. If the session has `async_tools` enabled, it can stay `running` with no time limit. The client can send a new prompt before it goes idle, which can end open tool calls. It can also go idle with `requires_action` if a tool call still waits on the client.

          - `BetaManagedAgentsRetryStatusTerminal object`

            The session encountered a terminal error and will transition to `terminated` state.

      - `BetaManagedAgentsS3AccessDeniedErrorObject object`

        S3 refused the sandbox's execution role, or the bucket does not belong to the account that created the session. No tool runs in the sandbox until it starts successfully.

        - `type: "s3_access_denied_error"`

        - `message: string`

          Human-readable error description.

        - `path: string or null`

          The `mount_path` of the entry that failed. Null when it could not be identified.

        - `retry_status: BetaManagedAgentsRetryStatusRetrying or BetaManagedAgentsRetryStatusExhausted or BetaManagedAgentsRetryStatusTerminal`

          What the client should do next. Always `exhausted`. Fix the cause before trying again. This error can end a running turn with the stop reason `retries_exhausted`. To retry, send a new message, which tries the mounts and copies again. Messages the session already accepted are kept, so do not send them again. If the session is already idle, it keeps its stop reason, and no `session.status_idle` event follows.

          - `BetaManagedAgentsRetryStatusRetrying object`

            The server is retrying automatically. Client should wait; the same error type may fire again as retrying, then once as exhausted when the retry budget runs out.

          - `BetaManagedAgentsRetryStatusExhausted object`

            This turn is dead and the session returns to idle. Client may send a new prompt. User messages that the agent has not yet read stay queued for a later turn. If the session has `async_tools` enabled, it can stay `running` with no time limit. The client can send a new prompt before it goes idle, which can end open tool calls. It can also go idle with `requires_action` if a tool call still waits on the client.

          - `BetaManagedAgentsRetryStatusTerminal object`

            The session encountered a terminal error and will transition to `terminated` state.

      - `BetaManagedAgentsS3NotFoundErrorObject object`

        The bucket of a mount, or the object of a copy, does not exist. No tool runs in the sandbox until it starts successfully.

        - `type: "s3_not_found_error"`

        - `message: string`

          Human-readable error description.

        - `path: string or null`

          The `mount_path` of the entry that failed. Null when it could not be identified.

        - `retry_status: BetaManagedAgentsRetryStatusRetrying or BetaManagedAgentsRetryStatusExhausted or BetaManagedAgentsRetryStatusTerminal`

          What the client should do next. Always `exhausted`. Fix the cause before trying again. This error can end a running turn with the stop reason `retries_exhausted`. To retry, send a new message, which tries the mounts and copies again. Messages the session already accepted are kept, so do not send them again. If the session is already idle, it keeps its stop reason, and no `session.status_idle` event follows.

          - `BetaManagedAgentsRetryStatusRetrying object`

            The server is retrying automatically. Client should wait; the same error type may fire again as retrying, then once as exhausted when the retry budget runs out.

          - `BetaManagedAgentsRetryStatusExhausted object`

            This turn is dead and the session returns to idle. Client may send a new prompt. User messages that the agent has not yet read stay queued for a later turn. If the session has `async_tools` enabled, it can stay `running` with no time limit. The client can send a new prompt before it goes idle, which can end open tool calls. It can also go idle with `requires_action` if a tool call still waits on the client.

          - `BetaManagedAgentsRetryStatusTerminal object`

            The session encountered a terminal error and will transition to `terminated` state.

      - `BetaManagedAgentsS3MountErrorObject object`

        A mount failed, and no more specific error type describes the cause. It can also be sent, with a null `path`, when the sandbox is not ready in time. No tool runs in the sandbox until it starts successfully.

        - `type: "s3_mount_error"`

        - `message: string`

          Human-readable error description.

        - `path: string or null`

          The `mount_path` of the entry that failed. Null when it could not be identified.

        - `retry_status: BetaManagedAgentsRetryStatusRetrying or BetaManagedAgentsRetryStatusExhausted or BetaManagedAgentsRetryStatusTerminal`

          What the client should do next. Always `exhausted`. Fix the cause, if there is one, before trying again. This error can end a running turn with the stop reason `retries_exhausted`. To retry, send a new message, which tries the mounts and copies again. Messages the session already accepted are kept, so do not send them again. If the session is already idle, it keeps its stop reason, and no `session.status_idle` event follows. If the sandbox stopped while a tool call was running and the retry fails too, create a new session.

          - `BetaManagedAgentsRetryStatusRetrying object`

            The server is retrying automatically. Client should wait; the same error type may fire again as retrying, then once as exhausted when the retry budget runs out.

          - `BetaManagedAgentsRetryStatusExhausted object`

            This turn is dead and the session returns to idle. Client may send a new prompt. User messages that the agent has not yet read stay queued for a later turn. If the session has `async_tools` enabled, it can stay `running` with no time limit. The client can send a new prompt before it goes idle, which can end open tool calls. It can also go idle with `requires_action` if a tool call still waits on the client.

          - `BetaManagedAgentsRetryStatusTerminal object`

            The session encountered a terminal error and will transition to `terminated` state.

      - `BetaManagedAgentsS3CopyErrorObject object`

        A copy failed, and no more specific error type describes the cause. An object over the `s3_object` size limits is one such cause. No tool runs in the sandbox until it starts successfully.

        - `type: "s3_copy_error"`

        - `message: string`

          Human-readable error description.

        - `path: string or null`

          The `mount_path` of the entry that failed. Null when it could not be identified.

        - `retry_status: BetaManagedAgentsRetryStatusRetrying or BetaManagedAgentsRetryStatusExhausted or BetaManagedAgentsRetryStatusTerminal`

          What the client should do next. Always `exhausted`. Fix the cause before trying again. This error can end a running turn with the stop reason `retries_exhausted`. To retry, send a new message, which tries the mounts and copies again. Messages the session already accepted are kept, so do not send them again. If the session is already idle, it keeps its stop reason, and no `session.status_idle` event follows.

          - `BetaManagedAgentsRetryStatusRetrying object`

            The server is retrying automatically. Client should wait; the same error type may fire again as retrying, then once as exhausted when the retry budget runs out.

          - `BetaManagedAgentsRetryStatusExhausted object`

            This turn is dead and the session returns to idle. Client may send a new prompt. User messages that the agent has not yet read stay queued for a later turn. If the session has `async_tools` enabled, it can stay `running` with no time limit. The client can send a new prompt before it goes idle, which can end open tool calls. It can also go idle with `requires_action` if a tool call still waits on the client.

          - `BetaManagedAgentsRetryStatusTerminal object`

            The session encountered a terminal error and will transition to `terminated` state.

      - `BetaManagedAgentsMountPathConflictErrorObject object`

        The `mount_path` of an `s3_mount` or `s3_object` is at, above, or under a mount the sandbox already holds. An `s3_object` under storage kept for this session alone, such as AgentCore session storage, is not a conflict. A retry cannot clear the conflict: create a new session with another path, or change the sandbox.

        - `type: "mount_path_conflict_error"`

        - `message: string`

          Human-readable error description.

        - `path: string or null`

          The `mount_path` of the entry that failed. Null when it could not be identified.

        - `retry_status: BetaManagedAgentsRetryStatusRetrying or BetaManagedAgentsRetryStatusExhausted or BetaManagedAgentsRetryStatusTerminal`

          What the client should do next. Always `exhausted`. Create a new session with another path, or change the sandbox. This error can end a running turn with the stop reason `retries_exhausted`. If the session is already idle, it keeps its stop reason, and no `session.status_idle` event follows.

          - `BetaManagedAgentsRetryStatusRetrying object`

            The server is retrying automatically. Client should wait; the same error type may fire again as retrying, then once as exhausted when the retry budget runs out.

          - `BetaManagedAgentsRetryStatusExhausted object`

            This turn is dead and the session returns to idle. Client may send a new prompt. User messages that the agent has not yet read stay queued for a later turn. If the session has `async_tools` enabled, it can stay `running` with no time limit. The client can send a new prompt before it goes idle, which can end open tool calls. It can also go idle with `requires_action` if a tool call still waits on the client.

          - `BetaManagedAgentsRetryStatusTerminal object`

            The session encountered a terminal error and will transition to `terminated` state.

      - `BetaManagedAgentsWorkingDirectoryErrorObject object`

        `working_directory` does not exist, and the user the session's tools run as may not create it. A retry cannot clear it: create a new session with another path, or change the sandbox.

        - `type: "working_directory_error"`

        - `message: string`

          Human-readable error description.

        - `path: string or null`

          The session's `working_directory`. Null when it could not be identified.

        - `retry_status: BetaManagedAgentsRetryStatusRetrying or BetaManagedAgentsRetryStatusExhausted or BetaManagedAgentsRetryStatusTerminal`

          What the client should do next. Always `exhausted`. Create a new session with another path, or change the sandbox. This error can end a running turn with the stop reason `retries_exhausted`. If the session is already idle, it keeps its stop reason, and no `session.status_idle` event follows.

          - `BetaManagedAgentsRetryStatusRetrying object`

            The server is retrying automatically. Client should wait; the same error type may fire again as retrying, then once as exhausted when the retry budget runs out.

          - `BetaManagedAgentsRetryStatusExhausted object`

            This turn is dead and the session returns to idle. Client may send a new prompt. User messages that the agent has not yet read stay queued for a later turn. If the session has `async_tools` enabled, it can stay `running` with no time limit. The client can send a new prompt before it goes idle, which can end open tool calls. It can also go idle with `requires_action` if a tool call still waits on the client.

          - `BetaManagedAgentsRetryStatusTerminal object`

            The session encountered a terminal error and will transition to `terminated` state.

    - `processed_at: string`

      Timestamp when the error occurred.

      format: date-time

  - `BetaManagedAgentsSessionStatusRescheduledEvent object`

    Indicates the session is recovering from an error state and is rescheduled for execution.

    - `type: "session.status_rescheduled"`

    - `id: string`

      Unique identifier for this event.

    - `processed_at: string`

      Timestamp of status change.

      format: date-time

  - `BetaManagedAgentsSessionStatusRunningEvent object`

    Indicates the session is actively running and the agent is working.

    - `type: "session.status_running"`

    - `id: string`

      Unique identifier for this event.

    - `processed_at: string`

      Timestamp of status change.

      format: date-time

  - `BetaManagedAgentsSessionStatusIdleEvent object`

    Indicates the agent has paused and is awaiting user input.

    - `type: "session.status_idle"`

    - `id: string`

      Unique identifier for this event.

    - `processed_at: string`

      Timestamp of status change.

      format: date-time

    - `stop_details: BetaManagedAgentsSessionRefusalStopDetails or null`

      Structured information about why the session stopped. `null` when there is nothing more to report.

      - `type: "refusal"`

      - `category: "cyber" or "bio" or "frontier_llm" or 3 more or null`

        The policy category that triggered the refusal, or `null` when there is no named category. New values can be added over time.

        - `"cyber"`

        - `"bio"`

        - `"frontier_llm"`

        - `"reasoning_extraction"`

        - `"general_harms"`

        - `"cryptanalysis"`

      - `explanation: string or null`

        Human-readable explanation of the refusal, or `null` when none is available. The wording can change, so do not parse it.

    - `stop_reason: BetaManagedAgentsSessionEndTurn or BetaManagedAgentsSessionRequiresAction or BetaManagedAgentsSessionRetriesExhausted or 2 more`

      - `BetaManagedAgentsSessionEndTurn object`

        The agent completed its turn naturally and is ready for the next user message.

        - `type: "end_turn"`

      - `BetaManagedAgentsSessionRequiresAction object`

        The agent is idle waiting on one or more blocking user-input events (tool confirmation, custom tool result, etc.). Resolving all of them transitions the session back to running. If the session has `async_tools` enabled, it can also go back to running after some of them are resolved, after an accepted `user.message`, or with no input from the client.

        - `type: "requires_action"`

        - `event_ids: array of string`

          The ids of events the agent is blocked on. Resolving fewer than all re-emits `session.status_idle` with the remainder. If the session has `async_tools` enabled, it can go to `running` first, and the next idle event can list other ids. Several idle events can list the same id, so execute each call only once.

      - `BetaManagedAgentsSessionRetriesExhausted object`

        The turn ended because repeated errors exhausted the retry budget or an error escalated to `retry_status: 'exhausted'`.

        - `type: "retries_exhausted"`

      - `BetaManagedAgentsSessionBudgetReached object`

        The agent stopped because the session's tracked list cost reached its budget, or because its usage includes a model with no list price (which the budget cannot measure). Raise the budget to continue — or, if raising is rejected because a model has no list price, remove the budget.

        - `type: "budget_reached"`

      - `BetaManagedAgentsSessionRefusal object`

        The turn ended because the model's response was refused, for example by a safety classifier.

        - `type: "refusal"`

  - `BetaManagedAgentsSessionStatusTerminatedEvent object`

    Indicates the session has terminated, either due to an error or completion.

    - `type: "session.status_terminated"`

    - `id: string`

      Unique identifier for this event.

    - `processed_at: string`

      Timestamp of status change.

      format: date-time

  - `BetaManagedAgentsSessionThreadCreatedEvent object`

    Emitted when a child thread is created. Written to the parent thread's output stream so clients observing the session see child creation.

    - `type: "session.thread_created"`

    - `id: string`

      Unique identifier for this event.

    - `agent_name: string`

      Name of the callable agent the thread runs.

    - `processed_at: string`

      Timestamp when the thread was created.

      format: date-time

    - `session_thread_id: string`

      Public `sthr_` ID of the newly created thread.

    - `workflow_run_id: string or null`

      Identifier of the workflow run that created the thread, or `null` for any other thread.

  - `BetaManagedAgentsSessionThreadStatusRunningEvent object`

    A session thread has begun executing. Emitted on the thread's own stream and cross-posted to the primary stream for child threads.

    - `type: "session.thread_status_running"`

    - `id: string`

      Unique identifier for this event.

    - `agent_name: string`

      Name of the agent the thread runs.

    - `processed_at: string`

      Timestamp of the status transition.

      format: date-time

    - `session_thread_id: string`

      Public sthr_ ID of the thread that started running.

  - `BetaManagedAgentsSessionThreadStatusIdleEvent object`

    A session thread has yielded and is awaiting input. Emitted on the thread's own stream and cross-posted to the primary stream for child threads.

    - `type: "session.thread_status_idle"`

    - `id: string`

      Unique identifier for this event.

    - `agent_name: string`

      Name of the agent the thread runs.

    - `processed_at: string`

      Timestamp of the status transition.

      format: date-time

    - `session_thread_id: string`

      Public sthr_ ID of the thread that went idle.

    - `stop_details: BetaManagedAgentsSessionRefusalStopDetails or null`

      Structured information about why the thread stopped. `null` when there is nothing more to report.

    - `stop_reason: BetaManagedAgentsSessionEndTurn or BetaManagedAgentsSessionRequiresAction or BetaManagedAgentsSessionRetriesExhausted or 2 more`

      - `BetaManagedAgentsSessionEndTurn object`

        The agent completed its turn naturally and is ready for the next user message.

      - `BetaManagedAgentsSessionRequiresAction object`

        The agent is idle waiting on one or more blocking user-input events (tool confirmation, custom tool result, etc.). Resolving all of them transitions the session back to running. If the session has `async_tools` enabled, it can also go back to running after some of them are resolved, after an accepted `user.message`, or with no input from the client.

      - `BetaManagedAgentsSessionRetriesExhausted object`

        The turn ended because repeated errors exhausted the retry budget or an error escalated to `retry_status: 'exhausted'`.

      - `BetaManagedAgentsSessionBudgetReached object`

        The agent stopped because the session's tracked list cost reached its budget, or because its usage includes a model with no list price (which the budget cannot measure). Raise the budget to continue — or, if raising is rejected because a model has no list price, remove the budget.

      - `BetaManagedAgentsSessionRefusal object`

        The turn ended because the model's response was refused, for example by a safety classifier.

  - `BetaManagedAgentsSessionThreadStatusTerminatedEvent object`

    A session thread has terminated and will accept no further input. Emitted on the thread's own stream and cross-posted to the primary stream for child threads.

    - `type: "session.thread_status_terminated"`

    - `id: string`

      Unique identifier for this event.

    - `agent_name: string`

      Name of the agent the thread runs.

    - `processed_at: string`

      Timestamp of the status transition.

      format: date-time

    - `session_thread_id: string`

      Public sthr_ ID of the thread that terminated.

  - `BetaManagedAgentsSessionThreadStatusRescheduledEvent object`

    A session thread hit a transient error and is retrying automatically. Emitted on the thread's own stream and cross-posted to the primary stream for child threads.

    - `type: "session.thread_status_rescheduled"`

    - `id: string`

      Unique identifier for this event.

    - `agent_name: string`

      Name of the agent the thread runs.

    - `processed_at: string`

      Timestamp of the status transition.

      format: date-time

    - `session_thread_id: string`

      Public sthr_ ID of the thread that is retrying.

  - `BetaManagedAgentsBedrockSessionUpdatedEvent object`

    Emitted when a session update changed at least one field. The new configuration applies from the next turn.

    - `type: "session.updated"`

    - `id: string`

      Unique identifier for this event.

      pattern: ^sevt_(local_)?01[1-9A-HJ-NP-Za-km-z]{22}$

    - `processed_at: string`

      Timestamp when the update was applied.

      format: date-time

    - `sent_by: BetaManagedAgentsCallerIdentity or null`

      The caller that made the update. Null when none was recorded.

    - `agent: optional BetaManagedAgentsBedrockSessionAgent`

      The session's effective agent configuration after the update. Present only when the update changed `agent` (tools or mcp_servers); when present it is the full materialised snapshot, not a diff.

      - `type: "agent"`

      - `id: string`

        Unique identifier of the agent.

      - `description: string or null`

        Description of what the agent does. Null if unset.

      - `mcp_servers: array of BetaManagedAgentsGatewayMCPServer`

        MCP servers the agent connects to.

        - `BetaManagedAgentsAWSAgentCoreGatewayMCPServer object`

          MCP server connection through an Amazon Bedrock AgentCore gateway as returned in API responses.

          - `type: "aws_agentcore_gateway"`

          - `gateway_arn: string`

            ARN of the gateway.

          - `name: string`

            Unique name of this server, referenced by mcp_toolset configurations.

      - `model: BetaManagedAgentsModelConfig`

        Model the agent uses.

        - `id: BetaManagedAgentsModel`

          The model that will power your agent.

          See [models](https://docs.anthropic.com/en/docs/models-overview) for additional details and options.

          - `"claude-opus-5-6"`

            Powerful intelligence for coding, knowledge work, and long-running agents

          - `"claude-sonnet-5-6"`

            Efficient model for coding and agents

          - `"claude-fable-5-2"`

            Built for the most ambitious work in coding, enterprise workflows, and the sciences

          - `"claude-haiku-5-5"`

            Fastest model for high-volume, real-time tasks

          - `"claude-sonnet-5-5"`

            Efficient model for coding and agents

          - `"claude-opus-5-5"`

            Powerful intelligence for coding, knowledge work, and long-running agents

          - `"claude-fable-5-1"`

            Frontier intelligence for ambitious tasks across coding, scientific discovery, and enterprise workflows

          - `"claude-sonnet-5"`

            Efficient model for coding and agents

          - `"claude-fable-5"`

            Next generation of intelligence for the hardest knowledge work and coding problems

          - `"claude-opus-5"`

            Powerful intelligence for long-running agents and coding

          - `"claude-opus-4-8"`

            Powerful intelligence for long-running agents and coding

          - `"claude-opus-4-7"`

            Powerful intelligence for long-running agents and coding

          - `"claude-opus-4-6"`

            Powerful intelligence for long-running agents and coding

          - `"claude-sonnet-4-6"`

            Best combination of speed and intelligence

          - `"claude-haiku-4-5"`

          - `"claude-haiku-4-5-20251001"`

          - `"claude-opus-4-5"`

            **Deprecated**: Will reach end-of-life on January 22, 2027. Please migrate to claude-opus-5-5. Visit https://docs.anthropic.com/en/docs/resources/model-deprecations for more information.

            Powerful intelligence for long-running agents and coding

          - `"claude-opus-4-5-20251101"`

            **Deprecated**: Will reach end-of-life on January 22, 2027. Please migrate to claude-opus-5-5. Visit https://docs.anthropic.com/en/docs/resources/model-deprecations for more information.

            Powerful intelligence for long-running agents and coding

          - `string`

        - `effort: optional BetaManagedAgentsEffortLow or BetaManagedAgentsEffortMedium or BetaManagedAgentsEffortHigh or 2 more`

          How hard Claude works on each inference call. One of `low`, `medium`, `high`, `xhigh`, `max`. Always present; resolved to the per-model default at save time when not supplied.

          - `BetaManagedAgentsEffortLow object`

            Low effort. Favors latency over reasoning depth.

            - `type: "low"`

          - `BetaManagedAgentsEffortMedium object`

            Medium effort. Balances latency and reasoning depth.

            - `type: "medium"`

          - `BetaManagedAgentsEffortHigh object`

            High effort. Favors reasoning depth.

            - `type: "high"`

          - `BetaManagedAgentsEffortXHigh object`

            Extra-high effort. Not all models accept this level.

            - `type: "xhigh"`

          - `BetaManagedAgentsEffortMax object`

            Maximum effort. Favors reasoning depth over latency.

            - `type: "max"`

        - `inference_geo: optional string`

          Geographic region for model inference. When unset, requests fall through to the workspace's default_inference_geo.

        - `speed: optional "standard" or "fast"`

          Inference speed mode. `fast` provides significantly faster output token generation at premium pricing. Defaults to `standard`. Not all models support `fast`; invalid combinations are rejected at create time.

          - `"standard"`

          - `"fast"`

      - `multiagent: BetaManagedAgentsBedrockSessionMultiagent or null`

        Resolved multiagent orchestration configuration. Null when the agent is single-threaded.

        - `BetaManagedAgentsBedrockSessionMultiagentCoordinator object`

          Resolved coordinator topology with full agent definitions for each roster member.

          - `type: "coordinator"`

          - `agents: array of BetaManagedAgentsBedrockSessionRosterEntry`

            Full `agent` definitions the coordinator may spawn as session threads.

            - `BetaManagedAgentsBedrockSessionThreadAgent object`

              Resolved `agent` definition for a single `session_thread` on Amazon Bedrock. Snapshot of the agent at thread creation time. The multiagent roster is not repeated here; read it from the session's `agent`.

              - `type: "agent"`

              - `id: string`

                Unique identifier of the agent.

              - `description: string or null`

                Description of what the agent does. Null if unset.

              - `mcp_servers: array of BetaManagedAgentsGatewayMCPServer`

                MCP servers the agent connects to.

                - `BetaManagedAgentsAWSAgentCoreGatewayMCPServer object`

                  MCP server connection through an Amazon Bedrock AgentCore gateway as returned in API responses.

              - `model: BetaManagedAgentsModelConfig`

                Model the agent uses.

              - `name: string`

                Human-readable name of the agent.

              - `skills: array of BetaManagedAgentsSandboxSkill`

                Folders of skills available to the agent, with `{session_id}` filled in.

                - `BetaManagedAgentsSandboxPathSkill object`

                  A folder in the session's sandbox that contains skills, as returned in API responses.

                  - `type: "sandbox_path"`

                  - `path: string`

                    Absolute path of the folder.

                - `BetaManagedAgentsS3MountSkill object`

                  An S3 folder that contains skills, as returned in API responses.

                  - `type: "s3_mount"`

                  - `mount_path: string`

                    Where the folder is mounted in the sandbox.

                  - `region: string`

                    AWS Region of the bucket.

                  - `s3_uri: string`

                    The S3 folder, with exactly one trailing `/`. `{session_id}` is returned as written.

              - `system: string or null`

                System prompt. Null if unset.

              - `tools: array of BetaManagedAgentsBedrockAgentTool`

                Tool configurations available to the agent.

                - `BetaManagedAgentsAgentToolset20260401 object`

                  - `type: "agent_toolset_20260401"`

                  - `configs: array of BetaManagedAgentsAgentToolConfig`

                    - `BetaManagedAgentsBashToolConfig object`

                      Configuration for the bash tool.

                      - `type: "bash"`

                      - `enabled: boolean`

                      - `name: "bash"`

                      - `permission_policy: BetaManagedAgentsAlwaysAllowPolicy or BetaManagedAgentsAlwaysAskPolicy or BetaManagedAgentsAutoPolicy`

                        Permission policy for tool execution.

                        - `BetaManagedAgentsAlwaysAllowPolicy object`

                          Tool calls are automatically approved without user confirmation.

                          - `type: "always_allow"`

                        - `BetaManagedAgentsAlwaysAskPolicy object`

                          Tool calls require user confirmation before execution.

                          - `type: "always_ask"`

                        - `BetaManagedAgentsAutoPolicy object`

                          The server decides each tool call individually: it judges, from the tool, its input, and the session content so far, whether the call is safe to execute or high-risk, and evaluates it to allow when judged safe and to deny when judged high-risk. A call the server cannot reach a judgement on evaluates to ask, or for some causes to deny, for example when the organization is out of credits or has reached a spend limit.

                          - `type: "auto"`

                    - `BetaManagedAgentsEditToolConfig object`

                      Configuration for the edit tool.

                      - `type: "edit"`

                      - `enabled: boolean`

                      - `name: "edit"`

                      - `permission_policy: BetaManagedAgentsAlwaysAllowPolicy or BetaManagedAgentsAlwaysAskPolicy or BetaManagedAgentsAutoPolicy`

                        Permission policy for tool execution.

                        - `BetaManagedAgentsAlwaysAllowPolicy object`

                          Tool calls are automatically approved without user confirmation.

                        - `BetaManagedAgentsAlwaysAskPolicy object`

                          Tool calls require user confirmation before execution.

                        - `BetaManagedAgentsAutoPolicy object`

                          The server decides each tool call individually: it judges, from the tool, its input, and the session content so far, whether the call is safe to execute or high-risk, and evaluates it to allow when judged safe and to deny when judged high-risk. A call the server cannot reach a judgement on evaluates to ask, or for some causes to deny, for example when the organization is out of credits or has reached a spend limit.

                    - `BetaManagedAgentsReadToolConfig object`

                      Configuration for the read tool.

                      - `type: "read"`

                      - `enabled: boolean`

                      - `name: "read"`

                      - `permission_policy: BetaManagedAgentsAlwaysAllowPolicy or BetaManagedAgentsAlwaysAskPolicy or BetaManagedAgentsAutoPolicy`

                        Permission policy for tool execution.

                        - `BetaManagedAgentsAlwaysAllowPolicy object`

                          Tool calls are automatically approved without user confirmation.

                        - `BetaManagedAgentsAlwaysAskPolicy object`

                          Tool calls require user confirmation before execution.

                        - `BetaManagedAgentsAutoPolicy object`

                          The server decides each tool call individually: it judges, from the tool, its input, and the session content so far, whether the call is safe to execute or high-risk, and evaluates it to allow when judged safe and to deny when judged high-risk. A call the server cannot reach a judgement on evaluates to ask, or for some causes to deny, for example when the organization is out of credits or has reached a spend limit.

                    - `BetaManagedAgentsWriteToolConfig object`

                      Configuration for the write tool.

                      - `type: "write"`

                      - `enabled: boolean`

                      - `name: "write"`

                      - `permission_policy: BetaManagedAgentsAlwaysAllowPolicy or BetaManagedAgentsAlwaysAskPolicy or BetaManagedAgentsAutoPolicy`

                        Permission policy for tool execution.

                        - `BetaManagedAgentsAlwaysAllowPolicy object`

                          Tool calls are automatically approved without user confirmation.

                        - `BetaManagedAgentsAlwaysAskPolicy object`

                          Tool calls require user confirmation before execution.

                        - `BetaManagedAgentsAutoPolicy object`

                          The server decides each tool call individually: it judges, from the tool, its input, and the session content so far, whether the call is safe to execute or high-risk, and evaluates it to allow when judged safe and to deny when judged high-risk. A call the server cannot reach a judgement on evaluates to ask, or for some causes to deny, for example when the organization is out of credits or has reached a spend limit.

                    - `BetaManagedAgentsGlobToolConfig object`

                      Configuration for the glob tool.

                      - `type: "glob"`

                      - `enabled: boolean`

                      - `name: "glob"`

                      - `permission_policy: BetaManagedAgentsAlwaysAllowPolicy or BetaManagedAgentsAlwaysAskPolicy or BetaManagedAgentsAutoPolicy`

                        Permission policy for tool execution.

                        - `BetaManagedAgentsAlwaysAllowPolicy object`

                          Tool calls are automatically approved without user confirmation.

                        - `BetaManagedAgentsAlwaysAskPolicy object`

                          Tool calls require user confirmation before execution.

                        - `BetaManagedAgentsAutoPolicy object`

                          The server decides each tool call individually: it judges, from the tool, its input, and the session content so far, whether the call is safe to execute or high-risk, and evaluates it to allow when judged safe and to deny when judged high-risk. A call the server cannot reach a judgement on evaluates to ask, or for some causes to deny, for example when the organization is out of credits or has reached a spend limit.

                    - `BetaManagedAgentsGrepToolConfig object`

                      Configuration for the grep tool.

                      - `type: "grep"`

                      - `enabled: boolean`

                      - `name: "grep"`

                      - `permission_policy: BetaManagedAgentsAlwaysAllowPolicy or BetaManagedAgentsAlwaysAskPolicy or BetaManagedAgentsAutoPolicy`

                        Permission policy for tool execution.

                        - `BetaManagedAgentsAlwaysAllowPolicy object`

                          Tool calls are automatically approved without user confirmation.

                        - `BetaManagedAgentsAlwaysAskPolicy object`

                          Tool calls require user confirmation before execution.

                        - `BetaManagedAgentsAutoPolicy object`

                          The server decides each tool call individually: it judges, from the tool, its input, and the session content so far, whether the call is safe to execute or high-risk, and evaluates it to allow when judged safe and to deny when judged high-risk. A call the server cannot reach a judgement on evaluates to ask, or for some causes to deny, for example when the organization is out of credits or has reached a spend limit.

                    - `BetaManagedAgentsWebFetchToolConfig object`

                      Configuration for the web_fetch tool.

                      - `type: "web_fetch"`

                      - `enabled: boolean`

                      - `name: "web_fetch"`

                      - `permission_policy: BetaManagedAgentsAlwaysAllowPolicy or BetaManagedAgentsAlwaysAskPolicy or BetaManagedAgentsAutoPolicy`

                        Permission policy for tool execution.

                        - `BetaManagedAgentsAlwaysAllowPolicy object`

                          Tool calls are automatically approved without user confirmation.

                        - `BetaManagedAgentsAlwaysAskPolicy object`

                          Tool calls require user confirmation before execution.

                        - `BetaManagedAgentsAutoPolicy object`

                          The server decides each tool call individually: it judges, from the tool, its input, and the session content so far, whether the call is safe to execute or high-risk, and evaluates it to allow when judged safe and to deny when judged high-risk. A call the server cannot reach a judgement on evaluates to ask, or for some causes to deny, for example when the organization is out of credits or has reached a spend limit.

                      - `url_sources: BetaManagedAgentsWebFetchURLSources or null`

                        Which sources contribute URLs the tool may fetch, always in the object form. Null when not set, which allows every source.

                        - `client_tool_results: BetaManagedAgentsWebFetchURLSourceToolFilter or null`

                          Which custom tools' results contribute URLs that may be fetched. Null when not set, which allows every custom tool's results.

                          - `BetaManagedAgentsWebFetchURLSourceAll object`

                            Every URL from this source may be fetched. This is the default.

                            - `type: "all"`

                          - `BetaManagedAgentsWebFetchURLSourceNone object`

                            This source contributes no URLs that may be fetched.

                            - `type: "none"`

                          - `BetaManagedAgentsWebFetchURLSourceOnly object`

                            Only the named tools' results contribute URLs that may be fetched.

                            - `type: "only"`

                            - `tools: array of BetaManagedAgentsWebFetchURLSourceToolReference`

                              The tools whose results contribute. Between 1 and 128 entries, each with a different name. An empty list is rejected; use "none" to allow no tool's results.

                              - `type: "tool_reference"`

                                Must be "tool_reference".

                              - `name: string`

                                Name of the tool. Compared exactly, so upper and lower case letters are different.

                                minLength: 1, maxLength: 128

                          - `BetaManagedAgentsWebFetchURLSourceExcept object`

                            Every tool's results contribute URLs that may be fetched, except the named tools' results.

                            - `type: "except"`

                            - `tools: array of BetaManagedAgentsWebFetchURLSourceToolReference`

                              The tools whose results do not contribute. Between 1 and 128 entries, each with a different name. An empty list is rejected; use "all" to leave out no tool's results.

                              - `type: "tool_reference"`

                                Must be "tool_reference".

                              - `name: string`

                                Name of the tool. Compared exactly, so upper and lower case letters are different.

                                minLength: 1, maxLength: 128

                        - `server_tool_results: BetaManagedAgentsWebFetchURLSourceToolFilter or null`

                          Which of the web_search and web_fetch tools' results contribute URLs that may be fetched. Null when not set, which allows both.

                        - `user_input: BetaManagedAgentsWebFetchURLSourceUserInput or null`

                          Whether URLs in the text of user messages may be fetched. Null when not set, which allows them.

                          - `BetaManagedAgentsWebFetchURLSourceAll object`

                            Every URL from this source may be fetched. This is the default.

                          - `BetaManagedAgentsWebFetchURLSourceNone object`

                            This source contributes no URLs that may be fetched.

                      - `allowed_domains: optional array of string`

                      - `blocked_domains: optional array of string`

                      - `max_content_tokens: optional number or null`

                        format: int32

                    - `BetaManagedAgentsWebSearchToolConfig object`

                      Configuration for the web_search tool.

                      - `type: "web_search"`

                      - `enabled: boolean`

                      - `name: "web_search"`

                      - `permission_policy: BetaManagedAgentsAlwaysAllowPolicy or BetaManagedAgentsAlwaysAskPolicy or BetaManagedAgentsAutoPolicy`

                        Permission policy for tool execution.

                        - `BetaManagedAgentsAlwaysAllowPolicy object`

                          Tool calls are automatically approved without user confirmation.

                        - `BetaManagedAgentsAlwaysAskPolicy object`

                          Tool calls require user confirmation before execution.

                        - `BetaManagedAgentsAutoPolicy object`

                          The server decides each tool call individually: it judges, from the tool, its input, and the session content so far, whether the call is safe to execute or high-risk, and evaluates it to allow when judged safe and to deny when judged high-risk. A call the server cannot reach a judgement on evaluates to ask, or for some causes to deny, for example when the organization is out of credits or has reached a spend limit.

                      - `allowed_domains: optional array of string`

                      - `blocked_domains: optional array of string`

                      - `user_location: optional BetaManagedAgentsUserLocation or null`

                        Approximate user location for search result localization.

                        - `type: "approximate"`

                          Location precision. Only "approximate" is supported.

                        - `city: optional string or null`

                          City name.

                          minLength: 1, maxLength: 255

                        - `country: optional string or null`

                          Two-letter ISO 3166-1 country code, uppercase.

                          pattern: ^[A-Z]{2}$

                        - `region: optional string or null`

                          Region or state name.

                          minLength: 1, maxLength: 255

                        - `timezone: optional string or null`

                          IANA timezone identifier, e.g. "America/Los_Angeles".

                          minLength: 1, maxLength: 255

                  - `default_config: BetaManagedAgentsAgentToolsetDefaultConfig`

                    Resolved default configuration for agent tools.

                    - `enabled: boolean`

                    - `permission_policy: BetaManagedAgentsAlwaysAllowPolicy or BetaManagedAgentsAlwaysAskPolicy or BetaManagedAgentsAutoPolicy`

                      Permission policy for tool execution.

                      - `BetaManagedAgentsAlwaysAllowPolicy object`

                        Tool calls are automatically approved without user confirmation.

                      - `BetaManagedAgentsAlwaysAskPolicy object`

                        Tool calls require user confirmation before execution.

                      - `BetaManagedAgentsAutoPolicy object`

                        The server decides each tool call individually: it judges, from the tool, its input, and the session content so far, whether the call is safe to execute or high-risk, and evaluates it to allow when judged safe and to deny when judged high-risk. A call the server cannot reach a judgement on evaluates to ask, or for some causes to deny, for example when the organization is out of credits or has reached a spend limit.

                - `BetaManagedAgentsMCPToolset object`

                  - `type: "mcp_toolset"`

                  - `configs: array of BetaManagedAgentsMCPToolConfig`

                    - `enabled: boolean`

                    - `name: string`

                    - `permission_policy: BetaManagedAgentsAlwaysAllowPolicy or BetaManagedAgentsAlwaysAskPolicy or BetaManagedAgentsAutoPolicy`

                      Permission policy for tool execution.

                      - `BetaManagedAgentsAlwaysAllowPolicy object`

                        Tool calls are automatically approved without user confirmation.

                      - `BetaManagedAgentsAlwaysAskPolicy object`

                        Tool calls require user confirmation before execution.

                      - `BetaManagedAgentsAutoPolicy object`

                        The server decides each tool call individually: it judges, from the tool, its input, and the session content so far, whether the call is safe to execute or high-risk, and evaluates it to allow when judged safe and to deny when judged high-risk. A call the server cannot reach a judgement on evaluates to ask, or for some causes to deny, for example when the organization is out of credits or has reached a spend limit.

                  - `default_config: BetaManagedAgentsMCPToolsetDefaultConfig`

                    Resolved default configuration for all tools from an MCP server.

                    - `enabled: boolean`

                    - `permission_policy: BetaManagedAgentsAlwaysAllowPolicy or BetaManagedAgentsAlwaysAskPolicy or BetaManagedAgentsAutoPolicy`

                      Permission policy for tool execution.

                      - `BetaManagedAgentsAlwaysAllowPolicy object`

                        Tool calls are automatically approved without user confirmation.

                      - `BetaManagedAgentsAlwaysAskPolicy object`

                        Tool calls require user confirmation before execution.

                      - `BetaManagedAgentsAutoPolicy object`

                        The server decides each tool call individually: it judges, from the tool, its input, and the session content so far, whether the call is safe to execute or high-risk, and evaluates it to allow when judged safe and to deny when judged high-risk. A call the server cannot reach a judgement on evaluates to ask, or for some causes to deny, for example when the organization is out of credits or has reached a spend limit.

                  - `mcp_server_name: string`

                - `BetaManagedAgentsCustomTool object`

                  A custom tool as returned in API responses.

                  - `type: "custom"`

                  - `description: string`

                  - `input_schema: BetaManagedAgentsCustomToolInputSchema`

                    JSON Schema for custom tool input parameters.

                    - `type: "object"`

                    - `properties: optional map[unknown] or null`

                    - `required: optional array of string or null`

                  - `name: string`

                  - `permission_policy: optional BetaManagedAgentsAlwaysAllowPolicy or BetaManagedAgentsAlwaysAskPolicy or BetaManagedAgentsAutoPolicy`

                    Permission policy for this tool. Can be absent when none was set, which means always_allow.

                    - `BetaManagedAgentsAlwaysAllowPolicy object`

                      Tool calls are automatically approved without user confirmation.

                    - `BetaManagedAgentsAlwaysAskPolicy object`

                      Tool calls require user confirmation before execution.

                    - `BetaManagedAgentsAutoPolicy object`

                      The server decides each tool call individually: it judges, from the tool, its input, and the session content so far, whether the call is safe to execute or high-risk, and evaluates it to allow when judged safe and to deny when judged high-risk. A call the server cannot reach a judgement on evaluates to ask, or for some causes to deny, for example when the organization is out of credits or has reached a spend limit.

                - `BetaManagedAgentsMemoryToolset20261030 object`

                  The memory toolset of an agent, with every default filled in.

                  - `type: "memory_toolset_20261030"`

                  - `configs: array of BetaManagedAgentsMemoryToolConfig`

                    The entries the request sent, in its order. Empty if it sent none.

                    - `type: BetaManagedAgentsMemoryToolName`

                      The same value as `name`.

                      - `"memory_list"`

                      - `"memory_read"`

                      - `"memory_search"`

                      - `"memory_write"`

                      - `"memory_str_replace"`

                      - `"memory_append"`

                      - `"memory_delete"`

                    - `enabled: boolean`

                    - `name: BetaManagedAgentsMemoryToolName`

                      Memory tool identifier. `memory_list`, `memory_read` and `memory_search` read. `memory_write`, `memory_str_replace`, `memory_append` and `memory_delete` write.

                    - `permission_policy: BetaManagedAgentsAlwaysAllowPolicy or BetaManagedAgentsAlwaysAskPolicy or BetaManagedAgentsAutoPolicy`

                      Permission policy for tool execution.

                      - `BetaManagedAgentsAlwaysAllowPolicy object`

                        Tool calls are automatically approved without user confirmation.

                      - `BetaManagedAgentsAlwaysAskPolicy object`

                        Tool calls require user confirmation before execution.

                      - `BetaManagedAgentsAutoPolicy object`

                        The server decides each tool call individually: it judges, from the tool, its input, and the session content so far, whether the call is safe to execute or high-risk, and evaluates it to allow when judged safe and to deny when judged high-risk. A call the server cannot reach a judgement on evaluates to ask, or for some causes to deny, for example when the organization is out of credits or has reached a spend limit.

                  - `default_config: BetaManagedAgentsAgentToolsetDefaultConfig`

                    Resolved default configuration for agent tools.

              - `version: number`

                Version of the agent the snapshot was taken from.

                format: int32

      - `name: string`

        Human-readable name of the agent.

      - `skills: array of BetaManagedAgentsSandboxSkill`

        Folders of skills available to the agent, with `{session_id}` filled in.

        - `BetaManagedAgentsSandboxPathSkill object`

          A folder in the session's sandbox that contains skills, as returned in API responses.

        - `BetaManagedAgentsS3MountSkill object`

          An S3 folder that contains skills, as returned in API responses.

      - `system: string or null`

        System prompt. Null if unset.

      - `tools: array of BetaManagedAgentsBedrockAgentTool`

        Tool configurations available to the agent.

        - `BetaManagedAgentsAgentToolset20260401 object`

        - `BetaManagedAgentsMCPToolset object`

        - `BetaManagedAgentsCustomTool object`

          A custom tool as returned in API responses.

        - `BetaManagedAgentsMemoryToolset20261030 object`

          The memory toolset of an agent, with every default filled in.

      - `version: number`

        Version of the agent the session was created from.

        format: int32

    - `budget: optional BetaManagedAgentsBudgetLimit or null`

      The session's budget after the update: the new budget when set or replaced, or null when the update removed it. Present only when the update changed the budget.

      - `type: "limit"`

      - `max_list_cost: BetaMonetaryAmount`

        Maximum list cost the session may accrue. List price is used regardless of any negotiated discount, so the cap fires at or before the actual charge.

        - `amount: string`

          Amount in minor units of the currency, as an integer decimal string with no leading zeros: "2500" is $25.00 and "50" is fifty cents. A string rather than a number so no float rounding is ever applied.

          maxLength: 19, pattern: ^(0|[1-9]\d*)$

        - `currency: BetaCurrency`

          Uppercase ISO-4217 currency code. `USD` is the only currency currently supported; the accepted set is closed and grows only when a new currency is priced.

    - `metadata: optional map[string]`

      The session's full metadata after the update, when this field has entries. If the field is absent or `{}`, the metadata did not change or was cleared. To get the metadata, read the session.

    - `title: optional string`

      The session's new title. Present only when the update changed it.

  - `BetaManagedAgentsSessionDeletedEvent object`

    Emitted when a session has been deleted. Terminates any active event stream — no further events will be emitted for this session.

    - `type: "session.deleted"`

    - `id: string`

      Unique identifier for this event.

    - `processed_at: string`

      Timestamp when the session was deleted.

      format: date-time

  - `BetaManagedAgentsSessionUsageEvent object`

    Periodic snapshot of the session's cumulative usage and tracked list cost.

    - `type: "session.usage"`

    - `id: string`

      Unique identifier for this event.

    - `processed_at: string`

      Timestamp when the snapshot was taken.

      format: date-time

    - `usage: BetaManagedAgentsSessionUsageSnapshot`

      The session's cumulative usage at the snapshot time.

      - `active_seconds: optional number`

        Cumulative time in seconds during which the session had at least one thread in running status. Overlapping activity from concurrent threads is counted once. This is the duration the session's runtime cost is priced on.

        format: double

      - `cache_creation: optional BetaManagedAgentsCacheCreationUsage`

        Tokens used to create prompt cache entries, broken down by cache TTL.

        - `ephemeral_1h_input_tokens: optional number`

          Tokens used to create 1-hour ephemeral cache entries.

          format: int64

        - `ephemeral_5m_input_tokens: optional number`

          Tokens used to create 5-minute ephemeral cache entries.

          format: int64

      - `cache_read_input_tokens: optional number`

        Total tokens read from prompt cache.

        format: int64

      - `input_tokens: optional number`

        Total input tokens consumed across all turns.

        format: int64

      - `list_cost: optional BetaMonetaryAmount`

        Cumulative list cost of the session across all turns, priced at public list rates.

      - `output_tokens: optional number`

        Total output tokens generated across all turns.

        format: int64

      - `server_tool_use: optional BetaManagedAgentsServerToolUsage`

        Cumulative server-executed tool usage across all turns.

        - `web_fetch_requests: optional number`

          Number of server-executed web fetch requests.

          format: int32

        - `web_search_requests: optional number`

          Number of server-executed web search requests.

          format: int32

    - `budget: optional BetaManagedAgentsBudgetLimit or null`

      The session's configured budget at the snapshot time, or null when the session has no budget.

  - `BetaManagedAgentsBedrockAgentMCPElicitationEvent object`

    An MCP server needs a person to act before it can finish a tool call, for example to sign in or give consent at a link. MCP calls this an elicitation. The person is the one who signed in through an identity provider and created the session: the `person_actor` in the session's `created_by`. The service sends this event only on a session that a person created and whose agent names a gateway that takes the person's token. On any other session, for example one whose `created_by` is a `role_actor`, a tool call whose MCP server asks ends with an error result.

    Show the request to the person, then send a `user.mcp_elicitation_response` event. Until then, or until a `user.interrupt` reaches the thread, the call waits. Such an interrupt ends the tool call with an error result, and the service applies no answer after it. The wait has no default answer and no time limit, but you can answer only while the session accepts events: a terminated or archived session accepts none. If the person needs a new link, send `accept`. A new link comes only if the MCP server asks again.

    Act on this event when it arrives. Do not wait for `session.status_idle`, which comes only when every thread is idle. The `session.thread_status_idle` event of the waiting thread has `stop_reason.type` `requires_action`, and its `stop_reason.event_ids` holds this event's id.

    - `type: "agent.mcp_elicitation"`

    - `id: string`

      Identifier for this event. A child thread's event has two copies, one in each stream, with the same id. A `user.mcp_elicitation_response` names it in `mcp_elicitation_id`.

      pattern: ^sevt_(local_)?01[1-9A-HJ-NP-Za-km-z]{22}$

    - `mcp_server_name: string`

      Name of the MCP server that asks. It is the same name as on the `agent.mcp_tool_use` event of the waiting call, and it names an entry of `mcp_servers` on the agent whose thread made the call.

    - `mcp_tool_use_id: string`

      The id of the `agent.mcp_tool_use` event of the waiting call. That event has the tool's name. If a child thread made the call, that event may be in the child thread's stream and not in the primary thread's stream. On the primary thread's copy of this event, `session_thread_id` names that thread.

      pattern: ^sevt_(local_)?01[1-9A-HJ-NP-Za-km-z]{22}$

    - `processed_at: string`

      Timestamp when this event was processed.

      format: date-time

    - `request: BetaManagedAgentsBedrockMCPElicitationRequest`

      What the MCP server asks the person to do.

      - `BetaManagedAgentsBedrockMCPElicitationURLRequest object`

        A link that the MCP server asks the person to open. The MCP server writes both the link and the message, and the service checks the form of the link and its host, not the page that it leads to. Every AWS account shares that host, so the host does not show who made the link or where it leads. Treat the link and the message as untrusted content from the MCP server. Show the person the whole link and which MCP server asks (`mcp_server_name` on the `agent.mcp_elicitation` event). Do not fetch or open the link until the person chooses to. Open it in a browser view that neither your application nor a model can read.

        - `type: "url"`

        - `message: string`

          Plain text from the MCP server, at most 10,000 characters. Empty when the MCP server gave none. The service takes the link out of this text: a word that holds the link's host reads `[link removed]`, and the whole text reads `[link removed]` when another word holds a part of the link that can be secret. Show it as plain text. Do not turn any address in it into a clickable link.

        - `url: string or null`

          The link, an `https` address of at most 8,192 bytes on the host `bedrock-agentcore.{region}.amazonaws.com`, where `{region}` is the AWS Region in the gateway's `gateway_arn`, with no port, user name or password. Only the person who created the session can read it. Every other caller gets null: to get the link, your application must read this event while signed in as that person.

    - `session_thread_id: string or null`

      The id of the child thread that made the call. It has a value only on the copy of this event in the primary thread's stream. Null on the child thread's own stream, and when the primary thread made the call. Both copies have the same `id`, so answer once.

      pattern: ^sthr_(local_)?01[1-9A-HJ-NP-Za-km-z]{22}$

  - `BetaManagedAgentsBedrockUserMCPElicitationResponseEvent object`

    An answer to an `agent.mcp_elicitation`, as the service returns it. The event list holds only the answer that the service applied. The response to your send-events request holds this event for every answer, even for an answer that the service did not apply.

    - `type: "user.mcp_elicitation_response"`

    - `id: string`

      Unique identifier for this event.

      pattern: ^sevt_(local_)?01[1-9A-HJ-NP-Za-km-z]{22}$

    - `mcp_elicitation_id: string`

      The id of the `agent.mcp_elicitation` event that this answers.

      pattern: ^sevt_(local_)?01[1-9A-HJ-NP-Za-km-z]{22}$

    - `processed_at: string or null`

      Timestamp when the service applied the answer. Null until then, so it is always null in the response to your send-events request.

      format: date-time

    - `response: BetaManagedAgentsBedrockMCPElicitationResponse`

      The answer. More types can be added: if you read a type that you do not recognize, treat the elicitation as answered.

      - `BetaManagedAgentsBedrockMCPElicitationAccept object`

        Send this in any of three cases: your application has completed the consent (see the parameters of `user.mcp_elicitation_response`), the person has already given the same consent at a different link, or the person needs a new link. The service then makes the tool call again with the same input, and writes no second `agent.mcp_tool_use` event. If the tool is by then removed or disabled, or the `mcp_servers` entry of that name has changed, the service does not make the call, and the tool call ends with an error result. If the first call already changed something, that change can happen twice. `accept` does not show that the consent succeeded: only the MCP server knows that, and it can ask again with a new `agent.mcp_elicitation`.

        - `type: "accept"`

      - `BetaManagedAgentsBedrockMCPElicitationDecline object`

        The person said no. The tool call ends with an error result.

        - `type: "decline"`

      - `BetaManagedAgentsBedrockMCPElicitationCancel object`

        The person left without choosing. The tool call ends with an error result.

        - `type: "cancel"`

    - `sent_by: BetaManagedAgentsCallerIdentity or null`

      The caller that sent this event. Null when no sender was recorded.

    - `session_thread_id: string or null`

      The id of the child thread that waited. Null if the primary thread made the call. It can also be null in the response to your send-events request, for an answer that the service did not apply. This event is in the primary thread's stream.

      pattern: ^sthr_(local_)?01[1-9A-HJ-NP-Za-km-z]{22}$

  - `BetaManagedAgentsSpanModelRequestStartEvent object`

    Emitted when a model request is initiated by the agent.

    - `type: "span.model_request_start"`

    - `id: string`

      Unique identifier for this event.

    - `processed_at: string`

      Timestamp when the model request started.

      format: date-time

  - `BetaManagedAgentsSpanModelRequestEndEvent object`

    Emitted when a model request completes.

    - `type: "span.model_request_end"`

    - `id: string`

      Unique identifier for this event.

    - `is_error: boolean or null`

      Whether the model request resulted in an error.

    - `model_request_start_id: string`

      The id of the corresponding `span.model_request_start` event.

    - `model_usage: BetaManagedAgentsSpanModelUsage`

      Token usage for this model request.

      - `cache_creation_input_tokens: number`

        Tokens used to create prompt cache in this request.

        format: int32

      - `cache_read_input_tokens: number`

        Tokens read from prompt cache in this request.

        format: int32

      - `input_tokens: number`

        Input tokens consumed by this request.

        format: int32

      - `output_tokens: number`

        Output tokens generated by this request.

        format: int32

      - `speed: optional "standard" or "fast" or null`

        Inference speed tier this request actually ran at. Mirrors `usage.speed` on /v1/messages. Only present when the fast-mode beta is active.

        - `"standard"`

        - `"fast"`

    - `processed_at: string`

      Timestamp when the model request completed.

      format: date-time

  - `BetaManagedAgentsSpanOutcomeEvaluationStartEvent object`

    Emitted when an outcome evaluation cycle begins.

    - `type: "span.outcome_evaluation_start"`

    - `id: string`

      Unique identifier for this event.

    - `iteration: number`

      0-indexed revision cycle. 0 is the first evaluation; 1 is the re-evaluation after the first revision; etc.

      format: int32

    - `outcome_id: string`

      The `outc_` ID of the outcome being evaluated.

    - `processed_at: string`

      Timestamp when outcome evaluation started.

      format: date-time

  - `BetaManagedAgentsSpanOutcomeEvaluationOngoingEvent object`

    Periodic heartbeat emitted while an outcome evaluation cycle is in progress. Distinguishes 'evaluation is actively running' from 'evaluation is stuck' between the corresponding `span.outcome_evaluation_start` and `span.outcome_evaluation_end` events.

    - `type: "span.outcome_evaluation_ongoing"`

    - `id: string`

      Unique identifier for this event.

    - `iteration: number`

      0-indexed revision cycle, matching the corresponding `span.outcome_evaluation_start`.

      format: int32

    - `outcome_id: string`

      The `outc_` ID of the outcome being evaluated.

    - `processed_at: string`

      Timestamp when this heartbeat was emitted.

      format: date-time

  - `BetaManagedAgentsSpanOutcomeEvaluationEndEvent object`

    Emitted when an outcome evaluation cycle completes. Carries the verdict and aggregate token usage. A verdict of `needs_revision` means another evaluation cycle follows; `satisfied`, `max_iterations_reached`, `failed`, or `interrupted` are terminal — no further evaluation cycles follow.

    - `type: "span.outcome_evaluation_end"`

    - `id: string`

      Unique identifier for this event.

    - `explanation: string`

      Human-readable explanation of the verdict. For `needs_revision`, describes which criteria failed and why.

    - `iteration: number`

      0-indexed revision cycle, matching the corresponding `span.outcome_evaluation_start`.

      format: int32

    - `outcome_evaluation_start_id: string`

      The id of the corresponding `span.outcome_evaluation_start` event.

    - `outcome_id: string`

      The `outc_` ID of the outcome being evaluated.

    - `processed_at: string`

      Timestamp when outcome evaluation ended.

      format: date-time

    - `result: string`

      Evaluation verdict. 'satisfied': criteria met, session goes idle. 'needs_revision': criteria not met, another revision cycle follows. 'max_iterations_reached': evaluation budget exhausted with criteria still unmet — one final acknowledgment turn follows before the session goes idle, but no further evaluation runs. 'failed': grader determined the rubric does not apply to the deliverables. 'interrupted': user sent an interrupt while evaluation was in progress.

    - `usage: BetaManagedAgentsSpanModelUsage`

      Aggregate token usage for this evaluation cycle. Sums across all grader model requests within the cycle.

- `next_page: optional string`

  Opaque cursor for the next page. Omitted when there are no more results.

  pattern: ^page_[A-Za-z0-9_-]+$

#### Example

```bash
curl https://bedrock.$AWS_REGION.amazonaws.com/anthropic/v1/sessions/$SESSION_ID/threads/$THREAD_ID/events \
    -H 'anthropic-version: 2026-10-21' \
    -H 'anthropic-beta: managed-agents-2026-04-01' \
    --aws-sigv4 "aws:amz:$AWS_REGION:bedrock" \
    --user "$AWS_ACCESS_KEY_ID:$AWS_SECRET_ACCESS_KEY" \
    -H "x-amz-security-token: $AWS_SESSION_TOKEN"
```

##### Response (200)

```json
{
  "data": [
    {
      "id": "sevt_011CZkZGPp1iBcp4kaQSihUm",
      "content": [
        {
          "text": "Summarize claim 2291.",
          "type": "text"
        }
      ],
      "sent_by": {
        "arn": "arn:aws:iam::111122223333:role/ExampleRole",
        "role_id": "AROAEXAMPLEID",
        "type": "role_actor"
      },
      "type": "user.message",
      "processed_at": "2026-03-15T10:00:00Z"
    }
  ],
  "next_page": "page_N"
}
```

### Stream Session Thread Events

**GET** `/anthropic/v1/sessions/{session_id}/threads/{thread_id}/stream`

Streams the thread's events. The result of a built-in tool call can be a `user.tool_result` event or an `agent.tool_result` event, so handle both.

#### Path parameters

- `session_id: string`

  Unique identifier of the session the thread belongs to.

- `thread_id: string`

  Thread ID to stream events from.

#### Query parameters

- `"event_deltas[]": optional array of BetaManagedAgentsBedrockDeltaType`

  When set, this connection also receives streaming deltas (`event_start`, `event_delta`) while an event is being produced, before the event itself arrives. Deltas are best-effort; when the final event is produced it carries the complete content. A model request that ends early (an error or interrupt) produces no final event — its terminal `span.model_request_end` closes the preview. Accepts one or more event types to preview and may be repeated: `agent.message` streams `content_delta` fragments; `agent.thinking` is start-only — a signal that the agent has begun extended thinking, concluded by the `agent.thinking` event itself. Only previews of the requested event types are sent.

  - `"agent.message"`

  - `"agent.thinking"`

#### Headers

- `"anthropic-version": optional string`

  The version of the Claude API you want to use.

  Read more about versioning and our version history [here](https://platform.claude.com/docs/en/api/versioning?sdk=http).

- `"anthropic-beta": optional array of AnthropicBeta`

  This endpoint is in beta: requests must send `managed-agents-2026-04-01` in this header.

  - `string`

  - `"computer-use-2024-10-22"`

  - `"computer-use-2025-01-24"`

  - `"output-128k-2025-02-19"`

  - `"mcp-client-2025-04-04"`

  - `"mcp-client-2025-11-20"`

  - `"dev-full-thinking-2025-05-14"`

  - `"interleaved-thinking-2025-05-14"`

  - `"code-execution-2025-05-22"`

  - `"context-1m-2025-08-07"`

  - `"context-management-2025-06-27"`

  - `"model-context-window-exceeded-2025-08-26"`

  - `"fast-mode-2026-02-01"`

  - `"output-300k-2026-03-24"`

  - `"user-profiles-2026-03-24"`

  - `"user-profiles-2026-08-18"`

  - `"user-profiles-2026-09-04"`

  - `"advisor-tool-2026-03-01"`

  - `"managed-agents-2026-04-01"`

  - `"dreaming-2026-04-21"`

  - `"thinking-token-count-2026-05-13"`

  - `"server-side-fallback-2026-06-01"`

  - `"server-side-fallback-2026-07-01"`

  - `"fallback-credit-2026-06-01"`

  - `"fallback-credit-2026-07-01"`

  - `"agent-memory-2026-07-22"`

  - `"mid-conversation-tool-changes-2026-07-01"`

  - `"compact-2026-01-12"`

  - `"computer-use-2025-11-24"`

  - `"mcp-tunnels-2026-06-22"`

  - `"structured-outputs-2025-11-13"`

  - `"task-budgets-2026-03-13"`

  - `"thinking-display-updates-2026-08-18"`

  - `"mid-conversation-output-config-2026-07-01"`

  - `"thinking-binding-controls-2026-08-01"`

  - `"mid-conversation-system-clear-at-2026-08-21"`

  - `"compact-2026-09-04"`

  - `"inline-tools-2026-09-15"`

  - `"mcp-client-2026-09-15"`

  - `"ce-plugins-2026-09-01"`

  - `"spend-limit-reads-2026-09-26"`

  - `"telemetry-destinations-2026-08-11"`

  - `"webhooks-2026-10-07"`

  - `"admin-user-sign-out-2026-10-08"`

  - `"message-threads-2026-08-12"`

  - `"analytics-usage-cost-2026-08-24"`

  - `"experimental-claude-tag-2026-10-21"`

  - `"admin-ip-allowlist-2026-10-22"`

  - `"ce-claude-code-managed-settings-2026-10-06"`

  - `"ce-connectors-2026-09-16"`

  - `"ce-project-tags-2026-10-09"`

  - `"efs-2026-10-01"`

  - `"google-managed-data-controls-2026-09-01"`

  - `"mcp-client-2026-11-21"`

  - `"platform-efs-attestation-2026-11-05"`

  - `"resumption-2026-10-08"`

  - `"thinking-display-titles-2026-12-01"`

  - `"user-profiles-billing-2026-10-01"`

#### Returns

- `BetaManagedAgentsStreamBedrockSessionThreadEvents = BetaManagedAgentsBedrockUserMessageEvent or BetaManagedAgentsBedrockUserInterruptEvent or BetaManagedAgentsBedrockUserToolConfirmationEvent or 36 more`

  Server-sent event in a single thread's stream.

  - `BetaManagedAgentsBedrockUserMessageEvent object`

    A user message event in the session conversation.

    - `type: "user.message"`

    - `id: string`

      Unique identifier for this event.

      pattern: ^sevt_(local_)?01[1-9A-HJ-NP-Za-km-z]{22}$

    - `content: array of BetaManagedAgentsTextBlock or BetaManagedAgentsImageBlock or BetaManagedAgentsDocumentBlock or BetaManagedAgentsRedactedBlock`

      Array of content blocks comprising the user message.

      - `BetaManagedAgentsTextBlock object`

        Regular text content.

        - `type: "text"`

        - `text: string`

          The text content.

          minLength: 1

      - `BetaManagedAgentsImageBlock object`

        Image content specified directly as base64 data or as a reference via a URL.

        - `type: "image"`

        - `source: BetaManagedAgentsBase64ImageSource or BetaManagedAgentsURLImageSource or BetaManagedAgentsFileImageSource`

          The source of the image data.

          - `BetaManagedAgentsBase64ImageSource object`

            Base64-encoded image data.

            - `type: "base64"`

            - `data: string`

              Base64-encoded image data.

              minLength: 1

            - `media_type: string`

              MIME type of the image (e.g., "image/png", "image/jpeg", "image/gif", "image/webp").

              minLength: 1

          - `BetaManagedAgentsURLImageSource object`

            Image referenced by URL.

            - `type: "url"`

            - `url: string`

              URL of the image to fetch.

              minLength: 1

          - `BetaManagedAgentsFileImageSource object`

            Image referenced by file ID.

            - `type: "file"`

            - `file_id: string`

              ID of a previously uploaded file.

              minLength: 1

      - `BetaManagedAgentsDocumentBlock object`

        Document content, either specified directly as base64 data, as text, or as a reference via a URL.

        - `type: "document"`

        - `source: BetaManagedAgentsBase64DocumentSource or BetaManagedAgentsPlainTextDocumentSource or BetaManagedAgentsURLDocumentSource or BetaManagedAgentsFileDocumentSource`

          The source of the document data.

          - `BetaManagedAgentsBase64DocumentSource object`

            Base64-encoded document data.

            - `type: "base64"`

            - `data: string`

              Base64-encoded document data.

              minLength: 1

            - `media_type: string`

              MIME type of the document (e.g., "application/pdf").

              minLength: 1

          - `BetaManagedAgentsPlainTextDocumentSource object`

            Plain text document content.

            - `type: "text"`

            - `data: string`

              The plain text content.

              minLength: 1

            - `media_type: "text/plain"`

              MIME type of the text content. Must be "text/plain".

          - `BetaManagedAgentsURLDocumentSource object`

            Document referenced by URL.

            - `type: "url"`

            - `url: string`

              URL of the document to fetch.

              minLength: 1

          - `BetaManagedAgentsFileDocumentSource object`

            Document referenced by file ID.

            - `type: "file"`

            - `file_id: string`

              ID of a previously uploaded file.

              minLength: 1

        - `context: optional string or null`

          Additional context about the document for the model.

        - `title: optional string or null`

          The title of the document.

      - `BetaManagedAgentsRedactedBlock object`

        Placeholder for content withheld by Anthropic model policy.

        - `type: "redacted"`

    - `sent_by: BetaManagedAgentsCallerIdentity or null`

      The caller that sent this event. Null when no sender was recorded.

      - `BetaManagedAgentsPersonActor object`

        A person who signed in through an identity provider.

        - `type: "person_actor"`

        - `issuer: string`

          The person's identity provider.

          maxLength: 512

        - `subject: string`

          The person's subject at that identity provider.

          maxLength: 1024

      - `BetaManagedAgentsRoleActor object`

        An IAM role.

        - `type: "role_actor"`

        - `arn: string`

          The IAM role's ARN.

          maxLength: 768

        - `role_id: string`

          The IAM role's unique ID.

          maxLength: 128

      - `BetaManagedAgentsIAMUserActor object`

        An IAM user.

        - `type: "iam_user_actor"`

        - `arn: string`

          The IAM user's ARN at the time of the request. Renaming the user changes its ARN and not its ID.

          maxLength: 768

        - `iam_user_id: string`

          The IAM user's unique ID.

          maxLength: 128

      - `BetaManagedAgentsRootUserActor object`

        The root user of an AWS account.

        - `type: "root_user_actor"`

        - `arn: string`

          The root user's ARN.

          maxLength: 768

    - `processed_at: optional string`

      Timestamp when the agent finished processing this message. Omitted while the event is queued.

      format: date-time

  - `BetaManagedAgentsBedrockUserInterruptEvent object`

    An interrupt event that pauses agent execution and returns control to the user.

    - `type: "user.interrupt"`

    - `id: string`

      Unique identifier for this event.

      pattern: ^sevt_(local_)?01[1-9A-HJ-NP-Za-km-z]{22}$

    - `sent_by: BetaManagedAgentsCallerIdentity or null`

      The caller that sent this event. Null when no sender was recorded.

    - `processed_at: optional string`

      Timestamp when the interrupt was processed. Omitted while the event is queued.

      format: date-time

    - `session_thread_id: optional string`

      If absent, interrupts every non-archived thread in a multiagent session (or the primary alone in a single-agent session). If present, interrupts only the named thread.

      pattern: ^sthr_(local_)?01[1-9A-HJ-NP-Za-km-z]{22}$

  - `BetaManagedAgentsBedrockUserToolConfirmationEvent object`

    A tool confirmation event that approves or denies a pending tool execution.

    - `type: "user.tool_confirmation"`

    - `id: string`

      Unique identifier for this event.

      pattern: ^sevt_(local_)?01[1-9A-HJ-NP-Za-km-z]{22}$

    - `result: "allow" or "deny"`

      The confirmation result: 'allow' or 'deny'.

      - `"allow"`

      - `"deny"`

    - `sent_by: BetaManagedAgentsCallerIdentity or null`

      The caller that sent this event. Null when no sender was recorded.

    - `tool_use_id: string`

      The id of the `agent.tool_use`, `agent.mcp_tool_use` or `agent.custom_tool_use` event this confirmation answers. That event has `evaluated_permission` `ask`. A `session.status_idle` event's `stop_reason.event_ids` field can also list the id, but that event can come much later, or never.

      pattern: ^(sevt_|toolu_)[A-Za-z0-9_-]+$

    - `deny_message: optional string`

      Message providing context for a 'deny' decision.

    - `processed_at: optional string`

      Timestamp when the confirmation was processed. Omitted while the event is queued.

      format: date-time

    - `session_thread_id: optional string`

      Set by the server to the subagent thread this confirmation was routed to. Omitted when it was routed to the primary thread.

      pattern: ^sthr_(local_)?01[1-9A-HJ-NP-Za-km-z]{22}$

  - `BetaManagedAgentsBedrockUserCustomToolResultEvent object`

    Event sent by the client providing the result of a custom tool execution.

    - `type: "user.custom_tool_result"`

    - `id: string`

      Unique identifier for this event.

      pattern: ^sevt_(local_)?01[1-9A-HJ-NP-Za-km-z]{22}$

    - `custom_tool_use_id: string`

      The id of the `agent.custom_tool_use` event this result corresponds to. A `session.status_idle` event's `stop_reason.event_ids` field can also list the id, but that event can come much later, or never.

    - `sent_by: BetaManagedAgentsCallerIdentity or null`

      The caller that sent this event. Null when no sender was recorded.

    - `content: optional array of BetaManagedAgentsTextBlock or BetaManagedAgentsImageBlock or BetaManagedAgentsDocumentBlock or BetaManagedAgentsSearchResultBlock`

      The result content returned by the tool.

      - `BetaManagedAgentsTextBlock object`

        Regular text content.

      - `BetaManagedAgentsImageBlock object`

        Image content specified directly as base64 data or as a reference via a URL.

      - `BetaManagedAgentsDocumentBlock object`

        Document content, either specified directly as base64 data, as text, or as a reference via a URL.

      - `BetaManagedAgentsSearchResultBlock object`

        A block containing a web search result.

        - `type: "search_result"`

        - `citations: BetaManagedAgentsSearchResultCitations`

          Citation settings for this search result.

          - `enabled: boolean`

            Whether citations are enabled for this search result.

        - `content: array of BetaManagedAgentsSearchResultContent`

          Array of text content blocks from the search result.

          - `type: "text"`

          - `text: string`

            The text content.

            minLength: 1

        - `source: string`

          The URL source of the search result.

          minLength: 1

        - `title: string`

          The title of the search result.

          minLength: 1

    - `is_error: optional boolean`

      Whether the tool execution resulted in an error.

    - `processed_at: optional string`

      Timestamp when this result was processed. Omitted while the event is queued.

      format: date-time

    - `session_thread_id: optional string`

      Set by the server to the subagent thread this result was routed to. Omitted when it was routed to the primary thread.

      pattern: ^sthr_(local_)?01[1-9A-HJ-NP-Za-km-z]{22}$

  - `BetaManagedAgentsBedrockUserDefineOutcomeEvent object`

    A stored `user.define_outcome` event. It holds the server-generated `outcome_id` that the `span.outcome_evaluation_*` events reference. Amazon Bedrock does not support outcomes: a request that sends this event fails with a 400 error. When the error has details, `error.details.error_code` is `feature_unsupported_on_platform`.

    - `type: "user.define_outcome"`

    - `id: string`

      Unique identifier for this event.

      pattern: ^sevt_(local_)?01[1-9A-HJ-NP-Za-km-z]{22}$

    - `description: string`

      What the agent should produce. Copied from the input event.

    - `max_iterations: number or null`

      Evaluate-then-revise cycles before giving up. Null when the input event set none.

      format: int32

    - `outcome_id: string`

      Server-generated `outc_` ID for this outcome. Referenced by `span.outcome_evaluation_*` events and the session's `outcome_evaluations` list.

      pattern: ^outc_(local_)?01[1-9A-HJ-NP-Za-km-z]{22}$

    - `processed_at: string`

      The arrival time while the outcome waits, then the time the server processed the event.

      format: date-time

    - `rubric: BetaManagedAgentsFileRubric or BetaManagedAgentsTextRubric`

      How to grade the outcome.

      - `BetaManagedAgentsFileRubric object`

        Rubric referenced by a file uploaded via the Files API.

        - `type: "file"`

        - `file_id: string`

          ID of the rubric file.

      - `BetaManagedAgentsTextRubric object`

        Rubric content provided inline as text.

        - `type: "text"`

        - `content: string`

          Rubric content. Plain text or markdown — the grader treats it as freeform text.

    - `sent_by: BetaManagedAgentsCallerIdentity or null`

      The caller that sent this event. Null when no sender was recorded.

  - `BetaManagedAgentsUserToolResultEvent object`

    Event sent by the client providing the result of an agent-toolset tool execution. Only valid on `self_hosted` environments, where sandbox-routed tools are executed by the client rather than the server.

    - `type: "user.tool_result"`

    - `id: string`

      Unique identifier for this event.

    - `tool_use_id: string`

      The id of the `agent.tool_use` event this result corresponds to, which can be found in the last `session.status_idle` [event's](https://platform.claude.com/docs/en/api/beta/sessions/events/list?sdk=http#beta_managed_agents_session_requires_action.event_ids) `stop_reason.event_ids` field. If the session has `async_tools` enabled, the session may never enter the idle state, so watch for `agent.tool_use` events and not session status. Run a call only if its `evaluated_permission` is `allow`, or after a `user.tool_confirmation` allows it.

    - `content: optional array of BetaManagedAgentsTextBlock or BetaManagedAgentsImageBlock or BetaManagedAgentsDocumentBlock or BetaManagedAgentsSearchResultBlock`

      The result content returned by the tool.

      - `BetaManagedAgentsTextBlock object`

        Regular text content.

      - `BetaManagedAgentsImageBlock object`

        Image content specified directly as base64 data or as a reference via a URL.

      - `BetaManagedAgentsDocumentBlock object`

        Document content, either specified directly as base64 data, as text, or as a reference via a URL.

      - `BetaManagedAgentsSearchResultBlock object`

        A block containing a web search result.

    - `is_error: optional boolean or null`

      Whether the tool execution resulted in an error.

    - `processed_at: optional string or null`

      Timestamp when this result was processed.

      format: date-time

    - `session_thread_id: optional string or null`

      Set by the server to the subagent thread this result was routed to. Omitted when it was routed to the primary thread.

  - `BetaManagedAgentsBedrockSystemMessageEvent object`

    A mid-conversation system message event. Carries system-role content that is appended to the session as a `role: "system"` turn.

    - `type: "system.message"`

    - `id: string`

      Unique identifier for this event.

      pattern: ^sevt_(local_)?01[1-9A-HJ-NP-Za-km-z]{22}$

    - `content: array of BetaManagedAgentsSystemContentBlock`

      System content blocks. Text-only.

      - `type: "text"`

      - `text: string`

        The text content.

        minLength: 1

    - `sent_by: BetaManagedAgentsCallerIdentity or null`

      The caller that sent this event. Null when no sender was recorded.

    - `processed_at: optional string`

      Timestamp when this system message was processed. Omitted while the event is queued.

      format: date-time

  - `BetaManagedAgentsAgentCustomToolUseEvent object`

    Event emitted when the agent calls a custom tool. When `evaluated_permission` is present, act on it as soon as this event arrives, without waiting for `session.status_idle`: on `allow`, run the tool and send `user.custom_tool_result`; on `ask`, send `user.tool_confirmation`; on `deny`, do not run the tool. The session stays `running` while it has other work to do, so an idle event for this call can come much later, or never. When `evaluated_permission` is absent, no decision is shown and the server may have refused the call: run it only once a `session.status_idle` lists its id in `stop_reason.event_ids`, even if that takes a long time or never happens. In either case, the server can close a call before the client answers it, for example at an interrupt: a result for this event's id that the client did not send then appears on the thread that made the call. The call is then over: do not start the tool, stop it if it is running, and send nothing more for this id.

    - `type: "agent.custom_tool_use"`

    - `id: string`

      Unique identifier for this event.

    - `input: map[unknown]`

      Input parameters for the tool call.

    - `name: string`

      Name of the custom tool being called.

    - `processed_at: string`

      Timestamp when this tool use was processed.

      format: date-time

    - `evaluated_permission: optional BetaManagedAgentsAgentEvaluatedPermission`

      The server's permission decision for this call. allow: the call waits for the client to run the tool and send `user.custom_tool_result`. ask: the call waits for a `user.tool_confirmation` naming this event's id; if the client allows the call, it then runs the tool and sends `user.custom_tool_result` for the same id, and no new `agent.custom_tool_use` event comes for it. deny: the call is not for the client to run; the server closes it with an error result itself, and any result the client sends for this id has no effect. Can be absent, for example on events recorded before custom tools carried a permission policy. An absent value is not a decision, and the server may have refused the call: run such a call only once a `session.status_idle` lists its id in `stop_reason.event_ids`. If `evaluated_permission` is present, do not wait for an idle event.

      - `"allow"`

      - `"ask"`

      - `"deny"`

    - `evaluation: optional BetaManagedAgentsAgentToolEvaluation`

      Which resolved permission_policy produced evaluated_permission: always_allow, always_ask, or auto (with the server's per-invocation judgement). Absent when evaluated_permission is absent, and when the server refused the call before any policy applied (for example, the tool was removed from the session); such a refusal has evaluated_permission deny.

      - `BetaManagedAgentsAgentToolEvaluationAlwaysAllow object`

        The resolved permission_policy was always_allow; accompanies evaluated_permission "allow".

        - `type: "always_allow"`

      - `BetaManagedAgentsAgentToolEvaluationAlwaysAsk object`

        The resolved permission_policy was always_ask; accompanies evaluated_permission "ask".

        - `type: "always_ask"`

      - `BetaManagedAgentsAgentToolEvaluationAuto object`

        The resolved permission_policy was auto: the server judged this invocation individually.

        - `type: "auto"`

        - `evaluated_permission: BetaManagedAgentsAgentAutoEvaluatedPermission`

          The server's judgement for this invocation.

          - `BetaManagedAgentsAgentAutoEvaluatedPermissionAllow object`

            The server judged the invocation safe to execute without client approval.

            - `type: "allow"`

          - `BetaManagedAgentsAgentAutoEvaluatedPermissionAsk object`

            The server reached no judgement; the invocation is held for client approval.

            - `type: "ask"`

            - `reason_code: string`

              The judgement's grounds in registry-bound terms, for client branching and audit rather than end-user display. Open registry; currently "indeterminate" (no judgement was reached). Clients must tolerate values outside this set.

              maxLength: 64

          - `BetaManagedAgentsAgentAutoEvaluatedPermissionDeny object`

            The server judged the invocation high-risk, or reached no judgement and did not hold it for client approval (for example, because the organization is out of credits or has reached a spend limit): it is not executed, and an error tool result is appended in its place.

            - `type: "deny"`

            - `reason_code: string`

              The judgement's grounds in registry-bound terms. Open registry; currently "high_risk" (judged high-risk; the call does not run) and "indeterminate" (no judgement was reached; the call does not run). Clients must tolerate values outside this set.

              maxLength: 64

    - `session_thread_id: optional string or null`

      When set, this event was cross-posted from a subagent's thread to surface its custom tool use on the primary thread's stream. Empty on the thread's own events. Informational only: the server routes the matching `user.custom_tool_result` by `custom_tool_use_id`, so clients do not send it back.

  - `BetaManagedAgentsAgentMessageEvent object`

    An agent response event in the session conversation.

    - `type: "agent.message"`

    - `id: string`

      Unique identifier for this event.

    - `content: array of BetaManagedAgentsTextBlock or BetaManagedAgentsRedactedBlock`

      Array of text blocks comprising the agent response.

      - `BetaManagedAgentsTextBlock object`

        Regular text content.

      - `BetaManagedAgentsRedactedBlock object`

        Placeholder for content withheld by Anthropic model policy.

    - `processed_at: string`

      Timestamp when this response was generated.

      format: date-time

  - `BetaManagedAgentsAgentThinkingEvent object`

    Indicates the agent is making forward progress via extended thinking. A progress signal, not a content carrier.

    - `type: "agent.thinking"`

    - `id: string`

      Unique identifier for this event.

    - `processed_at: string`

      Timestamp when this thinking was produced.

      format: date-time

  - `BetaManagedAgentsAgentMCPToolUseEvent object`

    Event emitted when the agent invokes a tool provided by an MCP server.

    - `type: "agent.mcp_tool_use"`

    - `id: string`

      Unique identifier for this event.

    - `input: map[unknown]`

      Input parameters for the tool call.

    - `mcp_server_name: string`

      Name of the MCP server providing the tool.

    - `name: string`

      Name of the MCP tool being used.

    - `processed_at: string`

      Timestamp when this event was processed.

      format: date-time

    - `evaluated_permission: optional BetaManagedAgentsAgentEvaluatedPermission`

      The evaluated permission policy for this tool invocation.

    - `evaluation: optional BetaManagedAgentsAgentToolEvaluation`

      Which resolved permission_policy produced evaluated_permission: always_allow, always_ask, or auto (with the server's per-invocation judgement). Absent only when the server refused the call before any policy applied (for example, the named tool is not enabled in the session); such a refusal has evaluated_permission deny. An event recorded before this field existed reads as the arm its evaluated_permission implies (always_allow for allow, always_ask for ask).

    - `session_thread_id: optional string or null`

      When set, this event was cross-posted from a subagent's thread to surface its permission request on the primary thread's stream. Empty on the thread's own events. Informational only: the server routes the matching `user.tool_confirmation` by `tool_use_id`, so clients do not send it back.

  - `BetaManagedAgentsBedrockAgentMCPToolResultEvent object`

    Event representing the result of an MCP tool execution.

    - `type: "agent.mcp_tool_result"`

    - `id: string`

      Unique identifier for this event.

      pattern: ^sevt_(local_)?01[1-9A-HJ-NP-Za-km-z]{22}$

    - `content: array of BetaManagedAgentsTextBlock or BetaManagedAgentsImageBlock or BetaManagedAgentsDocumentBlock or BetaManagedAgentsSearchResultBlock`

      The result content returned by the tool.

      - `BetaManagedAgentsTextBlock object`

        Regular text content.

      - `BetaManagedAgentsImageBlock object`

        Image content specified directly as base64 data or as a reference via a URL.

      - `BetaManagedAgentsDocumentBlock object`

        Document content, either specified directly as base64 data, as text, or as a reference via a URL.

      - `BetaManagedAgentsSearchResultBlock object`

        A block containing a web search result.

    - `is_error: boolean`

      Whether the tool execution resulted in an error.

    - `mcp_tool_use_id: string`

      The id of the `agent.mcp_tool_use` event this result corresponds to.

      pattern: ^sevt_(local_)?01[1-9A-HJ-NP-Za-km-z]{22}$

    - `processed_at: string or null`

      Timestamp when this event was processed. Null while the result is queued.

      format: date-time

  - `BetaManagedAgentsAgentToolUseEvent object`

    Event emitted when the agent invokes a built-in agent tool.

    - `type: "agent.tool_use"`

    - `id: string`

      Unique identifier for this event.

    - `input: map[unknown]`

      Input parameters for the tool call.

    - `name: string`

      Name of the agent tool being used.

    - `processed_at: string`

      Timestamp when this event was processed.

      format: date-time

    - `evaluated_permission: optional BetaManagedAgentsAgentEvaluatedPermission`

      The evaluated permission policy for this tool invocation.

    - `evaluation: optional BetaManagedAgentsAgentToolEvaluation`

      Which resolved permission_policy produced evaluated_permission: always_allow, always_ask, or auto (with the server's per-invocation judgement). Absent only when the server refused the call before any policy applied (for example, the named tool is not enabled in the session); such a refusal has evaluated_permission deny. An event recorded before this field existed reads as the arm its evaluated_permission implies (always_allow for allow, always_ask for ask).

    - `session_thread_id: optional string or null`

      When set, this event was cross-posted from a subagent's thread to surface its permission request on the primary thread's stream. Empty on the thread's own events. Informational only: the server routes the matching `user.tool_confirmation` or `user.tool_result` by `tool_use_id`, so clients do not send it back.

  - `BetaManagedAgentsBedrockAgentToolResultEvent object`

    The result of a tool call that the service ran or ended itself, such as a memory tool call, or a built-in tool call that was interrupted or denied. A call that goes to the sandbox normally gets a `user.tool_result` event instead, even when the sandbox does not start or stops answering. Clients cannot send either event.

    - `type: "agent.tool_result"`

    - `id: string`

      Unique identifier for this event.

      pattern: ^sevt_(local_)?01[1-9A-HJ-NP-Za-km-z]{22}$

    - `content: array of BetaManagedAgentsTextBlock or BetaManagedAgentsImageBlock or BetaManagedAgentsDocumentBlock or BetaManagedAgentsSearchResultBlock`

      The result content returned by the tool.

      - `BetaManagedAgentsTextBlock object`

        Regular text content.

      - `BetaManagedAgentsImageBlock object`

        Image content specified directly as base64 data or as a reference via a URL.

      - `BetaManagedAgentsDocumentBlock object`

        Document content, either specified directly as base64 data, as text, or as a reference via a URL.

      - `BetaManagedAgentsSearchResultBlock object`

        A block containing a web search result.

    - `is_error: boolean`

      Whether the tool execution resulted in an error.

    - `processed_at: string or null`

      Timestamp when this event was processed. Null while the result is queued.

      format: date-time

    - `tool_use_id: string`

      The id of the `agent.tool_use` event this result corresponds to.

      pattern: ^sevt_(local_)?01[1-9A-HJ-NP-Za-km-z]{22}$

  - `BetaManagedAgentsAgentThreadMessageReceivedEvent object`

    Delivery event written to the target thread's input stream when an agent-to-agent message arrives.

    - `type: "agent.thread_message_received"`

    - `id: string`

      Unique identifier for this event.

    - `content: array of BetaManagedAgentsTextBlock or BetaManagedAgentsImageBlock or BetaManagedAgentsDocumentBlock or BetaManagedAgentsRedactedBlock`

      Message content blocks.

      - `BetaManagedAgentsTextBlock object`

        Regular text content.

      - `BetaManagedAgentsImageBlock object`

        Image content specified directly as base64 data or as a reference via a URL.

      - `BetaManagedAgentsDocumentBlock object`

        Document content, either specified directly as base64 data, as text, or as a reference via a URL.

      - `BetaManagedAgentsRedactedBlock object`

        Placeholder for content withheld by Anthropic model policy.

    - `from_session_thread_id: string`

      Public `sthr_` ID of the thread that sent the message.

    - `processed_at: string`

      Timestamp when the message was received.

      format: date-time

    - `from_agent_name: optional string or null`

      Name of the callable agent this message came from. Absent when received from the primary agent.

  - `BetaManagedAgentsAgentThreadMessageSentEvent object`

    Observability event emitted to the sender's output stream when an agent-to-agent message is sent.

    - `type: "agent.thread_message_sent"`

    - `id: string`

      Unique identifier for this event.

    - `content: array of BetaManagedAgentsTextBlock or BetaManagedAgentsImageBlock or BetaManagedAgentsDocumentBlock or BetaManagedAgentsRedactedBlock`

      Message content blocks.

      - `BetaManagedAgentsTextBlock object`

        Regular text content.

      - `BetaManagedAgentsImageBlock object`

        Image content specified directly as base64 data or as a reference via a URL.

      - `BetaManagedAgentsDocumentBlock object`

        Document content, either specified directly as base64 data, as text, or as a reference via a URL.

      - `BetaManagedAgentsRedactedBlock object`

        Placeholder for content withheld by Anthropic model policy.

    - `processed_at: string`

      Timestamp when the message was sent.

      format: date-time

    - `to_session_thread_id: string`

      Public `sthr_` ID of the thread the message was sent to.

    - `to_agent_name: optional string or null`

      Name of the callable agent this message was sent to. Absent when sent to the primary agent.

  - `BetaManagedAgentsAgentThreadContextCompactedEvent object`

    Indicates that context compaction (summarization) occurred during the session.

    - `type: "agent.thread_context_compacted"`

    - `id: string`

      Unique identifier for this event.

    - `processed_at: string`

      Timestamp when compaction was processed.

      format: date-time

  - `BetaManagedAgentsBedrockSessionErrorEvent object`

    An error event indicating a problem occurred during session execution.

    - `type: "session.error"`

    - `id: string`

      Unique identifier for this event.

      pattern: ^sevt_(local_)?01[1-9A-HJ-NP-Za-km-z]{22}$

    - `error: BetaManagedAgentsUnknownErrorObject or BetaManagedAgentsModelOverloadedErrorObject or BetaManagedAgentsModelRateLimitedErrorObject or 11 more`

      - `BetaManagedAgentsUnknownErrorObject object`

        An unknown or unexpected error occurred during session execution. A fallback variant; clients that don't recognize a new error code can match on `retry_status` and `message` alone.

        - `type: "unknown_error"`

        - `message: string`

          Human-readable error description.

        - `retry_status: BetaManagedAgentsRetryStatusRetrying or BetaManagedAgentsRetryStatusExhausted or BetaManagedAgentsRetryStatusTerminal`

          What the client should do next.

          - `BetaManagedAgentsRetryStatusRetrying object`

            The server is retrying automatically. Client should wait; the same error type may fire again as retrying, then once as exhausted when the retry budget runs out.

            - `type: "retrying"`

          - `BetaManagedAgentsRetryStatusExhausted object`

            This turn is dead and the session returns to idle. Client may send a new prompt. User messages that the agent has not yet read stay queued for a later turn. If the session has `async_tools` enabled, it can stay `running` with no time limit. The client can send a new prompt before it goes idle, which can end open tool calls. It can also go idle with `requires_action` if a tool call still waits on the client.

            - `type: "exhausted"`

          - `BetaManagedAgentsRetryStatusTerminal object`

            The session encountered a terminal error and will transition to `terminated` state.

            - `type: "terminal"`

      - `BetaManagedAgentsModelOverloadedErrorObject object`

        The model is currently overloaded. Emitted after automatic retries are exhausted.

        - `type: "model_overloaded_error"`

        - `message: string`

          Human-readable error description.

        - `retry_status: BetaManagedAgentsRetryStatusRetrying or BetaManagedAgentsRetryStatusExhausted or BetaManagedAgentsRetryStatusTerminal`

          What the client should do next.

          - `BetaManagedAgentsRetryStatusRetrying object`

            The server is retrying automatically. Client should wait; the same error type may fire again as retrying, then once as exhausted when the retry budget runs out.

          - `BetaManagedAgentsRetryStatusExhausted object`

            This turn is dead and the session returns to idle. Client may send a new prompt. User messages that the agent has not yet read stay queued for a later turn. If the session has `async_tools` enabled, it can stay `running` with no time limit. The client can send a new prompt before it goes idle, which can end open tool calls. It can also go idle with `requires_action` if a tool call still waits on the client.

          - `BetaManagedAgentsRetryStatusTerminal object`

            The session encountered a terminal error and will transition to `terminated` state.

      - `BetaManagedAgentsModelRateLimitedErrorObject object`

        The model request was rate-limited.

        - `type: "model_rate_limited_error"`

        - `message: string`

          Human-readable error description.

        - `retry_status: BetaManagedAgentsRetryStatusRetrying or BetaManagedAgentsRetryStatusExhausted or BetaManagedAgentsRetryStatusTerminal`

          What the client should do next.

          - `BetaManagedAgentsRetryStatusRetrying object`

            The server is retrying automatically. Client should wait; the same error type may fire again as retrying, then once as exhausted when the retry budget runs out.

          - `BetaManagedAgentsRetryStatusExhausted object`

            This turn is dead and the session returns to idle. Client may send a new prompt. User messages that the agent has not yet read stay queued for a later turn. If the session has `async_tools` enabled, it can stay `running` with no time limit. The client can send a new prompt before it goes idle, which can end open tool calls. It can also go idle with `requires_action` if a tool call still waits on the client.

          - `BetaManagedAgentsRetryStatusTerminal object`

            The session encountered a terminal error and will transition to `terminated` state.

      - `BetaManagedAgentsModelRequestFailedErrorObject object`

        A model request failed for a reason other than overload or rate-limiting.

        - `type: "model_request_failed_error"`

        - `message: string`

          Human-readable error description.

        - `retry_status: BetaManagedAgentsRetryStatusRetrying or BetaManagedAgentsRetryStatusExhausted or BetaManagedAgentsRetryStatusTerminal`

          What the client should do next.

          - `BetaManagedAgentsRetryStatusRetrying object`

            The server is retrying automatically. Client should wait; the same error type may fire again as retrying, then once as exhausted when the retry budget runs out.

          - `BetaManagedAgentsRetryStatusExhausted object`

            This turn is dead and the session returns to idle. Client may send a new prompt. User messages that the agent has not yet read stay queued for a later turn. If the session has `async_tools` enabled, it can stay `running` with no time limit. The client can send a new prompt before it goes idle, which can end open tool calls. It can also go idle with `requires_action` if a tool call still waits on the client.

          - `BetaManagedAgentsRetryStatusTerminal object`

            The session encountered a terminal error and will transition to `terminated` state.

      - `BetaManagedAgentsMCPConnectionFailedErrorObject object`

        Failed to connect to an MCP server.

        - `type: "mcp_connection_failed_error"`

        - `mcp_server_name: string`

          Name of the MCP server that failed to connect.

        - `message: string`

          Human-readable error description.

        - `retry_status: BetaManagedAgentsRetryStatusRetrying or BetaManagedAgentsRetryStatusExhausted or BetaManagedAgentsRetryStatusTerminal`

          What the client should do next.

          - `BetaManagedAgentsRetryStatusRetrying object`

            The server is retrying automatically. Client should wait; the same error type may fire again as retrying, then once as exhausted when the retry budget runs out.

          - `BetaManagedAgentsRetryStatusExhausted object`

            This turn is dead and the session returns to idle. Client may send a new prompt. User messages that the agent has not yet read stay queued for a later turn. If the session has `async_tools` enabled, it can stay `running` with no time limit. The client can send a new prompt before it goes idle, which can end open tool calls. It can also go idle with `requires_action` if a tool call still waits on the client.

          - `BetaManagedAgentsRetryStatusTerminal object`

            The session encountered a terminal error and will transition to `terminated` state.

      - `BetaManagedAgentsMCPAuthenticationFailedErrorObject object`

        Authentication to an MCP server failed.

        - `type: "mcp_authentication_failed_error"`

        - `mcp_server_name: string`

          Name of the MCP server that failed authentication.

        - `message: string`

          Human-readable error description.

        - `retry_status: BetaManagedAgentsRetryStatusRetrying or BetaManagedAgentsRetryStatusExhausted or BetaManagedAgentsRetryStatusTerminal`

          What the client should do next.

          - `BetaManagedAgentsRetryStatusRetrying object`

            The server is retrying automatically. Client should wait; the same error type may fire again as retrying, then once as exhausted when the retry budget runs out.

          - `BetaManagedAgentsRetryStatusExhausted object`

            This turn is dead and the session returns to idle. Client may send a new prompt. User messages that the agent has not yet read stay queued for a later turn. If the session has `async_tools` enabled, it can stay `running` with no time limit. The client can send a new prompt before it goes idle, which can end open tool calls. It can also go idle with `requires_action` if a tool call still waits on the client.

          - `BetaManagedAgentsRetryStatusTerminal object`

            The session encountered a terminal error and will transition to `terminated` state.

      - `BetaManagedAgentsToolUseLimitReachedErrorObject object`

        The turn stopped at one of two limits on tool use, not because a request failed. One limit is on tool-use rounds (one model response that calls tools, plus running those tools, is one round). The other is on model responses in a row that each request a single tool call and are cut off by the model's output or context limit before the call is complete. None of those calls runs. `message` states the limit that applied. The thread goes idle with `stop_reason: retries_exhausted` (a child thread then terminates); the next `user.message` starts a new turn. If the session has `async_tools` enabled, the thread can stay `running` first. It can also go idle with `requires_action`, without terminating, if a tool call still waits on the client.

        - `type: "tool_use_limit_reached_error"`

        - `message: string`

          Human-readable error description.

        - `retry_status: BetaManagedAgentsRetryStatusRetrying or BetaManagedAgentsRetryStatusExhausted or BetaManagedAgentsRetryStatusTerminal`

          What the client should do next.

          - `BetaManagedAgentsRetryStatusRetrying object`

            The server is retrying automatically. Client should wait; the same error type may fire again as retrying, then once as exhausted when the retry budget runs out.

          - `BetaManagedAgentsRetryStatusExhausted object`

            This turn is dead and the session returns to idle. Client may send a new prompt. User messages that the agent has not yet read stay queued for a later turn. If the session has `async_tools` enabled, it can stay `running` with no time limit. The client can send a new prompt before it goes idle, which can end open tool calls. It can also go idle with `requires_action` if a tool call still waits on the client.

          - `BetaManagedAgentsRetryStatusTerminal object`

            The session encountered a terminal error and will transition to `terminated` state.

      - `BetaManagedAgentsCompactionLimitReachedErrorObject object`

        The turn stopped because the context was compacted the maximum number of times in a row without the model producing a message or a tool call, not because a request failed. The thread goes idle with `stop_reason: retries_exhausted` (a child thread then terminates); the next `user.message` starts a new turn. If the session has `async_tools` enabled, the thread can stay `running` first. It can also go idle with `requires_action`, without terminating, if a tool call still waits on the client.

        - `type: "compaction_limit_reached_error"`

        - `message: string`

          Human-readable error description.

        - `retry_status: BetaManagedAgentsRetryStatusRetrying or BetaManagedAgentsRetryStatusExhausted or BetaManagedAgentsRetryStatusTerminal`

          What the client should do next.

          - `BetaManagedAgentsRetryStatusRetrying object`

            The server is retrying automatically. Client should wait; the same error type may fire again as retrying, then once as exhausted when the retry budget runs out.

          - `BetaManagedAgentsRetryStatusExhausted object`

            This turn is dead and the session returns to idle. Client may send a new prompt. User messages that the agent has not yet read stay queued for a later turn. If the session has `async_tools` enabled, it can stay `running` with no time limit. The client can send a new prompt before it goes idle, which can end open tool calls. It can also go idle with `requires_action` if a tool call still waits on the client.

          - `BetaManagedAgentsRetryStatusTerminal object`

            The session encountered a terminal error and will transition to `terminated` state.

      - `BetaManagedAgentsS3AccessDeniedErrorObject object`

        S3 refused the sandbox's execution role, or the bucket does not belong to the account that created the session. No tool runs in the sandbox until it starts successfully.

        - `type: "s3_access_denied_error"`

        - `message: string`

          Human-readable error description.

        - `path: string or null`

          The `mount_path` of the entry that failed. Null when it could not be identified.

        - `retry_status: BetaManagedAgentsRetryStatusRetrying or BetaManagedAgentsRetryStatusExhausted or BetaManagedAgentsRetryStatusTerminal`

          What the client should do next. Always `exhausted`. Fix the cause before trying again. This error can end a running turn with the stop reason `retries_exhausted`. To retry, send a new message, which tries the mounts and copies again. Messages the session already accepted are kept, so do not send them again. If the session is already idle, it keeps its stop reason, and no `session.status_idle` event follows.

          - `BetaManagedAgentsRetryStatusRetrying object`

            The server is retrying automatically. Client should wait; the same error type may fire again as retrying, then once as exhausted when the retry budget runs out.

          - `BetaManagedAgentsRetryStatusExhausted object`

            This turn is dead and the session returns to idle. Client may send a new prompt. User messages that the agent has not yet read stay queued for a later turn. If the session has `async_tools` enabled, it can stay `running` with no time limit. The client can send a new prompt before it goes idle, which can end open tool calls. It can also go idle with `requires_action` if a tool call still waits on the client.

          - `BetaManagedAgentsRetryStatusTerminal object`

            The session encountered a terminal error and will transition to `terminated` state.

      - `BetaManagedAgentsS3NotFoundErrorObject object`

        The bucket of a mount, or the object of a copy, does not exist. No tool runs in the sandbox until it starts successfully.

        - `type: "s3_not_found_error"`

        - `message: string`

          Human-readable error description.

        - `path: string or null`

          The `mount_path` of the entry that failed. Null when it could not be identified.

        - `retry_status: BetaManagedAgentsRetryStatusRetrying or BetaManagedAgentsRetryStatusExhausted or BetaManagedAgentsRetryStatusTerminal`

          What the client should do next. Always `exhausted`. Fix the cause before trying again. This error can end a running turn with the stop reason `retries_exhausted`. To retry, send a new message, which tries the mounts and copies again. Messages the session already accepted are kept, so do not send them again. If the session is already idle, it keeps its stop reason, and no `session.status_idle` event follows.

          - `BetaManagedAgentsRetryStatusRetrying object`

            The server is retrying automatically. Client should wait; the same error type may fire again as retrying, then once as exhausted when the retry budget runs out.

          - `BetaManagedAgentsRetryStatusExhausted object`

            This turn is dead and the session returns to idle. Client may send a new prompt. User messages that the agent has not yet read stay queued for a later turn. If the session has `async_tools` enabled, it can stay `running` with no time limit. The client can send a new prompt before it goes idle, which can end open tool calls. It can also go idle with `requires_action` if a tool call still waits on the client.

          - `BetaManagedAgentsRetryStatusTerminal object`

            The session encountered a terminal error and will transition to `terminated` state.

      - `BetaManagedAgentsS3MountErrorObject object`

        A mount failed, and no more specific error type describes the cause. It can also be sent, with a null `path`, when the sandbox is not ready in time. No tool runs in the sandbox until it starts successfully.

        - `type: "s3_mount_error"`

        - `message: string`

          Human-readable error description.

        - `path: string or null`

          The `mount_path` of the entry that failed. Null when it could not be identified.

        - `retry_status: BetaManagedAgentsRetryStatusRetrying or BetaManagedAgentsRetryStatusExhausted or BetaManagedAgentsRetryStatusTerminal`

          What the client should do next. Always `exhausted`. Fix the cause, if there is one, before trying again. This error can end a running turn with the stop reason `retries_exhausted`. To retry, send a new message, which tries the mounts and copies again. Messages the session already accepted are kept, so do not send them again. If the session is already idle, it keeps its stop reason, and no `session.status_idle` event follows. If the sandbox stopped while a tool call was running and the retry fails too, create a new session.

          - `BetaManagedAgentsRetryStatusRetrying object`

            The server is retrying automatically. Client should wait; the same error type may fire again as retrying, then once as exhausted when the retry budget runs out.

          - `BetaManagedAgentsRetryStatusExhausted object`

            This turn is dead and the session returns to idle. Client may send a new prompt. User messages that the agent has not yet read stay queued for a later turn. If the session has `async_tools` enabled, it can stay `running` with no time limit. The client can send a new prompt before it goes idle, which can end open tool calls. It can also go idle with `requires_action` if a tool call still waits on the client.

          - `BetaManagedAgentsRetryStatusTerminal object`

            The session encountered a terminal error and will transition to `terminated` state.

      - `BetaManagedAgentsS3CopyErrorObject object`

        A copy failed, and no more specific error type describes the cause. An object over the `s3_object` size limits is one such cause. No tool runs in the sandbox until it starts successfully.

        - `type: "s3_copy_error"`

        - `message: string`

          Human-readable error description.

        - `path: string or null`

          The `mount_path` of the entry that failed. Null when it could not be identified.

        - `retry_status: BetaManagedAgentsRetryStatusRetrying or BetaManagedAgentsRetryStatusExhausted or BetaManagedAgentsRetryStatusTerminal`

          What the client should do next. Always `exhausted`. Fix the cause before trying again. This error can end a running turn with the stop reason `retries_exhausted`. To retry, send a new message, which tries the mounts and copies again. Messages the session already accepted are kept, so do not send them again. If the session is already idle, it keeps its stop reason, and no `session.status_idle` event follows.

          - `BetaManagedAgentsRetryStatusRetrying object`

            The server is retrying automatically. Client should wait; the same error type may fire again as retrying, then once as exhausted when the retry budget runs out.

          - `BetaManagedAgentsRetryStatusExhausted object`

            This turn is dead and the session returns to idle. Client may send a new prompt. User messages that the agent has not yet read stay queued for a later turn. If the session has `async_tools` enabled, it can stay `running` with no time limit. The client can send a new prompt before it goes idle, which can end open tool calls. It can also go idle with `requires_action` if a tool call still waits on the client.

          - `BetaManagedAgentsRetryStatusTerminal object`

            The session encountered a terminal error and will transition to `terminated` state.

      - `BetaManagedAgentsMountPathConflictErrorObject object`

        The `mount_path` of an `s3_mount` or `s3_object` is at, above, or under a mount the sandbox already holds. An `s3_object` under storage kept for this session alone, such as AgentCore session storage, is not a conflict. A retry cannot clear the conflict: create a new session with another path, or change the sandbox.

        - `type: "mount_path_conflict_error"`

        - `message: string`

          Human-readable error description.

        - `path: string or null`

          The `mount_path` of the entry that failed. Null when it could not be identified.

        - `retry_status: BetaManagedAgentsRetryStatusRetrying or BetaManagedAgentsRetryStatusExhausted or BetaManagedAgentsRetryStatusTerminal`

          What the client should do next. Always `exhausted`. Create a new session with another path, or change the sandbox. This error can end a running turn with the stop reason `retries_exhausted`. If the session is already idle, it keeps its stop reason, and no `session.status_idle` event follows.

          - `BetaManagedAgentsRetryStatusRetrying object`

            The server is retrying automatically. Client should wait; the same error type may fire again as retrying, then once as exhausted when the retry budget runs out.

          - `BetaManagedAgentsRetryStatusExhausted object`

            This turn is dead and the session returns to idle. Client may send a new prompt. User messages that the agent has not yet read stay queued for a later turn. If the session has `async_tools` enabled, it can stay `running` with no time limit. The client can send a new prompt before it goes idle, which can end open tool calls. It can also go idle with `requires_action` if a tool call still waits on the client.

          - `BetaManagedAgentsRetryStatusTerminal object`

            The session encountered a terminal error and will transition to `terminated` state.

      - `BetaManagedAgentsWorkingDirectoryErrorObject object`

        `working_directory` does not exist, and the user the session's tools run as may not create it. A retry cannot clear it: create a new session with another path, or change the sandbox.

        - `type: "working_directory_error"`

        - `message: string`

          Human-readable error description.

        - `path: string or null`

          The session's `working_directory`. Null when it could not be identified.

        - `retry_status: BetaManagedAgentsRetryStatusRetrying or BetaManagedAgentsRetryStatusExhausted or BetaManagedAgentsRetryStatusTerminal`

          What the client should do next. Always `exhausted`. Create a new session with another path, or change the sandbox. This error can end a running turn with the stop reason `retries_exhausted`. If the session is already idle, it keeps its stop reason, and no `session.status_idle` event follows.

          - `BetaManagedAgentsRetryStatusRetrying object`

            The server is retrying automatically. Client should wait; the same error type may fire again as retrying, then once as exhausted when the retry budget runs out.

          - `BetaManagedAgentsRetryStatusExhausted object`

            This turn is dead and the session returns to idle. Client may send a new prompt. User messages that the agent has not yet read stay queued for a later turn. If the session has `async_tools` enabled, it can stay `running` with no time limit. The client can send a new prompt before it goes idle, which can end open tool calls. It can also go idle with `requires_action` if a tool call still waits on the client.

          - `BetaManagedAgentsRetryStatusTerminal object`

            The session encountered a terminal error and will transition to `terminated` state.

    - `processed_at: string`

      Timestamp when the error occurred.

      format: date-time

  - `BetaManagedAgentsSessionStatusRescheduledEvent object`

    Indicates the session is recovering from an error state and is rescheduled for execution.

    - `type: "session.status_rescheduled"`

    - `id: string`

      Unique identifier for this event.

    - `processed_at: string`

      Timestamp of status change.

      format: date-time

  - `BetaManagedAgentsSessionStatusRunningEvent object`

    Indicates the session is actively running and the agent is working.

    - `type: "session.status_running"`

    - `id: string`

      Unique identifier for this event.

    - `processed_at: string`

      Timestamp of status change.

      format: date-time

  - `BetaManagedAgentsSessionStatusIdleEvent object`

    Indicates the agent has paused and is awaiting user input.

    - `type: "session.status_idle"`

    - `id: string`

      Unique identifier for this event.

    - `processed_at: string`

      Timestamp of status change.

      format: date-time

    - `stop_details: BetaManagedAgentsSessionRefusalStopDetails or null`

      Structured information about why the session stopped. `null` when there is nothing more to report.

      - `type: "refusal"`

      - `category: "cyber" or "bio" or "frontier_llm" or 3 more or null`

        The policy category that triggered the refusal, or `null` when there is no named category. New values can be added over time.

        - `"cyber"`

        - `"bio"`

        - `"frontier_llm"`

        - `"reasoning_extraction"`

        - `"general_harms"`

        - `"cryptanalysis"`

      - `explanation: string or null`

        Human-readable explanation of the refusal, or `null` when none is available. The wording can change, so do not parse it.

    - `stop_reason: BetaManagedAgentsSessionEndTurn or BetaManagedAgentsSessionRequiresAction or BetaManagedAgentsSessionRetriesExhausted or 2 more`

      - `BetaManagedAgentsSessionEndTurn object`

        The agent completed its turn naturally and is ready for the next user message.

        - `type: "end_turn"`

      - `BetaManagedAgentsSessionRequiresAction object`

        The agent is idle waiting on one or more blocking user-input events (tool confirmation, custom tool result, etc.). Resolving all of them transitions the session back to running. If the session has `async_tools` enabled, it can also go back to running after some of them are resolved, after an accepted `user.message`, or with no input from the client.

        - `type: "requires_action"`

        - `event_ids: array of string`

          The ids of events the agent is blocked on. Resolving fewer than all re-emits `session.status_idle` with the remainder. If the session has `async_tools` enabled, it can go to `running` first, and the next idle event can list other ids. Several idle events can list the same id, so execute each call only once.

      - `BetaManagedAgentsSessionRetriesExhausted object`

        The turn ended because repeated errors exhausted the retry budget or an error escalated to `retry_status: 'exhausted'`.

        - `type: "retries_exhausted"`

      - `BetaManagedAgentsSessionBudgetReached object`

        The agent stopped because the session's tracked list cost reached its budget, or because its usage includes a model with no list price (which the budget cannot measure). Raise the budget to continue — or, if raising is rejected because a model has no list price, remove the budget.

        - `type: "budget_reached"`

      - `BetaManagedAgentsSessionRefusal object`

        The turn ended because the model's response was refused, for example by a safety classifier.

        - `type: "refusal"`

  - `BetaManagedAgentsSessionStatusTerminatedEvent object`

    Indicates the session has terminated, either due to an error or completion.

    - `type: "session.status_terminated"`

    - `id: string`

      Unique identifier for this event.

    - `processed_at: string`

      Timestamp of status change.

      format: date-time

  - `BetaManagedAgentsSessionThreadCreatedEvent object`

    Emitted when a child thread is created. Written to the parent thread's output stream so clients observing the session see child creation.

    - `type: "session.thread_created"`

    - `id: string`

      Unique identifier for this event.

    - `agent_name: string`

      Name of the callable agent the thread runs.

    - `processed_at: string`

      Timestamp when the thread was created.

      format: date-time

    - `session_thread_id: string`

      Public `sthr_` ID of the newly created thread.

    - `workflow_run_id: string or null`

      Identifier of the workflow run that created the thread, or `null` for any other thread.

  - `BetaManagedAgentsSessionThreadStatusRunningEvent object`

    A session thread has begun executing. Emitted on the thread's own stream and cross-posted to the primary stream for child threads.

    - `type: "session.thread_status_running"`

    - `id: string`

      Unique identifier for this event.

    - `agent_name: string`

      Name of the agent the thread runs.

    - `processed_at: string`

      Timestamp of the status transition.

      format: date-time

    - `session_thread_id: string`

      Public sthr_ ID of the thread that started running.

  - `BetaManagedAgentsSessionThreadStatusIdleEvent object`

    A session thread has yielded and is awaiting input. Emitted on the thread's own stream and cross-posted to the primary stream for child threads.

    - `type: "session.thread_status_idle"`

    - `id: string`

      Unique identifier for this event.

    - `agent_name: string`

      Name of the agent the thread runs.

    - `processed_at: string`

      Timestamp of the status transition.

      format: date-time

    - `session_thread_id: string`

      Public sthr_ ID of the thread that went idle.

    - `stop_details: BetaManagedAgentsSessionRefusalStopDetails or null`

      Structured information about why the thread stopped. `null` when there is nothing more to report.

    - `stop_reason: BetaManagedAgentsSessionEndTurn or BetaManagedAgentsSessionRequiresAction or BetaManagedAgentsSessionRetriesExhausted or 2 more`

      - `BetaManagedAgentsSessionEndTurn object`

        The agent completed its turn naturally and is ready for the next user message.

      - `BetaManagedAgentsSessionRequiresAction object`

        The agent is idle waiting on one or more blocking user-input events (tool confirmation, custom tool result, etc.). Resolving all of them transitions the session back to running. If the session has `async_tools` enabled, it can also go back to running after some of them are resolved, after an accepted `user.message`, or with no input from the client.

      - `BetaManagedAgentsSessionRetriesExhausted object`

        The turn ended because repeated errors exhausted the retry budget or an error escalated to `retry_status: 'exhausted'`.

      - `BetaManagedAgentsSessionBudgetReached object`

        The agent stopped because the session's tracked list cost reached its budget, or because its usage includes a model with no list price (which the budget cannot measure). Raise the budget to continue — or, if raising is rejected because a model has no list price, remove the budget.

      - `BetaManagedAgentsSessionRefusal object`

        The turn ended because the model's response was refused, for example by a safety classifier.

  - `BetaManagedAgentsSessionThreadStatusTerminatedEvent object`

    A session thread has terminated and will accept no further input. Emitted on the thread's own stream and cross-posted to the primary stream for child threads.

    - `type: "session.thread_status_terminated"`

    - `id: string`

      Unique identifier for this event.

    - `agent_name: string`

      Name of the agent the thread runs.

    - `processed_at: string`

      Timestamp of the status transition.

      format: date-time

    - `session_thread_id: string`

      Public sthr_ ID of the thread that terminated.

  - `BetaManagedAgentsSessionThreadStatusRescheduledEvent object`

    A session thread hit a transient error and is retrying automatically. Emitted on the thread's own stream and cross-posted to the primary stream for child threads.

    - `type: "session.thread_status_rescheduled"`

    - `id: string`

      Unique identifier for this event.

    - `agent_name: string`

      Name of the agent the thread runs.

    - `processed_at: string`

      Timestamp of the status transition.

      format: date-time

    - `session_thread_id: string`

      Public sthr_ ID of the thread that is retrying.

  - `BetaManagedAgentsBedrockSessionUpdatedEvent object`

    Emitted when a session update changed at least one field. The new configuration applies from the next turn.

    - `type: "session.updated"`

    - `id: string`

      Unique identifier for this event.

      pattern: ^sevt_(local_)?01[1-9A-HJ-NP-Za-km-z]{22}$

    - `processed_at: string`

      Timestamp when the update was applied.

      format: date-time

    - `sent_by: BetaManagedAgentsCallerIdentity or null`

      The caller that made the update. Null when none was recorded.

    - `agent: optional BetaManagedAgentsBedrockSessionAgent`

      The session's effective agent configuration after the update. Present only when the update changed `agent` (tools or mcp_servers); when present it is the full materialised snapshot, not a diff.

      - `type: "agent"`

      - `id: string`

        Unique identifier of the agent.

      - `description: string or null`

        Description of what the agent does. Null if unset.

      - `mcp_servers: array of BetaManagedAgentsGatewayMCPServer`

        MCP servers the agent connects to.

        - `BetaManagedAgentsAWSAgentCoreGatewayMCPServer object`

          MCP server connection through an Amazon Bedrock AgentCore gateway as returned in API responses.

          - `type: "aws_agentcore_gateway"`

          - `gateway_arn: string`

            ARN of the gateway.

          - `name: string`

            Unique name of this server, referenced by mcp_toolset configurations.

      - `model: BetaManagedAgentsModelConfig`

        Model the agent uses.

        - `id: BetaManagedAgentsModel`

          The model that will power your agent.

          See [models](https://docs.anthropic.com/en/docs/models-overview) for additional details and options.

          - `"claude-opus-5-6"`

            Powerful intelligence for coding, knowledge work, and long-running agents

          - `"claude-sonnet-5-6"`

            Efficient model for coding and agents

          - `"claude-fable-5-2"`

            Built for the most ambitious work in coding, enterprise workflows, and the sciences

          - `"claude-haiku-5-5"`

            Fastest model for high-volume, real-time tasks

          - `"claude-sonnet-5-5"`

            Efficient model for coding and agents

          - `"claude-opus-5-5"`

            Powerful intelligence for coding, knowledge work, and long-running agents

          - `"claude-fable-5-1"`

            Frontier intelligence for ambitious tasks across coding, scientific discovery, and enterprise workflows

          - `"claude-sonnet-5"`

            Efficient model for coding and agents

          - `"claude-fable-5"`

            Next generation of intelligence for the hardest knowledge work and coding problems

          - `"claude-opus-5"`

            Powerful intelligence for long-running agents and coding

          - `"claude-opus-4-8"`

            Powerful intelligence for long-running agents and coding

          - `"claude-opus-4-7"`

            Powerful intelligence for long-running agents and coding

          - `"claude-opus-4-6"`

            Powerful intelligence for long-running agents and coding

          - `"claude-sonnet-4-6"`

            Best combination of speed and intelligence

          - `"claude-haiku-4-5"`

          - `"claude-haiku-4-5-20251001"`

          - `"claude-opus-4-5"`

            **Deprecated**: Will reach end-of-life on January 22, 2027. Please migrate to claude-opus-5-5. Visit https://docs.anthropic.com/en/docs/resources/model-deprecations for more information.

            Powerful intelligence for long-running agents and coding

          - `"claude-opus-4-5-20251101"`

            **Deprecated**: Will reach end-of-life on January 22, 2027. Please migrate to claude-opus-5-5. Visit https://docs.anthropic.com/en/docs/resources/model-deprecations for more information.

            Powerful intelligence for long-running agents and coding

          - `string`

        - `effort: optional BetaManagedAgentsEffortLow or BetaManagedAgentsEffortMedium or BetaManagedAgentsEffortHigh or 2 more`

          How hard Claude works on each inference call. One of `low`, `medium`, `high`, `xhigh`, `max`. Always present; resolved to the per-model default at save time when not supplied.

          - `BetaManagedAgentsEffortLow object`

            Low effort. Favors latency over reasoning depth.

            - `type: "low"`

          - `BetaManagedAgentsEffortMedium object`

            Medium effort. Balances latency and reasoning depth.

            - `type: "medium"`

          - `BetaManagedAgentsEffortHigh object`

            High effort. Favors reasoning depth.

            - `type: "high"`

          - `BetaManagedAgentsEffortXHigh object`

            Extra-high effort. Not all models accept this level.

            - `type: "xhigh"`

          - `BetaManagedAgentsEffortMax object`

            Maximum effort. Favors reasoning depth over latency.

            - `type: "max"`

        - `inference_geo: optional string`

          Geographic region for model inference. When unset, requests fall through to the workspace's default_inference_geo.

        - `speed: optional "standard" or "fast"`

          Inference speed mode. `fast` provides significantly faster output token generation at premium pricing. Defaults to `standard`. Not all models support `fast`; invalid combinations are rejected at create time.

          - `"standard"`

          - `"fast"`

      - `multiagent: BetaManagedAgentsBedrockSessionMultiagent or null`

        Resolved multiagent orchestration configuration. Null when the agent is single-threaded.

        - `BetaManagedAgentsBedrockSessionMultiagentCoordinator object`

          Resolved coordinator topology with full agent definitions for each roster member.

          - `type: "coordinator"`

          - `agents: array of BetaManagedAgentsBedrockSessionRosterEntry`

            Full `agent` definitions the coordinator may spawn as session threads.

            - `BetaManagedAgentsBedrockSessionThreadAgent object`

              Resolved `agent` definition for a single `session_thread` on Amazon Bedrock. Snapshot of the agent at thread creation time. The multiagent roster is not repeated here; read it from the session's `agent`.

              - `type: "agent"`

              - `id: string`

                Unique identifier of the agent.

              - `description: string or null`

                Description of what the agent does. Null if unset.

              - `mcp_servers: array of BetaManagedAgentsGatewayMCPServer`

                MCP servers the agent connects to.

                - `BetaManagedAgentsAWSAgentCoreGatewayMCPServer object`

                  MCP server connection through an Amazon Bedrock AgentCore gateway as returned in API responses.

              - `model: BetaManagedAgentsModelConfig`

                Model the agent uses.

              - `name: string`

                Human-readable name of the agent.

              - `skills: array of BetaManagedAgentsSandboxSkill`

                Folders of skills available to the agent, with `{session_id}` filled in.

                - `BetaManagedAgentsSandboxPathSkill object`

                  A folder in the session's sandbox that contains skills, as returned in API responses.

                  - `type: "sandbox_path"`

                  - `path: string`

                    Absolute path of the folder.

                - `BetaManagedAgentsS3MountSkill object`

                  An S3 folder that contains skills, as returned in API responses.

                  - `type: "s3_mount"`

                  - `mount_path: string`

                    Where the folder is mounted in the sandbox.

                  - `region: string`

                    AWS Region of the bucket.

                  - `s3_uri: string`

                    The S3 folder, with exactly one trailing `/`. `{session_id}` is returned as written.

              - `system: string or null`

                System prompt. Null if unset.

              - `tools: array of BetaManagedAgentsBedrockAgentTool`

                Tool configurations available to the agent.

                - `BetaManagedAgentsAgentToolset20260401 object`

                  - `type: "agent_toolset_20260401"`

                  - `configs: array of BetaManagedAgentsAgentToolConfig`

                    - `BetaManagedAgentsBashToolConfig object`

                      Configuration for the bash tool.

                      - `type: "bash"`

                      - `enabled: boolean`

                      - `name: "bash"`

                      - `permission_policy: BetaManagedAgentsAlwaysAllowPolicy or BetaManagedAgentsAlwaysAskPolicy or BetaManagedAgentsAutoPolicy`

                        Permission policy for tool execution.

                        - `BetaManagedAgentsAlwaysAllowPolicy object`

                          Tool calls are automatically approved without user confirmation.

                          - `type: "always_allow"`

                        - `BetaManagedAgentsAlwaysAskPolicy object`

                          Tool calls require user confirmation before execution.

                          - `type: "always_ask"`

                        - `BetaManagedAgentsAutoPolicy object`

                          The server decides each tool call individually: it judges, from the tool, its input, and the session content so far, whether the call is safe to execute or high-risk, and evaluates it to allow when judged safe and to deny when judged high-risk. A call the server cannot reach a judgement on evaluates to ask, or for some causes to deny, for example when the organization is out of credits or has reached a spend limit.

                          - `type: "auto"`

                    - `BetaManagedAgentsEditToolConfig object`

                      Configuration for the edit tool.

                      - `type: "edit"`

                      - `enabled: boolean`

                      - `name: "edit"`

                      - `permission_policy: BetaManagedAgentsAlwaysAllowPolicy or BetaManagedAgentsAlwaysAskPolicy or BetaManagedAgentsAutoPolicy`

                        Permission policy for tool execution.

                        - `BetaManagedAgentsAlwaysAllowPolicy object`

                          Tool calls are automatically approved without user confirmation.

                        - `BetaManagedAgentsAlwaysAskPolicy object`

                          Tool calls require user confirmation before execution.

                        - `BetaManagedAgentsAutoPolicy object`

                          The server decides each tool call individually: it judges, from the tool, its input, and the session content so far, whether the call is safe to execute or high-risk, and evaluates it to allow when judged safe and to deny when judged high-risk. A call the server cannot reach a judgement on evaluates to ask, or for some causes to deny, for example when the organization is out of credits or has reached a spend limit.

                    - `BetaManagedAgentsReadToolConfig object`

                      Configuration for the read tool.

                      - `type: "read"`

                      - `enabled: boolean`

                      - `name: "read"`

                      - `permission_policy: BetaManagedAgentsAlwaysAllowPolicy or BetaManagedAgentsAlwaysAskPolicy or BetaManagedAgentsAutoPolicy`

                        Permission policy for tool execution.

                        - `BetaManagedAgentsAlwaysAllowPolicy object`

                          Tool calls are automatically approved without user confirmation.

                        - `BetaManagedAgentsAlwaysAskPolicy object`

                          Tool calls require user confirmation before execution.

                        - `BetaManagedAgentsAutoPolicy object`

                          The server decides each tool call individually: it judges, from the tool, its input, and the session content so far, whether the call is safe to execute or high-risk, and evaluates it to allow when judged safe and to deny when judged high-risk. A call the server cannot reach a judgement on evaluates to ask, or for some causes to deny, for example when the organization is out of credits or has reached a spend limit.

                    - `BetaManagedAgentsWriteToolConfig object`

                      Configuration for the write tool.

                      - `type: "write"`

                      - `enabled: boolean`

                      - `name: "write"`

                      - `permission_policy: BetaManagedAgentsAlwaysAllowPolicy or BetaManagedAgentsAlwaysAskPolicy or BetaManagedAgentsAutoPolicy`

                        Permission policy for tool execution.

                        - `BetaManagedAgentsAlwaysAllowPolicy object`

                          Tool calls are automatically approved without user confirmation.

                        - `BetaManagedAgentsAlwaysAskPolicy object`

                          Tool calls require user confirmation before execution.

                        - `BetaManagedAgentsAutoPolicy object`

                          The server decides each tool call individually: it judges, from the tool, its input, and the session content so far, whether the call is safe to execute or high-risk, and evaluates it to allow when judged safe and to deny when judged high-risk. A call the server cannot reach a judgement on evaluates to ask, or for some causes to deny, for example when the organization is out of credits or has reached a spend limit.

                    - `BetaManagedAgentsGlobToolConfig object`

                      Configuration for the glob tool.

                      - `type: "glob"`

                      - `enabled: boolean`

                      - `name: "glob"`

                      - `permission_policy: BetaManagedAgentsAlwaysAllowPolicy or BetaManagedAgentsAlwaysAskPolicy or BetaManagedAgentsAutoPolicy`

                        Permission policy for tool execution.

                        - `BetaManagedAgentsAlwaysAllowPolicy object`

                          Tool calls are automatically approved without user confirmation.

                        - `BetaManagedAgentsAlwaysAskPolicy object`

                          Tool calls require user confirmation before execution.

                        - `BetaManagedAgentsAutoPolicy object`

                          The server decides each tool call individually: it judges, from the tool, its input, and the session content so far, whether the call is safe to execute or high-risk, and evaluates it to allow when judged safe and to deny when judged high-risk. A call the server cannot reach a judgement on evaluates to ask, or for some causes to deny, for example when the organization is out of credits or has reached a spend limit.

                    - `BetaManagedAgentsGrepToolConfig object`

                      Configuration for the grep tool.

                      - `type: "grep"`

                      - `enabled: boolean`

                      - `name: "grep"`

                      - `permission_policy: BetaManagedAgentsAlwaysAllowPolicy or BetaManagedAgentsAlwaysAskPolicy or BetaManagedAgentsAutoPolicy`

                        Permission policy for tool execution.

                        - `BetaManagedAgentsAlwaysAllowPolicy object`

                          Tool calls are automatically approved without user confirmation.

                        - `BetaManagedAgentsAlwaysAskPolicy object`

                          Tool calls require user confirmation before execution.

                        - `BetaManagedAgentsAutoPolicy object`

                          The server decides each tool call individually: it judges, from the tool, its input, and the session content so far, whether the call is safe to execute or high-risk, and evaluates it to allow when judged safe and to deny when judged high-risk. A call the server cannot reach a judgement on evaluates to ask, or for some causes to deny, for example when the organization is out of credits or has reached a spend limit.

                    - `BetaManagedAgentsWebFetchToolConfig object`

                      Configuration for the web_fetch tool.

                      - `type: "web_fetch"`

                      - `enabled: boolean`

                      - `name: "web_fetch"`

                      - `permission_policy: BetaManagedAgentsAlwaysAllowPolicy or BetaManagedAgentsAlwaysAskPolicy or BetaManagedAgentsAutoPolicy`

                        Permission policy for tool execution.

                        - `BetaManagedAgentsAlwaysAllowPolicy object`

                          Tool calls are automatically approved without user confirmation.

                        - `BetaManagedAgentsAlwaysAskPolicy object`

                          Tool calls require user confirmation before execution.

                        - `BetaManagedAgentsAutoPolicy object`

                          The server decides each tool call individually: it judges, from the tool, its input, and the session content so far, whether the call is safe to execute or high-risk, and evaluates it to allow when judged safe and to deny when judged high-risk. A call the server cannot reach a judgement on evaluates to ask, or for some causes to deny, for example when the organization is out of credits or has reached a spend limit.

                      - `url_sources: BetaManagedAgentsWebFetchURLSources or null`

                        Which sources contribute URLs the tool may fetch, always in the object form. Null when not set, which allows every source.

                        - `client_tool_results: BetaManagedAgentsWebFetchURLSourceToolFilter or null`

                          Which custom tools' results contribute URLs that may be fetched. Null when not set, which allows every custom tool's results.

                          - `BetaManagedAgentsWebFetchURLSourceAll object`

                            Every URL from this source may be fetched. This is the default.

                            - `type: "all"`

                          - `BetaManagedAgentsWebFetchURLSourceNone object`

                            This source contributes no URLs that may be fetched.

                            - `type: "none"`

                          - `BetaManagedAgentsWebFetchURLSourceOnly object`

                            Only the named tools' results contribute URLs that may be fetched.

                            - `type: "only"`

                            - `tools: array of BetaManagedAgentsWebFetchURLSourceToolReference`

                              The tools whose results contribute. Between 1 and 128 entries, each with a different name. An empty list is rejected; use "none" to allow no tool's results.

                              - `type: "tool_reference"`

                                Must be "tool_reference".

                              - `name: string`

                                Name of the tool. Compared exactly, so upper and lower case letters are different.

                                minLength: 1, maxLength: 128

                          - `BetaManagedAgentsWebFetchURLSourceExcept object`

                            Every tool's results contribute URLs that may be fetched, except the named tools' results.

                            - `type: "except"`

                            - `tools: array of BetaManagedAgentsWebFetchURLSourceToolReference`

                              The tools whose results do not contribute. Between 1 and 128 entries, each with a different name. An empty list is rejected; use "all" to leave out no tool's results.

                              - `type: "tool_reference"`

                                Must be "tool_reference".

                              - `name: string`

                                Name of the tool. Compared exactly, so upper and lower case letters are different.

                                minLength: 1, maxLength: 128

                        - `server_tool_results: BetaManagedAgentsWebFetchURLSourceToolFilter or null`

                          Which of the web_search and web_fetch tools' results contribute URLs that may be fetched. Null when not set, which allows both.

                        - `user_input: BetaManagedAgentsWebFetchURLSourceUserInput or null`

                          Whether URLs in the text of user messages may be fetched. Null when not set, which allows them.

                          - `BetaManagedAgentsWebFetchURLSourceAll object`

                            Every URL from this source may be fetched. This is the default.

                          - `BetaManagedAgentsWebFetchURLSourceNone object`

                            This source contributes no URLs that may be fetched.

                      - `allowed_domains: optional array of string`

                      - `blocked_domains: optional array of string`

                      - `max_content_tokens: optional number or null`

                        format: int32

                    - `BetaManagedAgentsWebSearchToolConfig object`

                      Configuration for the web_search tool.

                      - `type: "web_search"`

                      - `enabled: boolean`

                      - `name: "web_search"`

                      - `permission_policy: BetaManagedAgentsAlwaysAllowPolicy or BetaManagedAgentsAlwaysAskPolicy or BetaManagedAgentsAutoPolicy`

                        Permission policy for tool execution.

                        - `BetaManagedAgentsAlwaysAllowPolicy object`

                          Tool calls are automatically approved without user confirmation.

                        - `BetaManagedAgentsAlwaysAskPolicy object`

                          Tool calls require user confirmation before execution.

                        - `BetaManagedAgentsAutoPolicy object`

                          The server decides each tool call individually: it judges, from the tool, its input, and the session content so far, whether the call is safe to execute or high-risk, and evaluates it to allow when judged safe and to deny when judged high-risk. A call the server cannot reach a judgement on evaluates to ask, or for some causes to deny, for example when the organization is out of credits or has reached a spend limit.

                      - `allowed_domains: optional array of string`

                      - `blocked_domains: optional array of string`

                      - `user_location: optional BetaManagedAgentsUserLocation or null`

                        Approximate user location for search result localization.

                        - `type: "approximate"`

                          Location precision. Only "approximate" is supported.

                        - `city: optional string or null`

                          City name.

                          minLength: 1, maxLength: 255

                        - `country: optional string or null`

                          Two-letter ISO 3166-1 country code, uppercase.

                          pattern: ^[A-Z]{2}$

                        - `region: optional string or null`

                          Region or state name.

                          minLength: 1, maxLength: 255

                        - `timezone: optional string or null`

                          IANA timezone identifier, e.g. "America/Los_Angeles".

                          minLength: 1, maxLength: 255

                  - `default_config: BetaManagedAgentsAgentToolsetDefaultConfig`

                    Resolved default configuration for agent tools.

                    - `enabled: boolean`

                    - `permission_policy: BetaManagedAgentsAlwaysAllowPolicy or BetaManagedAgentsAlwaysAskPolicy or BetaManagedAgentsAutoPolicy`

                      Permission policy for tool execution.

                      - `BetaManagedAgentsAlwaysAllowPolicy object`

                        Tool calls are automatically approved without user confirmation.

                      - `BetaManagedAgentsAlwaysAskPolicy object`

                        Tool calls require user confirmation before execution.

                      - `BetaManagedAgentsAutoPolicy object`

                        The server decides each tool call individually: it judges, from the tool, its input, and the session content so far, whether the call is safe to execute or high-risk, and evaluates it to allow when judged safe and to deny when judged high-risk. A call the server cannot reach a judgement on evaluates to ask, or for some causes to deny, for example when the organization is out of credits or has reached a spend limit.

                - `BetaManagedAgentsMCPToolset object`

                  - `type: "mcp_toolset"`

                  - `configs: array of BetaManagedAgentsMCPToolConfig`

                    - `enabled: boolean`

                    - `name: string`

                    - `permission_policy: BetaManagedAgentsAlwaysAllowPolicy or BetaManagedAgentsAlwaysAskPolicy or BetaManagedAgentsAutoPolicy`

                      Permission policy for tool execution.

                      - `BetaManagedAgentsAlwaysAllowPolicy object`

                        Tool calls are automatically approved without user confirmation.

                      - `BetaManagedAgentsAlwaysAskPolicy object`

                        Tool calls require user confirmation before execution.

                      - `BetaManagedAgentsAutoPolicy object`

                        The server decides each tool call individually: it judges, from the tool, its input, and the session content so far, whether the call is safe to execute or high-risk, and evaluates it to allow when judged safe and to deny when judged high-risk. A call the server cannot reach a judgement on evaluates to ask, or for some causes to deny, for example when the organization is out of credits or has reached a spend limit.

                  - `default_config: BetaManagedAgentsMCPToolsetDefaultConfig`

                    Resolved default configuration for all tools from an MCP server.

                    - `enabled: boolean`

                    - `permission_policy: BetaManagedAgentsAlwaysAllowPolicy or BetaManagedAgentsAlwaysAskPolicy or BetaManagedAgentsAutoPolicy`

                      Permission policy for tool execution.

                      - `BetaManagedAgentsAlwaysAllowPolicy object`

                        Tool calls are automatically approved without user confirmation.

                      - `BetaManagedAgentsAlwaysAskPolicy object`

                        Tool calls require user confirmation before execution.

                      - `BetaManagedAgentsAutoPolicy object`

                        The server decides each tool call individually: it judges, from the tool, its input, and the session content so far, whether the call is safe to execute or high-risk, and evaluates it to allow when judged safe and to deny when judged high-risk. A call the server cannot reach a judgement on evaluates to ask, or for some causes to deny, for example when the organization is out of credits or has reached a spend limit.

                  - `mcp_server_name: string`

                - `BetaManagedAgentsCustomTool object`

                  A custom tool as returned in API responses.

                  - `type: "custom"`

                  - `description: string`

                  - `input_schema: BetaManagedAgentsCustomToolInputSchema`

                    JSON Schema for custom tool input parameters.

                    - `type: "object"`

                    - `properties: optional map[unknown] or null`

                    - `required: optional array of string or null`

                  - `name: string`

                  - `permission_policy: optional BetaManagedAgentsAlwaysAllowPolicy or BetaManagedAgentsAlwaysAskPolicy or BetaManagedAgentsAutoPolicy`

                    Permission policy for this tool. Can be absent when none was set, which means always_allow.

                    - `BetaManagedAgentsAlwaysAllowPolicy object`

                      Tool calls are automatically approved without user confirmation.

                    - `BetaManagedAgentsAlwaysAskPolicy object`

                      Tool calls require user confirmation before execution.

                    - `BetaManagedAgentsAutoPolicy object`

                      The server decides each tool call individually: it judges, from the tool, its input, and the session content so far, whether the call is safe to execute or high-risk, and evaluates it to allow when judged safe and to deny when judged high-risk. A call the server cannot reach a judgement on evaluates to ask, or for some causes to deny, for example when the organization is out of credits or has reached a spend limit.

                - `BetaManagedAgentsMemoryToolset20261030 object`

                  The memory toolset of an agent, with every default filled in.

                  - `type: "memory_toolset_20261030"`

                  - `configs: array of BetaManagedAgentsMemoryToolConfig`

                    The entries the request sent, in its order. Empty if it sent none.

                    - `type: BetaManagedAgentsMemoryToolName`

                      The same value as `name`.

                      - `"memory_list"`

                      - `"memory_read"`

                      - `"memory_search"`

                      - `"memory_write"`

                      - `"memory_str_replace"`

                      - `"memory_append"`

                      - `"memory_delete"`

                    - `enabled: boolean`

                    - `name: BetaManagedAgentsMemoryToolName`

                      Memory tool identifier. `memory_list`, `memory_read` and `memory_search` read. `memory_write`, `memory_str_replace`, `memory_append` and `memory_delete` write.

                    - `permission_policy: BetaManagedAgentsAlwaysAllowPolicy or BetaManagedAgentsAlwaysAskPolicy or BetaManagedAgentsAutoPolicy`

                      Permission policy for tool execution.

                      - `BetaManagedAgentsAlwaysAllowPolicy object`

                        Tool calls are automatically approved without user confirmation.

                      - `BetaManagedAgentsAlwaysAskPolicy object`

                        Tool calls require user confirmation before execution.

                      - `BetaManagedAgentsAutoPolicy object`

                        The server decides each tool call individually: it judges, from the tool, its input, and the session content so far, whether the call is safe to execute or high-risk, and evaluates it to allow when judged safe and to deny when judged high-risk. A call the server cannot reach a judgement on evaluates to ask, or for some causes to deny, for example when the organization is out of credits or has reached a spend limit.

                  - `default_config: BetaManagedAgentsAgentToolsetDefaultConfig`

                    Resolved default configuration for agent tools.

              - `version: number`

                Version of the agent the snapshot was taken from.

                format: int32

      - `name: string`

        Human-readable name of the agent.

      - `skills: array of BetaManagedAgentsSandboxSkill`

        Folders of skills available to the agent, with `{session_id}` filled in.

        - `BetaManagedAgentsSandboxPathSkill object`

          A folder in the session's sandbox that contains skills, as returned in API responses.

        - `BetaManagedAgentsS3MountSkill object`

          An S3 folder that contains skills, as returned in API responses.

      - `system: string or null`

        System prompt. Null if unset.

      - `tools: array of BetaManagedAgentsBedrockAgentTool`

        Tool configurations available to the agent.

        - `BetaManagedAgentsAgentToolset20260401 object`

        - `BetaManagedAgentsMCPToolset object`

        - `BetaManagedAgentsCustomTool object`

          A custom tool as returned in API responses.

        - `BetaManagedAgentsMemoryToolset20261030 object`

          The memory toolset of an agent, with every default filled in.

      - `version: number`

        Version of the agent the session was created from.

        format: int32

    - `budget: optional BetaManagedAgentsBudgetLimit or null`

      The session's budget after the update: the new budget when set or replaced, or null when the update removed it. Present only when the update changed the budget.

      - `type: "limit"`

      - `max_list_cost: BetaMonetaryAmount`

        Maximum list cost the session may accrue. List price is used regardless of any negotiated discount, so the cap fires at or before the actual charge.

        - `amount: string`

          Amount in minor units of the currency, as an integer decimal string with no leading zeros: "2500" is $25.00 and "50" is fifty cents. A string rather than a number so no float rounding is ever applied.

          maxLength: 19, pattern: ^(0|[1-9]\d*)$

        - `currency: BetaCurrency`

          Uppercase ISO-4217 currency code. `USD` is the only currency currently supported; the accepted set is closed and grows only when a new currency is priced.

    - `metadata: optional map[string]`

      The session's full metadata after the update, when this field has entries. If the field is absent or `{}`, the metadata did not change or was cleared. To get the metadata, read the session.

    - `title: optional string`

      The session's new title. Present only when the update changed it.

  - `BetaManagedAgentsSessionDeletedEvent object`

    Emitted when a session has been deleted. Terminates any active event stream — no further events will be emitted for this session.

    - `type: "session.deleted"`

    - `id: string`

      Unique identifier for this event.

    - `processed_at: string`

      Timestamp when the session was deleted.

      format: date-time

  - `BetaManagedAgentsSessionUsageEvent object`

    Periodic snapshot of the session's cumulative usage and tracked list cost.

    - `type: "session.usage"`

    - `id: string`

      Unique identifier for this event.

    - `processed_at: string`

      Timestamp when the snapshot was taken.

      format: date-time

    - `usage: BetaManagedAgentsSessionUsageSnapshot`

      The session's cumulative usage at the snapshot time.

      - `active_seconds: optional number`

        Cumulative time in seconds during which the session had at least one thread in running status. Overlapping activity from concurrent threads is counted once. This is the duration the session's runtime cost is priced on.

        format: double

      - `cache_creation: optional BetaManagedAgentsCacheCreationUsage`

        Tokens used to create prompt cache entries, broken down by cache TTL.

        - `ephemeral_1h_input_tokens: optional number`

          Tokens used to create 1-hour ephemeral cache entries.

          format: int64

        - `ephemeral_5m_input_tokens: optional number`

          Tokens used to create 5-minute ephemeral cache entries.

          format: int64

      - `cache_read_input_tokens: optional number`

        Total tokens read from prompt cache.

        format: int64

      - `input_tokens: optional number`

        Total input tokens consumed across all turns.

        format: int64

      - `list_cost: optional BetaMonetaryAmount`

        Cumulative list cost of the session across all turns, priced at public list rates.

      - `output_tokens: optional number`

        Total output tokens generated across all turns.

        format: int64

      - `server_tool_use: optional BetaManagedAgentsServerToolUsage`

        Cumulative server-executed tool usage across all turns.

        - `web_fetch_requests: optional number`

          Number of server-executed web fetch requests.

          format: int32

        - `web_search_requests: optional number`

          Number of server-executed web search requests.

          format: int32

    - `budget: optional BetaManagedAgentsBudgetLimit or null`

      The session's configured budget at the snapshot time, or null when the session has no budget.

  - `BetaManagedAgentsBedrockAgentMCPElicitationEvent object`

    An MCP server needs a person to act before it can finish a tool call, for example to sign in or give consent at a link. MCP calls this an elicitation. The person is the one who signed in through an identity provider and created the session: the `person_actor` in the session's `created_by`. The service sends this event only on a session that a person created and whose agent names a gateway that takes the person's token. On any other session, for example one whose `created_by` is a `role_actor`, a tool call whose MCP server asks ends with an error result.

    Show the request to the person, then send a `user.mcp_elicitation_response` event. Until then, or until a `user.interrupt` reaches the thread, the call waits. Such an interrupt ends the tool call with an error result, and the service applies no answer after it. The wait has no default answer and no time limit, but you can answer only while the session accepts events: a terminated or archived session accepts none. If the person needs a new link, send `accept`. A new link comes only if the MCP server asks again.

    Act on this event when it arrives. Do not wait for `session.status_idle`, which comes only when every thread is idle. The `session.thread_status_idle` event of the waiting thread has `stop_reason.type` `requires_action`, and its `stop_reason.event_ids` holds this event's id.

    - `type: "agent.mcp_elicitation"`

    - `id: string`

      Identifier for this event. A child thread's event has two copies, one in each stream, with the same id. A `user.mcp_elicitation_response` names it in `mcp_elicitation_id`.

      pattern: ^sevt_(local_)?01[1-9A-HJ-NP-Za-km-z]{22}$

    - `mcp_server_name: string`

      Name of the MCP server that asks. It is the same name as on the `agent.mcp_tool_use` event of the waiting call, and it names an entry of `mcp_servers` on the agent whose thread made the call.

    - `mcp_tool_use_id: string`

      The id of the `agent.mcp_tool_use` event of the waiting call. That event has the tool's name. If a child thread made the call, that event may be in the child thread's stream and not in the primary thread's stream. On the primary thread's copy of this event, `session_thread_id` names that thread.

      pattern: ^sevt_(local_)?01[1-9A-HJ-NP-Za-km-z]{22}$

    - `processed_at: string`

      Timestamp when this event was processed.

      format: date-time

    - `request: BetaManagedAgentsBedrockMCPElicitationRequest`

      What the MCP server asks the person to do.

      - `BetaManagedAgentsBedrockMCPElicitationURLRequest object`

        A link that the MCP server asks the person to open. The MCP server writes both the link and the message, and the service checks the form of the link and its host, not the page that it leads to. Every AWS account shares that host, so the host does not show who made the link or where it leads. Treat the link and the message as untrusted content from the MCP server. Show the person the whole link and which MCP server asks (`mcp_server_name` on the `agent.mcp_elicitation` event). Do not fetch or open the link until the person chooses to. Open it in a browser view that neither your application nor a model can read.

        - `type: "url"`

        - `message: string`

          Plain text from the MCP server, at most 10,000 characters. Empty when the MCP server gave none. The service takes the link out of this text: a word that holds the link's host reads `[link removed]`, and the whole text reads `[link removed]` when another word holds a part of the link that can be secret. Show it as plain text. Do not turn any address in it into a clickable link.

        - `url: string or null`

          The link, an `https` address of at most 8,192 bytes on the host `bedrock-agentcore.{region}.amazonaws.com`, where `{region}` is the AWS Region in the gateway's `gateway_arn`, with no port, user name or password. Only the person who created the session can read it. Every other caller gets null: to get the link, your application must read this event while signed in as that person.

    - `session_thread_id: string or null`

      The id of the child thread that made the call. It has a value only on the copy of this event in the primary thread's stream. Null on the child thread's own stream, and when the primary thread made the call. Both copies have the same `id`, so answer once.

      pattern: ^sthr_(local_)?01[1-9A-HJ-NP-Za-km-z]{22}$

  - `BetaManagedAgentsBedrockUserMCPElicitationResponseEvent object`

    An answer to an `agent.mcp_elicitation`, as the service returns it. The event list holds only the answer that the service applied. The response to your send-events request holds this event for every answer, even for an answer that the service did not apply.

    - `type: "user.mcp_elicitation_response"`

    - `id: string`

      Unique identifier for this event.

      pattern: ^sevt_(local_)?01[1-9A-HJ-NP-Za-km-z]{22}$

    - `mcp_elicitation_id: string`

      The id of the `agent.mcp_elicitation` event that this answers.

      pattern: ^sevt_(local_)?01[1-9A-HJ-NP-Za-km-z]{22}$

    - `processed_at: string or null`

      Timestamp when the service applied the answer. Null until then, so it is always null in the response to your send-events request.

      format: date-time

    - `response: BetaManagedAgentsBedrockMCPElicitationResponse`

      The answer. More types can be added: if you read a type that you do not recognize, treat the elicitation as answered.

      - `BetaManagedAgentsBedrockMCPElicitationAccept object`

        Send this in any of three cases: your application has completed the consent (see the parameters of `user.mcp_elicitation_response`), the person has already given the same consent at a different link, or the person needs a new link. The service then makes the tool call again with the same input, and writes no second `agent.mcp_tool_use` event. If the tool is by then removed or disabled, or the `mcp_servers` entry of that name has changed, the service does not make the call, and the tool call ends with an error result. If the first call already changed something, that change can happen twice. `accept` does not show that the consent succeeded: only the MCP server knows that, and it can ask again with a new `agent.mcp_elicitation`.

        - `type: "accept"`

      - `BetaManagedAgentsBedrockMCPElicitationDecline object`

        The person said no. The tool call ends with an error result.

        - `type: "decline"`

      - `BetaManagedAgentsBedrockMCPElicitationCancel object`

        The person left without choosing. The tool call ends with an error result.

        - `type: "cancel"`

    - `sent_by: BetaManagedAgentsCallerIdentity or null`

      The caller that sent this event. Null when no sender was recorded.

    - `session_thread_id: string or null`

      The id of the child thread that waited. Null if the primary thread made the call. It can also be null in the response to your send-events request, for an answer that the service did not apply. This event is in the primary thread's stream.

      pattern: ^sthr_(local_)?01[1-9A-HJ-NP-Za-km-z]{22}$

  - `BetaManagedAgentsSpanModelRequestStartEvent object`

    Emitted when a model request is initiated by the agent.

    - `type: "span.model_request_start"`

    - `id: string`

      Unique identifier for this event.

    - `processed_at: string`

      Timestamp when the model request started.

      format: date-time

  - `BetaManagedAgentsSpanModelRequestEndEvent object`

    Emitted when a model request completes.

    - `type: "span.model_request_end"`

    - `id: string`

      Unique identifier for this event.

    - `is_error: boolean or null`

      Whether the model request resulted in an error.

    - `model_request_start_id: string`

      The id of the corresponding `span.model_request_start` event.

    - `model_usage: BetaManagedAgentsSpanModelUsage`

      Token usage for this model request.

      - `cache_creation_input_tokens: number`

        Tokens used to create prompt cache in this request.

        format: int32

      - `cache_read_input_tokens: number`

        Tokens read from prompt cache in this request.

        format: int32

      - `input_tokens: number`

        Input tokens consumed by this request.

        format: int32

      - `output_tokens: number`

        Output tokens generated by this request.

        format: int32

      - `speed: optional "standard" or "fast" or null`

        Inference speed tier this request actually ran at. Mirrors `usage.speed` on /v1/messages. Only present when the fast-mode beta is active.

        - `"standard"`

        - `"fast"`

    - `processed_at: string`

      Timestamp when the model request completed.

      format: date-time

  - `BetaManagedAgentsSpanOutcomeEvaluationStartEvent object`

    Emitted when an outcome evaluation cycle begins.

    - `type: "span.outcome_evaluation_start"`

    - `id: string`

      Unique identifier for this event.

    - `iteration: number`

      0-indexed revision cycle. 0 is the first evaluation; 1 is the re-evaluation after the first revision; etc.

      format: int32

    - `outcome_id: string`

      The `outc_` ID of the outcome being evaluated.

    - `processed_at: string`

      Timestamp when outcome evaluation started.

      format: date-time

  - `BetaManagedAgentsSpanOutcomeEvaluationOngoingEvent object`

    Periodic heartbeat emitted while an outcome evaluation cycle is in progress. Distinguishes 'evaluation is actively running' from 'evaluation is stuck' between the corresponding `span.outcome_evaluation_start` and `span.outcome_evaluation_end` events.

    - `type: "span.outcome_evaluation_ongoing"`

    - `id: string`

      Unique identifier for this event.

    - `iteration: number`

      0-indexed revision cycle, matching the corresponding `span.outcome_evaluation_start`.

      format: int32

    - `outcome_id: string`

      The `outc_` ID of the outcome being evaluated.

    - `processed_at: string`

      Timestamp when this heartbeat was emitted.

      format: date-time

  - `BetaManagedAgentsSpanOutcomeEvaluationEndEvent object`

    Emitted when an outcome evaluation cycle completes. Carries the verdict and aggregate token usage. A verdict of `needs_revision` means another evaluation cycle follows; `satisfied`, `max_iterations_reached`, `failed`, or `interrupted` are terminal — no further evaluation cycles follow.

    - `type: "span.outcome_evaluation_end"`

    - `id: string`

      Unique identifier for this event.

    - `explanation: string`

      Human-readable explanation of the verdict. For `needs_revision`, describes which criteria failed and why.

    - `iteration: number`

      0-indexed revision cycle, matching the corresponding `span.outcome_evaluation_start`.

      format: int32

    - `outcome_evaluation_start_id: string`

      The id of the corresponding `span.outcome_evaluation_start` event.

    - `outcome_id: string`

      The `outc_` ID of the outcome being evaluated.

    - `processed_at: string`

      Timestamp when outcome evaluation ended.

      format: date-time

    - `result: string`

      Evaluation verdict. 'satisfied': criteria met, session goes idle. 'needs_revision': criteria not met, another revision cycle follows. 'max_iterations_reached': evaluation budget exhausted with criteria still unmet — one final acknowledgment turn follows before the session goes idle, but no further evaluation runs. 'failed': grader determined the rubric does not apply to the deliverables. 'interrupted': user sent an interrupt while evaluation was in progress.

    - `usage: BetaManagedAgentsSpanModelUsage`

      Aggregate token usage for this evaluation cycle. Sums across all grader model requests within the cycle.

  - `BetaManagedAgentsStartEvent object`

    Opens a preview of a buffered event. Carries the previewed event's type and id only. Followed by zero or more event_delta events with the same event id, normally concluded by the buffered event carrying that id. If the producing model request ends without that event (an error or interrupt mid-stream), its terminal span.model_request_end closes the preview. Only sent on stream connections that opt in via event_deltas; never appears in event history.

    - `type: "event_start"`

    - `event: BetaManagedAgentsStartEventPreview`

      The previewed event's type and id. The event type determines which delta types the preview's event_delta events carry: agent.message events stream content_delta fragments; agent.thinking previews are start-only — no deltas follow, and the buffered agent.thinking with the same id concludes them.

      - `BetaManagedAgentsAgentMessagePreview object`

        - `type: "agent.message"`

        - `id: string`

          The id the buffered agent.message will carry if it is emitted. Matches the event_id on this preview's event_delta events.

      - `BetaManagedAgentsAgentThinkingPreview object`

        - `type: "agent.thinking"`

        - `id: string`

          The id the buffered agent.thinking will carry if it is emitted. Start-only — no event_delta events follow.

  - `BetaManagedAgentsDeltaEvent object`

    An incremental update to an event that is still being streamed. Deltas are best-effort and may stop early; when the buffered event with id == event_id is produced it carries the complete content. A model request that ends early (an error or interrupt) produces no buffered event — its terminal span.model_request_end closes the preview. Only sent on stream connections that opt in via event_deltas; never appears in event history.

    - `type: "event_delta"`

    - `delta: BetaManagedAgentsDeltaContent`

      One fragment of the previewed event. The delta type is named for the previewed event's field it streams into: agent.message events stream content_delta fragments, each a partial element of the content array.

      - `type: "content_delta"`

      - `content: BetaManagedAgentsTextBlock`

        A partial element of the content array at index, typed like the element itself — the same shape the buffered agent.message carries in content.

      - `index: optional number`

        Which entry in the previewed event's content array this fragment lands in. Insert content as that entry when the index is new; append to the existing entry otherwise.

    - `event_id: string`

      The id of the event being previewed. Matches event.id on the corresponding event_start and the buffered event that reconciles the preview.

#### Example

```bash
curl https://bedrock.$AWS_REGION.amazonaws.com/anthropic/v1/sessions/$SESSION_ID/threads/$THREAD_ID/stream \
    -H 'anthropic-version: 2026-10-21' \
    -H 'anthropic-beta: managed-agents-2026-04-01' \
    --aws-sigv4 "aws:amz:$AWS_REGION:bedrock" \
    --user "$AWS_ACCESS_KEY_ID:$AWS_SECRET_ACCESS_KEY" \
    -H "x-amz-security-token: $AWS_SESSION_TOKEN"
```

##### Response (200)

```json
{
  "id": "sevt_011CZkZGPp1iBcp4kaQSihUm",
  "content": [
    {
      "text": "Summarize claim 2291.",
      "type": "text"
    }
  ],
  "sent_by": {
    "arn": "arn:aws:iam::111122223333:role/ExampleRole",
    "role_id": "AROAEXAMPLEID",
    "type": "role_actor"
  },
  "type": "user.message",
  "processed_at": "2026-03-15T10:00:00Z"
}
```