---
title: Threads
url: https://platform.claude.com/docs/en/api/beta/sessions/threads
---

# Threads

See the [Amazon Bedrock version](/docs/en/api/http/beta/bedrock/sessions/threads.md) of this page.

## List Session Threads

**GET** `/v1/sessions/{session_id}/threads`

List Session Threads

### Path parameters

- `session_id: string`

### Query parameters

- `limit: optional number`

  Maximum results per page. Defaults to 1000.

  format: int32, maximum: 1000

- `page: optional string`

  Opaque pagination cursor from a previous response's `next_page`. Forward-only.

- `"statuses[]": optional array of BetaManagedAgentsSessionThreadStatus`

  Return only threads that have one of these statuses.

  Repeat the parameter to give more than one status. Leave it out to return threads of every status.

  - `"running"`

  - `"idle"`

  - `"rescheduling"`

  - `"terminated"`

### Headers

- `"anthropic-version": optional string`

  The version of the Claude API you want to use.

  Read more about versioning and our version history [here](https://platform.claude.com/docs/en/api/versioning?sdk=http).

- `"anthropic-beta": optional array of AnthropicBeta`

  This endpoint is in beta: requests must send `managed-agents-2026-04-01` in this header.

  - `string`

  - `"computer-use-2024-10-22"`

  - `"computer-use-2025-01-24"`

  - `"output-128k-2025-02-19"`

  - `"mcp-client-2025-04-04"`

  - `"mcp-client-2025-11-20"`

  - `"dev-full-thinking-2025-05-14"`

  - `"interleaved-thinking-2025-05-14"`

  - `"code-execution-2025-05-22"`

  - `"context-1m-2025-08-07"`

  - `"context-management-2025-06-27"`

  - `"model-context-window-exceeded-2025-08-26"`

  - `"fast-mode-2026-02-01"`

  - `"output-300k-2026-03-24"`

  - `"user-profiles-2026-03-24"`

  - `"user-profiles-2026-08-18"`

  - `"user-profiles-2026-09-04"`

  - `"advisor-tool-2026-03-01"`

  - `"managed-agents-2026-04-01"`

  - `"dreaming-2026-04-21"`

  - `"thinking-token-count-2026-05-13"`

  - `"server-side-fallback-2026-06-01"`

  - `"server-side-fallback-2026-07-01"`

  - `"fallback-credit-2026-06-01"`

  - `"fallback-credit-2026-07-01"`

  - `"agent-memory-2026-07-22"`

  - `"mid-conversation-tool-changes-2026-07-01"`

  - `"compact-2026-01-12"`

  - `"computer-use-2025-11-24"`

  - `"mcp-tunnels-2026-06-22"`

  - `"structured-outputs-2025-11-13"`

  - `"task-budgets-2026-03-13"`

  - `"thinking-display-updates-2026-08-18"`

  - `"mid-conversation-output-config-2026-07-01"`

  - `"thinking-binding-controls-2026-08-01"`

  - `"mid-conversation-system-clear-at-2026-08-21"`

  - `"compact-2026-09-04"`

  - `"inline-tools-2026-09-15"`

  - `"mcp-client-2026-09-15"`

  - `"ce-plugins-2026-09-01"`

  - `"spend-limit-reads-2026-09-26"`

  - `"telemetry-destinations-2026-08-11"`

  - `"webhooks-2026-10-07"`

  - `"admin-user-sign-out-2026-10-08"`

  - `"message-threads-2026-08-12"`

  - `"analytics-usage-cost-2026-08-24"`

  - `"experimental-claude-tag-2026-10-21"`

  - `"admin-ip-allowlist-2026-10-22"`

  - `"ce-claude-code-managed-settings-2026-10-06"`

  - `"ce-connectors-2026-09-16"`

  - `"ce-project-tags-2026-10-09"`

  - `"efs-2026-10-01"`

  - `"google-managed-data-controls-2026-09-01"`

  - `"mcp-client-2026-11-21"`

  - `"platform-efs-attestation-2026-11-05"`

  - `"resumption-2026-10-08"`

  - `"thinking-display-titles-2026-12-01"`

  - `"user-profiles-billing-2026-10-01"`

- `"anthropic-workspace-id": optional string`

  Optional header to select the Workspace for this request. The value is a Workspace ID (for example, `wrkspc_011CZkZaBF1tNoB5wlCeusgy`).

  Only needed for credentials that can act on more than one Workspace. A credential that belongs to a specific Workspace may omit it; if sent, it must match that Workspace.

### Returns

- `data: optional array of BetaManagedAgentsSessionThread`

  Threads in the session, primary first then children in spawn order.

  - `type: "session_thread"`

  - `id: string`

    Unique identifier for this thread.

  - `agent: BetaManagedAgentsSessionThreadAgent or BetaManagedAgentsAdvisor or BetaManagedAgentsInlineAgent`

    Resolved agent definition for this thread. Snapshot of the agent at thread creation time.

    - `BetaManagedAgentsSessionThreadAgent object`

      Resolved `agent` definition for a single `session_thread`. Snapshot of the agent at thread creation time. The multiagent roster is not repeated here; read it from `Session.agent`.

      - `type: "agent"`

      - `id: string`

      - `description: string or null`

      - `execution_identity: BetaManagedAgentsExecutionIdentity`

        Execution principal snapshotted from the agent at session creation. Always present; `{"type": "service_account"}` when runs carry no customer-named principal.

        - `BetaManagedAgentsAWSRoleExecutionIdentity object`

          An AWS IAM role principal as returned in API responses.

          - `type: "aws_role"`

          - `role_arn: string`

            The IAM role's ARN.

        - `BetaManagedAgentsServiceAccountExecutionIdentity object`

          The Anthropic-managed service account as returned in API responses.

          - `type: "service_account"`

      - `mcp_servers: array of BetaManagedAgentsMCPServerURLDefinition`

        - `type: "url"`

        - `name: string`

        - `url: string`

      - `model: BetaManagedAgentsModelConfig`

        Model identifier and configuration.

        - `id: BetaManagedAgentsModel`

          The model that will power your agent.

          See [models](https://docs.anthropic.com/en/docs/models-overview) for additional details and options.

          - `"claude-opus-5-6"`

            Powerful intelligence for coding, knowledge work, and long-running agents

          - `"claude-sonnet-5-6"`

            Efficient model for coding and agents

          - `"claude-fable-5-2"`

            Built for the most ambitious work in coding, enterprise workflows, and the sciences

          - `"claude-haiku-5-5"`

            Fastest model for high-volume, real-time tasks

          - `"claude-sonnet-5-5"`

            Efficient model for coding and agents

          - `"claude-opus-5-5"`

            Powerful intelligence for coding, knowledge work, and long-running agents

          - `"claude-fable-5-1"`

            Frontier intelligence for ambitious tasks across coding, scientific discovery, and enterprise workflows

          - `"claude-sonnet-5"`

            Efficient model for coding and agents

          - `"claude-fable-5"`

            Next generation of intelligence for the hardest knowledge work and coding problems

          - `"claude-opus-5"`

            Powerful intelligence for long-running agents and coding

          - `"claude-opus-4-8"`

            Powerful intelligence for long-running agents and coding

          - `"claude-opus-4-7"`

            Powerful intelligence for long-running agents and coding

          - `"claude-opus-4-6"`

            Powerful intelligence for long-running agents and coding

          - `"claude-sonnet-4-6"`

            Best combination of speed and intelligence

          - `"claude-haiku-4-5"`

          - `"claude-haiku-4-5-20251001"`

          - `"claude-opus-4-5"`

            **Deprecated**: Will reach end-of-life on January 22, 2027. Please migrate to claude-opus-5-5. Visit https://docs.anthropic.com/en/docs/resources/model-deprecations for more information.

            Powerful intelligence for long-running agents and coding

          - `"claude-opus-4-5-20251101"`

            **Deprecated**: Will reach end-of-life on January 22, 2027. Please migrate to claude-opus-5-5. Visit https://docs.anthropic.com/en/docs/resources/model-deprecations for more information.

            Powerful intelligence for long-running agents and coding

          - `string`

        - `effort: optional BetaManagedAgentsEffortLow or BetaManagedAgentsEffortMedium or BetaManagedAgentsEffortHigh or 2 more`

          How hard Claude works on each inference call. One of `low`, `medium`, `high`, `xhigh`, `max`. Always present; resolved to the per-model default at save time when not supplied.

          - `BetaManagedAgentsEffortLow object`

            Low effort. Favors latency over reasoning depth.

            - `type: "low"`

          - `BetaManagedAgentsEffortMedium object`

            Medium effort. Balances latency and reasoning depth.

            - `type: "medium"`

          - `BetaManagedAgentsEffortHigh object`

            High effort. Favors reasoning depth.

            - `type: "high"`

          - `BetaManagedAgentsEffortXHigh object`

            Extra-high effort. Not all models accept this level.

            - `type: "xhigh"`

          - `BetaManagedAgentsEffortMax object`

            Maximum effort. Favors reasoning depth over latency.

            - `type: "max"`

        - `inference_geo: optional string`

          Geographic region for model inference. When unset, requests fall through to the workspace's default_inference_geo.

        - `speed: optional "standard" or "fast"`

          Inference speed mode. `fast` provides significantly faster output token generation at premium pricing. Defaults to `standard`. Not all models support `fast`; invalid combinations are rejected at create time.

          - `"standard"`

          - `"fast"`

      - `name: string`

      - `skills: array of BetaManagedAgentsAnthropicSkill or BetaManagedAgentsCustomSkill`

        - `BetaManagedAgentsAnthropicSkill object`

          A resolved Anthropic-managed skill.

          - `type: "anthropic"`

          - `skill_id: string`

          - `version: string`

        - `BetaManagedAgentsCustomSkill object`

          A resolved user-created custom skill.

          - `type: "custom"`

          - `skill_id: string`

          - `version: string`

      - `system: string or null`

      - `tools: array of BetaManagedAgentsAgentToolset20260401 or BetaManagedAgentsMCPToolset or BetaManagedAgentsCustomTool`

        - `BetaManagedAgentsAgentToolset20260401 object`

          - `type: "agent_toolset_20260401"`

          - `configs: array of BetaManagedAgentsAgentToolConfig`

            - `BetaManagedAgentsBashToolConfig object`

              Configuration for the bash tool.

              - `type: "bash"`

              - `enabled: boolean`

              - `name: "bash"`

              - `permission_policy: BetaManagedAgentsAlwaysAllowPolicy or BetaManagedAgentsAlwaysAskPolicy or BetaManagedAgentsAutoPolicy`

                Permission policy for tool execution.

                - `BetaManagedAgentsAlwaysAllowPolicy object`

                  Tool calls are automatically approved without user confirmation.

                  - `type: "always_allow"`

                - `BetaManagedAgentsAlwaysAskPolicy object`

                  Tool calls require user confirmation before execution.

                  - `type: "always_ask"`

                - `BetaManagedAgentsAutoPolicy object`

                  The server decides each tool call individually: it judges, from the tool, its input, and the session content so far, whether the call is safe to execute or high-risk, and evaluates it to allow when judged safe and to deny when judged high-risk. A call the server cannot reach a judgement on evaluates to ask, or for some causes to deny, for example when the organization is out of credits or has reached a spend limit.

                  - `type: "auto"`

            - `BetaManagedAgentsEditToolConfig object`

              Configuration for the edit tool.

              - `type: "edit"`

              - `enabled: boolean`

              - `name: "edit"`

              - `permission_policy: BetaManagedAgentsAlwaysAllowPolicy or BetaManagedAgentsAlwaysAskPolicy or BetaManagedAgentsAutoPolicy`

                Permission policy for tool execution.

                - `BetaManagedAgentsAlwaysAllowPolicy object`

                  Tool calls are automatically approved without user confirmation.

                - `BetaManagedAgentsAlwaysAskPolicy object`

                  Tool calls require user confirmation before execution.

                - `BetaManagedAgentsAutoPolicy object`

                  The server decides each tool call individually: it judges, from the tool, its input, and the session content so far, whether the call is safe to execute or high-risk, and evaluates it to allow when judged safe and to deny when judged high-risk. A call the server cannot reach a judgement on evaluates to ask, or for some causes to deny, for example when the organization is out of credits or has reached a spend limit.

            - `BetaManagedAgentsReadToolConfig object`

              Configuration for the read tool.

              - `type: "read"`

              - `enabled: boolean`

              - `name: "read"`

              - `permission_policy: BetaManagedAgentsAlwaysAllowPolicy or BetaManagedAgentsAlwaysAskPolicy or BetaManagedAgentsAutoPolicy`

                Permission policy for tool execution.

                - `BetaManagedAgentsAlwaysAllowPolicy object`

                  Tool calls are automatically approved without user confirmation.

                - `BetaManagedAgentsAlwaysAskPolicy object`

                  Tool calls require user confirmation before execution.

                - `BetaManagedAgentsAutoPolicy object`

                  The server decides each tool call individually: it judges, from the tool, its input, and the session content so far, whether the call is safe to execute or high-risk, and evaluates it to allow when judged safe and to deny when judged high-risk. A call the server cannot reach a judgement on evaluates to ask, or for some causes to deny, for example when the organization is out of credits or has reached a spend limit.

            - `BetaManagedAgentsWriteToolConfig object`

              Configuration for the write tool.

              - `type: "write"`

              - `enabled: boolean`

              - `name: "write"`

              - `permission_policy: BetaManagedAgentsAlwaysAllowPolicy or BetaManagedAgentsAlwaysAskPolicy or BetaManagedAgentsAutoPolicy`

                Permission policy for tool execution.

                - `BetaManagedAgentsAlwaysAllowPolicy object`

                  Tool calls are automatically approved without user confirmation.

                - `BetaManagedAgentsAlwaysAskPolicy object`

                  Tool calls require user confirmation before execution.

                - `BetaManagedAgentsAutoPolicy object`

                  The server decides each tool call individually: it judges, from the tool, its input, and the session content so far, whether the call is safe to execute or high-risk, and evaluates it to allow when judged safe and to deny when judged high-risk. A call the server cannot reach a judgement on evaluates to ask, or for some causes to deny, for example when the organization is out of credits or has reached a spend limit.

            - `BetaManagedAgentsGlobToolConfig object`

              Configuration for the glob tool.

              - `type: "glob"`

              - `enabled: boolean`

              - `name: "glob"`

              - `permission_policy: BetaManagedAgentsAlwaysAllowPolicy or BetaManagedAgentsAlwaysAskPolicy or BetaManagedAgentsAutoPolicy`

                Permission policy for tool execution.

                - `BetaManagedAgentsAlwaysAllowPolicy object`

                  Tool calls are automatically approved without user confirmation.

                - `BetaManagedAgentsAlwaysAskPolicy object`

                  Tool calls require user confirmation before execution.

                - `BetaManagedAgentsAutoPolicy object`

                  The server decides each tool call individually: it judges, from the tool, its input, and the session content so far, whether the call is safe to execute or high-risk, and evaluates it to allow when judged safe and to deny when judged high-risk. A call the server cannot reach a judgement on evaluates to ask, or for some causes to deny, for example when the organization is out of credits or has reached a spend limit.

            - `BetaManagedAgentsGrepToolConfig object`

              Configuration for the grep tool.

              - `type: "grep"`

              - `enabled: boolean`

              - `name: "grep"`

              - `permission_policy: BetaManagedAgentsAlwaysAllowPolicy or BetaManagedAgentsAlwaysAskPolicy or BetaManagedAgentsAutoPolicy`

                Permission policy for tool execution.

                - `BetaManagedAgentsAlwaysAllowPolicy object`

                  Tool calls are automatically approved without user confirmation.

                - `BetaManagedAgentsAlwaysAskPolicy object`

                  Tool calls require user confirmation before execution.

                - `BetaManagedAgentsAutoPolicy object`

                  The server decides each tool call individually: it judges, from the tool, its input, and the session content so far, whether the call is safe to execute or high-risk, and evaluates it to allow when judged safe and to deny when judged high-risk. A call the server cannot reach a judgement on evaluates to ask, or for some causes to deny, for example when the organization is out of credits or has reached a spend limit.

            - `BetaManagedAgentsWebFetchToolConfig object`

              Configuration for the web_fetch tool.

              - `type: "web_fetch"`

              - `enabled: boolean`

              - `name: "web_fetch"`

              - `permission_policy: BetaManagedAgentsAlwaysAllowPolicy or BetaManagedAgentsAlwaysAskPolicy or BetaManagedAgentsAutoPolicy`

                Permission policy for tool execution.

                - `BetaManagedAgentsAlwaysAllowPolicy object`

                  Tool calls are automatically approved without user confirmation.

                - `BetaManagedAgentsAlwaysAskPolicy object`

                  Tool calls require user confirmation before execution.

                - `BetaManagedAgentsAutoPolicy object`

                  The server decides each tool call individually: it judges, from the tool, its input, and the session content so far, whether the call is safe to execute or high-risk, and evaluates it to allow when judged safe and to deny when judged high-risk. A call the server cannot reach a judgement on evaluates to ask, or for some causes to deny, for example when the organization is out of credits or has reached a spend limit.

              - `url_sources: BetaManagedAgentsWebFetchURLSources or null`

                Which sources contribute URLs the tool may fetch, always in the object form. Null when not set, which allows every source.

                - `client_tool_results: BetaManagedAgentsWebFetchURLSourceToolFilter or null`

                  Which custom tools' results contribute URLs that may be fetched. Null when not set, which allows every custom tool's results.

                  - `BetaManagedAgentsWebFetchURLSourceAll object`

                    Every URL from this source may be fetched. This is the default.

                    - `type: "all"`

                  - `BetaManagedAgentsWebFetchURLSourceNone object`

                    This source contributes no URLs that may be fetched.

                    - `type: "none"`

                  - `BetaManagedAgentsWebFetchURLSourceOnly object`

                    Only the named tools' results contribute URLs that may be fetched.

                    - `type: "only"`

                    - `tools: array of BetaManagedAgentsWebFetchURLSourceToolReference`

                      The tools whose results contribute. Between 1 and 128 entries, each with a different name. An empty list is rejected; use "none" to allow no tool's results.

                      - `type: "tool_reference"`

                        Must be "tool_reference".

                      - `name: string`

                        Name of the tool. Compared exactly, so upper and lower case letters are different.

                        minLength: 1, maxLength: 128

                  - `BetaManagedAgentsWebFetchURLSourceExcept object`

                    Every tool's results contribute URLs that may be fetched, except the named tools' results.

                    - `type: "except"`

                    - `tools: array of BetaManagedAgentsWebFetchURLSourceToolReference`

                      The tools whose results do not contribute. Between 1 and 128 entries, each with a different name. An empty list is rejected; use "all" to leave out no tool's results.

                      - `type: "tool_reference"`

                        Must be "tool_reference".

                      - `name: string`

                        Name of the tool. Compared exactly, so upper and lower case letters are different.

                        minLength: 1, maxLength: 128

                - `server_tool_results: BetaManagedAgentsWebFetchURLSourceToolFilter or null`

                  Which of the web_search and web_fetch tools' results contribute URLs that may be fetched. Null when not set, which allows both.

                - `user_input: BetaManagedAgentsWebFetchURLSourceUserInput or null`

                  Whether URLs in the text of user messages may be fetched. Null when not set, which allows them.

                  - `BetaManagedAgentsWebFetchURLSourceAll object`

                    Every URL from this source may be fetched. This is the default.

                  - `BetaManagedAgentsWebFetchURLSourceNone object`

                    This source contributes no URLs that may be fetched.

              - `allowed_domains: optional array of string`

              - `blocked_domains: optional array of string`

              - `max_content_tokens: optional number or null`

                format: int32

            - `BetaManagedAgentsWebSearchToolConfig object`

              Configuration for the web_search tool.

              - `type: "web_search"`

              - `enabled: boolean`

              - `name: "web_search"`

              - `permission_policy: BetaManagedAgentsAlwaysAllowPolicy or BetaManagedAgentsAlwaysAskPolicy or BetaManagedAgentsAutoPolicy`

                Permission policy for tool execution.

                - `BetaManagedAgentsAlwaysAllowPolicy object`

                  Tool calls are automatically approved without user confirmation.

                - `BetaManagedAgentsAlwaysAskPolicy object`

                  Tool calls require user confirmation before execution.

                - `BetaManagedAgentsAutoPolicy object`

                  The server decides each tool call individually: it judges, from the tool, its input, and the session content so far, whether the call is safe to execute or high-risk, and evaluates it to allow when judged safe and to deny when judged high-risk. A call the server cannot reach a judgement on evaluates to ask, or for some causes to deny, for example when the organization is out of credits or has reached a spend limit.

              - `allowed_domains: optional array of string`

              - `blocked_domains: optional array of string`

              - `user_location: optional BetaManagedAgentsUserLocation or null`

                Approximate user location for search result localization.

                - `type: "approximate"`

                  Location precision. Only "approximate" is supported.

                - `city: optional string or null`

                  City name.

                  minLength: 1, maxLength: 255

                - `country: optional string or null`

                  Two-letter ISO 3166-1 country code, uppercase.

                  pattern: ^[A-Z]{2}$

                - `region: optional string or null`

                  Region or state name.

                  minLength: 1, maxLength: 255

                - `timezone: optional string or null`

                  IANA timezone identifier, e.g. "America/Los_Angeles".

                  minLength: 1, maxLength: 255

          - `default_config: BetaManagedAgentsAgentToolsetDefaultConfig`

            Resolved default configuration for agent tools.

            - `enabled: boolean`

            - `permission_policy: BetaManagedAgentsAlwaysAllowPolicy or BetaManagedAgentsAlwaysAskPolicy or BetaManagedAgentsAutoPolicy`

              Permission policy for tool execution.

              - `BetaManagedAgentsAlwaysAllowPolicy object`

                Tool calls are automatically approved without user confirmation.

              - `BetaManagedAgentsAlwaysAskPolicy object`

                Tool calls require user confirmation before execution.

              - `BetaManagedAgentsAutoPolicy object`

                The server decides each tool call individually: it judges, from the tool, its input, and the session content so far, whether the call is safe to execute or high-risk, and evaluates it to allow when judged safe and to deny when judged high-risk. A call the server cannot reach a judgement on evaluates to ask, or for some causes to deny, for example when the organization is out of credits or has reached a spend limit.

        - `BetaManagedAgentsMCPToolset object`

          - `type: "mcp_toolset"`

          - `configs: array of BetaManagedAgentsMCPToolConfig`

            - `enabled: boolean`

            - `name: string`

            - `permission_policy: BetaManagedAgentsAlwaysAllowPolicy or BetaManagedAgentsAlwaysAskPolicy or BetaManagedAgentsAutoPolicy`

              Permission policy for tool execution.

              - `BetaManagedAgentsAlwaysAllowPolicy object`

                Tool calls are automatically approved without user confirmation.

              - `BetaManagedAgentsAlwaysAskPolicy object`

                Tool calls require user confirmation before execution.

              - `BetaManagedAgentsAutoPolicy object`

                The server decides each tool call individually: it judges, from the tool, its input, and the session content so far, whether the call is safe to execute or high-risk, and evaluates it to allow when judged safe and to deny when judged high-risk. A call the server cannot reach a judgement on evaluates to ask, or for some causes to deny, for example when the organization is out of credits or has reached a spend limit.

          - `default_config: BetaManagedAgentsMCPToolsetDefaultConfig`

            Resolved default configuration for all tools from an MCP server.

            - `enabled: boolean`

            - `permission_policy: BetaManagedAgentsAlwaysAllowPolicy or BetaManagedAgentsAlwaysAskPolicy or BetaManagedAgentsAutoPolicy`

              Permission policy for tool execution.

              - `BetaManagedAgentsAlwaysAllowPolicy object`

                Tool calls are automatically approved without user confirmation.

              - `BetaManagedAgentsAlwaysAskPolicy object`

                Tool calls require user confirmation before execution.

              - `BetaManagedAgentsAutoPolicy object`

                The server decides each tool call individually: it judges, from the tool, its input, and the session content so far, whether the call is safe to execute or high-risk, and evaluates it to allow when judged safe and to deny when judged high-risk. A call the server cannot reach a judgement on evaluates to ask, or for some causes to deny, for example when the organization is out of credits or has reached a spend limit.

          - `mcp_server_name: string`

        - `BetaManagedAgentsCustomTool object`

          A custom tool as returned in API responses.

          - `type: "custom"`

          - `description: string`

          - `input_schema: BetaManagedAgentsCustomToolInputSchema`

            JSON Schema for custom tool input parameters.

            - `type: "object"`

            - `properties: optional map[unknown] or null`

            - `required: optional array of string or null`

          - `name: string`

          - `permission_policy: optional BetaManagedAgentsAlwaysAllowPolicy or BetaManagedAgentsAlwaysAskPolicy or BetaManagedAgentsAutoPolicy`

            Permission policy for this tool. Can be absent when none was set, which means always_allow.

            - `BetaManagedAgentsAlwaysAllowPolicy object`

              Tool calls are automatically approved without user confirmation.

            - `BetaManagedAgentsAlwaysAskPolicy object`

              Tool calls require user confirmation before execution.

            - `BetaManagedAgentsAutoPolicy object`

              The server decides each tool call individually: it judges, from the tool, its input, and the session content so far, whether the call is safe to execute or high-risk, and evaluates it to allow when judged safe and to deny when judged high-risk. A call the server cannot reach a judgement on evaluates to ask, or for some causes to deny, for example when the organization is out of credits or has reached a spend limit.

      - `version: number`

        format: int32

    - `BetaManagedAgentsAdvisor object`

      Platform advisor roster entry: a model the session's primary thread may consult mid-turn.

      - `type: "advisor"`

      - `model: string`

        The advisor model id.

    - `BetaManagedAgentsInlineAgent object`

      An agent that has no Agent resource, and so no `id` or `version`. It is defined inline, in a workflow run's plan or when a session thread is spawned, and is not saved.

      - `type: "inline"`

      - `description: string or null`

      - `execution_identity: BetaManagedAgentsExecutionIdentity`

        The session's execution principal.

      - `mcp_servers: array of BetaManagedAgentsMCPServerURLDefinition`

        - `type: "url"`

        - `name: string`

        - `url: string`

      - `model: BetaManagedAgentsModelConfig`

        Model identifier and configuration.

      - `name: string`

        The name that the agent's definition gave, or one that the server assigned.

      - `skills: array of BetaManagedAgentsAnthropicSkill or BetaManagedAgentsCustomSkill`

        - `BetaManagedAgentsAnthropicSkill object`

          A resolved Anthropic-managed skill.

        - `BetaManagedAgentsCustomSkill object`

          A resolved user-created custom skill.

      - `system: string or null`

      - `tools: array of BetaManagedAgentsAgentToolset20260401 or BetaManagedAgentsMCPToolset or BetaManagedAgentsCustomTool`

        - `BetaManagedAgentsAgentToolset20260401 object`

        - `BetaManagedAgentsMCPToolset object`

        - `BetaManagedAgentsCustomTool object`

          A custom tool as returned in API responses.

  - `archived_at: string or null`

    When the thread was archived. Null if not archived.

    format: date-time

  - `created_at: string`

    When the thread was created.

    format: date-time

  - `parent_thread_id: string or null`

    Parent thread that spawned this thread. Null for the primary thread.

  - `session_id: string`

    The session this thread belongs to.

  - `stats: BetaManagedAgentsSessionThreadStats or null`

    Timing statistics for this thread. Null until the thread's first status transition.

    - `active_seconds: optional number`

      Cumulative time in seconds the thread spent actively running. Excludes idle time.

      format: double

    - `duration_seconds: optional number`

      Elapsed time since thread creation in seconds. For archived threads, frozen at the final update.

      format: double

    - `startup_seconds: optional number`

      Time in seconds for the thread to begin running. Zero for child threads, which start immediately.

      format: double

  - `status: BetaManagedAgentsSessionThreadStatus`

    Current execution status of the thread.

    - `"running"`

    - `"idle"`

    - `"rescheduling"`

    - `"terminated"`

  - `updated_at: string`

    When the thread was last updated.

    format: date-time

  - `usage: BetaManagedAgentsSessionThreadUsage or null`

    Cumulative token usage for this thread. Null until the thread's first idle transition.

    - `active_seconds: optional number`

      Cumulative time in seconds this thread spent in running status. Equal to `stats.active_seconds`; surfaced here so a thread's usage carries every quantity its cost is priced on.

      format: double

    - `cache_creation: optional BetaManagedAgentsCacheCreationUsage`

      Tokens used to create prompt cache entries, broken down by cache TTL.

      - `ephemeral_1h_input_tokens: optional number`

        Tokens used to create 1-hour ephemeral cache entries.

        format: int64

      - `ephemeral_5m_input_tokens: optional number`

        Tokens used to create 5-minute ephemeral cache entries.

        format: int64

    - `cache_read_input_tokens: optional number`

      Total tokens read from prompt cache.

      format: int64

    - `input_tokens: optional number`

      Total input tokens consumed across all turns.

      format: int64

    - `list_cost: optional BetaMonetaryAmount or null`

      Cumulative list cost of this thread across all turns, priced at public list rates. Absent until cost tracking is available for the thread. Each figure is rounded to the nearest cent independently and the session's aggregate `usage.list_cost` additionally includes session runtime, so per-thread costs do not sum exactly to the session figure; the session figure is authoritative and is what a budget is enforced against.

      - `amount: string`

        Amount in minor units of the currency, as an integer decimal string with no leading zeros: "2500" is $25.00 and "50" is fifty cents. A string rather than a number so no float rounding is ever applied.

        maxLength: 19, pattern: ^(0|[1-9]\d*)$

      - `currency: BetaCurrency`

        Uppercase ISO-4217 currency code. `USD` is the only currency currently supported; the accepted set is closed and grows only when a new currency is priced.

    - `output_tokens: optional number`

      Total output tokens generated across all turns.

      format: int64

    - `server_tool_use: optional BetaManagedAgentsServerToolUsage or null`

      Cumulative server-executed tool usage across all turns of this thread. Absent until server-tool tracking is available for the thread.

      - `web_fetch_requests: optional number`

        Number of server-executed web fetch requests.

        format: int32

      - `web_search_requests: optional number`

        Number of server-executed web search requests.

        format: int32

  - `workflow_run_id: string or null`

    Identifier of the workflow run that created the thread, or `null` for any other thread.

- `next_page: optional string or null`

  Opaque cursor for the next page. Null when no more results.

### Example

```bash
curl https://api.anthropic.com/v1/sessions/$SESSION_ID/threads \
    -H 'anthropic-version: 2026-10-21' \
    -H 'anthropic-beta: managed-agents-2026-04-01' \
    -H "Authorization: Bearer $ANTHROPIC_API_KEY"
```

#### Response (200)

```json
{
  "data": [
    {
      "id": "sthr_011CZkZVWa6oJjw1rgXZpnBt",
      "agent": {
        "id": "agent_011CZkYqphY8vELVzwCUpqiQ",
        "description": "A focused research subagent.",
        "execution_identity": {
          "type": "service_account"
        },
        "mcp_servers": [],
        "model": {
          "id": "claude-opus-5-5",
          "effort": {
            "type": "low"
          },
          "inference_geo": "inference_geo",
          "speed": "standard"
        },
        "name": "Researcher",
        "skills": [],
        "system": "You are a research subagent that gathers and summarises sources for the coordinating agent.",
        "tools": [
          {
            "configs": [],
            "default_config": {
              "enabled": true,
              "permission_policy": {
                "type": "always_ask"
              }
            },
            "type": "agent_toolset_20260401"
          }
        ],
        "type": "agent",
        "version": 1
      },
      "archived_at": null,
      "created_at": "2026-03-15T10:00:00Z",
      "parent_thread_id": null,
      "session_id": "sesn_011CZkZAtmR3yMPDzynEDxu7",
      "stats": {
        "active_seconds": 0,
        "duration_seconds": 0,
        "startup_seconds": 0
      },
      "status": "idle",
      "type": "session_thread",
      "updated_at": "2026-03-15T10:00:00Z",
      "usage": {
        "active_seconds": 0,
        "cache_creation": {
          "ephemeral_1h_input_tokens": 0,
          "ephemeral_5m_input_tokens": 0
        },
        "cache_read_input_tokens": 0,
        "input_tokens": 0,
        "list_cost": {
          "amount": "2500",
          "currency": "USD"
        },
        "output_tokens": 0,
        "server_tool_use": {
          "web_fetch_requests": 0,
          "web_search_requests": 3
        }
      },
      "workflow_run_id": null
    }
  ],
  "next_page": "page_MjAyNS0wNS0xNFQwMDowMDowMFo="
}
```

### Example (Claude Platform on AWS)

```bash
curl https://aws-external-anthropic.$AWS_REGION.api.aws/v1/sessions/$SESSION_ID/threads \
    -H 'anthropic-version: 2026-10-21' \
    -H 'anthropic-beta: managed-agents-2026-04-01' \
    --aws-sigv4 "aws:amz:$AWS_REGION:aws-external-anthropic" \
    --user "$AWS_ACCESS_KEY_ID:$AWS_SECRET_ACCESS_KEY" \
    -H "x-amz-security-token: $AWS_SESSION_TOKEN" \
    -H "anthropic-workspace-id: $ANTHROPIC_AWS_WORKSPACE_ID"
```

### Example (Google Cloud, Anthropic managed)

```bash
curl https://claude.googleapis.com/v1/projects/$ANTHROPIC_GOOGLE_CLOUD_PROJECT/locations/global/workspaces/$ANTHROPIC_GOOGLE_CLOUD_WORKSPACE_ID/invoke/v1/sessions/$SESSION_ID/threads \
    -H 'anthropic-version: 2026-10-21' \
    -H 'anthropic-beta: managed-agents-2026-04-01' \
    -H "Authorization: Bearer $(gcloud auth application-default print-access-token)"
```

## Get Session Thread

**GET** `/v1/sessions/{session_id}/threads/{thread_id}`

Get Session Thread

### Path parameters

- `session_id: string`

- `thread_id: string`

### Headers

- `"anthropic-version": optional string`

  The version of the Claude API you want to use.

  Read more about versioning and our version history [here](https://platform.claude.com/docs/en/api/versioning?sdk=http).

- `"anthropic-beta": optional array of AnthropicBeta`

  This endpoint is in beta: requests must send `managed-agents-2026-04-01` in this header.

  - `string`

  - `"computer-use-2024-10-22"`

  - `"computer-use-2025-01-24"`

  - `"output-128k-2025-02-19"`

  - `"mcp-client-2025-04-04"`

  - `"mcp-client-2025-11-20"`

  - `"dev-full-thinking-2025-05-14"`

  - `"interleaved-thinking-2025-05-14"`

  - `"code-execution-2025-05-22"`

  - `"context-1m-2025-08-07"`

  - `"context-management-2025-06-27"`

  - `"model-context-window-exceeded-2025-08-26"`

  - `"fast-mode-2026-02-01"`

  - `"output-300k-2026-03-24"`

  - `"user-profiles-2026-03-24"`

  - `"user-profiles-2026-08-18"`

  - `"user-profiles-2026-09-04"`

  - `"advisor-tool-2026-03-01"`

  - `"managed-agents-2026-04-01"`

  - `"dreaming-2026-04-21"`

  - `"thinking-token-count-2026-05-13"`

  - `"server-side-fallback-2026-06-01"`

  - `"server-side-fallback-2026-07-01"`

  - `"fallback-credit-2026-06-01"`

  - `"fallback-credit-2026-07-01"`

  - `"agent-memory-2026-07-22"`

  - `"mid-conversation-tool-changes-2026-07-01"`

  - `"compact-2026-01-12"`

  - `"computer-use-2025-11-24"`

  - `"mcp-tunnels-2026-06-22"`

  - `"structured-outputs-2025-11-13"`

  - `"task-budgets-2026-03-13"`

  - `"thinking-display-updates-2026-08-18"`

  - `"mid-conversation-output-config-2026-07-01"`

  - `"thinking-binding-controls-2026-08-01"`

  - `"mid-conversation-system-clear-at-2026-08-21"`

  - `"compact-2026-09-04"`

  - `"inline-tools-2026-09-15"`

  - `"mcp-client-2026-09-15"`

  - `"ce-plugins-2026-09-01"`

  - `"spend-limit-reads-2026-09-26"`

  - `"telemetry-destinations-2026-08-11"`

  - `"webhooks-2026-10-07"`

  - `"admin-user-sign-out-2026-10-08"`

  - `"message-threads-2026-08-12"`

  - `"analytics-usage-cost-2026-08-24"`

  - `"experimental-claude-tag-2026-10-21"`

  - `"admin-ip-allowlist-2026-10-22"`

  - `"ce-claude-code-managed-settings-2026-10-06"`

  - `"ce-connectors-2026-09-16"`

  - `"ce-project-tags-2026-10-09"`

  - `"efs-2026-10-01"`

  - `"google-managed-data-controls-2026-09-01"`

  - `"mcp-client-2026-11-21"`

  - `"platform-efs-attestation-2026-11-05"`

  - `"resumption-2026-10-08"`

  - `"thinking-display-titles-2026-12-01"`

  - `"user-profiles-billing-2026-10-01"`

- `"anthropic-workspace-id": optional string`

  Optional header to select the Workspace for this request. The value is a Workspace ID (for example, `wrkspc_011CZkZaBF1tNoB5wlCeusgy`).

  Only needed for credentials that can act on more than one Workspace. A credential that belongs to a specific Workspace may omit it; if sent, it must match that Workspace.

### Returns

- `BetaManagedAgentsSessionThread object`

  An execution thread within a `session`. Each session has one primary thread plus zero or more child threads.

  - `type: "session_thread"`

  - `id: string`

    Unique identifier for this thread.

  - `agent: BetaManagedAgentsSessionThreadAgent or BetaManagedAgentsAdvisor or BetaManagedAgentsInlineAgent`

    Resolved agent definition for this thread. Snapshot of the agent at thread creation time.

    - `BetaManagedAgentsSessionThreadAgent object`

      Resolved `agent` definition for a single `session_thread`. Snapshot of the agent at thread creation time. The multiagent roster is not repeated here; read it from `Session.agent`.

      - `type: "agent"`

      - `id: string`

      - `description: string or null`

      - `execution_identity: BetaManagedAgentsExecutionIdentity`

        Execution principal snapshotted from the agent at session creation. Always present; `{"type": "service_account"}` when runs carry no customer-named principal.

        - `BetaManagedAgentsAWSRoleExecutionIdentity object`

          An AWS IAM role principal as returned in API responses.

          - `type: "aws_role"`

          - `role_arn: string`

            The IAM role's ARN.

        - `BetaManagedAgentsServiceAccountExecutionIdentity object`

          The Anthropic-managed service account as returned in API responses.

          - `type: "service_account"`

      - `mcp_servers: array of BetaManagedAgentsMCPServerURLDefinition`

        - `type: "url"`

        - `name: string`

        - `url: string`

      - `model: BetaManagedAgentsModelConfig`

        Model identifier and configuration.

        - `id: BetaManagedAgentsModel`

          The model that will power your agent.

          See [models](https://docs.anthropic.com/en/docs/models-overview) for additional details and options.

          - `"claude-opus-5-6"`

            Powerful intelligence for coding, knowledge work, and long-running agents

          - `"claude-sonnet-5-6"`

            Efficient model for coding and agents

          - `"claude-fable-5-2"`

            Built for the most ambitious work in coding, enterprise workflows, and the sciences

          - `"claude-haiku-5-5"`

            Fastest model for high-volume, real-time tasks

          - `"claude-sonnet-5-5"`

            Efficient model for coding and agents

          - `"claude-opus-5-5"`

            Powerful intelligence for coding, knowledge work, and long-running agents

          - `"claude-fable-5-1"`

            Frontier intelligence for ambitious tasks across coding, scientific discovery, and enterprise workflows

          - `"claude-sonnet-5"`

            Efficient model for coding and agents

          - `"claude-fable-5"`

            Next generation of intelligence for the hardest knowledge work and coding problems

          - `"claude-opus-5"`

            Powerful intelligence for long-running agents and coding

          - `"claude-opus-4-8"`

            Powerful intelligence for long-running agents and coding

          - `"claude-opus-4-7"`

            Powerful intelligence for long-running agents and coding

          - `"claude-opus-4-6"`

            Powerful intelligence for long-running agents and coding

          - `"claude-sonnet-4-6"`

            Best combination of speed and intelligence

          - `"claude-haiku-4-5"`

          - `"claude-haiku-4-5-20251001"`

          - `"claude-opus-4-5"`

            **Deprecated**: Will reach end-of-life on January 22, 2027. Please migrate to claude-opus-5-5. Visit https://docs.anthropic.com/en/docs/resources/model-deprecations for more information.

            Powerful intelligence for long-running agents and coding

          - `"claude-opus-4-5-20251101"`

            **Deprecated**: Will reach end-of-life on January 22, 2027. Please migrate to claude-opus-5-5. Visit https://docs.anthropic.com/en/docs/resources/model-deprecations for more information.

            Powerful intelligence for long-running agents and coding

          - `string`

        - `effort: optional BetaManagedAgentsEffortLow or BetaManagedAgentsEffortMedium or BetaManagedAgentsEffortHigh or 2 more`

          How hard Claude works on each inference call. One of `low`, `medium`, `high`, `xhigh`, `max`. Always present; resolved to the per-model default at save time when not supplied.

          - `BetaManagedAgentsEffortLow object`

            Low effort. Favors latency over reasoning depth.

            - `type: "low"`

          - `BetaManagedAgentsEffortMedium object`

            Medium effort. Balances latency and reasoning depth.

            - `type: "medium"`

          - `BetaManagedAgentsEffortHigh object`

            High effort. Favors reasoning depth.

            - `type: "high"`

          - `BetaManagedAgentsEffortXHigh object`

            Extra-high effort. Not all models accept this level.

            - `type: "xhigh"`

          - `BetaManagedAgentsEffortMax object`

            Maximum effort. Favors reasoning depth over latency.

            - `type: "max"`

        - `inference_geo: optional string`

          Geographic region for model inference. When unset, requests fall through to the workspace's default_inference_geo.

        - `speed: optional "standard" or "fast"`

          Inference speed mode. `fast` provides significantly faster output token generation at premium pricing. Defaults to `standard`. Not all models support `fast`; invalid combinations are rejected at create time.

          - `"standard"`

          - `"fast"`

      - `name: string`

      - `skills: array of BetaManagedAgentsAnthropicSkill or BetaManagedAgentsCustomSkill`

        - `BetaManagedAgentsAnthropicSkill object`

          A resolved Anthropic-managed skill.

          - `type: "anthropic"`

          - `skill_id: string`

          - `version: string`

        - `BetaManagedAgentsCustomSkill object`

          A resolved user-created custom skill.

          - `type: "custom"`

          - `skill_id: string`

          - `version: string`

      - `system: string or null`

      - `tools: array of BetaManagedAgentsAgentToolset20260401 or BetaManagedAgentsMCPToolset or BetaManagedAgentsCustomTool`

        - `BetaManagedAgentsAgentToolset20260401 object`

          - `type: "agent_toolset_20260401"`

          - `configs: array of BetaManagedAgentsAgentToolConfig`

            - `BetaManagedAgentsBashToolConfig object`

              Configuration for the bash tool.

              - `type: "bash"`

              - `enabled: boolean`

              - `name: "bash"`

              - `permission_policy: BetaManagedAgentsAlwaysAllowPolicy or BetaManagedAgentsAlwaysAskPolicy or BetaManagedAgentsAutoPolicy`

                Permission policy for tool execution.

                - `BetaManagedAgentsAlwaysAllowPolicy object`

                  Tool calls are automatically approved without user confirmation.

                  - `type: "always_allow"`

                - `BetaManagedAgentsAlwaysAskPolicy object`

                  Tool calls require user confirmation before execution.

                  - `type: "always_ask"`

                - `BetaManagedAgentsAutoPolicy object`

                  The server decides each tool call individually: it judges, from the tool, its input, and the session content so far, whether the call is safe to execute or high-risk, and evaluates it to allow when judged safe and to deny when judged high-risk. A call the server cannot reach a judgement on evaluates to ask, or for some causes to deny, for example when the organization is out of credits or has reached a spend limit.

                  - `type: "auto"`

            - `BetaManagedAgentsEditToolConfig object`

              Configuration for the edit tool.

              - `type: "edit"`

              - `enabled: boolean`

              - `name: "edit"`

              - `permission_policy: BetaManagedAgentsAlwaysAllowPolicy or BetaManagedAgentsAlwaysAskPolicy or BetaManagedAgentsAutoPolicy`

                Permission policy for tool execution.

                - `BetaManagedAgentsAlwaysAllowPolicy object`

                  Tool calls are automatically approved without user confirmation.

                - `BetaManagedAgentsAlwaysAskPolicy object`

                  Tool calls require user confirmation before execution.

                - `BetaManagedAgentsAutoPolicy object`

                  The server decides each tool call individually: it judges, from the tool, its input, and the session content so far, whether the call is safe to execute or high-risk, and evaluates it to allow when judged safe and to deny when judged high-risk. A call the server cannot reach a judgement on evaluates to ask, or for some causes to deny, for example when the organization is out of credits or has reached a spend limit.

            - `BetaManagedAgentsReadToolConfig object`

              Configuration for the read tool.

              - `type: "read"`

              - `enabled: boolean`

              - `name: "read"`

              - `permission_policy: BetaManagedAgentsAlwaysAllowPolicy or BetaManagedAgentsAlwaysAskPolicy or BetaManagedAgentsAutoPolicy`

                Permission policy for tool execution.

                - `BetaManagedAgentsAlwaysAllowPolicy object`

                  Tool calls are automatically approved without user confirmation.

                - `BetaManagedAgentsAlwaysAskPolicy object`

                  Tool calls require user confirmation before execution.

                - `BetaManagedAgentsAutoPolicy object`

                  The server decides each tool call individually: it judges, from the tool, its input, and the session content so far, whether the call is safe to execute or high-risk, and evaluates it to allow when judged safe and to deny when judged high-risk. A call the server cannot reach a judgement on evaluates to ask, or for some causes to deny, for example when the organization is out of credits or has reached a spend limit.

            - `BetaManagedAgentsWriteToolConfig object`

              Configuration for the write tool.

              - `type: "write"`

              - `enabled: boolean`

              - `name: "write"`

              - `permission_policy: BetaManagedAgentsAlwaysAllowPolicy or BetaManagedAgentsAlwaysAskPolicy or BetaManagedAgentsAutoPolicy`

                Permission policy for tool execution.

                - `BetaManagedAgentsAlwaysAllowPolicy object`

                  Tool calls are automatically approved without user confirmation.

                - `BetaManagedAgentsAlwaysAskPolicy object`

                  Tool calls require user confirmation before execution.

                - `BetaManagedAgentsAutoPolicy object`

                  The server decides each tool call individually: it judges, from the tool, its input, and the session content so far, whether the call is safe to execute or high-risk, and evaluates it to allow when judged safe and to deny when judged high-risk. A call the server cannot reach a judgement on evaluates to ask, or for some causes to deny, for example when the organization is out of credits or has reached a spend limit.

            - `BetaManagedAgentsGlobToolConfig object`

              Configuration for the glob tool.

              - `type: "glob"`

              - `enabled: boolean`

              - `name: "glob"`

              - `permission_policy: BetaManagedAgentsAlwaysAllowPolicy or BetaManagedAgentsAlwaysAskPolicy or BetaManagedAgentsAutoPolicy`

                Permission policy for tool execution.

                - `BetaManagedAgentsAlwaysAllowPolicy object`

                  Tool calls are automatically approved without user confirmation.

                - `BetaManagedAgentsAlwaysAskPolicy object`

                  Tool calls require user confirmation before execution.

                - `BetaManagedAgentsAutoPolicy object`

                  The server decides each tool call individually: it judges, from the tool, its input, and the session content so far, whether the call is safe to execute or high-risk, and evaluates it to allow when judged safe and to deny when judged high-risk. A call the server cannot reach a judgement on evaluates to ask, or for some causes to deny, for example when the organization is out of credits or has reached a spend limit.

            - `BetaManagedAgentsGrepToolConfig object`

              Configuration for the grep tool.

              - `type: "grep"`

              - `enabled: boolean`

              - `name: "grep"`

              - `permission_policy: BetaManagedAgentsAlwaysAllowPolicy or BetaManagedAgentsAlwaysAskPolicy or BetaManagedAgentsAutoPolicy`

                Permission policy for tool execution.

                - `BetaManagedAgentsAlwaysAllowPolicy object`

                  Tool calls are automatically approved without user confirmation.

                - `BetaManagedAgentsAlwaysAskPolicy object`

                  Tool calls require user confirmation before execution.

                - `BetaManagedAgentsAutoPolicy object`

                  The server decides each tool call individually: it judges, from the tool, its input, and the session content so far, whether the call is safe to execute or high-risk, and evaluates it to allow when judged safe and to deny when judged high-risk. A call the server cannot reach a judgement on evaluates to ask, or for some causes to deny, for example when the organization is out of credits or has reached a spend limit.

            - `BetaManagedAgentsWebFetchToolConfig object`

              Configuration for the web_fetch tool.

              - `type: "web_fetch"`

              - `enabled: boolean`

              - `name: "web_fetch"`

              - `permission_policy: BetaManagedAgentsAlwaysAllowPolicy or BetaManagedAgentsAlwaysAskPolicy or BetaManagedAgentsAutoPolicy`

                Permission policy for tool execution.

                - `BetaManagedAgentsAlwaysAllowPolicy object`

                  Tool calls are automatically approved without user confirmation.

                - `BetaManagedAgentsAlwaysAskPolicy object`

                  Tool calls require user confirmation before execution.

                - `BetaManagedAgentsAutoPolicy object`

                  The server decides each tool call individually: it judges, from the tool, its input, and the session content so far, whether the call is safe to execute or high-risk, and evaluates it to allow when judged safe and to deny when judged high-risk. A call the server cannot reach a judgement on evaluates to ask, or for some causes to deny, for example when the organization is out of credits or has reached a spend limit.

              - `url_sources: BetaManagedAgentsWebFetchURLSources or null`

                Which sources contribute URLs the tool may fetch, always in the object form. Null when not set, which allows every source.

                - `client_tool_results: BetaManagedAgentsWebFetchURLSourceToolFilter or null`

                  Which custom tools' results contribute URLs that may be fetched. Null when not set, which allows every custom tool's results.

                  - `BetaManagedAgentsWebFetchURLSourceAll object`

                    Every URL from this source may be fetched. This is the default.

                    - `type: "all"`

                  - `BetaManagedAgentsWebFetchURLSourceNone object`

                    This source contributes no URLs that may be fetched.

                    - `type: "none"`

                  - `BetaManagedAgentsWebFetchURLSourceOnly object`

                    Only the named tools' results contribute URLs that may be fetched.

                    - `type: "only"`

                    - `tools: array of BetaManagedAgentsWebFetchURLSourceToolReference`

                      The tools whose results contribute. Between 1 and 128 entries, each with a different name. An empty list is rejected; use "none" to allow no tool's results.

                      - `type: "tool_reference"`

                        Must be "tool_reference".

                      - `name: string`

                        Name of the tool. Compared exactly, so upper and lower case letters are different.

                        minLength: 1, maxLength: 128

                  - `BetaManagedAgentsWebFetchURLSourceExcept object`

                    Every tool's results contribute URLs that may be fetched, except the named tools' results.

                    - `type: "except"`

                    - `tools: array of BetaManagedAgentsWebFetchURLSourceToolReference`

                      The tools whose results do not contribute. Between 1 and 128 entries, each with a different name. An empty list is rejected; use "all" to leave out no tool's results.

                      - `type: "tool_reference"`

                        Must be "tool_reference".

                      - `name: string`

                        Name of the tool. Compared exactly, so upper and lower case letters are different.

                        minLength: 1, maxLength: 128

                - `server_tool_results: BetaManagedAgentsWebFetchURLSourceToolFilter or null`

                  Which of the web_search and web_fetch tools' results contribute URLs that may be fetched. Null when not set, which allows both.

                - `user_input: BetaManagedAgentsWebFetchURLSourceUserInput or null`

                  Whether URLs in the text of user messages may be fetched. Null when not set, which allows them.

                  - `BetaManagedAgentsWebFetchURLSourceAll object`

                    Every URL from this source may be fetched. This is the default.

                  - `BetaManagedAgentsWebFetchURLSourceNone object`

                    This source contributes no URLs that may be fetched.

              - `allowed_domains: optional array of string`

              - `blocked_domains: optional array of string`

              - `max_content_tokens: optional number or null`

                format: int32

            - `BetaManagedAgentsWebSearchToolConfig object`

              Configuration for the web_search tool.

              - `type: "web_search"`

              - `enabled: boolean`

              - `name: "web_search"`

              - `permission_policy: BetaManagedAgentsAlwaysAllowPolicy or BetaManagedAgentsAlwaysAskPolicy or BetaManagedAgentsAutoPolicy`

                Permission policy for tool execution.

                - `BetaManagedAgentsAlwaysAllowPolicy object`

                  Tool calls are automatically approved without user confirmation.

                - `BetaManagedAgentsAlwaysAskPolicy object`

                  Tool calls require user confirmation before execution.

                - `BetaManagedAgentsAutoPolicy object`

                  The server decides each tool call individually: it judges, from the tool, its input, and the session content so far, whether the call is safe to execute or high-risk, and evaluates it to allow when judged safe and to deny when judged high-risk. A call the server cannot reach a judgement on evaluates to ask, or for some causes to deny, for example when the organization is out of credits or has reached a spend limit.

              - `allowed_domains: optional array of string`

              - `blocked_domains: optional array of string`

              - `user_location: optional BetaManagedAgentsUserLocation or null`

                Approximate user location for search result localization.

                - `type: "approximate"`

                  Location precision. Only "approximate" is supported.

                - `city: optional string or null`

                  City name.

                  minLength: 1, maxLength: 255

                - `country: optional string or null`

                  Two-letter ISO 3166-1 country code, uppercase.

                  pattern: ^[A-Z]{2}$

                - `region: optional string or null`

                  Region or state name.

                  minLength: 1, maxLength: 255

                - `timezone: optional string or null`

                  IANA timezone identifier, e.g. "America/Los_Angeles".

                  minLength: 1, maxLength: 255

          - `default_config: BetaManagedAgentsAgentToolsetDefaultConfig`

            Resolved default configuration for agent tools.

            - `enabled: boolean`

            - `permission_policy: BetaManagedAgentsAlwaysAllowPolicy or BetaManagedAgentsAlwaysAskPolicy or BetaManagedAgentsAutoPolicy`

              Permission policy for tool execution.

              - `BetaManagedAgentsAlwaysAllowPolicy object`

                Tool calls are automatically approved without user confirmation.

              - `BetaManagedAgentsAlwaysAskPolicy object`

                Tool calls require user confirmation before execution.

              - `BetaManagedAgentsAutoPolicy object`

                The server decides each tool call individually: it judges, from the tool, its input, and the session content so far, whether the call is safe to execute or high-risk, and evaluates it to allow when judged safe and to deny when judged high-risk. A call the server cannot reach a judgement on evaluates to ask, or for some causes to deny, for example when the organization is out of credits or has reached a spend limit.

        - `BetaManagedAgentsMCPToolset object`

          - `type: "mcp_toolset"`

          - `configs: array of BetaManagedAgentsMCPToolConfig`

            - `enabled: boolean`

            - `name: string`

            - `permission_policy: BetaManagedAgentsAlwaysAllowPolicy or BetaManagedAgentsAlwaysAskPolicy or BetaManagedAgentsAutoPolicy`

              Permission policy for tool execution.

              - `BetaManagedAgentsAlwaysAllowPolicy object`

                Tool calls are automatically approved without user confirmation.

              - `BetaManagedAgentsAlwaysAskPolicy object`

                Tool calls require user confirmation before execution.

              - `BetaManagedAgentsAutoPolicy object`

                The server decides each tool call individually: it judges, from the tool, its input, and the session content so far, whether the call is safe to execute or high-risk, and evaluates it to allow when judged safe and to deny when judged high-risk. A call the server cannot reach a judgement on evaluates to ask, or for some causes to deny, for example when the organization is out of credits or has reached a spend limit.

          - `default_config: BetaManagedAgentsMCPToolsetDefaultConfig`

            Resolved default configuration for all tools from an MCP server.

            - `enabled: boolean`

            - `permission_policy: BetaManagedAgentsAlwaysAllowPolicy or BetaManagedAgentsAlwaysAskPolicy or BetaManagedAgentsAutoPolicy`

              Permission policy for tool execution.

              - `BetaManagedAgentsAlwaysAllowPolicy object`

                Tool calls are automatically approved without user confirmation.

              - `BetaManagedAgentsAlwaysAskPolicy object`

                Tool calls require user confirmation before execution.

              - `BetaManagedAgentsAutoPolicy object`

                The server decides each tool call individually: it judges, from the tool, its input, and the session content so far, whether the call is safe to execute or high-risk, and evaluates it to allow when judged safe and to deny when judged high-risk. A call the server cannot reach a judgement on evaluates to ask, or for some causes to deny, for example when the organization is out of credits or has reached a spend limit.

          - `mcp_server_name: string`

        - `BetaManagedAgentsCustomTool object`

          A custom tool as returned in API responses.

          - `type: "custom"`

          - `description: string`

          - `input_schema: BetaManagedAgentsCustomToolInputSchema`

            JSON Schema for custom tool input parameters.

            - `type: "object"`

            - `properties: optional map[unknown] or null`

            - `required: optional array of string or null`

          - `name: string`

          - `permission_policy: optional BetaManagedAgentsAlwaysAllowPolicy or BetaManagedAgentsAlwaysAskPolicy or BetaManagedAgentsAutoPolicy`

            Permission policy for this tool. Can be absent when none was set, which means always_allow.

            - `BetaManagedAgentsAlwaysAllowPolicy object`

              Tool calls are automatically approved without user confirmation.

            - `BetaManagedAgentsAlwaysAskPolicy object`

              Tool calls require user confirmation before execution.

            - `BetaManagedAgentsAutoPolicy object`

              The server decides each tool call individually: it judges, from the tool, its input, and the session content so far, whether the call is safe to execute or high-risk, and evaluates it to allow when judged safe and to deny when judged high-risk. A call the server cannot reach a judgement on evaluates to ask, or for some causes to deny, for example when the organization is out of credits or has reached a spend limit.

      - `version: number`

        format: int32

    - `BetaManagedAgentsAdvisor object`

      Platform advisor roster entry: a model the session's primary thread may consult mid-turn.

      - `type: "advisor"`

      - `model: string`

        The advisor model id.

    - `BetaManagedAgentsInlineAgent object`

      An agent that has no Agent resource, and so no `id` or `version`. It is defined inline, in a workflow run's plan or when a session thread is spawned, and is not saved.

      - `type: "inline"`

      - `description: string or null`

      - `execution_identity: BetaManagedAgentsExecutionIdentity`

        The session's execution principal.

      - `mcp_servers: array of BetaManagedAgentsMCPServerURLDefinition`

        - `type: "url"`

        - `name: string`

        - `url: string`

      - `model: BetaManagedAgentsModelConfig`

        Model identifier and configuration.

      - `name: string`

        The name that the agent's definition gave, or one that the server assigned.

      - `skills: array of BetaManagedAgentsAnthropicSkill or BetaManagedAgentsCustomSkill`

        - `BetaManagedAgentsAnthropicSkill object`

          A resolved Anthropic-managed skill.

        - `BetaManagedAgentsCustomSkill object`

          A resolved user-created custom skill.

      - `system: string or null`

      - `tools: array of BetaManagedAgentsAgentToolset20260401 or BetaManagedAgentsMCPToolset or BetaManagedAgentsCustomTool`

        - `BetaManagedAgentsAgentToolset20260401 object`

        - `BetaManagedAgentsMCPToolset object`

        - `BetaManagedAgentsCustomTool object`

          A custom tool as returned in API responses.

  - `archived_at: string or null`

    When the thread was archived. Null if not archived.

    format: date-time

  - `created_at: string`

    When the thread was created.

    format: date-time

  - `parent_thread_id: string or null`

    Parent thread that spawned this thread. Null for the primary thread.

  - `session_id: string`

    The session this thread belongs to.

  - `stats: BetaManagedAgentsSessionThreadStats or null`

    Timing statistics for this thread. Null until the thread's first status transition.

    - `active_seconds: optional number`

      Cumulative time in seconds the thread spent actively running. Excludes idle time.

      format: double

    - `duration_seconds: optional number`

      Elapsed time since thread creation in seconds. For archived threads, frozen at the final update.

      format: double

    - `startup_seconds: optional number`

      Time in seconds for the thread to begin running. Zero for child threads, which start immediately.

      format: double

  - `status: BetaManagedAgentsSessionThreadStatus`

    Current execution status of the thread.

    - `"running"`

    - `"idle"`

    - `"rescheduling"`

    - `"terminated"`

  - `updated_at: string`

    When the thread was last updated.

    format: date-time

  - `usage: BetaManagedAgentsSessionThreadUsage or null`

    Cumulative token usage for this thread. Null until the thread's first idle transition.

    - `active_seconds: optional number`

      Cumulative time in seconds this thread spent in running status. Equal to `stats.active_seconds`; surfaced here so a thread's usage carries every quantity its cost is priced on.

      format: double

    - `cache_creation: optional BetaManagedAgentsCacheCreationUsage`

      Tokens used to create prompt cache entries, broken down by cache TTL.

      - `ephemeral_1h_input_tokens: optional number`

        Tokens used to create 1-hour ephemeral cache entries.

        format: int64

      - `ephemeral_5m_input_tokens: optional number`

        Tokens used to create 5-minute ephemeral cache entries.

        format: int64

    - `cache_read_input_tokens: optional number`

      Total tokens read from prompt cache.

      format: int64

    - `input_tokens: optional number`

      Total input tokens consumed across all turns.

      format: int64

    - `list_cost: optional BetaMonetaryAmount or null`

      Cumulative list cost of this thread across all turns, priced at public list rates. Absent until cost tracking is available for the thread. Each figure is rounded to the nearest cent independently and the session's aggregate `usage.list_cost` additionally includes session runtime, so per-thread costs do not sum exactly to the session figure; the session figure is authoritative and is what a budget is enforced against.

      - `amount: string`

        Amount in minor units of the currency, as an integer decimal string with no leading zeros: "2500" is $25.00 and "50" is fifty cents. A string rather than a number so no float rounding is ever applied.

        maxLength: 19, pattern: ^(0|[1-9]\d*)$

      - `currency: BetaCurrency`

        Uppercase ISO-4217 currency code. `USD` is the only currency currently supported; the accepted set is closed and grows only when a new currency is priced.

    - `output_tokens: optional number`

      Total output tokens generated across all turns.

      format: int64

    - `server_tool_use: optional BetaManagedAgentsServerToolUsage or null`

      Cumulative server-executed tool usage across all turns of this thread. Absent until server-tool tracking is available for the thread.

      - `web_fetch_requests: optional number`

        Number of server-executed web fetch requests.

        format: int32

      - `web_search_requests: optional number`

        Number of server-executed web search requests.

        format: int32

  - `workflow_run_id: string or null`

    Identifier of the workflow run that created the thread, or `null` for any other thread.

### Example

```bash
curl https://api.anthropic.com/v1/sessions/$SESSION_ID/threads/$THREAD_ID \
    -H 'anthropic-version: 2026-10-21' \
    -H 'anthropic-beta: managed-agents-2026-04-01' \
    -H "Authorization: Bearer $ANTHROPIC_API_KEY"
```

#### Response (200)

```json
{
  "id": "sthr_011CZkZVWa6oJjw1rgXZpnBt",
  "agent": {
    "id": "agent_011CZkYqphY8vELVzwCUpqiQ",
    "description": "A focused research subagent.",
    "execution_identity": {
      "type": "service_account"
    },
    "mcp_servers": [],
    "model": {
      "id": "claude-opus-5-5",
      "effort": {
        "type": "low"
      },
      "inference_geo": "inference_geo",
      "speed": "standard"
    },
    "name": "Researcher",
    "skills": [],
    "system": "You are a research subagent that gathers and summarises sources for the coordinating agent.",
    "tools": [
      {
        "configs": [],
        "default_config": {
          "enabled": true,
          "permission_policy": {
            "type": "always_ask"
          }
        },
        "type": "agent_toolset_20260401"
      }
    ],
    "type": "agent",
    "version": 1
  },
  "archived_at": null,
  "created_at": "2026-03-15T10:00:00Z",
  "parent_thread_id": null,
  "session_id": "sesn_011CZkZAtmR3yMPDzynEDxu7",
  "stats": {
    "active_seconds": 0,
    "duration_seconds": 0,
    "startup_seconds": 0
  },
  "status": "idle",
  "type": "session_thread",
  "updated_at": "2026-03-15T10:00:00Z",
  "usage": {
    "active_seconds": 0,
    "cache_creation": {
      "ephemeral_1h_input_tokens": 0,
      "ephemeral_5m_input_tokens": 0
    },
    "cache_read_input_tokens": 0,
    "input_tokens": 0,
    "list_cost": {
      "amount": "2500",
      "currency": "USD"
    },
    "output_tokens": 0,
    "server_tool_use": {
      "web_fetch_requests": 0,
      "web_search_requests": 3
    }
  },
  "workflow_run_id": null
}
```

### Example (Claude Platform on AWS)

```bash
curl https://aws-external-anthropic.$AWS_REGION.api.aws/v1/sessions/$SESSION_ID/threads/$THREAD_ID \
    -H 'anthropic-version: 2026-10-21' \
    -H 'anthropic-beta: managed-agents-2026-04-01' \
    --aws-sigv4 "aws:amz:$AWS_REGION:aws-external-anthropic" \
    --user "$AWS_ACCESS_KEY_ID:$AWS_SECRET_ACCESS_KEY" \
    -H "x-amz-security-token: $AWS_SESSION_TOKEN" \
    -H "anthropic-workspace-id: $ANTHROPIC_AWS_WORKSPACE_ID"
```

### Example (Google Cloud, Anthropic managed)

```bash
curl https://claude.googleapis.com/v1/projects/$ANTHROPIC_GOOGLE_CLOUD_PROJECT/locations/global/workspaces/$ANTHROPIC_GOOGLE_CLOUD_WORKSPACE_ID/invoke/v1/sessions/$SESSION_ID/threads/$THREAD_ID \
    -H 'anthropic-version: 2026-10-21' \
    -H 'anthropic-beta: managed-agents-2026-04-01' \
    -H "Authorization: Bearer $(gcloud auth application-default print-access-token)"
```

## Archive Session Thread

**POST** `/v1/sessions/{session_id}/threads/{thread_id}/archive`

Archive Session Thread

### Path parameters

- `session_id: string`

- `thread_id: string`

### Headers

- `"anthropic-version": optional string`

  The version of the Claude API you want to use.

  Read more about versioning and our version history [here](https://platform.claude.com/docs/en/api/versioning?sdk=http).

- `"anthropic-beta": optional array of AnthropicBeta`

  This endpoint is in beta: requests must send `managed-agents-2026-04-01` in this header.

  - `string`

  - `"computer-use-2024-10-22"`

  - `"computer-use-2025-01-24"`

  - `"output-128k-2025-02-19"`

  - `"mcp-client-2025-04-04"`

  - `"mcp-client-2025-11-20"`

  - `"dev-full-thinking-2025-05-14"`

  - `"interleaved-thinking-2025-05-14"`

  - `"code-execution-2025-05-22"`

  - `"context-1m-2025-08-07"`

  - `"context-management-2025-06-27"`

  - `"model-context-window-exceeded-2025-08-26"`

  - `"fast-mode-2026-02-01"`

  - `"output-300k-2026-03-24"`

  - `"user-profiles-2026-03-24"`

  - `"user-profiles-2026-08-18"`

  - `"user-profiles-2026-09-04"`

  - `"advisor-tool-2026-03-01"`

  - `"managed-agents-2026-04-01"`

  - `"dreaming-2026-04-21"`

  - `"thinking-token-count-2026-05-13"`

  - `"server-side-fallback-2026-06-01"`

  - `"server-side-fallback-2026-07-01"`

  - `"fallback-credit-2026-06-01"`

  - `"fallback-credit-2026-07-01"`

  - `"agent-memory-2026-07-22"`

  - `"mid-conversation-tool-changes-2026-07-01"`

  - `"compact-2026-01-12"`

  - `"computer-use-2025-11-24"`

  - `"mcp-tunnels-2026-06-22"`

  - `"structured-outputs-2025-11-13"`

  - `"task-budgets-2026-03-13"`

  - `"thinking-display-updates-2026-08-18"`

  - `"mid-conversation-output-config-2026-07-01"`

  - `"thinking-binding-controls-2026-08-01"`

  - `"mid-conversation-system-clear-at-2026-08-21"`

  - `"compact-2026-09-04"`

  - `"inline-tools-2026-09-15"`

  - `"mcp-client-2026-09-15"`

  - `"ce-plugins-2026-09-01"`

  - `"spend-limit-reads-2026-09-26"`

  - `"telemetry-destinations-2026-08-11"`

  - `"webhooks-2026-10-07"`

  - `"admin-user-sign-out-2026-10-08"`

  - `"message-threads-2026-08-12"`

  - `"analytics-usage-cost-2026-08-24"`

  - `"experimental-claude-tag-2026-10-21"`

  - `"admin-ip-allowlist-2026-10-22"`

  - `"ce-claude-code-managed-settings-2026-10-06"`

  - `"ce-connectors-2026-09-16"`

  - `"ce-project-tags-2026-10-09"`

  - `"efs-2026-10-01"`

  - `"google-managed-data-controls-2026-09-01"`

  - `"mcp-client-2026-11-21"`

  - `"platform-efs-attestation-2026-11-05"`

  - `"resumption-2026-10-08"`

  - `"thinking-display-titles-2026-12-01"`

  - `"user-profiles-billing-2026-10-01"`

- `"anthropic-workspace-id": optional string`

  Optional header to select the Workspace for this request. The value is a Workspace ID (for example, `wrkspc_011CZkZaBF1tNoB5wlCeusgy`).

  Only needed for credentials that can act on more than one Workspace. A credential that belongs to a specific Workspace may omit it; if sent, it must match that Workspace.

### Returns

- `BetaManagedAgentsSessionThread object`

  An execution thread within a `session`. Each session has one primary thread plus zero or more child threads.

  - `type: "session_thread"`

  - `id: string`

    Unique identifier for this thread.

  - `agent: BetaManagedAgentsSessionThreadAgent or BetaManagedAgentsAdvisor or BetaManagedAgentsInlineAgent`

    Resolved agent definition for this thread. Snapshot of the agent at thread creation time.

    - `BetaManagedAgentsSessionThreadAgent object`

      Resolved `agent` definition for a single `session_thread`. Snapshot of the agent at thread creation time. The multiagent roster is not repeated here; read it from `Session.agent`.

      - `type: "agent"`

      - `id: string`

      - `description: string or null`

      - `execution_identity: BetaManagedAgentsExecutionIdentity`

        Execution principal snapshotted from the agent at session creation. Always present; `{"type": "service_account"}` when runs carry no customer-named principal.

        - `BetaManagedAgentsAWSRoleExecutionIdentity object`

          An AWS IAM role principal as returned in API responses.

          - `type: "aws_role"`

          - `role_arn: string`

            The IAM role's ARN.

        - `BetaManagedAgentsServiceAccountExecutionIdentity object`

          The Anthropic-managed service account as returned in API responses.

          - `type: "service_account"`

      - `mcp_servers: array of BetaManagedAgentsMCPServerURLDefinition`

        - `type: "url"`

        - `name: string`

        - `url: string`

      - `model: BetaManagedAgentsModelConfig`

        Model identifier and configuration.

        - `id: BetaManagedAgentsModel`

          The model that will power your agent.

          See [models](https://docs.anthropic.com/en/docs/models-overview) for additional details and options.

          - `"claude-opus-5-6"`

            Powerful intelligence for coding, knowledge work, and long-running agents

          - `"claude-sonnet-5-6"`

            Efficient model for coding and agents

          - `"claude-fable-5-2"`

            Built for the most ambitious work in coding, enterprise workflows, and the sciences

          - `"claude-haiku-5-5"`

            Fastest model for high-volume, real-time tasks

          - `"claude-sonnet-5-5"`

            Efficient model for coding and agents

          - `"claude-opus-5-5"`

            Powerful intelligence for coding, knowledge work, and long-running agents

          - `"claude-fable-5-1"`

            Frontier intelligence for ambitious tasks across coding, scientific discovery, and enterprise workflows

          - `"claude-sonnet-5"`

            Efficient model for coding and agents

          - `"claude-fable-5"`

            Next generation of intelligence for the hardest knowledge work and coding problems

          - `"claude-opus-5"`

            Powerful intelligence for long-running agents and coding

          - `"claude-opus-4-8"`

            Powerful intelligence for long-running agents and coding

          - `"claude-opus-4-7"`

            Powerful intelligence for long-running agents and coding

          - `"claude-opus-4-6"`

            Powerful intelligence for long-running agents and coding

          - `"claude-sonnet-4-6"`

            Best combination of speed and intelligence

          - `"claude-haiku-4-5"`

          - `"claude-haiku-4-5-20251001"`

          - `"claude-opus-4-5"`

            **Deprecated**: Will reach end-of-life on January 22, 2027. Please migrate to claude-opus-5-5. Visit https://docs.anthropic.com/en/docs/resources/model-deprecations for more information.

            Powerful intelligence for long-running agents and coding

          - `"claude-opus-4-5-20251101"`

            **Deprecated**: Will reach end-of-life on January 22, 2027. Please migrate to claude-opus-5-5. Visit https://docs.anthropic.com/en/docs/resources/model-deprecations for more information.

            Powerful intelligence for long-running agents and coding

          - `string`

        - `effort: optional BetaManagedAgentsEffortLow or BetaManagedAgentsEffortMedium or BetaManagedAgentsEffortHigh or 2 more`

          How hard Claude works on each inference call. One of `low`, `medium`, `high`, `xhigh`, `max`. Always present; resolved to the per-model default at save time when not supplied.

          - `BetaManagedAgentsEffortLow object`

            Low effort. Favors latency over reasoning depth.

            - `type: "low"`

          - `BetaManagedAgentsEffortMedium object`

            Medium effort. Balances latency and reasoning depth.

            - `type: "medium"`

          - `BetaManagedAgentsEffortHigh object`

            High effort. Favors reasoning depth.

            - `type: "high"`

          - `BetaManagedAgentsEffortXHigh object`

            Extra-high effort. Not all models accept this level.

            - `type: "xhigh"`

          - `BetaManagedAgentsEffortMax object`

            Maximum effort. Favors reasoning depth over latency.

            - `type: "max"`

        - `inference_geo: optional string`

          Geographic region for model inference. When unset, requests fall through to the workspace's default_inference_geo.

        - `speed: optional "standard" or "fast"`

          Inference speed mode. `fast` provides significantly faster output token generation at premium pricing. Defaults to `standard`. Not all models support `fast`; invalid combinations are rejected at create time.

          - `"standard"`

          - `"fast"`

      - `name: string`

      - `skills: array of BetaManagedAgentsAnthropicSkill or BetaManagedAgentsCustomSkill`

        - `BetaManagedAgentsAnthropicSkill object`

          A resolved Anthropic-managed skill.

          - `type: "anthropic"`

          - `skill_id: string`

          - `version: string`

        - `BetaManagedAgentsCustomSkill object`

          A resolved user-created custom skill.

          - `type: "custom"`

          - `skill_id: string`

          - `version: string`

      - `system: string or null`

      - `tools: array of BetaManagedAgentsAgentToolset20260401 or BetaManagedAgentsMCPToolset or BetaManagedAgentsCustomTool`

        - `BetaManagedAgentsAgentToolset20260401 object`

          - `type: "agent_toolset_20260401"`

          - `configs: array of BetaManagedAgentsAgentToolConfig`

            - `BetaManagedAgentsBashToolConfig object`

              Configuration for the bash tool.

              - `type: "bash"`

              - `enabled: boolean`

              - `name: "bash"`

              - `permission_policy: BetaManagedAgentsAlwaysAllowPolicy or BetaManagedAgentsAlwaysAskPolicy or BetaManagedAgentsAutoPolicy`

                Permission policy for tool execution.

                - `BetaManagedAgentsAlwaysAllowPolicy object`

                  Tool calls are automatically approved without user confirmation.

                  - `type: "always_allow"`

                - `BetaManagedAgentsAlwaysAskPolicy object`

                  Tool calls require user confirmation before execution.

                  - `type: "always_ask"`

                - `BetaManagedAgentsAutoPolicy object`

                  The server decides each tool call individually: it judges, from the tool, its input, and the session content so far, whether the call is safe to execute or high-risk, and evaluates it to allow when judged safe and to deny when judged high-risk. A call the server cannot reach a judgement on evaluates to ask, or for some causes to deny, for example when the organization is out of credits or has reached a spend limit.

                  - `type: "auto"`

            - `BetaManagedAgentsEditToolConfig object`

              Configuration for the edit tool.

              - `type: "edit"`

              - `enabled: boolean`

              - `name: "edit"`

              - `permission_policy: BetaManagedAgentsAlwaysAllowPolicy or BetaManagedAgentsAlwaysAskPolicy or BetaManagedAgentsAutoPolicy`

                Permission policy for tool execution.

                - `BetaManagedAgentsAlwaysAllowPolicy object`

                  Tool calls are automatically approved without user confirmation.

                - `BetaManagedAgentsAlwaysAskPolicy object`

                  Tool calls require user confirmation before execution.

                - `BetaManagedAgentsAutoPolicy object`

                  The server decides each tool call individually: it judges, from the tool, its input, and the session content so far, whether the call is safe to execute or high-risk, and evaluates it to allow when judged safe and to deny when judged high-risk. A call the server cannot reach a judgement on evaluates to ask, or for some causes to deny, for example when the organization is out of credits or has reached a spend limit.

            - `BetaManagedAgentsReadToolConfig object`

              Configuration for the read tool.

              - `type: "read"`

              - `enabled: boolean`

              - `name: "read"`

              - `permission_policy: BetaManagedAgentsAlwaysAllowPolicy or BetaManagedAgentsAlwaysAskPolicy or BetaManagedAgentsAutoPolicy`

                Permission policy for tool execution.

                - `BetaManagedAgentsAlwaysAllowPolicy object`

                  Tool calls are automatically approved without user confirmation.

                - `BetaManagedAgentsAlwaysAskPolicy object`

                  Tool calls require user confirmation before execution.

                - `BetaManagedAgentsAutoPolicy object`

                  The server decides each tool call individually: it judges, from the tool, its input, and the session content so far, whether the call is safe to execute or high-risk, and evaluates it to allow when judged safe and to deny when judged high-risk. A call the server cannot reach a judgement on evaluates to ask, or for some causes to deny, for example when the organization is out of credits or has reached a spend limit.

            - `BetaManagedAgentsWriteToolConfig object`

              Configuration for the write tool.

              - `type: "write"`

              - `enabled: boolean`

              - `name: "write"`

              - `permission_policy: BetaManagedAgentsAlwaysAllowPolicy or BetaManagedAgentsAlwaysAskPolicy or BetaManagedAgentsAutoPolicy`

                Permission policy for tool execution.

                - `BetaManagedAgentsAlwaysAllowPolicy object`

                  Tool calls are automatically approved without user confirmation.

                - `BetaManagedAgentsAlwaysAskPolicy object`

                  Tool calls require user confirmation before execution.

                - `BetaManagedAgentsAutoPolicy object`

                  The server decides each tool call individually: it judges, from the tool, its input, and the session content so far, whether the call is safe to execute or high-risk, and evaluates it to allow when judged safe and to deny when judged high-risk. A call the server cannot reach a judgement on evaluates to ask, or for some causes to deny, for example when the organization is out of credits or has reached a spend limit.

            - `BetaManagedAgentsGlobToolConfig object`

              Configuration for the glob tool.

              - `type: "glob"`

              - `enabled: boolean`

              - `name: "glob"`

              - `permission_policy: BetaManagedAgentsAlwaysAllowPolicy or BetaManagedAgentsAlwaysAskPolicy or BetaManagedAgentsAutoPolicy`

                Permission policy for tool execution.

                - `BetaManagedAgentsAlwaysAllowPolicy object`

                  Tool calls are automatically approved without user confirmation.

                - `BetaManagedAgentsAlwaysAskPolicy object`

                  Tool calls require user confirmation before execution.

                - `BetaManagedAgentsAutoPolicy object`

                  The server decides each tool call individually: it judges, from the tool, its input, and the session content so far, whether the call is safe to execute or high-risk, and evaluates it to allow when judged safe and to deny when judged high-risk. A call the server cannot reach a judgement on evaluates to ask, or for some causes to deny, for example when the organization is out of credits or has reached a spend limit.

            - `BetaManagedAgentsGrepToolConfig object`

              Configuration for the grep tool.

              - `type: "grep"`

              - `enabled: boolean`

              - `name: "grep"`

              - `permission_policy: BetaManagedAgentsAlwaysAllowPolicy or BetaManagedAgentsAlwaysAskPolicy or BetaManagedAgentsAutoPolicy`

                Permission policy for tool execution.

                - `BetaManagedAgentsAlwaysAllowPolicy object`

                  Tool calls are automatically approved without user confirmation.

                - `BetaManagedAgentsAlwaysAskPolicy object`

                  Tool calls require user confirmation before execution.

                - `BetaManagedAgentsAutoPolicy object`

                  The server decides each tool call individually: it judges, from the tool, its input, and the session content so far, whether the call is safe to execute or high-risk, and evaluates it to allow when judged safe and to deny when judged high-risk. A call the server cannot reach a judgement on evaluates to ask, or for some causes to deny, for example when the organization is out of credits or has reached a spend limit.

            - `BetaManagedAgentsWebFetchToolConfig object`

              Configuration for the web_fetch tool.

              - `type: "web_fetch"`

              - `enabled: boolean`

              - `name: "web_fetch"`

              - `permission_policy: BetaManagedAgentsAlwaysAllowPolicy or BetaManagedAgentsAlwaysAskPolicy or BetaManagedAgentsAutoPolicy`

                Permission policy for tool execution.

                - `BetaManagedAgentsAlwaysAllowPolicy object`

                  Tool calls are automatically approved without user confirmation.

                - `BetaManagedAgentsAlwaysAskPolicy object`

                  Tool calls require user confirmation before execution.

                - `BetaManagedAgentsAutoPolicy object`

                  The server decides each tool call individually: it judges, from the tool, its input, and the session content so far, whether the call is safe to execute or high-risk, and evaluates it to allow when judged safe and to deny when judged high-risk. A call the server cannot reach a judgement on evaluates to ask, or for some causes to deny, for example when the organization is out of credits or has reached a spend limit.

              - `url_sources: BetaManagedAgentsWebFetchURLSources or null`

                Which sources contribute URLs the tool may fetch, always in the object form. Null when not set, which allows every source.

                - `client_tool_results: BetaManagedAgentsWebFetchURLSourceToolFilter or null`

                  Which custom tools' results contribute URLs that may be fetched. Null when not set, which allows every custom tool's results.

                  - `BetaManagedAgentsWebFetchURLSourceAll object`

                    Every URL from this source may be fetched. This is the default.

                    - `type: "all"`

                  - `BetaManagedAgentsWebFetchURLSourceNone object`

                    This source contributes no URLs that may be fetched.

                    - `type: "none"`

                  - `BetaManagedAgentsWebFetchURLSourceOnly object`

                    Only the named tools' results contribute URLs that may be fetched.

                    - `type: "only"`

                    - `tools: array of BetaManagedAgentsWebFetchURLSourceToolReference`

                      The tools whose results contribute. Between 1 and 128 entries, each with a different name. An empty list is rejected; use "none" to allow no tool's results.

                      - `type: "tool_reference"`

                        Must be "tool_reference".

                      - `name: string`

                        Name of the tool. Compared exactly, so upper and lower case letters are different.

                        minLength: 1, maxLength: 128

                  - `BetaManagedAgentsWebFetchURLSourceExcept object`

                    Every tool's results contribute URLs that may be fetched, except the named tools' results.

                    - `type: "except"`

                    - `tools: array of BetaManagedAgentsWebFetchURLSourceToolReference`

                      The tools whose results do not contribute. Between 1 and 128 entries, each with a different name. An empty list is rejected; use "all" to leave out no tool's results.

                      - `type: "tool_reference"`

                        Must be "tool_reference".

                      - `name: string`

                        Name of the tool. Compared exactly, so upper and lower case letters are different.

                        minLength: 1, maxLength: 128

                - `server_tool_results: BetaManagedAgentsWebFetchURLSourceToolFilter or null`

                  Which of the web_search and web_fetch tools' results contribute URLs that may be fetched. Null when not set, which allows both.

                - `user_input: BetaManagedAgentsWebFetchURLSourceUserInput or null`

                  Whether URLs in the text of user messages may be fetched. Null when not set, which allows them.

                  - `BetaManagedAgentsWebFetchURLSourceAll object`

                    Every URL from this source may be fetched. This is the default.

                  - `BetaManagedAgentsWebFetchURLSourceNone object`

                    This source contributes no URLs that may be fetched.

              - `allowed_domains: optional array of string`

              - `blocked_domains: optional array of string`

              - `max_content_tokens: optional number or null`

                format: int32

            - `BetaManagedAgentsWebSearchToolConfig object`

              Configuration for the web_search tool.

              - `type: "web_search"`

              - `enabled: boolean`

              - `name: "web_search"`

              - `permission_policy: BetaManagedAgentsAlwaysAllowPolicy or BetaManagedAgentsAlwaysAskPolicy or BetaManagedAgentsAutoPolicy`

                Permission policy for tool execution.

                - `BetaManagedAgentsAlwaysAllowPolicy object`

                  Tool calls are automatically approved without user confirmation.

                - `BetaManagedAgentsAlwaysAskPolicy object`

                  Tool calls require user confirmation before execution.

                - `BetaManagedAgentsAutoPolicy object`

                  The server decides each tool call individually: it judges, from the tool, its input, and the session content so far, whether the call is safe to execute or high-risk, and evaluates it to allow when judged safe and to deny when judged high-risk. A call the server cannot reach a judgement on evaluates to ask, or for some causes to deny, for example when the organization is out of credits or has reached a spend limit.

              - `allowed_domains: optional array of string`

              - `blocked_domains: optional array of string`

              - `user_location: optional BetaManagedAgentsUserLocation or null`

                Approximate user location for search result localization.

                - `type: "approximate"`

                  Location precision. Only "approximate" is supported.

                - `city: optional string or null`

                  City name.

                  minLength: 1, maxLength: 255

                - `country: optional string or null`

                  Two-letter ISO 3166-1 country code, uppercase.

                  pattern: ^[A-Z]{2}$

                - `region: optional string or null`

                  Region or state name.

                  minLength: 1, maxLength: 255

                - `timezone: optional string or null`

                  IANA timezone identifier, e.g. "America/Los_Angeles".

                  minLength: 1, maxLength: 255

          - `default_config: BetaManagedAgentsAgentToolsetDefaultConfig`

            Resolved default configuration for agent tools.

            - `enabled: boolean`

            - `permission_policy: BetaManagedAgentsAlwaysAllowPolicy or BetaManagedAgentsAlwaysAskPolicy or BetaManagedAgentsAutoPolicy`

              Permission policy for tool execution.

              - `BetaManagedAgentsAlwaysAllowPolicy object`

                Tool calls are automatically approved without user confirmation.

              - `BetaManagedAgentsAlwaysAskPolicy object`

                Tool calls require user confirmation before execution.

              - `BetaManagedAgentsAutoPolicy object`

                The server decides each tool call individually: it judges, from the tool, its input, and the session content so far, whether the call is safe to execute or high-risk, and evaluates it to allow when judged safe and to deny when judged high-risk. A call the server cannot reach a judgement on evaluates to ask, or for some causes to deny, for example when the organization is out of credits or has reached a spend limit.

        - `BetaManagedAgentsMCPToolset object`

          - `type: "mcp_toolset"`

          - `configs: array of BetaManagedAgentsMCPToolConfig`

            - `enabled: boolean`

            - `name: string`

            - `permission_policy: BetaManagedAgentsAlwaysAllowPolicy or BetaManagedAgentsAlwaysAskPolicy or BetaManagedAgentsAutoPolicy`

              Permission policy for tool execution.

              - `BetaManagedAgentsAlwaysAllowPolicy object`

                Tool calls are automatically approved without user confirmation.

              - `BetaManagedAgentsAlwaysAskPolicy object`

                Tool calls require user confirmation before execution.

              - `BetaManagedAgentsAutoPolicy object`

                The server decides each tool call individually: it judges, from the tool, its input, and the session content so far, whether the call is safe to execute or high-risk, and evaluates it to allow when judged safe and to deny when judged high-risk. A call the server cannot reach a judgement on evaluates to ask, or for some causes to deny, for example when the organization is out of credits or has reached a spend limit.

          - `default_config: BetaManagedAgentsMCPToolsetDefaultConfig`

            Resolved default configuration for all tools from an MCP server.

            - `enabled: boolean`

            - `permission_policy: BetaManagedAgentsAlwaysAllowPolicy or BetaManagedAgentsAlwaysAskPolicy or BetaManagedAgentsAutoPolicy`

              Permission policy for tool execution.

              - `BetaManagedAgentsAlwaysAllowPolicy object`

                Tool calls are automatically approved without user confirmation.

              - `BetaManagedAgentsAlwaysAskPolicy object`

                Tool calls require user confirmation before execution.

              - `BetaManagedAgentsAutoPolicy object`

                The server decides each tool call individually: it judges, from the tool, its input, and the session content so far, whether the call is safe to execute or high-risk, and evaluates it to allow when judged safe and to deny when judged high-risk. A call the server cannot reach a judgement on evaluates to ask, or for some causes to deny, for example when the organization is out of credits or has reached a spend limit.

          - `mcp_server_name: string`

        - `BetaManagedAgentsCustomTool object`

          A custom tool as returned in API responses.

          - `type: "custom"`

          - `description: string`

          - `input_schema: BetaManagedAgentsCustomToolInputSchema`

            JSON Schema for custom tool input parameters.

            - `type: "object"`

            - `properties: optional map[unknown] or null`

            - `required: optional array of string or null`

          - `name: string`

          - `permission_policy: optional BetaManagedAgentsAlwaysAllowPolicy or BetaManagedAgentsAlwaysAskPolicy or BetaManagedAgentsAutoPolicy`

            Permission policy for this tool. Can be absent when none was set, which means always_allow.

            - `BetaManagedAgentsAlwaysAllowPolicy object`

              Tool calls are automatically approved without user confirmation.

            - `BetaManagedAgentsAlwaysAskPolicy object`

              Tool calls require user confirmation before execution.

            - `BetaManagedAgentsAutoPolicy object`

              The server decides each tool call individually: it judges, from the tool, its input, and the session content so far, whether the call is safe to execute or high-risk, and evaluates it to allow when judged safe and to deny when judged high-risk. A call the server cannot reach a judgement on evaluates to ask, or for some causes to deny, for example when the organization is out of credits or has reached a spend limit.

      - `version: number`

        format: int32

    - `BetaManagedAgentsAdvisor object`

      Platform advisor roster entry: a model the session's primary thread may consult mid-turn.

      - `type: "advisor"`

      - `model: string`

        The advisor model id.

    - `BetaManagedAgentsInlineAgent object`

      An agent that has no Agent resource, and so no `id` or `version`. It is defined inline, in a workflow run's plan or when a session thread is spawned, and is not saved.

      - `type: "inline"`

      - `description: string or null`

      - `execution_identity: BetaManagedAgentsExecutionIdentity`

        The session's execution principal.

      - `mcp_servers: array of BetaManagedAgentsMCPServerURLDefinition`

        - `type: "url"`

        - `name: string`

        - `url: string`

      - `model: BetaManagedAgentsModelConfig`

        Model identifier and configuration.

      - `name: string`

        The name that the agent's definition gave, or one that the server assigned.

      - `skills: array of BetaManagedAgentsAnthropicSkill or BetaManagedAgentsCustomSkill`

        - `BetaManagedAgentsAnthropicSkill object`

          A resolved Anthropic-managed skill.

        - `BetaManagedAgentsCustomSkill object`

          A resolved user-created custom skill.

      - `system: string or null`

      - `tools: array of BetaManagedAgentsAgentToolset20260401 or BetaManagedAgentsMCPToolset or BetaManagedAgentsCustomTool`

        - `BetaManagedAgentsAgentToolset20260401 object`

        - `BetaManagedAgentsMCPToolset object`

        - `BetaManagedAgentsCustomTool object`

          A custom tool as returned in API responses.

  - `archived_at: string or null`

    When the thread was archived. Null if not archived.

    format: date-time

  - `created_at: string`

    When the thread was created.

    format: date-time

  - `parent_thread_id: string or null`

    Parent thread that spawned this thread. Null for the primary thread.

  - `session_id: string`

    The session this thread belongs to.

  - `stats: BetaManagedAgentsSessionThreadStats or null`

    Timing statistics for this thread. Null until the thread's first status transition.

    - `active_seconds: optional number`

      Cumulative time in seconds the thread spent actively running. Excludes idle time.

      format: double

    - `duration_seconds: optional number`

      Elapsed time since thread creation in seconds. For archived threads, frozen at the final update.

      format: double

    - `startup_seconds: optional number`

      Time in seconds for the thread to begin running. Zero for child threads, which start immediately.

      format: double

  - `status: BetaManagedAgentsSessionThreadStatus`

    Current execution status of the thread.

    - `"running"`

    - `"idle"`

    - `"rescheduling"`

    - `"terminated"`

  - `updated_at: string`

    When the thread was last updated.

    format: date-time

  - `usage: BetaManagedAgentsSessionThreadUsage or null`

    Cumulative token usage for this thread. Null until the thread's first idle transition.

    - `active_seconds: optional number`

      Cumulative time in seconds this thread spent in running status. Equal to `stats.active_seconds`; surfaced here so a thread's usage carries every quantity its cost is priced on.

      format: double

    - `cache_creation: optional BetaManagedAgentsCacheCreationUsage`

      Tokens used to create prompt cache entries, broken down by cache TTL.

      - `ephemeral_1h_input_tokens: optional number`

        Tokens used to create 1-hour ephemeral cache entries.

        format: int64

      - `ephemeral_5m_input_tokens: optional number`

        Tokens used to create 5-minute ephemeral cache entries.

        format: int64

    - `cache_read_input_tokens: optional number`

      Total tokens read from prompt cache.

      format: int64

    - `input_tokens: optional number`

      Total input tokens consumed across all turns.

      format: int64

    - `list_cost: optional BetaMonetaryAmount or null`

      Cumulative list cost of this thread across all turns, priced at public list rates. Absent until cost tracking is available for the thread. Each figure is rounded to the nearest cent independently and the session's aggregate `usage.list_cost` additionally includes session runtime, so per-thread costs do not sum exactly to the session figure; the session figure is authoritative and is what a budget is enforced against.

      - `amount: string`

        Amount in minor units of the currency, as an integer decimal string with no leading zeros: "2500" is $25.00 and "50" is fifty cents. A string rather than a number so no float rounding is ever applied.

        maxLength: 19, pattern: ^(0|[1-9]\d*)$

      - `currency: BetaCurrency`

        Uppercase ISO-4217 currency code. `USD` is the only currency currently supported; the accepted set is closed and grows only when a new currency is priced.

    - `output_tokens: optional number`

      Total output tokens generated across all turns.

      format: int64

    - `server_tool_use: optional BetaManagedAgentsServerToolUsage or null`

      Cumulative server-executed tool usage across all turns of this thread. Absent until server-tool tracking is available for the thread.

      - `web_fetch_requests: optional number`

        Number of server-executed web fetch requests.

        format: int32

      - `web_search_requests: optional number`

        Number of server-executed web search requests.

        format: int32

  - `workflow_run_id: string or null`

    Identifier of the workflow run that created the thread, or `null` for any other thread.

### Example

```bash
curl https://api.anthropic.com/v1/sessions/$SESSION_ID/threads/$THREAD_ID/archive \
    -X POST \
    -H 'Content-Length: 0' \
    -H 'anthropic-version: 2026-10-21' \
    -H 'anthropic-beta: managed-agents-2026-04-01' \
    -H "Authorization: Bearer $ANTHROPIC_API_KEY"
```

#### Response (200)

```json
{
  "id": "sthr_011CZkZVWa6oJjw1rgXZpnBt",
  "agent": {
    "id": "agent_011CZkYqphY8vELVzwCUpqiQ",
    "description": "A focused research subagent.",
    "execution_identity": {
      "type": "service_account"
    },
    "mcp_servers": [],
    "model": {
      "id": "claude-opus-5-5",
      "effort": {
        "type": "low"
      },
      "inference_geo": "inference_geo",
      "speed": "standard"
    },
    "name": "Researcher",
    "skills": [],
    "system": "You are a research subagent that gathers and summarises sources for the coordinating agent.",
    "tools": [
      {
        "configs": [],
        "default_config": {
          "enabled": true,
          "permission_policy": {
            "type": "always_ask"
          }
        },
        "type": "agent_toolset_20260401"
      }
    ],
    "type": "agent",
    "version": 1
  },
  "archived_at": null,
  "created_at": "2026-03-15T10:00:00Z",
  "parent_thread_id": null,
  "session_id": "sesn_011CZkZAtmR3yMPDzynEDxu7",
  "stats": {
    "active_seconds": 0,
    "duration_seconds": 0,
    "startup_seconds": 0
  },
  "status": "idle",
  "type": "session_thread",
  "updated_at": "2026-03-15T10:00:00Z",
  "usage": {
    "active_seconds": 0,
    "cache_creation": {
      "ephemeral_1h_input_tokens": 0,
      "ephemeral_5m_input_tokens": 0
    },
    "cache_read_input_tokens": 0,
    "input_tokens": 0,
    "list_cost": {
      "amount": "2500",
      "currency": "USD"
    },
    "output_tokens": 0,
    "server_tool_use": {
      "web_fetch_requests": 0,
      "web_search_requests": 3
    }
  },
  "workflow_run_id": null
}
```

### Example (Claude Platform on AWS)

```bash
curl https://aws-external-anthropic.$AWS_REGION.api.aws/v1/sessions/$SESSION_ID/threads/$THREAD_ID/archive \
    -X POST \
    -H 'anthropic-version: 2026-10-21' \
    -H 'anthropic-beta: managed-agents-2026-04-01' \
    --aws-sigv4 "aws:amz:$AWS_REGION:aws-external-anthropic" \
    --user "$AWS_ACCESS_KEY_ID:$AWS_SECRET_ACCESS_KEY" \
    -H "x-amz-security-token: $AWS_SESSION_TOKEN" \
    -H "anthropic-workspace-id: $ANTHROPIC_AWS_WORKSPACE_ID"
```

### Example (Google Cloud, Anthropic managed)

```bash
curl https://claude.googleapis.com/v1/projects/$ANTHROPIC_GOOGLE_CLOUD_PROJECT/locations/global/workspaces/$ANTHROPIC_GOOGLE_CLOUD_WORKSPACE_ID/invoke/v1/sessions/$SESSION_ID/threads/$THREAD_ID/archive \
    -X POST \
    -H 'Content-Length: 0' \
    -H 'anthropic-version: 2026-10-21' \
    -H 'anthropic-beta: managed-agents-2026-04-01' \
    -H "Authorization: Bearer $(gcloud auth application-default print-access-token)"
```

## Domain types

### Beta Managed Agents Inline Agent

- `BetaManagedAgentsInlineAgent object`

  An agent that has no Agent resource, and so no `id` or `version`. It is defined inline, in a workflow run's plan or when a session thread is spawned, and is not saved.

  - `type: "inline"`

  - `description: string or null`

  - `execution_identity: BetaManagedAgentsExecutionIdentity`

    The session's execution principal.

    - `BetaManagedAgentsAWSRoleExecutionIdentity object`

      An AWS IAM role principal as returned in API responses.

      - `type: "aws_role"`

      - `role_arn: string`

        The IAM role's ARN.

    - `BetaManagedAgentsServiceAccountExecutionIdentity object`

      The Anthropic-managed service account as returned in API responses.

      - `type: "service_account"`

  - `mcp_servers: array of BetaManagedAgentsMCPServerURLDefinition`

    - `type: "url"`

    - `name: string`

    - `url: string`

  - `model: BetaManagedAgentsModelConfig`

    Model identifier and configuration.

    - `id: BetaManagedAgentsModel`

      The model that will power your agent.

      See [models](https://docs.anthropic.com/en/docs/models-overview) for additional details and options.

      - `"claude-opus-5-6"`

        Powerful intelligence for coding, knowledge work, and long-running agents

      - `"claude-sonnet-5-6"`

        Efficient model for coding and agents

      - `"claude-fable-5-2"`

        Built for the most ambitious work in coding, enterprise workflows, and the sciences

      - `"claude-haiku-5-5"`

        Fastest model for high-volume, real-time tasks

      - `"claude-sonnet-5-5"`

        Efficient model for coding and agents

      - `"claude-opus-5-5"`

        Powerful intelligence for coding, knowledge work, and long-running agents

      - `"claude-fable-5-1"`

        Frontier intelligence for ambitious tasks across coding, scientific discovery, and enterprise workflows

      - `"claude-sonnet-5"`

        Efficient model for coding and agents

      - `"claude-fable-5"`

        Next generation of intelligence for the hardest knowledge work and coding problems

      - `"claude-opus-5"`

        Powerful intelligence for long-running agents and coding

      - `"claude-opus-4-8"`

        Powerful intelligence for long-running agents and coding

      - `"claude-opus-4-7"`

        Powerful intelligence for long-running agents and coding

      - `"claude-opus-4-6"`

        Powerful intelligence for long-running agents and coding

      - `"claude-sonnet-4-6"`

        Best combination of speed and intelligence

      - `"claude-haiku-4-5"`

      - `"claude-haiku-4-5-20251001"`

      - `"claude-opus-4-5"`

        **Deprecated**: Will reach end-of-life on January 22, 2027. Please migrate to claude-opus-5-5. Visit https://docs.anthropic.com/en/docs/resources/model-deprecations for more information.

        Powerful intelligence for long-running agents and coding

      - `"claude-opus-4-5-20251101"`

        **Deprecated**: Will reach end-of-life on January 22, 2027. Please migrate to claude-opus-5-5. Visit https://docs.anthropic.com/en/docs/resources/model-deprecations for more information.

        Powerful intelligence for long-running agents and coding

      - `string`

    - `effort: optional BetaManagedAgentsEffortLow or BetaManagedAgentsEffortMedium or BetaManagedAgentsEffortHigh or 2 more`

      How hard Claude works on each inference call. One of `low`, `medium`, `high`, `xhigh`, `max`. Always present; resolved to the per-model default at save time when not supplied.

      - `BetaManagedAgentsEffortLow object`

        Low effort. Favors latency over reasoning depth.

        - `type: "low"`

      - `BetaManagedAgentsEffortMedium object`

        Medium effort. Balances latency and reasoning depth.

        - `type: "medium"`

      - `BetaManagedAgentsEffortHigh object`

        High effort. Favors reasoning depth.

        - `type: "high"`

      - `BetaManagedAgentsEffortXHigh object`

        Extra-high effort. Not all models accept this level.

        - `type: "xhigh"`

      - `BetaManagedAgentsEffortMax object`

        Maximum effort. Favors reasoning depth over latency.

        - `type: "max"`

    - `inference_geo: optional string`

      Geographic region for model inference. When unset, requests fall through to the workspace's default_inference_geo.

    - `speed: optional "standard" or "fast"`

      Inference speed mode. `fast` provides significantly faster output token generation at premium pricing. Defaults to `standard`. Not all models support `fast`; invalid combinations are rejected at create time.

      - `"standard"`

      - `"fast"`

  - `name: string`

    The name that the agent's definition gave, or one that the server assigned.

  - `skills: array of BetaManagedAgentsAnthropicSkill or BetaManagedAgentsCustomSkill`

    - `BetaManagedAgentsAnthropicSkill object`

      A resolved Anthropic-managed skill.

      - `type: "anthropic"`

      - `skill_id: string`

      - `version: string`

    - `BetaManagedAgentsCustomSkill object`

      A resolved user-created custom skill.

      - `type: "custom"`

      - `skill_id: string`

      - `version: string`

  - `system: string or null`

  - `tools: array of BetaManagedAgentsAgentToolset20260401 or BetaManagedAgentsMCPToolset or BetaManagedAgentsCustomTool`

    - `BetaManagedAgentsAgentToolset20260401 object`

      - `type: "agent_toolset_20260401"`

      - `configs: array of BetaManagedAgentsAgentToolConfig`

        - `BetaManagedAgentsBashToolConfig object`

          Configuration for the bash tool.

          - `type: "bash"`

          - `enabled: boolean`

          - `name: "bash"`

          - `permission_policy: BetaManagedAgentsAlwaysAllowPolicy or BetaManagedAgentsAlwaysAskPolicy or BetaManagedAgentsAutoPolicy`

            Permission policy for tool execution.

            - `BetaManagedAgentsAlwaysAllowPolicy object`

              Tool calls are automatically approved without user confirmation.

              - `type: "always_allow"`

            - `BetaManagedAgentsAlwaysAskPolicy object`

              Tool calls require user confirmation before execution.

              - `type: "always_ask"`

            - `BetaManagedAgentsAutoPolicy object`

              The server decides each tool call individually: it judges, from the tool, its input, and the session content so far, whether the call is safe to execute or high-risk, and evaluates it to allow when judged safe and to deny when judged high-risk. A call the server cannot reach a judgement on evaluates to ask, or for some causes to deny, for example when the organization is out of credits or has reached a spend limit.

              - `type: "auto"`

        - `BetaManagedAgentsEditToolConfig object`

          Configuration for the edit tool.

          - `type: "edit"`

          - `enabled: boolean`

          - `name: "edit"`

          - `permission_policy: BetaManagedAgentsAlwaysAllowPolicy or BetaManagedAgentsAlwaysAskPolicy or BetaManagedAgentsAutoPolicy`

            Permission policy for tool execution.

            - `BetaManagedAgentsAlwaysAllowPolicy object`

              Tool calls are automatically approved without user confirmation.

            - `BetaManagedAgentsAlwaysAskPolicy object`

              Tool calls require user confirmation before execution.

            - `BetaManagedAgentsAutoPolicy object`

              The server decides each tool call individually: it judges, from the tool, its input, and the session content so far, whether the call is safe to execute or high-risk, and evaluates it to allow when judged safe and to deny when judged high-risk. A call the server cannot reach a judgement on evaluates to ask, or for some causes to deny, for example when the organization is out of credits or has reached a spend limit.

        - `BetaManagedAgentsReadToolConfig object`

          Configuration for the read tool.

          - `type: "read"`

          - `enabled: boolean`

          - `name: "read"`

          - `permission_policy: BetaManagedAgentsAlwaysAllowPolicy or BetaManagedAgentsAlwaysAskPolicy or BetaManagedAgentsAutoPolicy`

            Permission policy for tool execution.

            - `BetaManagedAgentsAlwaysAllowPolicy object`

              Tool calls are automatically approved without user confirmation.

            - `BetaManagedAgentsAlwaysAskPolicy object`

              Tool calls require user confirmation before execution.

            - `BetaManagedAgentsAutoPolicy object`

              The server decides each tool call individually: it judges, from the tool, its input, and the session content so far, whether the call is safe to execute or high-risk, and evaluates it to allow when judged safe and to deny when judged high-risk. A call the server cannot reach a judgement on evaluates to ask, or for some causes to deny, for example when the organization is out of credits or has reached a spend limit.

        - `BetaManagedAgentsWriteToolConfig object`

          Configuration for the write tool.

          - `type: "write"`

          - `enabled: boolean`

          - `name: "write"`

          - `permission_policy: BetaManagedAgentsAlwaysAllowPolicy or BetaManagedAgentsAlwaysAskPolicy or BetaManagedAgentsAutoPolicy`

            Permission policy for tool execution.

            - `BetaManagedAgentsAlwaysAllowPolicy object`

              Tool calls are automatically approved without user confirmation.

            - `BetaManagedAgentsAlwaysAskPolicy object`

              Tool calls require user confirmation before execution.

            - `BetaManagedAgentsAutoPolicy object`

              The server decides each tool call individually: it judges, from the tool, its input, and the session content so far, whether the call is safe to execute or high-risk, and evaluates it to allow when judged safe and to deny when judged high-risk. A call the server cannot reach a judgement on evaluates to ask, or for some causes to deny, for example when the organization is out of credits or has reached a spend limit.

        - `BetaManagedAgentsGlobToolConfig object`

          Configuration for the glob tool.

          - `type: "glob"`

          - `enabled: boolean`

          - `name: "glob"`

          - `permission_policy: BetaManagedAgentsAlwaysAllowPolicy or BetaManagedAgentsAlwaysAskPolicy or BetaManagedAgentsAutoPolicy`

            Permission policy for tool execution.

            - `BetaManagedAgentsAlwaysAllowPolicy object`

              Tool calls are automatically approved without user confirmation.

            - `BetaManagedAgentsAlwaysAskPolicy object`

              Tool calls require user confirmation before execution.

            - `BetaManagedAgentsAutoPolicy object`

              The server decides each tool call individually: it judges, from the tool, its input, and the session content so far, whether the call is safe to execute or high-risk, and evaluates it to allow when judged safe and to deny when judged high-risk. A call the server cannot reach a judgement on evaluates to ask, or for some causes to deny, for example when the organization is out of credits or has reached a spend limit.

        - `BetaManagedAgentsGrepToolConfig object`

          Configuration for the grep tool.

          - `type: "grep"`

          - `enabled: boolean`

          - `name: "grep"`

          - `permission_policy: BetaManagedAgentsAlwaysAllowPolicy or BetaManagedAgentsAlwaysAskPolicy or BetaManagedAgentsAutoPolicy`

            Permission policy for tool execution.

            - `BetaManagedAgentsAlwaysAllowPolicy object`

              Tool calls are automatically approved without user confirmation.

            - `BetaManagedAgentsAlwaysAskPolicy object`

              Tool calls require user confirmation before execution.

            - `BetaManagedAgentsAutoPolicy object`

              The server decides each tool call individually: it judges, from the tool, its input, and the session content so far, whether the call is safe to execute or high-risk, and evaluates it to allow when judged safe and to deny when judged high-risk. A call the server cannot reach a judgement on evaluates to ask, or for some causes to deny, for example when the organization is out of credits or has reached a spend limit.

        - `BetaManagedAgentsWebFetchToolConfig object`

          Configuration for the web_fetch tool.

          - `type: "web_fetch"`

          - `enabled: boolean`

          - `name: "web_fetch"`

          - `permission_policy: BetaManagedAgentsAlwaysAllowPolicy or BetaManagedAgentsAlwaysAskPolicy or BetaManagedAgentsAutoPolicy`

            Permission policy for tool execution.

            - `BetaManagedAgentsAlwaysAllowPolicy object`

              Tool calls are automatically approved without user confirmation.

            - `BetaManagedAgentsAlwaysAskPolicy object`

              Tool calls require user confirmation before execution.

            - `BetaManagedAgentsAutoPolicy object`

              The server decides each tool call individually: it judges, from the tool, its input, and the session content so far, whether the call is safe to execute or high-risk, and evaluates it to allow when judged safe and to deny when judged high-risk. A call the server cannot reach a judgement on evaluates to ask, or for some causes to deny, for example when the organization is out of credits or has reached a spend limit.

          - `url_sources: BetaManagedAgentsWebFetchURLSources or null`

            Which sources contribute URLs the tool may fetch, always in the object form. Null when not set, which allows every source.

            - `client_tool_results: BetaManagedAgentsWebFetchURLSourceToolFilter or null`

              Which custom tools' results contribute URLs that may be fetched. Null when not set, which allows every custom tool's results.

              - `BetaManagedAgentsWebFetchURLSourceAll object`

                Every URL from this source may be fetched. This is the default.

                - `type: "all"`

              - `BetaManagedAgentsWebFetchURLSourceNone object`

                This source contributes no URLs that may be fetched.

                - `type: "none"`

              - `BetaManagedAgentsWebFetchURLSourceOnly object`

                Only the named tools' results contribute URLs that may be fetched.

                - `type: "only"`

                - `tools: array of BetaManagedAgentsWebFetchURLSourceToolReference`

                  The tools whose results contribute. Between 1 and 128 entries, each with a different name. An empty list is rejected; use "none" to allow no tool's results.

                  - `type: "tool_reference"`

                    Must be "tool_reference".

                  - `name: string`

                    Name of the tool. Compared exactly, so upper and lower case letters are different.

                    minLength: 1, maxLength: 128

              - `BetaManagedAgentsWebFetchURLSourceExcept object`

                Every tool's results contribute URLs that may be fetched, except the named tools' results.

                - `type: "except"`

                - `tools: array of BetaManagedAgentsWebFetchURLSourceToolReference`

                  The tools whose results do not contribute. Between 1 and 128 entries, each with a different name. An empty list is rejected; use "all" to leave out no tool's results.

                  - `type: "tool_reference"`

                    Must be "tool_reference".

                  - `name: string`

                    Name of the tool. Compared exactly, so upper and lower case letters are different.

                    minLength: 1, maxLength: 128

            - `server_tool_results: BetaManagedAgentsWebFetchURLSourceToolFilter or null`

              Which of the web_search and web_fetch tools' results contribute URLs that may be fetched. Null when not set, which allows both.

            - `user_input: BetaManagedAgentsWebFetchURLSourceUserInput or null`

              Whether URLs in the text of user messages may be fetched. Null when not set, which allows them.

              - `BetaManagedAgentsWebFetchURLSourceAll object`

                Every URL from this source may be fetched. This is the default.

              - `BetaManagedAgentsWebFetchURLSourceNone object`

                This source contributes no URLs that may be fetched.

          - `allowed_domains: optional array of string`

          - `blocked_domains: optional array of string`

          - `max_content_tokens: optional number or null`

            format: int32

        - `BetaManagedAgentsWebSearchToolConfig object`

          Configuration for the web_search tool.

          - `type: "web_search"`

          - `enabled: boolean`

          - `name: "web_search"`

          - `permission_policy: BetaManagedAgentsAlwaysAllowPolicy or BetaManagedAgentsAlwaysAskPolicy or BetaManagedAgentsAutoPolicy`

            Permission policy for tool execution.

            - `BetaManagedAgentsAlwaysAllowPolicy object`

              Tool calls are automatically approved without user confirmation.

            - `BetaManagedAgentsAlwaysAskPolicy object`

              Tool calls require user confirmation before execution.

            - `BetaManagedAgentsAutoPolicy object`

              The server decides each tool call individually: it judges, from the tool, its input, and the session content so far, whether the call is safe to execute or high-risk, and evaluates it to allow when judged safe and to deny when judged high-risk. A call the server cannot reach a judgement on evaluates to ask, or for some causes to deny, for example when the organization is out of credits or has reached a spend limit.

          - `allowed_domains: optional array of string`

          - `blocked_domains: optional array of string`

          - `user_location: optional BetaManagedAgentsUserLocation or null`

            Approximate user location for search result localization.

            - `type: "approximate"`

              Location precision. Only "approximate" is supported.

            - `city: optional string or null`

              City name.

              minLength: 1, maxLength: 255

            - `country: optional string or null`

              Two-letter ISO 3166-1 country code, uppercase.

              pattern: ^[A-Z]{2}$

            - `region: optional string or null`

              Region or state name.

              minLength: 1, maxLength: 255

            - `timezone: optional string or null`

              IANA timezone identifier, e.g. "America/Los_Angeles".

              minLength: 1, maxLength: 255

      - `default_config: BetaManagedAgentsAgentToolsetDefaultConfig`

        Resolved default configuration for agent tools.

        - `enabled: boolean`

        - `permission_policy: BetaManagedAgentsAlwaysAllowPolicy or BetaManagedAgentsAlwaysAskPolicy or BetaManagedAgentsAutoPolicy`

          Permission policy for tool execution.

          - `BetaManagedAgentsAlwaysAllowPolicy object`

            Tool calls are automatically approved without user confirmation.

          - `BetaManagedAgentsAlwaysAskPolicy object`

            Tool calls require user confirmation before execution.

          - `BetaManagedAgentsAutoPolicy object`

            The server decides each tool call individually: it judges, from the tool, its input, and the session content so far, whether the call is safe to execute or high-risk, and evaluates it to allow when judged safe and to deny when judged high-risk. A call the server cannot reach a judgement on evaluates to ask, or for some causes to deny, for example when the organization is out of credits or has reached a spend limit.

    - `BetaManagedAgentsMCPToolset object`

      - `type: "mcp_toolset"`

      - `configs: array of BetaManagedAgentsMCPToolConfig`

        - `enabled: boolean`

        - `name: string`

        - `permission_policy: BetaManagedAgentsAlwaysAllowPolicy or BetaManagedAgentsAlwaysAskPolicy or BetaManagedAgentsAutoPolicy`

          Permission policy for tool execution.

          - `BetaManagedAgentsAlwaysAllowPolicy object`

            Tool calls are automatically approved without user confirmation.

          - `BetaManagedAgentsAlwaysAskPolicy object`

            Tool calls require user confirmation before execution.

          - `BetaManagedAgentsAutoPolicy object`

            The server decides each tool call individually: it judges, from the tool, its input, and the session content so far, whether the call is safe to execute or high-risk, and evaluates it to allow when judged safe and to deny when judged high-risk. A call the server cannot reach a judgement on evaluates to ask, or for some causes to deny, for example when the organization is out of credits or has reached a spend limit.

      - `default_config: BetaManagedAgentsMCPToolsetDefaultConfig`

        Resolved default configuration for all tools from an MCP server.

        - `enabled: boolean`

        - `permission_policy: BetaManagedAgentsAlwaysAllowPolicy or BetaManagedAgentsAlwaysAskPolicy or BetaManagedAgentsAutoPolicy`

          Permission policy for tool execution.

          - `BetaManagedAgentsAlwaysAllowPolicy object`

            Tool calls are automatically approved without user confirmation.

          - `BetaManagedAgentsAlwaysAskPolicy object`

            Tool calls require user confirmation before execution.

          - `BetaManagedAgentsAutoPolicy object`

            The server decides each tool call individually: it judges, from the tool, its input, and the session content so far, whether the call is safe to execute or high-risk, and evaluates it to allow when judged safe and to deny when judged high-risk. A call the server cannot reach a judgement on evaluates to ask, or for some causes to deny, for example when the organization is out of credits or has reached a spend limit.

      - `mcp_server_name: string`

    - `BetaManagedAgentsCustomTool object`

      A custom tool as returned in API responses.

      - `type: "custom"`

      - `description: string`

      - `input_schema: BetaManagedAgentsCustomToolInputSchema`

        JSON Schema for custom tool input parameters.

        - `type: "object"`

        - `properties: optional map[unknown] or null`

        - `required: optional array of string or null`

      - `name: string`

      - `permission_policy: optional BetaManagedAgentsAlwaysAllowPolicy or BetaManagedAgentsAlwaysAskPolicy or BetaManagedAgentsAutoPolicy`

        Permission policy for this tool. Can be absent when none was set, which means always_allow.

        - `BetaManagedAgentsAlwaysAllowPolicy object`

          Tool calls are automatically approved without user confirmation.

        - `BetaManagedAgentsAlwaysAskPolicy object`

          Tool calls require user confirmation before execution.

        - `BetaManagedAgentsAutoPolicy object`

          The server decides each tool call individually: it judges, from the tool, its input, and the session content so far, whether the call is safe to execute or high-risk, and evaluates it to allow when judged safe and to deny when judged high-risk. A call the server cannot reach a judgement on evaluates to ask, or for some causes to deny, for example when the organization is out of credits or has reached a spend limit.

### Beta Managed Agents Session Thread

- `BetaManagedAgentsSessionThread object`

  An execution thread within a `session`. Each session has one primary thread plus zero or more child threads.

  - `type: "session_thread"`

  - `id: string`

    Unique identifier for this thread.

  - `agent: BetaManagedAgentsSessionThreadAgent or BetaManagedAgentsAdvisor or BetaManagedAgentsInlineAgent`

    Resolved agent definition for this thread. Snapshot of the agent at thread creation time.

    - `BetaManagedAgentsSessionThreadAgent object`

      Resolved `agent` definition for a single `session_thread`. Snapshot of the agent at thread creation time. The multiagent roster is not repeated here; read it from `Session.agent`.

      - `type: "agent"`

      - `id: string`

      - `description: string or null`

      - `execution_identity: BetaManagedAgentsExecutionIdentity`

        Execution principal snapshotted from the agent at session creation. Always present; `{"type": "service_account"}` when runs carry no customer-named principal.

        - `BetaManagedAgentsAWSRoleExecutionIdentity object`

          An AWS IAM role principal as returned in API responses.

          - `type: "aws_role"`

          - `role_arn: string`

            The IAM role's ARN.

        - `BetaManagedAgentsServiceAccountExecutionIdentity object`

          The Anthropic-managed service account as returned in API responses.

          - `type: "service_account"`

      - `mcp_servers: array of BetaManagedAgentsMCPServerURLDefinition`

        - `type: "url"`

        - `name: string`

        - `url: string`

      - `model: BetaManagedAgentsModelConfig`

        Model identifier and configuration.

        - `id: BetaManagedAgentsModel`

          The model that will power your agent.

          See [models](https://docs.anthropic.com/en/docs/models-overview) for additional details and options.

          - `"claude-opus-5-6"`

            Powerful intelligence for coding, knowledge work, and long-running agents

          - `"claude-sonnet-5-6"`

            Efficient model for coding and agents

          - `"claude-fable-5-2"`

            Built for the most ambitious work in coding, enterprise workflows, and the sciences

          - `"claude-haiku-5-5"`

            Fastest model for high-volume, real-time tasks

          - `"claude-sonnet-5-5"`

            Efficient model for coding and agents

          - `"claude-opus-5-5"`

            Powerful intelligence for coding, knowledge work, and long-running agents

          - `"claude-fable-5-1"`

            Frontier intelligence for ambitious tasks across coding, scientific discovery, and enterprise workflows

          - `"claude-sonnet-5"`

            Efficient model for coding and agents

          - `"claude-fable-5"`

            Next generation of intelligence for the hardest knowledge work and coding problems

          - `"claude-opus-5"`

            Powerful intelligence for long-running agents and coding

          - `"claude-opus-4-8"`

            Powerful intelligence for long-running agents and coding

          - `"claude-opus-4-7"`

            Powerful intelligence for long-running agents and coding

          - `"claude-opus-4-6"`

            Powerful intelligence for long-running agents and coding

          - `"claude-sonnet-4-6"`

            Best combination of speed and intelligence

          - `"claude-haiku-4-5"`

          - `"claude-haiku-4-5-20251001"`

          - `"claude-opus-4-5"`

            **Deprecated**: Will reach end-of-life on January 22, 2027. Please migrate to claude-opus-5-5. Visit https://docs.anthropic.com/en/docs/resources/model-deprecations for more information.

            Powerful intelligence for long-running agents and coding

          - `"claude-opus-4-5-20251101"`

            **Deprecated**: Will reach end-of-life on January 22, 2027. Please migrate to claude-opus-5-5. Visit https://docs.anthropic.com/en/docs/resources/model-deprecations for more information.

            Powerful intelligence for long-running agents and coding

          - `string`

        - `effort: optional BetaManagedAgentsEffortLow or BetaManagedAgentsEffortMedium or BetaManagedAgentsEffortHigh or 2 more`

          How hard Claude works on each inference call. One of `low`, `medium`, `high`, `xhigh`, `max`. Always present; resolved to the per-model default at save time when not supplied.

          - `BetaManagedAgentsEffortLow object`

            Low effort. Favors latency over reasoning depth.

            - `type: "low"`

          - `BetaManagedAgentsEffortMedium object`

            Medium effort. Balances latency and reasoning depth.

            - `type: "medium"`

          - `BetaManagedAgentsEffortHigh object`

            High effort. Favors reasoning depth.

            - `type: "high"`

          - `BetaManagedAgentsEffortXHigh object`

            Extra-high effort. Not all models accept this level.

            - `type: "xhigh"`

          - `BetaManagedAgentsEffortMax object`

            Maximum effort. Favors reasoning depth over latency.

            - `type: "max"`

        - `inference_geo: optional string`

          Geographic region for model inference. When unset, requests fall through to the workspace's default_inference_geo.

        - `speed: optional "standard" or "fast"`

          Inference speed mode. `fast` provides significantly faster output token generation at premium pricing. Defaults to `standard`. Not all models support `fast`; invalid combinations are rejected at create time.

          - `"standard"`

          - `"fast"`

      - `name: string`

      - `skills: array of BetaManagedAgentsAnthropicSkill or BetaManagedAgentsCustomSkill`

        - `BetaManagedAgentsAnthropicSkill object`

          A resolved Anthropic-managed skill.

          - `type: "anthropic"`

          - `skill_id: string`

          - `version: string`

        - `BetaManagedAgentsCustomSkill object`

          A resolved user-created custom skill.

          - `type: "custom"`

          - `skill_id: string`

          - `version: string`

      - `system: string or null`

      - `tools: array of BetaManagedAgentsAgentToolset20260401 or BetaManagedAgentsMCPToolset or BetaManagedAgentsCustomTool`

        - `BetaManagedAgentsAgentToolset20260401 object`

          - `type: "agent_toolset_20260401"`

          - `configs: array of BetaManagedAgentsAgentToolConfig`

            - `BetaManagedAgentsBashToolConfig object`

              Configuration for the bash tool.

              - `type: "bash"`

              - `enabled: boolean`

              - `name: "bash"`

              - `permission_policy: BetaManagedAgentsAlwaysAllowPolicy or BetaManagedAgentsAlwaysAskPolicy or BetaManagedAgentsAutoPolicy`

                Permission policy for tool execution.

                - `BetaManagedAgentsAlwaysAllowPolicy object`

                  Tool calls are automatically approved without user confirmation.

                  - `type: "always_allow"`

                - `BetaManagedAgentsAlwaysAskPolicy object`

                  Tool calls require user confirmation before execution.

                  - `type: "always_ask"`

                - `BetaManagedAgentsAutoPolicy object`

                  The server decides each tool call individually: it judges, from the tool, its input, and the session content so far, whether the call is safe to execute or high-risk, and evaluates it to allow when judged safe and to deny when judged high-risk. A call the server cannot reach a judgement on evaluates to ask, or for some causes to deny, for example when the organization is out of credits or has reached a spend limit.

                  - `type: "auto"`

            - `BetaManagedAgentsEditToolConfig object`

              Configuration for the edit tool.

              - `type: "edit"`

              - `enabled: boolean`

              - `name: "edit"`

              - `permission_policy: BetaManagedAgentsAlwaysAllowPolicy or BetaManagedAgentsAlwaysAskPolicy or BetaManagedAgentsAutoPolicy`

                Permission policy for tool execution.

                - `BetaManagedAgentsAlwaysAllowPolicy object`

                  Tool calls are automatically approved without user confirmation.

                - `BetaManagedAgentsAlwaysAskPolicy object`

                  Tool calls require user confirmation before execution.

                - `BetaManagedAgentsAutoPolicy object`

                  The server decides each tool call individually: it judges, from the tool, its input, and the session content so far, whether the call is safe to execute or high-risk, and evaluates it to allow when judged safe and to deny when judged high-risk. A call the server cannot reach a judgement on evaluates to ask, or for some causes to deny, for example when the organization is out of credits or has reached a spend limit.

            - `BetaManagedAgentsReadToolConfig object`

              Configuration for the read tool.

              - `type: "read"`

              - `enabled: boolean`

              - `name: "read"`

              - `permission_policy: BetaManagedAgentsAlwaysAllowPolicy or BetaManagedAgentsAlwaysAskPolicy or BetaManagedAgentsAutoPolicy`

                Permission policy for tool execution.

                - `BetaManagedAgentsAlwaysAllowPolicy object`

                  Tool calls are automatically approved without user confirmation.

                - `BetaManagedAgentsAlwaysAskPolicy object`

                  Tool calls require user confirmation before execution.

                - `BetaManagedAgentsAutoPolicy object`

                  The server decides each tool call individually: it judges, from the tool, its input, and the session content so far, whether the call is safe to execute or high-risk, and evaluates it to allow when judged safe and to deny when judged high-risk. A call the server cannot reach a judgement on evaluates to ask, or for some causes to deny, for example when the organization is out of credits or has reached a spend limit.

            - `BetaManagedAgentsWriteToolConfig object`

              Configuration for the write tool.

              - `type: "write"`

              - `enabled: boolean`

              - `name: "write"`

              - `permission_policy: BetaManagedAgentsAlwaysAllowPolicy or BetaManagedAgentsAlwaysAskPolicy or BetaManagedAgentsAutoPolicy`

                Permission policy for tool execution.

                - `BetaManagedAgentsAlwaysAllowPolicy object`

                  Tool calls are automatically approved without user confirmation.

                - `BetaManagedAgentsAlwaysAskPolicy object`

                  Tool calls require user confirmation before execution.

                - `BetaManagedAgentsAutoPolicy object`

                  The server decides each tool call individually: it judges, from the tool, its input, and the session content so far, whether the call is safe to execute or high-risk, and evaluates it to allow when judged safe and to deny when judged high-risk. A call the server cannot reach a judgement on evaluates to ask, or for some causes to deny, for example when the organization is out of credits or has reached a spend limit.

            - `BetaManagedAgentsGlobToolConfig object`

              Configuration for the glob tool.

              - `type: "glob"`

              - `enabled: boolean`

              - `name: "glob"`

              - `permission_policy: BetaManagedAgentsAlwaysAllowPolicy or BetaManagedAgentsAlwaysAskPolicy or BetaManagedAgentsAutoPolicy`

                Permission policy for tool execution.

                - `BetaManagedAgentsAlwaysAllowPolicy object`

                  Tool calls are automatically approved without user confirmation.

                - `BetaManagedAgentsAlwaysAskPolicy object`

                  Tool calls require user confirmation before execution.

                - `BetaManagedAgentsAutoPolicy object`

                  The server decides each tool call individually: it judges, from the tool, its input, and the session content so far, whether the call is safe to execute or high-risk, and evaluates it to allow when judged safe and to deny when judged high-risk. A call the server cannot reach a judgement on evaluates to ask, or for some causes to deny, for example when the organization is out of credits or has reached a spend limit.

            - `BetaManagedAgentsGrepToolConfig object`

              Configuration for the grep tool.

              - `type: "grep"`

              - `enabled: boolean`

              - `name: "grep"`

              - `permission_policy: BetaManagedAgentsAlwaysAllowPolicy or BetaManagedAgentsAlwaysAskPolicy or BetaManagedAgentsAutoPolicy`

                Permission policy for tool execution.

                - `BetaManagedAgentsAlwaysAllowPolicy object`

                  Tool calls are automatically approved without user confirmation.

                - `BetaManagedAgentsAlwaysAskPolicy object`

                  Tool calls require user confirmation before execution.

                - `BetaManagedAgentsAutoPolicy object`

                  The server decides each tool call individually: it judges, from the tool, its input, and the session content so far, whether the call is safe to execute or high-risk, and evaluates it to allow when judged safe and to deny when judged high-risk. A call the server cannot reach a judgement on evaluates to ask, or for some causes to deny, for example when the organization is out of credits or has reached a spend limit.

            - `BetaManagedAgentsWebFetchToolConfig object`

              Configuration for the web_fetch tool.

              - `type: "web_fetch"`

              - `enabled: boolean`

              - `name: "web_fetch"`

              - `permission_policy: BetaManagedAgentsAlwaysAllowPolicy or BetaManagedAgentsAlwaysAskPolicy or BetaManagedAgentsAutoPolicy`

                Permission policy for tool execution.

                - `BetaManagedAgentsAlwaysAllowPolicy object`

                  Tool calls are automatically approved without user confirmation.

                - `BetaManagedAgentsAlwaysAskPolicy object`

                  Tool calls require user confirmation before execution.

                - `BetaManagedAgentsAutoPolicy object`

                  The server decides each tool call individually: it judges, from the tool, its input, and the session content so far, whether the call is safe to execute or high-risk, and evaluates it to allow when judged safe and to deny when judged high-risk. A call the server cannot reach a judgement on evaluates to ask, or for some causes to deny, for example when the organization is out of credits or has reached a spend limit.

              - `url_sources: BetaManagedAgentsWebFetchURLSources or null`

                Which sources contribute URLs the tool may fetch, always in the object form. Null when not set, which allows every source.

                - `client_tool_results: BetaManagedAgentsWebFetchURLSourceToolFilter or null`

                  Which custom tools' results contribute URLs that may be fetched. Null when not set, which allows every custom tool's results.

                  - `BetaManagedAgentsWebFetchURLSourceAll object`

                    Every URL from this source may be fetched. This is the default.

                    - `type: "all"`

                  - `BetaManagedAgentsWebFetchURLSourceNone object`

                    This source contributes no URLs that may be fetched.

                    - `type: "none"`

                  - `BetaManagedAgentsWebFetchURLSourceOnly object`

                    Only the named tools' results contribute URLs that may be fetched.

                    - `type: "only"`

                    - `tools: array of BetaManagedAgentsWebFetchURLSourceToolReference`

                      The tools whose results contribute. Between 1 and 128 entries, each with a different name. An empty list is rejected; use "none" to allow no tool's results.

                      - `type: "tool_reference"`

                        Must be "tool_reference".

                      - `name: string`

                        Name of the tool. Compared exactly, so upper and lower case letters are different.

                        minLength: 1, maxLength: 128

                  - `BetaManagedAgentsWebFetchURLSourceExcept object`

                    Every tool's results contribute URLs that may be fetched, except the named tools' results.

                    - `type: "except"`

                    - `tools: array of BetaManagedAgentsWebFetchURLSourceToolReference`

                      The tools whose results do not contribute. Between 1 and 128 entries, each with a different name. An empty list is rejected; use "all" to leave out no tool's results.

                      - `type: "tool_reference"`

                        Must be "tool_reference".

                      - `name: string`

                        Name of the tool. Compared exactly, so upper and lower case letters are different.

                        minLength: 1, maxLength: 128

                - `server_tool_results: BetaManagedAgentsWebFetchURLSourceToolFilter or null`

                  Which of the web_search and web_fetch tools' results contribute URLs that may be fetched. Null when not set, which allows both.

                - `user_input: BetaManagedAgentsWebFetchURLSourceUserInput or null`

                  Whether URLs in the text of user messages may be fetched. Null when not set, which allows them.

                  - `BetaManagedAgentsWebFetchURLSourceAll object`

                    Every URL from this source may be fetched. This is the default.

                  - `BetaManagedAgentsWebFetchURLSourceNone object`

                    This source contributes no URLs that may be fetched.

              - `allowed_domains: optional array of string`

              - `blocked_domains: optional array of string`

              - `max_content_tokens: optional number or null`

                format: int32

            - `BetaManagedAgentsWebSearchToolConfig object`

              Configuration for the web_search tool.

              - `type: "web_search"`

              - `enabled: boolean`

              - `name: "web_search"`

              - `permission_policy: BetaManagedAgentsAlwaysAllowPolicy or BetaManagedAgentsAlwaysAskPolicy or BetaManagedAgentsAutoPolicy`

                Permission policy for tool execution.

                - `BetaManagedAgentsAlwaysAllowPolicy object`

                  Tool calls are automatically approved without user confirmation.

                - `BetaManagedAgentsAlwaysAskPolicy object`

                  Tool calls require user confirmation before execution.

                - `BetaManagedAgentsAutoPolicy object`

                  The server decides each tool call individually: it judges, from the tool, its input, and the session content so far, whether the call is safe to execute or high-risk, and evaluates it to allow when judged safe and to deny when judged high-risk. A call the server cannot reach a judgement on evaluates to ask, or for some causes to deny, for example when the organization is out of credits or has reached a spend limit.

              - `allowed_domains: optional array of string`

              - `blocked_domains: optional array of string`

              - `user_location: optional BetaManagedAgentsUserLocation or null`

                Approximate user location for search result localization.

                - `type: "approximate"`

                  Location precision. Only "approximate" is supported.

                - `city: optional string or null`

                  City name.

                  minLength: 1, maxLength: 255

                - `country: optional string or null`

                  Two-letter ISO 3166-1 country code, uppercase.

                  pattern: ^[A-Z]{2}$

                - `region: optional string or null`

                  Region or state name.

                  minLength: 1, maxLength: 255

                - `timezone: optional string or null`

                  IANA timezone identifier, e.g. "America/Los_Angeles".

                  minLength: 1, maxLength: 255

          - `default_config: BetaManagedAgentsAgentToolsetDefaultConfig`

            Resolved default configuration for agent tools.

            - `enabled: boolean`

            - `permission_policy: BetaManagedAgentsAlwaysAllowPolicy or BetaManagedAgentsAlwaysAskPolicy or BetaManagedAgentsAutoPolicy`

              Permission policy for tool execution.

              - `BetaManagedAgentsAlwaysAllowPolicy object`

                Tool calls are automatically approved without user confirmation.

              - `BetaManagedAgentsAlwaysAskPolicy object`

                Tool calls require user confirmation before execution.

              - `BetaManagedAgentsAutoPolicy object`

                The server decides each tool call individually: it judges, from the tool, its input, and the session content so far, whether the call is safe to execute or high-risk, and evaluates it to allow when judged safe and to deny when judged high-risk. A call the server cannot reach a judgement on evaluates to ask, or for some causes to deny, for example when the organization is out of credits or has reached a spend limit.

        - `BetaManagedAgentsMCPToolset object`

          - `type: "mcp_toolset"`

          - `configs: array of BetaManagedAgentsMCPToolConfig`

            - `enabled: boolean`

            - `name: string`

            - `permission_policy: BetaManagedAgentsAlwaysAllowPolicy or BetaManagedAgentsAlwaysAskPolicy or BetaManagedAgentsAutoPolicy`

              Permission policy for tool execution.

              - `BetaManagedAgentsAlwaysAllowPolicy object`

                Tool calls are automatically approved without user confirmation.

              - `BetaManagedAgentsAlwaysAskPolicy object`

                Tool calls require user confirmation before execution.

              - `BetaManagedAgentsAutoPolicy object`

                The server decides each tool call individually: it judges, from the tool, its input, and the session content so far, whether the call is safe to execute or high-risk, and evaluates it to allow when judged safe and to deny when judged high-risk. A call the server cannot reach a judgement on evaluates to ask, or for some causes to deny, for example when the organization is out of credits or has reached a spend limit.

          - `default_config: BetaManagedAgentsMCPToolsetDefaultConfig`

            Resolved default configuration for all tools from an MCP server.

            - `enabled: boolean`

            - `permission_policy: BetaManagedAgentsAlwaysAllowPolicy or BetaManagedAgentsAlwaysAskPolicy or BetaManagedAgentsAutoPolicy`

              Permission policy for tool execution.

              - `BetaManagedAgentsAlwaysAllowPolicy object`

                Tool calls are automatically approved without user confirmation.

              - `BetaManagedAgentsAlwaysAskPolicy object`

                Tool calls require user confirmation before execution.

              - `BetaManagedAgentsAutoPolicy object`

                The server decides each tool call individually: it judges, from the tool, its input, and the session content so far, whether the call is safe to execute or high-risk, and evaluates it to allow when judged safe and to deny when judged high-risk. A call the server cannot reach a judgement on evaluates to ask, or for some causes to deny, for example when the organization is out of credits or has reached a spend limit.

          - `mcp_server_name: string`

        - `BetaManagedAgentsCustomTool object`

          A custom tool as returned in API responses.

          - `type: "custom"`

          - `description: string`

          - `input_schema: BetaManagedAgentsCustomToolInputSchema`

            JSON Schema for custom tool input parameters.

            - `type: "object"`

            - `properties: optional map[unknown] or null`

            - `required: optional array of string or null`

          - `name: string`

          - `permission_policy: optional BetaManagedAgentsAlwaysAllowPolicy or BetaManagedAgentsAlwaysAskPolicy or BetaManagedAgentsAutoPolicy`

            Permission policy for this tool. Can be absent when none was set, which means always_allow.

            - `BetaManagedAgentsAlwaysAllowPolicy object`

              Tool calls are automatically approved without user confirmation.

            - `BetaManagedAgentsAlwaysAskPolicy object`

              Tool calls require user confirmation before execution.

            - `BetaManagedAgentsAutoPolicy object`

              The server decides each tool call individually: it judges, from the tool, its input, and the session content so far, whether the call is safe to execute or high-risk, and evaluates it to allow when judged safe and to deny when judged high-risk. A call the server cannot reach a judgement on evaluates to ask, or for some causes to deny, for example when the organization is out of credits or has reached a spend limit.

      - `version: number`

        format: int32

    - `BetaManagedAgentsAdvisor object`

      Platform advisor roster entry: a model the session's primary thread may consult mid-turn.

      - `type: "advisor"`

      - `model: string`

        The advisor model id.

    - `BetaManagedAgentsInlineAgent object`

      An agent that has no Agent resource, and so no `id` or `version`. It is defined inline, in a workflow run's plan or when a session thread is spawned, and is not saved.

      - `type: "inline"`

      - `description: string or null`

      - `execution_identity: BetaManagedAgentsExecutionIdentity`

        The session's execution principal.

      - `mcp_servers: array of BetaManagedAgentsMCPServerURLDefinition`

        - `type: "url"`

        - `name: string`

        - `url: string`

      - `model: BetaManagedAgentsModelConfig`

        Model identifier and configuration.

      - `name: string`

        The name that the agent's definition gave, or one that the server assigned.

      - `skills: array of BetaManagedAgentsAnthropicSkill or BetaManagedAgentsCustomSkill`

        - `BetaManagedAgentsAnthropicSkill object`

          A resolved Anthropic-managed skill.

        - `BetaManagedAgentsCustomSkill object`

          A resolved user-created custom skill.

      - `system: string or null`

      - `tools: array of BetaManagedAgentsAgentToolset20260401 or BetaManagedAgentsMCPToolset or BetaManagedAgentsCustomTool`

        - `BetaManagedAgentsAgentToolset20260401 object`

        - `BetaManagedAgentsMCPToolset object`

        - `BetaManagedAgentsCustomTool object`

          A custom tool as returned in API responses.

  - `archived_at: string or null`

    When the thread was archived. Null if not archived.

    format: date-time

  - `created_at: string`

    When the thread was created.

    format: date-time

  - `parent_thread_id: string or null`

    Parent thread that spawned this thread. Null for the primary thread.

  - `session_id: string`

    The session this thread belongs to.

  - `stats: BetaManagedAgentsSessionThreadStats or null`

    Timing statistics for this thread. Null until the thread's first status transition.

    - `active_seconds: optional number`

      Cumulative time in seconds the thread spent actively running. Excludes idle time.

      format: double

    - `duration_seconds: optional number`

      Elapsed time since thread creation in seconds. For archived threads, frozen at the final update.

      format: double

    - `startup_seconds: optional number`

      Time in seconds for the thread to begin running. Zero for child threads, which start immediately.

      format: double

  - `status: BetaManagedAgentsSessionThreadStatus`

    Current execution status of the thread.

    - `"running"`

    - `"idle"`

    - `"rescheduling"`

    - `"terminated"`

  - `updated_at: string`

    When the thread was last updated.

    format: date-time

  - `usage: BetaManagedAgentsSessionThreadUsage or null`

    Cumulative token usage for this thread. Null until the thread's first idle transition.

    - `active_seconds: optional number`

      Cumulative time in seconds this thread spent in running status. Equal to `stats.active_seconds`; surfaced here so a thread's usage carries every quantity its cost is priced on.

      format: double

    - `cache_creation: optional BetaManagedAgentsCacheCreationUsage`

      Tokens used to create prompt cache entries, broken down by cache TTL.

      - `ephemeral_1h_input_tokens: optional number`

        Tokens used to create 1-hour ephemeral cache entries.

        format: int64

      - `ephemeral_5m_input_tokens: optional number`

        Tokens used to create 5-minute ephemeral cache entries.

        format: int64

    - `cache_read_input_tokens: optional number`

      Total tokens read from prompt cache.

      format: int64

    - `input_tokens: optional number`

      Total input tokens consumed across all turns.

      format: int64

    - `list_cost: optional BetaMonetaryAmount or null`

      Cumulative list cost of this thread across all turns, priced at public list rates. Absent until cost tracking is available for the thread. Each figure is rounded to the nearest cent independently and the session's aggregate `usage.list_cost` additionally includes session runtime, so per-thread costs do not sum exactly to the session figure; the session figure is authoritative and is what a budget is enforced against.

      - `amount: string`

        Amount in minor units of the currency, as an integer decimal string with no leading zeros: "2500" is $25.00 and "50" is fifty cents. A string rather than a number so no float rounding is ever applied.

        maxLength: 19, pattern: ^(0|[1-9]\d*)$

      - `currency: BetaCurrency`

        Uppercase ISO-4217 currency code. `USD` is the only currency currently supported; the accepted set is closed and grows only when a new currency is priced.

    - `output_tokens: optional number`

      Total output tokens generated across all turns.

      format: int64

    - `server_tool_use: optional BetaManagedAgentsServerToolUsage or null`

      Cumulative server-executed tool usage across all turns of this thread. Absent until server-tool tracking is available for the thread.

      - `web_fetch_requests: optional number`

        Number of server-executed web fetch requests.

        format: int32

      - `web_search_requests: optional number`

        Number of server-executed web search requests.

        format: int32

  - `workflow_run_id: string or null`

    Identifier of the workflow run that created the thread, or `null` for any other thread.

### Beta Managed Agents Session Thread Stats

- `BetaManagedAgentsSessionThreadStats object`

  Timing statistics for a session thread.

  - `active_seconds: optional number`

    Cumulative time in seconds the thread spent actively running. Excludes idle time.

    format: double

  - `duration_seconds: optional number`

    Elapsed time since thread creation in seconds. For archived threads, frozen at the final update.

    format: double

  - `startup_seconds: optional number`

    Time in seconds for the thread to begin running. Zero for child threads, which start immediately.

    format: double

### Beta Managed Agents Session Thread Status

- `BetaManagedAgentsSessionThreadStatus = "running" or "idle" or "rescheduling" or "terminated"`

  - `"running"`

  - `"idle"`

  - `"rescheduling"`

  - `"terminated"`

### Beta Managed Agents Session Thread Usage

- `BetaManagedAgentsSessionThreadUsage object`

  Cumulative token usage for a session thread across all turns.

  - `active_seconds: optional number`

    Cumulative time in seconds this thread spent in running status. Equal to `stats.active_seconds`; surfaced here so a thread's usage carries every quantity its cost is priced on.

    format: double

  - `cache_creation: optional BetaManagedAgentsCacheCreationUsage`

    Tokens used to create prompt cache entries, broken down by cache TTL.

    - `ephemeral_1h_input_tokens: optional number`

      Tokens used to create 1-hour ephemeral cache entries.

      format: int64

    - `ephemeral_5m_input_tokens: optional number`

      Tokens used to create 5-minute ephemeral cache entries.

      format: int64

  - `cache_read_input_tokens: optional number`

    Total tokens read from prompt cache.

    format: int64

  - `input_tokens: optional number`

    Total input tokens consumed across all turns.

    format: int64

  - `list_cost: optional BetaMonetaryAmount or null`

    Cumulative list cost of this thread across all turns, priced at public list rates. Absent until cost tracking is available for the thread. Each figure is rounded to the nearest cent independently and the session's aggregate `usage.list_cost` additionally includes session runtime, so per-thread costs do not sum exactly to the session figure; the session figure is authoritative and is what a budget is enforced against.

    - `amount: string`

      Amount in minor units of the currency, as an integer decimal string with no leading zeros: "2500" is $25.00 and "50" is fifty cents. A string rather than a number so no float rounding is ever applied.

      maxLength: 19, pattern: ^(0|[1-9]\d*)$

    - `currency: BetaCurrency`

      Uppercase ISO-4217 currency code. `USD` is the only currency currently supported; the accepted set is closed and grows only when a new currency is priced.

  - `output_tokens: optional number`

    Total output tokens generated across all turns.

    format: int64

  - `server_tool_use: optional BetaManagedAgentsServerToolUsage or null`

    Cumulative server-executed tool usage across all turns of this thread. Absent until server-tool tracking is available for the thread.

    - `web_fetch_requests: optional number`

      Number of server-executed web fetch requests.

      format: int32

    - `web_search_requests: optional number`

      Number of server-executed web search requests.

      format: int32

### Beta Managed Agents Stream Session Thread Events

- `BetaManagedAgentsStreamSessionThreadEvents = BetaManagedAgentsUserMessageEvent or BetaManagedAgentsUserInterruptEvent or BetaManagedAgentsUserToolConfirmationEvent or 41 more`

  Server-sent event in a single thread's stream.

  - `BetaManagedAgentsUserMessageEvent object`

    A user message event in the session conversation.

    - `type: "user.message"`

    - `id: string`

      Unique identifier for this event.

    - `content: array of BetaManagedAgentsTextBlock or BetaManagedAgentsImageBlock or BetaManagedAgentsDocumentBlock or BetaManagedAgentsRedactedBlock`

      Array of content blocks comprising the user message.

      - `BetaManagedAgentsTextBlock object`

        Regular text content.

        - `type: "text"`

        - `text: string`

          The text content.

          minLength: 1

      - `BetaManagedAgentsImageBlock object`

        Image content specified directly as base64 data or as a reference via a URL.

        - `type: "image"`

        - `source: BetaManagedAgentsBase64ImageSource or BetaManagedAgentsURLImageSource or BetaManagedAgentsFileImageSource`

          The source of the image data.

          - `BetaManagedAgentsBase64ImageSource object`

            Base64-encoded image data.

            - `type: "base64"`

            - `data: string`

              Base64-encoded image data.

              minLength: 1

            - `media_type: string`

              MIME type of the image (e.g., "image/png", "image/jpeg", "image/gif", "image/webp").

              minLength: 1

          - `BetaManagedAgentsURLImageSource object`

            Image referenced by URL.

            - `type: "url"`

            - `url: string`

              URL of the image to fetch.

              minLength: 1

          - `BetaManagedAgentsFileImageSource object`

            Image referenced by file ID.

            - `type: "file"`

            - `file_id: string`

              ID of a previously uploaded file.

              minLength: 1

      - `BetaManagedAgentsDocumentBlock object`

        Document content, either specified directly as base64 data, as text, or as a reference via a URL.

        - `type: "document"`

        - `source: BetaManagedAgentsBase64DocumentSource or BetaManagedAgentsPlainTextDocumentSource or BetaManagedAgentsURLDocumentSource or BetaManagedAgentsFileDocumentSource`

          The source of the document data.

          - `BetaManagedAgentsBase64DocumentSource object`

            Base64-encoded document data.

            - `type: "base64"`

            - `data: string`

              Base64-encoded document data.

              minLength: 1

            - `media_type: string`

              MIME type of the document (e.g., "application/pdf").

              minLength: 1

          - `BetaManagedAgentsPlainTextDocumentSource object`

            Plain text document content.

            - `type: "text"`

            - `data: string`

              The plain text content.

              minLength: 1

            - `media_type: "text/plain"`

              MIME type of the text content. Must be "text/plain".

          - `BetaManagedAgentsURLDocumentSource object`

            Document referenced by URL.

            - `type: "url"`

            - `url: string`

              URL of the document to fetch.

              minLength: 1

          - `BetaManagedAgentsFileDocumentSource object`

            Document referenced by file ID.

            - `type: "file"`

            - `file_id: string`

              ID of a previously uploaded file.

              minLength: 1

        - `context: optional string or null`

          Additional context about the document for the model.

        - `title: optional string or null`

          The title of the document.

      - `BetaManagedAgentsRedactedBlock object`

        Placeholder for content withheld by Anthropic model policy.

        - `type: "redacted"`

    - `processed_at: optional string or null`

      Timestamp when the agent finished processing this message.

      format: date-time

  - `BetaManagedAgentsUserInterruptEvent object`

    An interrupt event that pauses agent execution and returns control to the user.

    - `type: "user.interrupt"`

    - `id: string`

      Unique identifier for this event.

    - `processed_at: optional string or null`

      Timestamp when the interrupt was processed.

      format: date-time

    - `session_thread_id: optional string or null`

      If absent, interrupts every non-archived thread in a multiagent session (or the primary alone in a single-agent session). If present, interrupts only the named thread.

  - `BetaManagedAgentsUserToolConfirmationEvent object`

    A tool confirmation event that approves or denies a pending tool execution.

    - `type: "user.tool_confirmation"`

    - `id: string`

      Unique identifier for this event.

    - `result: "allow" or "deny"`

      The confirmation result: 'allow' or 'deny'.

      - `"allow"`

      - `"deny"`

    - `tool_use_id: string`

      The id of the `agent.tool_use`, `agent.mcp_tool_use` or `agent.custom_tool_use` event this confirmation answers. That event has `evaluated_permission` `ask`. A `session.status_idle` [event's](https://platform.claude.com/docs/en/api/beta/sessions/events/list?sdk=http#beta_managed_agents_session_requires_action.event_ids) `stop_reason.event_ids` field can also list the id, but that event can come much later, or never.

    - `deny_message: optional string or null`

      Optional message providing context for a 'deny' decision. Only allowed when result is 'deny'.

      maxLength: 10000

    - `processed_at: optional string or null`

      Timestamp when the confirmation was processed.

      format: date-time

    - `session_thread_id: optional string or null`

      Set by the server to the subagent thread this confirmation was routed to. Omitted when it was routed to the primary thread.

  - `BetaManagedAgentsUserCustomToolResultEvent object`

    Event sent by the client providing the result of a custom tool execution.

    - `type: "user.custom_tool_result"`

    - `id: string`

      Unique identifier for this event.

    - `custom_tool_use_id: string`

      The id of the `agent.custom_tool_use` event this result corresponds to. A `session.status_idle` [event's](https://platform.claude.com/docs/en/api/beta/sessions/events/list?sdk=http#beta_managed_agents_session_requires_action.event_ids) `stop_reason.event_ids` field can also list the id, but that event can come much later, or never.

    - `content: optional array of BetaManagedAgentsTextBlock or BetaManagedAgentsImageBlock or BetaManagedAgentsDocumentBlock or BetaManagedAgentsSearchResultBlock`

      The result content returned by the tool.

      - `BetaManagedAgentsTextBlock object`

        Regular text content.

      - `BetaManagedAgentsImageBlock object`

        Image content specified directly as base64 data or as a reference via a URL.

      - `BetaManagedAgentsDocumentBlock object`

        Document content, either specified directly as base64 data, as text, or as a reference via a URL.

      - `BetaManagedAgentsSearchResultBlock object`

        A block containing a web search result.

        - `type: "search_result"`

        - `citations: BetaManagedAgentsSearchResultCitations`

          Citation settings for this search result.

          - `enabled: boolean`

            Whether citations are enabled for this search result.

        - `content: array of BetaManagedAgentsSearchResultContent`

          Array of text content blocks from the search result.

          - `type: "text"`

          - `text: string`

            The text content.

            minLength: 1

        - `source: string`

          The URL source of the search result.

          minLength: 1

        - `title: string`

          The title of the search result.

          minLength: 1

    - `is_error: optional boolean or null`

      Whether the tool execution resulted in an error.

    - `processed_at: optional string or null`

      Timestamp when this result was processed.

      format: date-time

    - `session_thread_id: optional string or null`

      Set by the server to the subagent thread this result was routed to. Omitted when it was routed to the primary thread.

  - `BetaManagedAgentsAgentCustomToolUseEvent object`

    Event emitted when the agent calls a custom tool. When `evaluated_permission` is present, act on it as soon as this event arrives, without waiting for `session.status_idle`: on `allow`, run the tool and send `user.custom_tool_result`; on `ask`, send `user.tool_confirmation`; on `deny`, do not run the tool. The session stays `running` while it has other work to do, so an idle event for this call can come much later, or never. When `evaluated_permission` is absent, no decision is shown and the server may have refused the call: run it only once a `session.status_idle` lists its id in `stop_reason.event_ids`, even if that takes a long time or never happens. In either case, the server can close a call before the client answers it, for example at an interrupt: a result for this event's id that the client did not send then appears on the thread that made the call. The call is then over: do not start the tool, stop it if it is running, and send nothing more for this id.

    - `type: "agent.custom_tool_use"`

    - `id: string`

      Unique identifier for this event.

    - `input: map[unknown]`

      Input parameters for the tool call.

    - `name: string`

      Name of the custom tool being called.

    - `processed_at: string`

      Timestamp when this tool use was processed.

      format: date-time

    - `evaluated_permission: optional BetaManagedAgentsAgentEvaluatedPermission`

      The server's permission decision for this call. allow: the call waits for the client to run the tool and send `user.custom_tool_result`. ask: the call waits for a `user.tool_confirmation` naming this event's id; if the client allows the call, it then runs the tool and sends `user.custom_tool_result` for the same id, and no new `agent.custom_tool_use` event comes for it. deny: the call is not for the client to run; the server closes it with an error result itself, and any result the client sends for this id has no effect. Can be absent, for example on events recorded before custom tools carried a permission policy. An absent value is not a decision, and the server may have refused the call: run such a call only once a `session.status_idle` lists its id in `stop_reason.event_ids`. If `evaluated_permission` is present, do not wait for an idle event.

      - `"allow"`

      - `"ask"`

      - `"deny"`

    - `evaluation: optional BetaManagedAgentsAgentToolEvaluation`

      Which resolved permission_policy produced evaluated_permission: always_allow, always_ask, or auto (with the server's per-invocation judgement). Absent when evaluated_permission is absent, and when the server refused the call before any policy applied (for example, the tool was removed from the session); such a refusal has evaluated_permission deny.

      - `BetaManagedAgentsAgentToolEvaluationAlwaysAllow object`

        The resolved permission_policy was always_allow; accompanies evaluated_permission "allow".

        - `type: "always_allow"`

      - `BetaManagedAgentsAgentToolEvaluationAlwaysAsk object`

        The resolved permission_policy was always_ask; accompanies evaluated_permission "ask".

        - `type: "always_ask"`

      - `BetaManagedAgentsAgentToolEvaluationAuto object`

        The resolved permission_policy was auto: the server judged this invocation individually.

        - `type: "auto"`

        - `evaluated_permission: BetaManagedAgentsAgentAutoEvaluatedPermission`

          The server's judgement for this invocation.

          - `BetaManagedAgentsAgentAutoEvaluatedPermissionAllow object`

            The server judged the invocation safe to execute without client approval.

            - `type: "allow"`

          - `BetaManagedAgentsAgentAutoEvaluatedPermissionAsk object`

            The server reached no judgement; the invocation is held for client approval.

            - `type: "ask"`

            - `reason_code: string`

              The judgement's grounds in registry-bound terms, for client branching and audit rather than end-user display. Open registry; currently "indeterminate" (no judgement was reached). Clients must tolerate values outside this set.

              maxLength: 64

          - `BetaManagedAgentsAgentAutoEvaluatedPermissionDeny object`

            The server judged the invocation high-risk, or reached no judgement and did not hold it for client approval (for example, because the organization is out of credits or has reached a spend limit): it is not executed, and an error tool result is appended in its place.

            - `type: "deny"`

            - `reason_code: string`

              The judgement's grounds in registry-bound terms. Open registry; currently "high_risk" (judged high-risk; the call does not run) and "indeterminate" (no judgement was reached; the call does not run). Clients must tolerate values outside this set.

              maxLength: 64

    - `session_thread_id: optional string or null`

      When set, this event was cross-posted from a subagent's thread to surface its custom tool use on the primary thread's stream. Empty on the thread's own events. Informational only: the server routes the matching `user.custom_tool_result` by `custom_tool_use_id`, so clients do not send it back.

  - `BetaManagedAgentsAgentMessageEvent object`

    An agent response event in the session conversation.

    - `type: "agent.message"`

    - `id: string`

      Unique identifier for this event.

    - `content: array of BetaManagedAgentsTextBlock or BetaManagedAgentsRedactedBlock`

      Array of text blocks comprising the agent response.

      - `BetaManagedAgentsTextBlock object`

        Regular text content.

      - `BetaManagedAgentsRedactedBlock object`

        Placeholder for content withheld by Anthropic model policy.

    - `processed_at: string`

      Timestamp when this response was generated.

      format: date-time

  - `BetaManagedAgentsAgentThinkingEvent object`

    Indicates the agent is making forward progress via extended thinking. A progress signal, not a content carrier.

    - `type: "agent.thinking"`

    - `id: string`

      Unique identifier for this event.

    - `processed_at: string`

      Timestamp when this thinking was produced.

      format: date-time

  - `BetaManagedAgentsAgentMCPToolUseEvent object`

    Event emitted when the agent invokes a tool provided by an MCP server.

    - `type: "agent.mcp_tool_use"`

    - `id: string`

      Unique identifier for this event.

    - `input: map[unknown]`

      Input parameters for the tool call.

    - `mcp_server_name: string`

      Name of the MCP server providing the tool.

    - `name: string`

      Name of the MCP tool being used.

    - `processed_at: string`

      Timestamp when this event was processed.

      format: date-time

    - `evaluated_permission: optional BetaManagedAgentsAgentEvaluatedPermission`

      The evaluated permission policy for this tool invocation.

    - `evaluation: optional BetaManagedAgentsAgentToolEvaluation`

      Which resolved permission_policy produced evaluated_permission: always_allow, always_ask, or auto (with the server's per-invocation judgement). Absent only when the server refused the call before any policy applied (for example, the named tool is not enabled in the session); such a refusal has evaluated_permission deny. An event recorded before this field existed reads as the arm its evaluated_permission implies (always_allow for allow, always_ask for ask).

    - `session_thread_id: optional string or null`

      When set, this event was cross-posted from a subagent's thread to surface its permission request on the primary thread's stream. Empty on the thread's own events. Informational only: the server routes the matching `user.tool_confirmation` by `tool_use_id`, so clients do not send it back.

  - `BetaManagedAgentsAgentMCPToolResultEvent object`

    Event representing the result of an MCP tool execution.

    - `type: "agent.mcp_tool_result"`

    - `id: string`

      Unique identifier for this event.

    - `mcp_tool_use_id: string`

      The id of the `agent.mcp_tool_use` event this result corresponds to.

    - `processed_at: string`

      Timestamp when this event was processed.

      format: date-time

    - `content: optional array of BetaManagedAgentsTextBlock or BetaManagedAgentsImageBlock or BetaManagedAgentsDocumentBlock or BetaManagedAgentsSearchResultBlock`

      The result content returned by the tool.

      - `BetaManagedAgentsTextBlock object`

        Regular text content.

      - `BetaManagedAgentsImageBlock object`

        Image content specified directly as base64 data or as a reference via a URL.

      - `BetaManagedAgentsDocumentBlock object`

        Document content, either specified directly as base64 data, as text, or as a reference via a URL.

      - `BetaManagedAgentsSearchResultBlock object`

        A block containing a web search result.

    - `is_error: optional boolean or null`

      Whether the tool execution resulted in an error.

  - `BetaManagedAgentsAgentToolUseEvent object`

    Event emitted when the agent invokes a built-in agent tool.

    - `type: "agent.tool_use"`

    - `id: string`

      Unique identifier for this event.

    - `input: map[unknown]`

      Input parameters for the tool call.

    - `name: string`

      Name of the agent tool being used.

    - `processed_at: string`

      Timestamp when this event was processed.

      format: date-time

    - `evaluated_permission: optional BetaManagedAgentsAgentEvaluatedPermission`

      The evaluated permission policy for this tool invocation.

    - `evaluation: optional BetaManagedAgentsAgentToolEvaluation`

      Which resolved permission_policy produced evaluated_permission: always_allow, always_ask, or auto (with the server's per-invocation judgement). Absent only when the server refused the call before any policy applied (for example, the named tool is not enabled in the session); such a refusal has evaluated_permission deny. An event recorded before this field existed reads as the arm its evaluated_permission implies (always_allow for allow, always_ask for ask).

    - `session_thread_id: optional string or null`

      When set, this event was cross-posted from a subagent's thread to surface its permission request on the primary thread's stream. Empty on the thread's own events. Informational only: the server routes the matching `user.tool_confirmation` or `user.tool_result` by `tool_use_id`, so clients do not send it back.

  - `BetaManagedAgentsAgentToolResultEvent object`

    Event representing the result of an agent tool execution.

    - `type: "agent.tool_result"`

    - `id: string`

      Unique identifier for this event.

    - `processed_at: string`

      Timestamp when this event was processed.

      format: date-time

    - `tool_use_id: string`

      The id of the `agent.tool_use` event this result corresponds to.

    - `content: optional array of BetaManagedAgentsTextBlock or BetaManagedAgentsImageBlock or BetaManagedAgentsDocumentBlock or BetaManagedAgentsSearchResultBlock`

      The result content returned by the tool.

      - `BetaManagedAgentsTextBlock object`

        Regular text content.

      - `BetaManagedAgentsImageBlock object`

        Image content specified directly as base64 data or as a reference via a URL.

      - `BetaManagedAgentsDocumentBlock object`

        Document content, either specified directly as base64 data, as text, or as a reference via a URL.

      - `BetaManagedAgentsSearchResultBlock object`

        A block containing a web search result.

    - `is_error: optional boolean or null`

      Whether the tool execution resulted in an error.

  - `BetaManagedAgentsAgentThreadMessageReceivedEvent object`

    Delivery event written to the target thread's input stream when an agent-to-agent message arrives.

    - `type: "agent.thread_message_received"`

    - `id: string`

      Unique identifier for this event.

    - `content: array of BetaManagedAgentsTextBlock or BetaManagedAgentsImageBlock or BetaManagedAgentsDocumentBlock or BetaManagedAgentsRedactedBlock`

      Message content blocks.

      - `BetaManagedAgentsTextBlock object`

        Regular text content.

      - `BetaManagedAgentsImageBlock object`

        Image content specified directly as base64 data or as a reference via a URL.

      - `BetaManagedAgentsDocumentBlock object`

        Document content, either specified directly as base64 data, as text, or as a reference via a URL.

      - `BetaManagedAgentsRedactedBlock object`

        Placeholder for content withheld by Anthropic model policy.

    - `from_session_thread_id: string`

      Public `sthr_` ID of the thread that sent the message.

    - `processed_at: string`

      Timestamp when the message was received.

      format: date-time

    - `from_agent_name: optional string or null`

      Name of the callable agent this message came from. Absent when received from the primary agent.

  - `BetaManagedAgentsAgentThreadMessageSentEvent object`

    Observability event emitted to the sender's output stream when an agent-to-agent message is sent.

    - `type: "agent.thread_message_sent"`

    - `id: string`

      Unique identifier for this event.

    - `content: array of BetaManagedAgentsTextBlock or BetaManagedAgentsImageBlock or BetaManagedAgentsDocumentBlock or BetaManagedAgentsRedactedBlock`

      Message content blocks.

      - `BetaManagedAgentsTextBlock object`

        Regular text content.

      - `BetaManagedAgentsImageBlock object`

        Image content specified directly as base64 data or as a reference via a URL.

      - `BetaManagedAgentsDocumentBlock object`

        Document content, either specified directly as base64 data, as text, or as a reference via a URL.

      - `BetaManagedAgentsRedactedBlock object`

        Placeholder for content withheld by Anthropic model policy.

    - `processed_at: string`

      Timestamp when the message was sent.

      format: date-time

    - `to_session_thread_id: string`

      Public `sthr_` ID of the thread the message was sent to.

    - `to_agent_name: optional string or null`

      Name of the callable agent this message was sent to. Absent when sent to the primary agent.

  - `BetaManagedAgentsAgentThreadContextCompactedEvent object`

    Indicates that context compaction (summarization) occurred during the session.

    - `type: "agent.thread_context_compacted"`

    - `id: string`

      Unique identifier for this event.

    - `processed_at: string`

      Timestamp when compaction was processed.

      format: date-time

  - `BetaManagedAgentsSessionErrorEvent object`

    An error event indicating a problem occurred during session execution.

    - `type: "session.error"`

    - `id: string`

      Unique identifier for this event.

    - `error: BetaManagedAgentsUnknownErrorObject or BetaManagedAgentsModelOverloadedErrorObject or BetaManagedAgentsModelRateLimitedErrorObject or 17 more`

      - `BetaManagedAgentsUnknownErrorObject object`

        An unknown or unexpected error occurred during session execution. A fallback variant; clients that don't recognize a new error code can match on `retry_status` and `message` alone.

        - `type: "unknown_error"`

        - `message: string`

          Human-readable error description.

        - `retry_status: BetaManagedAgentsRetryStatusRetrying or BetaManagedAgentsRetryStatusExhausted or BetaManagedAgentsRetryStatusTerminal`

          What the client should do next.

          - `BetaManagedAgentsRetryStatusRetrying object`

            The server is retrying automatically. Client should wait; the same error type may fire again as retrying, then once as exhausted when the retry budget runs out.

            - `type: "retrying"`

          - `BetaManagedAgentsRetryStatusExhausted object`

            This turn is dead and the session returns to idle. Client may send a new prompt. User messages that the agent has not yet read stay queued for a later turn. If the session has `async_tools` enabled, it can stay `running` with no time limit. The client can send a new prompt before it goes idle, which can end open tool calls. It can also go idle with `requires_action` if a tool call still waits on the client.

            - `type: "exhausted"`

          - `BetaManagedAgentsRetryStatusTerminal object`

            The session encountered a terminal error and will transition to `terminated` state.

            - `type: "terminal"`

      - `BetaManagedAgentsModelOverloadedErrorObject object`

        The model is currently overloaded. Emitted after automatic retries are exhausted.

        - `type: "model_overloaded_error"`

        - `message: string`

          Human-readable error description.

        - `retry_status: BetaManagedAgentsRetryStatusRetrying or BetaManagedAgentsRetryStatusExhausted or BetaManagedAgentsRetryStatusTerminal`

          What the client should do next.

          - `BetaManagedAgentsRetryStatusRetrying object`

            The server is retrying automatically. Client should wait; the same error type may fire again as retrying, then once as exhausted when the retry budget runs out.

          - `BetaManagedAgentsRetryStatusExhausted object`

            This turn is dead and the session returns to idle. Client may send a new prompt. User messages that the agent has not yet read stay queued for a later turn. If the session has `async_tools` enabled, it can stay `running` with no time limit. The client can send a new prompt before it goes idle, which can end open tool calls. It can also go idle with `requires_action` if a tool call still waits on the client.

          - `BetaManagedAgentsRetryStatusTerminal object`

            The session encountered a terminal error and will transition to `terminated` state.

      - `BetaManagedAgentsModelRateLimitedErrorObject object`

        The model request was rate-limited.

        - `type: "model_rate_limited_error"`

        - `message: string`

          Human-readable error description.

        - `retry_status: BetaManagedAgentsRetryStatusRetrying or BetaManagedAgentsRetryStatusExhausted or BetaManagedAgentsRetryStatusTerminal`

          What the client should do next.

          - `BetaManagedAgentsRetryStatusRetrying object`

            The server is retrying automatically. Client should wait; the same error type may fire again as retrying, then once as exhausted when the retry budget runs out.

          - `BetaManagedAgentsRetryStatusExhausted object`

            This turn is dead and the session returns to idle. Client may send a new prompt. User messages that the agent has not yet read stay queued for a later turn. If the session has `async_tools` enabled, it can stay `running` with no time limit. The client can send a new prompt before it goes idle, which can end open tool calls. It can also go idle with `requires_action` if a tool call still waits on the client.

          - `BetaManagedAgentsRetryStatusTerminal object`

            The session encountered a terminal error and will transition to `terminated` state.

      - `BetaManagedAgentsModelRequestFailedErrorObject object`

        A model request failed for a reason other than overload or rate-limiting.

        - `type: "model_request_failed_error"`

        - `message: string`

          Human-readable error description.

        - `retry_status: BetaManagedAgentsRetryStatusRetrying or BetaManagedAgentsRetryStatusExhausted or BetaManagedAgentsRetryStatusTerminal`

          What the client should do next.

          - `BetaManagedAgentsRetryStatusRetrying object`

            The server is retrying automatically. Client should wait; the same error type may fire again as retrying, then once as exhausted when the retry budget runs out.

          - `BetaManagedAgentsRetryStatusExhausted object`

            This turn is dead and the session returns to idle. Client may send a new prompt. User messages that the agent has not yet read stay queued for a later turn. If the session has `async_tools` enabled, it can stay `running` with no time limit. The client can send a new prompt before it goes idle, which can end open tool calls. It can also go idle with `requires_action` if a tool call still waits on the client.

          - `BetaManagedAgentsRetryStatusTerminal object`

            The session encountered a terminal error and will transition to `terminated` state.

      - `BetaManagedAgentsMCPConnectionFailedErrorObject object`

        Failed to connect to an MCP server.

        - `type: "mcp_connection_failed_error"`

        - `mcp_server_name: string`

          Name of the MCP server that failed to connect.

        - `message: string`

          Human-readable error description.

        - `retry_status: BetaManagedAgentsRetryStatusRetrying or BetaManagedAgentsRetryStatusExhausted or BetaManagedAgentsRetryStatusTerminal`

          What the client should do next.

          - `BetaManagedAgentsRetryStatusRetrying object`

            The server is retrying automatically. Client should wait; the same error type may fire again as retrying, then once as exhausted when the retry budget runs out.

          - `BetaManagedAgentsRetryStatusExhausted object`

            This turn is dead and the session returns to idle. Client may send a new prompt. User messages that the agent has not yet read stay queued for a later turn. If the session has `async_tools` enabled, it can stay `running` with no time limit. The client can send a new prompt before it goes idle, which can end open tool calls. It can also go idle with `requires_action` if a tool call still waits on the client.

          - `BetaManagedAgentsRetryStatusTerminal object`

            The session encountered a terminal error and will transition to `terminated` state.

      - `BetaManagedAgentsMCPAuthenticationFailedErrorObject object`

        Authentication to an MCP server failed.

        - `type: "mcp_authentication_failed_error"`

        - `mcp_server_name: string`

          Name of the MCP server that failed authentication.

        - `message: string`

          Human-readable error description.

        - `retry_status: BetaManagedAgentsRetryStatusRetrying or BetaManagedAgentsRetryStatusExhausted or BetaManagedAgentsRetryStatusTerminal`

          What the client should do next.

          - `BetaManagedAgentsRetryStatusRetrying object`

            The server is retrying automatically. Client should wait; the same error type may fire again as retrying, then once as exhausted when the retry budget runs out.

          - `BetaManagedAgentsRetryStatusExhausted object`

            This turn is dead and the session returns to idle. Client may send a new prompt. User messages that the agent has not yet read stay queued for a later turn. If the session has `async_tools` enabled, it can stay `running` with no time limit. The client can send a new prompt before it goes idle, which can end open tool calls. It can also go idle with `requires_action` if a tool call still waits on the client.

          - `BetaManagedAgentsRetryStatusTerminal object`

            The session encountered a terminal error and will transition to `terminated` state.

      - `BetaManagedAgentsBillingErrorObject object`

        The caller's organization or workspace cannot make model requests — out of credits or spend limit reached. Retrying with the same credentials will not succeed; the caller must resolve the billing state.

        - `type: "billing_error"`

        - `message: string`

          Human-readable error description.

        - `retry_status: BetaManagedAgentsRetryStatusRetrying or BetaManagedAgentsRetryStatusExhausted or BetaManagedAgentsRetryStatusTerminal`

          What the client should do next.

          - `BetaManagedAgentsRetryStatusRetrying object`

            The server is retrying automatically. Client should wait; the same error type may fire again as retrying, then once as exhausted when the retry budget runs out.

          - `BetaManagedAgentsRetryStatusExhausted object`

            This turn is dead and the session returns to idle. Client may send a new prompt. User messages that the agent has not yet read stay queued for a later turn. If the session has `async_tools` enabled, it can stay `running` with no time limit. The client can send a new prompt before it goes idle, which can end open tool calls. It can also go idle with `requires_action` if a tool call still waits on the client.

          - `BetaManagedAgentsRetryStatusTerminal object`

            The session encountered a terminal error and will transition to `terminated` state.

      - `BetaManagedAgentsCredentialHostUnreachableErrorObject object`

        An `environment_variable` credential's `auth.networking.allowed_hosts` includes a host the environment's network policy does not permit.

        - `type: "credential_host_unreachable_error"`

        - `credential_id: string`

          ID of the affected credential.

        - `message: string`

          Human-readable error description.

        - `retry_status: BetaManagedAgentsRetryStatusRetrying or BetaManagedAgentsRetryStatusExhausted or BetaManagedAgentsRetryStatusTerminal`

          What the client should do next.

          - `BetaManagedAgentsRetryStatusRetrying object`

            The server is retrying automatically. Client should wait; the same error type may fire again as retrying, then once as exhausted when the retry budget runs out.

          - `BetaManagedAgentsRetryStatusExhausted object`

            This turn is dead and the session returns to idle. Client may send a new prompt. User messages that the agent has not yet read stay queued for a later turn. If the session has `async_tools` enabled, it can stay `running` with no time limit. The client can send a new prompt before it goes idle, which can end open tool calls. It can also go idle with `requires_action` if a tool call still waits on the client.

          - `BetaManagedAgentsRetryStatusTerminal object`

            The session encountered a terminal error and will transition to `terminated` state.

        - `vault_id: string`

          ID of the vault containing the affected credential.

      - `BetaManagedAgentsToolUseLimitReachedErrorObject object`

        The turn stopped at one of two limits on tool use, not because a request failed. One limit is on tool-use rounds (one model response that calls tools, plus running those tools, is one round). The other is on model responses in a row that each request a single tool call and are cut off by the model's output or context limit before the call is complete. None of those calls runs. `message` states the limit that applied. The thread goes idle with `stop_reason: retries_exhausted` (a child thread then terminates); the next `user.message` starts a new turn. If the session has `async_tools` enabled, the thread can stay `running` first. It can also go idle with `requires_action`, without terminating, if a tool call still waits on the client.

        - `type: "tool_use_limit_reached_error"`

        - `message: string`

          Human-readable error description.

        - `retry_status: BetaManagedAgentsRetryStatusRetrying or BetaManagedAgentsRetryStatusExhausted or BetaManagedAgentsRetryStatusTerminal`

          What the client should do next.

          - `BetaManagedAgentsRetryStatusRetrying object`

            The server is retrying automatically. Client should wait; the same error type may fire again as retrying, then once as exhausted when the retry budget runs out.

          - `BetaManagedAgentsRetryStatusExhausted object`

            This turn is dead and the session returns to idle. Client may send a new prompt. User messages that the agent has not yet read stay queued for a later turn. If the session has `async_tools` enabled, it can stay `running` with no time limit. The client can send a new prompt before it goes idle, which can end open tool calls. It can also go idle with `requires_action` if a tool call still waits on the client.

          - `BetaManagedAgentsRetryStatusTerminal object`

            The session encountered a terminal error and will transition to `terminated` state.

      - `BetaManagedAgentsCompactionLimitReachedErrorObject object`

        The turn stopped because the context was compacted the maximum number of times in a row without the model producing a message or a tool call, not because a request failed. The thread goes idle with `stop_reason: retries_exhausted` (a child thread then terminates); the next `user.message` starts a new turn. If the session has `async_tools` enabled, the thread can stay `running` first. It can also go idle with `requires_action`, without terminating, if a tool call still waits on the client.

        - `type: "compaction_limit_reached_error"`

        - `message: string`

          Human-readable error description.

        - `retry_status: BetaManagedAgentsRetryStatusRetrying or BetaManagedAgentsRetryStatusExhausted or BetaManagedAgentsRetryStatusTerminal`

          What the client should do next.

          - `BetaManagedAgentsRetryStatusRetrying object`

            The server is retrying automatically. Client should wait; the same error type may fire again as retrying, then once as exhausted when the retry budget runs out.

          - `BetaManagedAgentsRetryStatusExhausted object`

            This turn is dead and the session returns to idle. Client may send a new prompt. User messages that the agent has not yet read stay queued for a later turn. If the session has `async_tools` enabled, it can stay `running` with no time limit. The client can send a new prompt before it goes idle, which can end open tool calls. It can also go idle with `requires_action` if a tool call still waits on the client.

          - `BetaManagedAgentsRetryStatusTerminal object`

            The session encountered a terminal error and will transition to `terminated` state.

      - `BetaManagedAgentsRepositoryAuthenticationErrorObject object`

        The repository host rejected the credentials, or required credentials and received none.

        - `type: "repository_authentication_error"`

        - `message: string`

          Human-readable error description.

        - `repository_url: string or null`

          URL of the repository that could not be cloned. Null when it could not be identified.

        - `retry_status: BetaManagedAgentsRetryStatusRetrying or BetaManagedAgentsRetryStatusExhausted or BetaManagedAgentsRetryStatusTerminal`

          What the client should do next. Always `retrying`: the session keeps running without the repository.

          - `BetaManagedAgentsRetryStatusRetrying object`

            The server is retrying automatically. Client should wait; the same error type may fire again as retrying, then once as exhausted when the retry budget runs out.

          - `BetaManagedAgentsRetryStatusExhausted object`

            This turn is dead and the session returns to idle. Client may send a new prompt. User messages that the agent has not yet read stay queued for a later turn. If the session has `async_tools` enabled, it can stay `running` with no time limit. The client can send a new prompt before it goes idle, which can end open tool calls. It can also go idle with `requires_action` if a tool call still waits on the client.

          - `BetaManagedAgentsRetryStatusTerminal object`

            The session encountered a terminal error and will transition to `terminated` state.

      - `BetaManagedAgentsRepositoryForbiddenErrorObject object`

        The repository host refused access to the repository.

        - `type: "repository_forbidden_error"`

        - `message: string`

          Human-readable error description.

        - `repository_url: string or null`

          URL of the repository that could not be cloned. Null when it could not be identified.

        - `retry_status: BetaManagedAgentsRetryStatusRetrying or BetaManagedAgentsRetryStatusExhausted or BetaManagedAgentsRetryStatusTerminal`

          What the client should do next. Always `retrying`: the session keeps running without the repository.

          - `BetaManagedAgentsRetryStatusRetrying object`

            The server is retrying automatically. Client should wait; the same error type may fire again as retrying, then once as exhausted when the retry budget runs out.

          - `BetaManagedAgentsRetryStatusExhausted object`

            This turn is dead and the session returns to idle. Client may send a new prompt. User messages that the agent has not yet read stay queued for a later turn. If the session has `async_tools` enabled, it can stay `running` with no time limit. The client can send a new prompt before it goes idle, which can end open tool calls. It can also go idle with `requires_action` if a tool call still waits on the client.

          - `BetaManagedAgentsRetryStatusTerminal object`

            The session encountered a terminal error and will transition to `terminated` state.

      - `BetaManagedAgentsRepositoryNotFoundErrorObject object`

        The repository host reported the repository as not found.

        - `type: "repository_not_found_error"`

        - `message: string`

          Human-readable error description.

        - `repository_url: string or null`

          URL of the repository that could not be cloned. Null when it could not be identified.

        - `retry_status: BetaManagedAgentsRetryStatusRetrying or BetaManagedAgentsRetryStatusExhausted or BetaManagedAgentsRetryStatusTerminal`

          What the client should do next. Always `retrying`: the session keeps running without the repository.

          - `BetaManagedAgentsRetryStatusRetrying object`

            The server is retrying automatically. Client should wait; the same error type may fire again as retrying, then once as exhausted when the retry budget runs out.

          - `BetaManagedAgentsRetryStatusExhausted object`

            This turn is dead and the session returns to idle. Client may send a new prompt. User messages that the agent has not yet read stay queued for a later turn. If the session has `async_tools` enabled, it can stay `running` with no time limit. The client can send a new prompt before it goes idle, which can end open tool calls. It can also go idle with `requires_action` if a tool call still waits on the client.

          - `BetaManagedAgentsRetryStatusTerminal object`

            The session encountered a terminal error and will transition to `terminated` state.

      - `BetaManagedAgentsRepositoryCheckoutErrorObject object`

        The requested branch or commit does not exist in the repository.

        - `type: "repository_checkout_error"`

        - `message: string`

          Human-readable error description.

        - `repository_url: string or null`

          URL of the repository that could not be cloned. Null when it could not be identified.

        - `retry_status: BetaManagedAgentsRetryStatusRetrying or BetaManagedAgentsRetryStatusExhausted or BetaManagedAgentsRetryStatusTerminal`

          What the client should do next. Always `retrying`: the session keeps running without the repository.

          - `BetaManagedAgentsRetryStatusRetrying object`

            The server is retrying automatically. Client should wait; the same error type may fire again as retrying, then once as exhausted when the retry budget runs out.

          - `BetaManagedAgentsRetryStatusExhausted object`

            This turn is dead and the session returns to idle. Client may send a new prompt. User messages that the agent has not yet read stay queued for a later turn. If the session has `async_tools` enabled, it can stay `running` with no time limit. The client can send a new prompt before it goes idle, which can end open tool calls. It can also go idle with `requires_action` if a tool call still waits on the client.

          - `BetaManagedAgentsRetryStatusTerminal object`

            The session encountered a terminal error and will transition to `terminated` state.

      - `BetaManagedAgentsRepositoryCloneErrorObject object`

        The repository could not be cloned.

        - `type: "repository_clone_error"`

        - `message: string`

          Human-readable error description.

        - `repository_url: string or null`

          URL of the repository that could not be cloned. Null when it could not be identified.

        - `retry_status: BetaManagedAgentsRetryStatusRetrying or BetaManagedAgentsRetryStatusExhausted or BetaManagedAgentsRetryStatusTerminal`

          What the client should do next. Always `retrying`: the session keeps running without the repository.

          - `BetaManagedAgentsRetryStatusRetrying object`

            The server is retrying automatically. Client should wait; the same error type may fire again as retrying, then once as exhausted when the retry budget runs out.

          - `BetaManagedAgentsRetryStatusExhausted object`

            This turn is dead and the session returns to idle. Client may send a new prompt. User messages that the agent has not yet read stay queued for a later turn. If the session has `async_tools` enabled, it can stay `running` with no time limit. The client can send a new prompt before it goes idle, which can end open tool calls. It can also go idle with `requires_action` if a tool call still waits on the client.

          - `BetaManagedAgentsRetryStatusTerminal object`

            The session encountered a terminal error and will transition to `terminated` state.

      - `BetaManagedAgentsMediaDownloadFailedErrorObject object`

        The agent went on without an image or document, because its URL could not be downloaded.

        - `type: "media_download_failed_error"`

        - `content_index: number or null`

          The block's zero-based position in that event's `content`. Null when the position is not known.

          format: int32

        - `event_id: string or null`

          The `id` of the event whose `content` holds the block. Null when the event is not known.

        - `message: string`

          Human-readable error description.

        - `retry_status: BetaManagedAgentsRetryStatusRetrying or BetaManagedAgentsRetryStatusExhausted or BetaManagedAgentsRetryStatusTerminal`

          What the client should do next. Always `retrying`: the session keeps running without the content block.

          - `BetaManagedAgentsRetryStatusRetrying object`

            The server is retrying automatically. Client should wait; the same error type may fire again as retrying, then once as exhausted when the retry budget runs out.

          - `BetaManagedAgentsRetryStatusExhausted object`

            This turn is dead and the session returns to idle. Client may send a new prompt. User messages that the agent has not yet read stay queued for a later turn. If the session has `async_tools` enabled, it can stay `running` with no time limit. The client can send a new prompt before it goes idle, which can end open tool calls. It can also go idle with `requires_action` if a tool call still waits on the client.

          - `BetaManagedAgentsRetryStatusTerminal object`

            The session encountered a terminal error and will transition to `terminated` state.

      - `BetaManagedAgentsMediaProcessingFailedErrorObject object`

        The agent went on without an image or document, because its content could not be read.

        - `type: "media_processing_failed_error"`

        - `content_index: number or null`

          The block's zero-based position in that event's `content`. Null when the position is not known.

          format: int32

        - `event_id: string or null`

          The `id` of the event whose `content` holds the block. Null when the event is not known.

        - `message: string`

          Human-readable error description.

        - `retry_status: BetaManagedAgentsRetryStatusRetrying or BetaManagedAgentsRetryStatusExhausted or BetaManagedAgentsRetryStatusTerminal`

          What the client should do next. Always `retrying`: the session keeps running without the content block.

          - `BetaManagedAgentsRetryStatusRetrying object`

            The server is retrying automatically. Client should wait; the same error type may fire again as retrying, then once as exhausted when the retry budget runs out.

          - `BetaManagedAgentsRetryStatusExhausted object`

            This turn is dead and the session returns to idle. Client may send a new prompt. User messages that the agent has not yet read stay queued for a later turn. If the session has `async_tools` enabled, it can stay `running` with no time limit. The client can send a new prompt before it goes idle, which can end open tool calls. It can also go idle with `requires_action` if a tool call still waits on the client.

          - `BetaManagedAgentsRetryStatusTerminal object`

            The session encountered a terminal error and will transition to `terminated` state.

      - `BetaManagedAgentsImageDimensionsTooLargeErrorObject object`

        The agent went on without an image, because its width or height is over the limit. The limit is lower on a model request with many images.

        - `type: "image_dimensions_too_large_error"`

        - `content_index: number or null`

          The block's zero-based position in that event's `content`. Null when the position is not known.

          format: int32

        - `event_id: string or null`

          The `id` of the event whose `content` holds the block. Null when the event is not known.

        - `message: string`

          Human-readable error description.

        - `retry_status: BetaManagedAgentsRetryStatusRetrying or BetaManagedAgentsRetryStatusExhausted or BetaManagedAgentsRetryStatusTerminal`

          What the client should do next. Always `retrying`: the session keeps running without the content block.

          - `BetaManagedAgentsRetryStatusRetrying object`

            The server is retrying automatically. Client should wait; the same error type may fire again as retrying, then once as exhausted when the retry budget runs out.

          - `BetaManagedAgentsRetryStatusExhausted object`

            This turn is dead and the session returns to idle. Client may send a new prompt. User messages that the agent has not yet read stay queued for a later turn. If the session has `async_tools` enabled, it can stay `running` with no time limit. The client can send a new prompt before it goes idle, which can end open tool calls. It can also go idle with `requires_action` if a tool call still waits on the client.

          - `BetaManagedAgentsRetryStatusTerminal object`

            The session encountered a terminal error and will transition to `terminated` state.

      - `BetaManagedAgentsFileNotFoundErrorObject object`

        The agent went on without an image or document, because its File no longer exists or the session cannot access it.

        - `type: "file_not_found_error"`

        - `content_index: number or null`

          The block's zero-based position in that event's `content`. Null when the position is not known.

          format: int32

        - `event_id: string or null`

          The `id` of the event whose `content` holds the block. Null when the event is not known.

        - `message: string`

          Human-readable error description.

        - `retry_status: BetaManagedAgentsRetryStatusRetrying or BetaManagedAgentsRetryStatusExhausted or BetaManagedAgentsRetryStatusTerminal`

          What the client should do next. Always `retrying`: the session keeps running without the content block.

          - `BetaManagedAgentsRetryStatusRetrying object`

            The server is retrying automatically. Client should wait; the same error type may fire again as retrying, then once as exhausted when the retry budget runs out.

          - `BetaManagedAgentsRetryStatusExhausted object`

            This turn is dead and the session returns to idle. Client may send a new prompt. User messages that the agent has not yet read stay queued for a later turn. If the session has `async_tools` enabled, it can stay `running` with no time limit. The client can send a new prompt before it goes idle, which can end open tool calls. It can also go idle with `requires_action` if a tool call still waits on the client.

          - `BetaManagedAgentsRetryStatusTerminal object`

            The session encountered a terminal error and will transition to `terminated` state.

      - `BetaManagedAgentsMediaRejectedErrorObject object`

        The agent went on without an image or document, because a model request was rejected for a cause that has no type of its own. The image or document may be fine.

        - `type: "media_rejected_error"`

        - `content_index: number or null`

          The block's zero-based position in that event's `content`. Null when the position is not known.

          format: int32

        - `event_id: string or null`

          The `id` of the event whose `content` holds the block. Null when the event is not known.

        - `message: string`

          Human-readable error description.

        - `retry_status: BetaManagedAgentsRetryStatusRetrying or BetaManagedAgentsRetryStatusExhausted or BetaManagedAgentsRetryStatusTerminal`

          What the client should do next. Always `retrying`: the session keeps running without the content block.

          - `BetaManagedAgentsRetryStatusRetrying object`

            The server is retrying automatically. Client should wait; the same error type may fire again as retrying, then once as exhausted when the retry budget runs out.

          - `BetaManagedAgentsRetryStatusExhausted object`

            This turn is dead and the session returns to idle. Client may send a new prompt. User messages that the agent has not yet read stay queued for a later turn. If the session has `async_tools` enabled, it can stay `running` with no time limit. The client can send a new prompt before it goes idle, which can end open tool calls. It can also go idle with `requires_action` if a tool call still waits on the client.

          - `BetaManagedAgentsRetryStatusTerminal object`

            The session encountered a terminal error and will transition to `terminated` state.

    - `processed_at: string`

      Timestamp when the error occurred.

      format: date-time

  - `BetaManagedAgentsSessionStatusRescheduledEvent object`

    Indicates the session is recovering from an error state and is rescheduled for execution.

    - `type: "session.status_rescheduled"`

    - `id: string`

      Unique identifier for this event.

    - `processed_at: string`

      Timestamp of status change.

      format: date-time

  - `BetaManagedAgentsSessionStatusRunningEvent object`

    Indicates the session is actively running and the agent is working.

    - `type: "session.status_running"`

    - `id: string`

      Unique identifier for this event.

    - `processed_at: string`

      Timestamp of status change.

      format: date-time

  - `BetaManagedAgentsSessionStatusIdleEvent object`

    Indicates the agent has paused and is awaiting user input.

    - `type: "session.status_idle"`

    - `id: string`

      Unique identifier for this event.

    - `processed_at: string`

      Timestamp of status change.

      format: date-time

    - `stop_details: BetaManagedAgentsSessionRefusalStopDetails or null`

      Structured information about why the session stopped. `null` when there is nothing more to report.

      - `type: "refusal"`

      - `category: "cyber" or "bio" or "frontier_llm" or 3 more or null`

        The policy category that triggered the refusal, or `null` when there is no named category. New values can be added over time.

        - `"cyber"`

        - `"bio"`

        - `"frontier_llm"`

        - `"reasoning_extraction"`

        - `"general_harms"`

        - `"cryptanalysis"`

      - `explanation: string or null`

        Human-readable explanation of the refusal, or `null` when none is available. The wording can change, so do not parse it.

    - `stop_reason: BetaManagedAgentsSessionEndTurn or BetaManagedAgentsSessionRequiresAction or BetaManagedAgentsSessionRetriesExhausted or 2 more`

      - `BetaManagedAgentsSessionEndTurn object`

        The agent completed its turn naturally and is ready for the next user message.

        - `type: "end_turn"`

      - `BetaManagedAgentsSessionRequiresAction object`

        The agent is idle waiting on one or more blocking user-input events (tool confirmation, custom tool result, etc.). Resolving all of them transitions the session back to running. If the session has `async_tools` enabled, it can also go back to running after some of them are resolved, after an accepted `user.message`, or with no input from the client.

        - `type: "requires_action"`

        - `event_ids: array of string`

          The ids of events the agent is blocked on. Resolving fewer than all re-emits `session.status_idle` with the remainder. If the session has `async_tools` enabled, it can go to `running` first, and the next idle event can list other ids. Several idle events can list the same id, so execute each call only once.

      - `BetaManagedAgentsSessionRetriesExhausted object`

        The turn ended because repeated errors exhausted the retry budget or an error escalated to `retry_status: 'exhausted'`.

        - `type: "retries_exhausted"`

      - `BetaManagedAgentsSessionBudgetReached object`

        The agent stopped because the session's tracked list cost reached its budget, or because its usage includes a model with no list price (which the budget cannot measure). Raise the budget to continue — or, if raising is rejected because a model has no list price, remove the budget.

        - `type: "budget_reached"`

      - `BetaManagedAgentsSessionRefusal object`

        The turn ended because the model's response was refused, for example by a safety classifier.

        - `type: "refusal"`

  - `BetaManagedAgentsSessionStatusTerminatedEvent object`

    Indicates the session has terminated, either due to an error or completion.

    - `type: "session.status_terminated"`

    - `id: string`

      Unique identifier for this event.

    - `processed_at: string`

      Timestamp of status change.

      format: date-time

  - `BetaManagedAgentsSessionThreadCreatedEvent object`

    Emitted when a child thread is created. Written to the parent thread's output stream so clients observing the session see child creation.

    - `type: "session.thread_created"`

    - `id: string`

      Unique identifier for this event.

    - `agent_name: string`

      Name of the callable agent the thread runs.

    - `processed_at: string`

      Timestamp when the thread was created.

      format: date-time

    - `session_thread_id: string`

      Public `sthr_` ID of the newly created thread.

    - `workflow_run_id: string or null`

      Identifier of the workflow run that created the thread, or `null` for any other thread.

  - `BetaManagedAgentsSpanOutcomeEvaluationStartEvent object`

    Emitted when an outcome evaluation cycle begins.

    - `type: "span.outcome_evaluation_start"`

    - `id: string`

      Unique identifier for this event.

    - `iteration: number`

      0-indexed revision cycle. 0 is the first evaluation; 1 is the re-evaluation after the first revision; etc.

      format: int32

    - `outcome_id: string`

      The `outc_` ID of the outcome being evaluated.

    - `processed_at: string`

      Timestamp when outcome evaluation started.

      format: date-time

  - `BetaManagedAgentsSpanOutcomeEvaluationEndEvent object`

    Emitted when an outcome evaluation cycle completes. Carries the verdict and aggregate token usage. A verdict of `needs_revision` means another evaluation cycle follows; `satisfied`, `max_iterations_reached`, `failed`, or `interrupted` are terminal — no further evaluation cycles follow.

    - `type: "span.outcome_evaluation_end"`

    - `id: string`

      Unique identifier for this event.

    - `explanation: string`

      Human-readable explanation of the verdict. For `needs_revision`, describes which criteria failed and why.

    - `iteration: number`

      0-indexed revision cycle, matching the corresponding `span.outcome_evaluation_start`.

      format: int32

    - `outcome_evaluation_start_id: string`

      The id of the corresponding `span.outcome_evaluation_start` event.

    - `outcome_id: string`

      The `outc_` ID of the outcome being evaluated.

    - `processed_at: string`

      Timestamp when outcome evaluation ended.

      format: date-time

    - `result: string`

      Evaluation verdict. 'satisfied': criteria met, session goes idle. 'needs_revision': criteria not met, another revision cycle follows. 'max_iterations_reached': evaluation budget exhausted with criteria still unmet — one final acknowledgment turn follows before the session goes idle, but no further evaluation runs. 'failed': grader determined the rubric does not apply to the deliverables. 'interrupted': user sent an interrupt while evaluation was in progress.

    - `usage: BetaManagedAgentsSpanModelUsage`

      Aggregate token usage for this evaluation cycle. Sums across all grader model requests within the cycle.

      - `cache_creation_input_tokens: number`

        Tokens used to create prompt cache in this request.

        format: int32

      - `cache_read_input_tokens: number`

        Tokens read from prompt cache in this request.

        format: int32

      - `input_tokens: number`

        Input tokens consumed by this request.

        format: int32

      - `output_tokens: number`

        Output tokens generated by this request.

        format: int32

      - `speed: optional "standard" or "fast" or null`

        Inference speed tier this request actually ran at. Mirrors `usage.speed` on /v1/messages. Only present when the fast-mode beta is active.

        - `"standard"`

        - `"fast"`

  - `BetaManagedAgentsSpanModelRequestStartEvent object`

    Emitted when a model request is initiated by the agent.

    - `type: "span.model_request_start"`

    - `id: string`

      Unique identifier for this event.

    - `processed_at: string`

      Timestamp when the model request started.

      format: date-time

  - `BetaManagedAgentsSpanModelRequestEndEvent object`

    Emitted when a model request completes.

    - `type: "span.model_request_end"`

    - `id: string`

      Unique identifier for this event.

    - `is_error: boolean or null`

      Whether the model request resulted in an error.

    - `model_request_start_id: string`

      The id of the corresponding `span.model_request_start` event.

    - `model_usage: BetaManagedAgentsSpanModelUsage`

      Token usage for this model request.

    - `processed_at: string`

      Timestamp when the model request completed.

      format: date-time

  - `BetaManagedAgentsSpanOutcomeEvaluationOngoingEvent object`

    Periodic heartbeat emitted while an outcome evaluation cycle is in progress. Distinguishes 'evaluation is actively running' from 'evaluation is stuck' between the corresponding `span.outcome_evaluation_start` and `span.outcome_evaluation_end` events.

    - `type: "span.outcome_evaluation_ongoing"`

    - `id: string`

      Unique identifier for this event.

    - `iteration: number`

      0-indexed revision cycle, matching the corresponding `span.outcome_evaluation_start`.

      format: int32

    - `outcome_id: string`

      The `outc_` ID of the outcome being evaluated.

    - `processed_at: string`

      Timestamp when this heartbeat was emitted.

      format: date-time

  - `BetaManagedAgentsUserDefineOutcomeEvent object`

    Echo of a `user.define_outcome` input event. Carries the server-generated `outcome_id` that subsequent `span.outcome_evaluation_*` events reference.

    - `type: "user.define_outcome"`

    - `id: string`

      Unique identifier for this event.

    - `description: string`

      What the agent should produce. Copied from the input event.

    - `max_iterations: number or null`

      Evaluate-then-revise cycles before giving up. Default 3, max 20.

      format: int32

    - `outcome_id: string`

      Server-generated `outc_` ID for this outcome. Referenced by `span.outcome_evaluation_*` events and the session's `outcome_evaluations` list.

    - `processed_at: string`

      Timestamp when the outcome was accepted.

      format: date-time

    - `rubric: BetaManagedAgentsFileRubric or BetaManagedAgentsTextRubric`

      How to grade the outcome. File rubrics are currently resolved to their text content; clients should handle both variants.

      - `BetaManagedAgentsFileRubric object`

        Rubric referenced by a file uploaded via the Files API.

        - `type: "file"`

        - `file_id: string`

          ID of the rubric file.

      - `BetaManagedAgentsTextRubric object`

        Rubric content provided inline as text.

        - `type: "text"`

        - `content: string`

          Rubric content. Plain text or markdown — the grader treats it as freeform text.

  - `BetaManagedAgentsSessionDeletedEvent object`

    Emitted when a session has been deleted. Terminates any active event stream — no further events will be emitted for this session.

    - `type: "session.deleted"`

    - `id: string`

      Unique identifier for this event.

    - `processed_at: string`

      Timestamp when the session was deleted.

      format: date-time

  - `BetaManagedAgentsSessionThreadStatusRunningEvent object`

    A session thread has begun executing. Emitted on the thread's own stream and cross-posted to the primary stream for child threads.

    - `type: "session.thread_status_running"`

    - `id: string`

      Unique identifier for this event.

    - `agent_name: string`

      Name of the agent the thread runs.

    - `processed_at: string`

      Timestamp of the status transition.

      format: date-time

    - `session_thread_id: string`

      Public sthr_ ID of the thread that started running.

  - `BetaManagedAgentsSessionThreadStatusIdleEvent object`

    A session thread has yielded and is awaiting input. Emitted on the thread's own stream and cross-posted to the primary stream for child threads.

    - `type: "session.thread_status_idle"`

    - `id: string`

      Unique identifier for this event.

    - `agent_name: string`

      Name of the agent the thread runs.

    - `processed_at: string`

      Timestamp of the status transition.

      format: date-time

    - `session_thread_id: string`

      Public sthr_ ID of the thread that went idle.

    - `stop_details: BetaManagedAgentsSessionRefusalStopDetails or null`

      Structured information about why the thread stopped. `null` when there is nothing more to report.

    - `stop_reason: BetaManagedAgentsSessionEndTurn or BetaManagedAgentsSessionRequiresAction or BetaManagedAgentsSessionRetriesExhausted or 2 more`

      - `BetaManagedAgentsSessionEndTurn object`

        The agent completed its turn naturally and is ready for the next user message.

      - `BetaManagedAgentsSessionRequiresAction object`

        The agent is idle waiting on one or more blocking user-input events (tool confirmation, custom tool result, etc.). Resolving all of them transitions the session back to running. If the session has `async_tools` enabled, it can also go back to running after some of them are resolved, after an accepted `user.message`, or with no input from the client.

      - `BetaManagedAgentsSessionRetriesExhausted object`

        The turn ended because repeated errors exhausted the retry budget or an error escalated to `retry_status: 'exhausted'`.

      - `BetaManagedAgentsSessionBudgetReached object`

        The agent stopped because the session's tracked list cost reached its budget, or because its usage includes a model with no list price (which the budget cannot measure). Raise the budget to continue — or, if raising is rejected because a model has no list price, remove the budget.

      - `BetaManagedAgentsSessionRefusal object`

        The turn ended because the model's response was refused, for example by a safety classifier.

  - `BetaManagedAgentsSessionThreadStatusTerminatedEvent object`

    A session thread has terminated and will accept no further input. Emitted on the thread's own stream and cross-posted to the primary stream for child threads.

    - `type: "session.thread_status_terminated"`

    - `id: string`

      Unique identifier for this event.

    - `agent_name: string`

      Name of the agent the thread runs.

    - `processed_at: string`

      Timestamp of the status transition.

      format: date-time

    - `session_thread_id: string`

      Public sthr_ ID of the thread that terminated.

  - `BetaManagedAgentsUserToolResultEvent object`

    Event sent by the client providing the result of an agent-toolset tool execution. Only valid on `self_hosted` environments, where sandbox-routed tools are executed by the client rather than the server.

    - `type: "user.tool_result"`

    - `id: string`

      Unique identifier for this event.

    - `tool_use_id: string`

      The id of the `agent.tool_use` event this result corresponds to, which can be found in the last `session.status_idle` [event's](https://platform.claude.com/docs/en/api/beta/sessions/events/list?sdk=http#beta_managed_agents_session_requires_action.event_ids) `stop_reason.event_ids` field. If the session has `async_tools` enabled, the session may never enter the idle state, so watch for `agent.tool_use` events and not session status. Run a call only if its `evaluated_permission` is `allow`, or after a `user.tool_confirmation` allows it.

    - `content: optional array of BetaManagedAgentsTextBlock or BetaManagedAgentsImageBlock or BetaManagedAgentsDocumentBlock or BetaManagedAgentsSearchResultBlock`

      The result content returned by the tool.

      - `BetaManagedAgentsTextBlock object`

        Regular text content.

      - `BetaManagedAgentsImageBlock object`

        Image content specified directly as base64 data or as a reference via a URL.

      - `BetaManagedAgentsDocumentBlock object`

        Document content, either specified directly as base64 data, as text, or as a reference via a URL.

      - `BetaManagedAgentsSearchResultBlock object`

        A block containing a web search result.

    - `is_error: optional boolean or null`

      Whether the tool execution resulted in an error.

    - `processed_at: optional string or null`

      Timestamp when this result was processed.

      format: date-time

    - `session_thread_id: optional string or null`

      Set by the server to the subagent thread this result was routed to. Omitted when it was routed to the primary thread.

  - `BetaManagedAgentsSessionThreadStatusRescheduledEvent object`

    A session thread hit a transient error and is retrying automatically. Emitted on the thread's own stream and cross-posted to the primary stream for child threads.

    - `type: "session.thread_status_rescheduled"`

    - `id: string`

      Unique identifier for this event.

    - `agent_name: string`

      Name of the agent the thread runs.

    - `processed_at: string`

      Timestamp of the status transition.

      format: date-time

    - `session_thread_id: string`

      Public sthr_ ID of the thread that is retrying.

  - `BetaManagedAgentsSessionUpdatedEvent object`

    Emitted when an UpdateSession request changed at least one field. Carries only the fields that changed; absent fields were not part of the update. The new configuration applies from the next turn.

    - `type: "session.updated"`

    - `id: string`

      Unique identifier for this event.

    - `processed_at: string`

      Timestamp when the update was applied.

      format: date-time

    - `agent: optional BetaManagedAgentsSessionAgent or null`

      The session's effective agent configuration after the update. Present only when the update changed `agent` (tools or mcp_servers); when present it is the full materialised snapshot, not a diff.

      - `type: "agent"`

      - `id: string`

      - `description: string or null`

      - `execution_identity: BetaManagedAgentsExecutionIdentity`

        Execution principal snapshotted from the agent at session creation. Always present; `{"type": "service_account"}` when runs carry no customer-named principal.

        - `BetaManagedAgentsAWSRoleExecutionIdentity object`

          An AWS IAM role principal as returned in API responses.

          - `type: "aws_role"`

          - `role_arn: string`

            The IAM role's ARN.

        - `BetaManagedAgentsServiceAccountExecutionIdentity object`

          The Anthropic-managed service account as returned in API responses.

          - `type: "service_account"`

      - `mcp_servers: array of BetaManagedAgentsMCPServerURLDefinition`

        - `type: "url"`

        - `name: string`

        - `url: string`

      - `model: BetaManagedAgentsModelConfig`

        Model identifier and configuration.

        - `id: BetaManagedAgentsModel`

          The model that will power your agent.

          See [models](https://docs.anthropic.com/en/docs/models-overview) for additional details and options.

          - `"claude-opus-5-6"`

            Powerful intelligence for coding, knowledge work, and long-running agents

          - `"claude-sonnet-5-6"`

            Efficient model for coding and agents

          - `"claude-fable-5-2"`

            Built for the most ambitious work in coding, enterprise workflows, and the sciences

          - `"claude-haiku-5-5"`

            Fastest model for high-volume, real-time tasks

          - `"claude-sonnet-5-5"`

            Efficient model for coding and agents

          - `"claude-opus-5-5"`

            Powerful intelligence for coding, knowledge work, and long-running agents

          - `"claude-fable-5-1"`

            Frontier intelligence for ambitious tasks across coding, scientific discovery, and enterprise workflows

          - `"claude-sonnet-5"`

            Efficient model for coding and agents

          - `"claude-fable-5"`

            Next generation of intelligence for the hardest knowledge work and coding problems

          - `"claude-opus-5"`

            Powerful intelligence for long-running agents and coding

          - `"claude-opus-4-8"`

            Powerful intelligence for long-running agents and coding

          - `"claude-opus-4-7"`

            Powerful intelligence for long-running agents and coding

          - `"claude-opus-4-6"`

            Powerful intelligence for long-running agents and coding

          - `"claude-sonnet-4-6"`

            Best combination of speed and intelligence

          - `"claude-haiku-4-5"`

          - `"claude-haiku-4-5-20251001"`

          - `"claude-opus-4-5"`

            **Deprecated**: Will reach end-of-life on January 22, 2027. Please migrate to claude-opus-5-5. Visit https://docs.anthropic.com/en/docs/resources/model-deprecations for more information.

            Powerful intelligence for long-running agents and coding

          - `"claude-opus-4-5-20251101"`

            **Deprecated**: Will reach end-of-life on January 22, 2027. Please migrate to claude-opus-5-5. Visit https://docs.anthropic.com/en/docs/resources/model-deprecations for more information.

            Powerful intelligence for long-running agents and coding

          - `string`

        - `effort: optional BetaManagedAgentsEffortLow or BetaManagedAgentsEffortMedium or BetaManagedAgentsEffortHigh or 2 more`

          How hard Claude works on each inference call. One of `low`, `medium`, `high`, `xhigh`, `max`. Always present; resolved to the per-model default at save time when not supplied.

          - `BetaManagedAgentsEffortLow object`

            Low effort. Favors latency over reasoning depth.

            - `type: "low"`

          - `BetaManagedAgentsEffortMedium object`

            Medium effort. Balances latency and reasoning depth.

            - `type: "medium"`

          - `BetaManagedAgentsEffortHigh object`

            High effort. Favors reasoning depth.

            - `type: "high"`

          - `BetaManagedAgentsEffortXHigh object`

            Extra-high effort. Not all models accept this level.

            - `type: "xhigh"`

          - `BetaManagedAgentsEffortMax object`

            Maximum effort. Favors reasoning depth over latency.

            - `type: "max"`

        - `inference_geo: optional string`

          Geographic region for model inference. When unset, requests fall through to the workspace's default_inference_geo.

        - `speed: optional "standard" or "fast"`

          Inference speed mode. `fast` provides significantly faster output token generation at premium pricing. Defaults to `standard`. Not all models support `fast`; invalid combinations are rejected at create time.

          - `"standard"`

          - `"fast"`

      - `multiagent: BetaManagedAgentsSessionMultiagent or null`

        Resolved multiagent orchestration configuration. Null when the agent is single-threaded.

        - `BetaManagedAgentsSessionMultiagentCoordinator object`

          Resolved coordinator topology with full agent definitions for each roster member.

          - `type: "coordinator"`

          - `agents: array of BetaManagedAgentsSessionThreadAgent or BetaManagedAgentsAdvisor`

            Full `agent` definitions the coordinator may spawn as session threads.

            - `BetaManagedAgentsSessionThreadAgent object`

              Resolved `agent` definition for a single `session_thread`. Snapshot of the agent at thread creation time. The multiagent roster is not repeated here; read it from `Session.agent`.

              - `type: "agent"`

              - `id: string`

              - `description: string or null`

              - `execution_identity: BetaManagedAgentsExecutionIdentity`

                Execution principal snapshotted from the agent at session creation. Always present; `{"type": "service_account"}` when runs carry no customer-named principal.

              - `mcp_servers: array of BetaManagedAgentsMCPServerURLDefinition`

                - `type: "url"`

                - `name: string`

                - `url: string`

              - `model: BetaManagedAgentsModelConfig`

                Model identifier and configuration.

              - `name: string`

              - `skills: array of BetaManagedAgentsAnthropicSkill or BetaManagedAgentsCustomSkill`

                - `BetaManagedAgentsAnthropicSkill object`

                  A resolved Anthropic-managed skill.

                  - `type: "anthropic"`

                  - `skill_id: string`

                  - `version: string`

                - `BetaManagedAgentsCustomSkill object`

                  A resolved user-created custom skill.

                  - `type: "custom"`

                  - `skill_id: string`

                  - `version: string`

              - `system: string or null`

              - `tools: array of BetaManagedAgentsAgentToolset20260401 or BetaManagedAgentsMCPToolset or BetaManagedAgentsCustomTool`

                - `BetaManagedAgentsAgentToolset20260401 object`

                  - `type: "agent_toolset_20260401"`

                  - `configs: array of BetaManagedAgentsAgentToolConfig`

                    - `BetaManagedAgentsBashToolConfig object`

                      Configuration for the bash tool.

                      - `type: "bash"`

                      - `enabled: boolean`

                      - `name: "bash"`

                      - `permission_policy: BetaManagedAgentsAlwaysAllowPolicy or BetaManagedAgentsAlwaysAskPolicy or BetaManagedAgentsAutoPolicy`

                        Permission policy for tool execution.

                        - `BetaManagedAgentsAlwaysAllowPolicy object`

                          Tool calls are automatically approved without user confirmation.

                          - `type: "always_allow"`

                        - `BetaManagedAgentsAlwaysAskPolicy object`

                          Tool calls require user confirmation before execution.

                          - `type: "always_ask"`

                        - `BetaManagedAgentsAutoPolicy object`

                          The server decides each tool call individually: it judges, from the tool, its input, and the session content so far, whether the call is safe to execute or high-risk, and evaluates it to allow when judged safe and to deny when judged high-risk. A call the server cannot reach a judgement on evaluates to ask, or for some causes to deny, for example when the organization is out of credits or has reached a spend limit.

                          - `type: "auto"`

                    - `BetaManagedAgentsEditToolConfig object`

                      Configuration for the edit tool.

                      - `type: "edit"`

                      - `enabled: boolean`

                      - `name: "edit"`

                      - `permission_policy: BetaManagedAgentsAlwaysAllowPolicy or BetaManagedAgentsAlwaysAskPolicy or BetaManagedAgentsAutoPolicy`

                        Permission policy for tool execution.

                        - `BetaManagedAgentsAlwaysAllowPolicy object`

                          Tool calls are automatically approved without user confirmation.

                        - `BetaManagedAgentsAlwaysAskPolicy object`

                          Tool calls require user confirmation before execution.

                        - `BetaManagedAgentsAutoPolicy object`

                          The server decides each tool call individually: it judges, from the tool, its input, and the session content so far, whether the call is safe to execute or high-risk, and evaluates it to allow when judged safe and to deny when judged high-risk. A call the server cannot reach a judgement on evaluates to ask, or for some causes to deny, for example when the organization is out of credits or has reached a spend limit.

                    - `BetaManagedAgentsReadToolConfig object`

                      Configuration for the read tool.

                      - `type: "read"`

                      - `enabled: boolean`

                      - `name: "read"`

                      - `permission_policy: BetaManagedAgentsAlwaysAllowPolicy or BetaManagedAgentsAlwaysAskPolicy or BetaManagedAgentsAutoPolicy`

                        Permission policy for tool execution.

                        - `BetaManagedAgentsAlwaysAllowPolicy object`

                          Tool calls are automatically approved without user confirmation.

                        - `BetaManagedAgentsAlwaysAskPolicy object`

                          Tool calls require user confirmation before execution.

                        - `BetaManagedAgentsAutoPolicy object`

                          The server decides each tool call individually: it judges, from the tool, its input, and the session content so far, whether the call is safe to execute or high-risk, and evaluates it to allow when judged safe and to deny when judged high-risk. A call the server cannot reach a judgement on evaluates to ask, or for some causes to deny, for example when the organization is out of credits or has reached a spend limit.

                    - `BetaManagedAgentsWriteToolConfig object`

                      Configuration for the write tool.

                      - `type: "write"`

                      - `enabled: boolean`

                      - `name: "write"`

                      - `permission_policy: BetaManagedAgentsAlwaysAllowPolicy or BetaManagedAgentsAlwaysAskPolicy or BetaManagedAgentsAutoPolicy`

                        Permission policy for tool execution.

                        - `BetaManagedAgentsAlwaysAllowPolicy object`

                          Tool calls are automatically approved without user confirmation.

                        - `BetaManagedAgentsAlwaysAskPolicy object`

                          Tool calls require user confirmation before execution.

                        - `BetaManagedAgentsAutoPolicy object`

                          The server decides each tool call individually: it judges, from the tool, its input, and the session content so far, whether the call is safe to execute or high-risk, and evaluates it to allow when judged safe and to deny when judged high-risk. A call the server cannot reach a judgement on evaluates to ask, or for some causes to deny, for example when the organization is out of credits or has reached a spend limit.

                    - `BetaManagedAgentsGlobToolConfig object`

                      Configuration for the glob tool.

                      - `type: "glob"`

                      - `enabled: boolean`

                      - `name: "glob"`

                      - `permission_policy: BetaManagedAgentsAlwaysAllowPolicy or BetaManagedAgentsAlwaysAskPolicy or BetaManagedAgentsAutoPolicy`

                        Permission policy for tool execution.

                        - `BetaManagedAgentsAlwaysAllowPolicy object`

                          Tool calls are automatically approved without user confirmation.

                        - `BetaManagedAgentsAlwaysAskPolicy object`

                          Tool calls require user confirmation before execution.

                        - `BetaManagedAgentsAutoPolicy object`

                          The server decides each tool call individually: it judges, from the tool, its input, and the session content so far, whether the call is safe to execute or high-risk, and evaluates it to allow when judged safe and to deny when judged high-risk. A call the server cannot reach a judgement on evaluates to ask, or for some causes to deny, for example when the organization is out of credits or has reached a spend limit.

                    - `BetaManagedAgentsGrepToolConfig object`

                      Configuration for the grep tool.

                      - `type: "grep"`

                      - `enabled: boolean`

                      - `name: "grep"`

                      - `permission_policy: BetaManagedAgentsAlwaysAllowPolicy or BetaManagedAgentsAlwaysAskPolicy or BetaManagedAgentsAutoPolicy`

                        Permission policy for tool execution.

                        - `BetaManagedAgentsAlwaysAllowPolicy object`

                          Tool calls are automatically approved without user confirmation.

                        - `BetaManagedAgentsAlwaysAskPolicy object`

                          Tool calls require user confirmation before execution.

                        - `BetaManagedAgentsAutoPolicy object`

                          The server decides each tool call individually: it judges, from the tool, its input, and the session content so far, whether the call is safe to execute or high-risk, and evaluates it to allow when judged safe and to deny when judged high-risk. A call the server cannot reach a judgement on evaluates to ask, or for some causes to deny, for example when the organization is out of credits or has reached a spend limit.

                    - `BetaManagedAgentsWebFetchToolConfig object`

                      Configuration for the web_fetch tool.

                      - `type: "web_fetch"`

                      - `enabled: boolean`

                      - `name: "web_fetch"`

                      - `permission_policy: BetaManagedAgentsAlwaysAllowPolicy or BetaManagedAgentsAlwaysAskPolicy or BetaManagedAgentsAutoPolicy`

                        Permission policy for tool execution.

                        - `BetaManagedAgentsAlwaysAllowPolicy object`

                          Tool calls are automatically approved without user confirmation.

                        - `BetaManagedAgentsAlwaysAskPolicy object`

                          Tool calls require user confirmation before execution.

                        - `BetaManagedAgentsAutoPolicy object`

                          The server decides each tool call individually: it judges, from the tool, its input, and the session content so far, whether the call is safe to execute or high-risk, and evaluates it to allow when judged safe and to deny when judged high-risk. A call the server cannot reach a judgement on evaluates to ask, or for some causes to deny, for example when the organization is out of credits or has reached a spend limit.

                      - `url_sources: BetaManagedAgentsWebFetchURLSources or null`

                        Which sources contribute URLs the tool may fetch, always in the object form. Null when not set, which allows every source.

                        - `client_tool_results: BetaManagedAgentsWebFetchURLSourceToolFilter or null`

                          Which custom tools' results contribute URLs that may be fetched. Null when not set, which allows every custom tool's results.

                          - `BetaManagedAgentsWebFetchURLSourceAll object`

                            Every URL from this source may be fetched. This is the default.

                            - `type: "all"`

                          - `BetaManagedAgentsWebFetchURLSourceNone object`

                            This source contributes no URLs that may be fetched.

                            - `type: "none"`

                          - `BetaManagedAgentsWebFetchURLSourceOnly object`

                            Only the named tools' results contribute URLs that may be fetched.

                            - `type: "only"`

                            - `tools: array of BetaManagedAgentsWebFetchURLSourceToolReference`

                              The tools whose results contribute. Between 1 and 128 entries, each with a different name. An empty list is rejected; use "none" to allow no tool's results.

                              - `type: "tool_reference"`

                                Must be "tool_reference".

                              - `name: string`

                                Name of the tool. Compared exactly, so upper and lower case letters are different.

                                minLength: 1, maxLength: 128

                          - `BetaManagedAgentsWebFetchURLSourceExcept object`

                            Every tool's results contribute URLs that may be fetched, except the named tools' results.

                            - `type: "except"`

                            - `tools: array of BetaManagedAgentsWebFetchURLSourceToolReference`

                              The tools whose results do not contribute. Between 1 and 128 entries, each with a different name. An empty list is rejected; use "all" to leave out no tool's results.

                              - `type: "tool_reference"`

                                Must be "tool_reference".

                              - `name: string`

                                Name of the tool. Compared exactly, so upper and lower case letters are different.

                                minLength: 1, maxLength: 128

                        - `server_tool_results: BetaManagedAgentsWebFetchURLSourceToolFilter or null`

                          Which of the web_search and web_fetch tools' results contribute URLs that may be fetched. Null when not set, which allows both.

                        - `user_input: BetaManagedAgentsWebFetchURLSourceUserInput or null`

                          Whether URLs in the text of user messages may be fetched. Null when not set, which allows them.

                          - `BetaManagedAgentsWebFetchURLSourceAll object`

                            Every URL from this source may be fetched. This is the default.

                          - `BetaManagedAgentsWebFetchURLSourceNone object`

                            This source contributes no URLs that may be fetched.

                      - `allowed_domains: optional array of string`

                      - `blocked_domains: optional array of string`

                      - `max_content_tokens: optional number or null`

                        format: int32

                    - `BetaManagedAgentsWebSearchToolConfig object`

                      Configuration for the web_search tool.

                      - `type: "web_search"`

                      - `enabled: boolean`

                      - `name: "web_search"`

                      - `permission_policy: BetaManagedAgentsAlwaysAllowPolicy or BetaManagedAgentsAlwaysAskPolicy or BetaManagedAgentsAutoPolicy`

                        Permission policy for tool execution.

                        - `BetaManagedAgentsAlwaysAllowPolicy object`

                          Tool calls are automatically approved without user confirmation.

                        - `BetaManagedAgentsAlwaysAskPolicy object`

                          Tool calls require user confirmation before execution.

                        - `BetaManagedAgentsAutoPolicy object`

                          The server decides each tool call individually: it judges, from the tool, its input, and the session content so far, whether the call is safe to execute or high-risk, and evaluates it to allow when judged safe and to deny when judged high-risk. A call the server cannot reach a judgement on evaluates to ask, or for some causes to deny, for example when the organization is out of credits or has reached a spend limit.

                      - `allowed_domains: optional array of string`

                      - `blocked_domains: optional array of string`

                      - `user_location: optional BetaManagedAgentsUserLocation or null`

                        Approximate user location for search result localization.

                        - `type: "approximate"`

                          Location precision. Only "approximate" is supported.

                        - `city: optional string or null`

                          City name.

                          minLength: 1, maxLength: 255

                        - `country: optional string or null`

                          Two-letter ISO 3166-1 country code, uppercase.

                          pattern: ^[A-Z]{2}$

                        - `region: optional string or null`

                          Region or state name.

                          minLength: 1, maxLength: 255

                        - `timezone: optional string or null`

                          IANA timezone identifier, e.g. "America/Los_Angeles".

                          minLength: 1, maxLength: 255

                  - `default_config: BetaManagedAgentsAgentToolsetDefaultConfig`

                    Resolved default configuration for agent tools.

                    - `enabled: boolean`

                    - `permission_policy: BetaManagedAgentsAlwaysAllowPolicy or BetaManagedAgentsAlwaysAskPolicy or BetaManagedAgentsAutoPolicy`

                      Permission policy for tool execution.

                      - `BetaManagedAgentsAlwaysAllowPolicy object`

                        Tool calls are automatically approved without user confirmation.

                      - `BetaManagedAgentsAlwaysAskPolicy object`

                        Tool calls require user confirmation before execution.

                      - `BetaManagedAgentsAutoPolicy object`

                        The server decides each tool call individually: it judges, from the tool, its input, and the session content so far, whether the call is safe to execute or high-risk, and evaluates it to allow when judged safe and to deny when judged high-risk. A call the server cannot reach a judgement on evaluates to ask, or for some causes to deny, for example when the organization is out of credits or has reached a spend limit.

                - `BetaManagedAgentsMCPToolset object`

                  - `type: "mcp_toolset"`

                  - `configs: array of BetaManagedAgentsMCPToolConfig`

                    - `enabled: boolean`

                    - `name: string`

                    - `permission_policy: BetaManagedAgentsAlwaysAllowPolicy or BetaManagedAgentsAlwaysAskPolicy or BetaManagedAgentsAutoPolicy`

                      Permission policy for tool execution.

                      - `BetaManagedAgentsAlwaysAllowPolicy object`

                        Tool calls are automatically approved without user confirmation.

                      - `BetaManagedAgentsAlwaysAskPolicy object`

                        Tool calls require user confirmation before execution.

                      - `BetaManagedAgentsAutoPolicy object`

                        The server decides each tool call individually: it judges, from the tool, its input, and the session content so far, whether the call is safe to execute or high-risk, and evaluates it to allow when judged safe and to deny when judged high-risk. A call the server cannot reach a judgement on evaluates to ask, or for some causes to deny, for example when the organization is out of credits or has reached a spend limit.

                  - `default_config: BetaManagedAgentsMCPToolsetDefaultConfig`

                    Resolved default configuration for all tools from an MCP server.

                    - `enabled: boolean`

                    - `permission_policy: BetaManagedAgentsAlwaysAllowPolicy or BetaManagedAgentsAlwaysAskPolicy or BetaManagedAgentsAutoPolicy`

                      Permission policy for tool execution.

                      - `BetaManagedAgentsAlwaysAllowPolicy object`

                        Tool calls are automatically approved without user confirmation.

                      - `BetaManagedAgentsAlwaysAskPolicy object`

                        Tool calls require user confirmation before execution.

                      - `BetaManagedAgentsAutoPolicy object`

                        The server decides each tool call individually: it judges, from the tool, its input, and the session content so far, whether the call is safe to execute or high-risk, and evaluates it to allow when judged safe and to deny when judged high-risk. A call the server cannot reach a judgement on evaluates to ask, or for some causes to deny, for example when the organization is out of credits or has reached a spend limit.

                  - `mcp_server_name: string`

                - `BetaManagedAgentsCustomTool object`

                  A custom tool as returned in API responses.

                  - `type: "custom"`

                  - `description: string`

                  - `input_schema: BetaManagedAgentsCustomToolInputSchema`

                    JSON Schema for custom tool input parameters.

                    - `type: "object"`

                    - `properties: optional map[unknown] or null`

                    - `required: optional array of string or null`

                  - `name: string`

                  - `permission_policy: optional BetaManagedAgentsAlwaysAllowPolicy or BetaManagedAgentsAlwaysAskPolicy or BetaManagedAgentsAutoPolicy`

                    Permission policy for this tool. Can be absent when none was set, which means always_allow.

                    - `BetaManagedAgentsAlwaysAllowPolicy object`

                      Tool calls are automatically approved without user confirmation.

                    - `BetaManagedAgentsAlwaysAskPolicy object`

                      Tool calls require user confirmation before execution.

                    - `BetaManagedAgentsAutoPolicy object`

                      The server decides each tool call individually: it judges, from the tool, its input, and the session content so far, whether the call is safe to execute or high-risk, and evaluates it to allow when judged safe and to deny when judged high-risk. A call the server cannot reach a judgement on evaluates to ask, or for some causes to deny, for example when the organization is out of credits or has reached a spend limit.

              - `version: number`

                format: int32

            - `BetaManagedAgentsAdvisor object`

              Platform advisor roster entry: a model the session's primary thread may consult mid-turn.

              - `type: "advisor"`

              - `model: string`

                The advisor model id.

        - `BetaManagedAgentsSessionMultiagent20261001 object`

          Resolved multiagent configuration with three members, as copied to the `session` at creation.

          - `type: "multiagent_20261001"`

          - `advisor: BetaManagedAgentsMultiagentAdvisor`

            Whether the session's primary thread can consult an advisor model.

            - `BetaManagedAgentsMultiagentAdvisorEnabled object`

              The session's primary thread can consult `model` mid-turn.

              - `type: "enabled"`

              - `model: string`

                The advisor model id.

            - `BetaManagedAgentsMultiagentAdvisorDisabled object`

              The agent has no advisor.

              - `type: "disabled"`

          - `subagents: BetaManagedAgentsSessionMultiagentSubagents`

            Whether the agent can spawn session threads.

            - `BetaManagedAgentsSessionMultiagentSubagentsEnabled object`

              The agent can spawn session threads.

              - `type: "enabled"`

              - `inline_agents: BetaManagedAgentsMultiagentInlineAgents`

                Whether the agent can define inline agents, which are not saved, when it spawns session threads.

                - `BetaManagedAgentsMultiagentInlineAgentsEnabled object`

                  The agent can define inline agents.

                  - `type: "enabled"`

                - `BetaManagedAgentsMultiagentInlineAgentsDisabled object`

                  The agent cannot define inline agents.

                  - `type: "disabled"`

              - `predefined_agents: array of BetaManagedAgentsSessionThreadAgent`

                Full `agent` definitions of the predefined agents, which are saved agents that this agent can spawn as session threads.

                - `type: "agent"`

                - `id: string`

                - `description: string or null`

                - `execution_identity: BetaManagedAgentsExecutionIdentity`

                  Execution principal snapshotted from the agent at session creation. Always present; `{"type": "service_account"}` when runs carry no customer-named principal.

                - `mcp_servers: array of BetaManagedAgentsMCPServerURLDefinition`

                - `model: BetaManagedAgentsModelConfig`

                  Model identifier and configuration.

                - `name: string`

                - `skills: array of BetaManagedAgentsAnthropicSkill or BetaManagedAgentsCustomSkill`

                - `system: string or null`

                - `tools: array of BetaManagedAgentsAgentToolset20260401 or BetaManagedAgentsMCPToolset or BetaManagedAgentsCustomTool`

                - `version: number`

                  format: int32

            - `BetaManagedAgentsMultiagentSubagentsDisabled object`

              The agent cannot spawn session threads.

              - `type: "disabled"`

          - `workflows: BetaManagedAgentsSessionMultiagentWorkflows`

            Whether the agent can start workflow runs.

            - `BetaManagedAgentsSessionMultiagentWorkflowsEnabled object`

              The agent can start workflow runs.

              - `type: "enabled"`

              - `inline_agents: BetaManagedAgentsMultiagentInlineAgents`

                Whether a run's plan can define inline agents, which are not saved.

              - `predefined_agents: array of BetaManagedAgentsSessionThreadAgent`

                Full `agent` definitions of the predefined agents, which are saved agents that a run's plan can use.

                - `type: "agent"`

                - `id: string`

                - `description: string or null`

                - `execution_identity: BetaManagedAgentsExecutionIdentity`

                  Execution principal snapshotted from the agent at session creation. Always present; `{"type": "service_account"}` when runs carry no customer-named principal.

                - `mcp_servers: array of BetaManagedAgentsMCPServerURLDefinition`

                - `model: BetaManagedAgentsModelConfig`

                  Model identifier and configuration.

                - `name: string`

                - `skills: array of BetaManagedAgentsAnthropicSkill or BetaManagedAgentsCustomSkill`

                - `system: string or null`

                - `tools: array of BetaManagedAgentsAgentToolset20260401 or BetaManagedAgentsMCPToolset or BetaManagedAgentsCustomTool`

                - `version: number`

                  format: int32

            - `BetaManagedAgentsMultiagentWorkflowsDisabled object`

              The agent cannot start workflow runs.

              - `type: "disabled"`

      - `name: string`

      - `skills: array of BetaManagedAgentsAnthropicSkill or BetaManagedAgentsCustomSkill`

        - `BetaManagedAgentsAnthropicSkill object`

          A resolved Anthropic-managed skill.

        - `BetaManagedAgentsCustomSkill object`

          A resolved user-created custom skill.

      - `system: string or null`

      - `tools: array of BetaManagedAgentsAgentToolset20260401 or BetaManagedAgentsMCPToolset or BetaManagedAgentsCustomTool`

        - `BetaManagedAgentsAgentToolset20260401 object`

        - `BetaManagedAgentsMCPToolset object`

        - `BetaManagedAgentsCustomTool object`

          A custom tool as returned in API responses.

      - `version: number`

        format: int32

    - `budget: optional BetaManagedAgentsBudgetLimit or null`

      The session's budget after the update: the new budget when set or replaced, or null when the update removed it. Present only when the update changed the budget.

      - `type: "limit"`

      - `max_list_cost: BetaMonetaryAmount`

        Maximum list cost the session may accrue. List price is used regardless of any negotiated discount, so the cap fires at or before the actual charge.

        - `amount: string`

          Amount in minor units of the currency, as an integer decimal string with no leading zeros: "2500" is $25.00 and "50" is fifty cents. A string rather than a number so no float rounding is ever applied.

          maxLength: 19, pattern: ^(0|[1-9]\d*)$

        - `currency: BetaCurrency`

          Uppercase ISO-4217 currency code. `USD` is the only currency currently supported; the accepted set is closed and grows only when a new currency is priced.

    - `metadata: optional map[string]`

      The session's full metadata bag after the update. Present when the update set non-empty metadata; absent when metadata was unchanged or cleared to empty.

    - `title: optional string or null`

      The session's new title. Present only when the update changed it.

  - `BetaManagedAgentsStartEvent object`

    Opens a preview of a buffered event. Carries the previewed event's type and id only. Followed by zero or more event_delta events with the same event id, normally concluded by the buffered event carrying that id. If the producing model request ends without that event (an error or interrupt mid-stream), its terminal span.model_request_end closes the preview. Only sent on stream connections that opt in via event_deltas; never appears in event history.

    - `type: "event_start"`

    - `event: BetaManagedAgentsStartEventPreview`

      The previewed event's type and id. The event type determines which delta types the preview's event_delta events carry: agent.message events stream content_delta fragments; agent.thinking previews are start-only — no deltas follow, and the buffered agent.thinking with the same id concludes them.

      - `BetaManagedAgentsAgentMessagePreview object`

        - `type: "agent.message"`

        - `id: string`

          The id the buffered agent.message will carry if it is emitted. Matches the event_id on this preview's event_delta events.

      - `BetaManagedAgentsAgentThinkingPreview object`

        - `type: "agent.thinking"`

        - `id: string`

          The id the buffered agent.thinking will carry if it is emitted. Start-only — no event_delta events follow.

  - `BetaManagedAgentsDeltaEvent object`

    An incremental update to an event that is still being streamed. Deltas are best-effort and may stop early; when the buffered event with id == event_id is produced it carries the complete content. A model request that ends early (an error or interrupt) produces no buffered event — its terminal span.model_request_end closes the preview. Only sent on stream connections that opt in via event_deltas; never appears in event history.

    - `type: "event_delta"`

    - `delta: BetaManagedAgentsDeltaContent`

      One fragment of the previewed event. The delta type is named for the previewed event's field it streams into: agent.message events stream content_delta fragments, each a partial element of the content array.

      - `type: "content_delta"`

      - `content: BetaManagedAgentsTextBlock`

        A partial element of the content array at index, typed like the element itself — the same shape the buffered agent.message carries in content.

      - `index: optional number`

        Which entry in the previewed event's content array this fragment lands in. Insert content as that entry when the index is new; append to the existing entry otherwise.

    - `event_id: string`

      The id of the event being previewed. Matches event.id on the corresponding event_start and the buffered event that reconciles the preview.

  - `BetaManagedAgentsSystemMessageEvent object`

    A mid-conversation system message event. Carries system-role content that is appended to the session as a `role: "system"` turn.

    - `type: "system.message"`

    - `id: string`

      Unique identifier for this event.

    - `content: array of BetaManagedAgentsSystemContentBlock`

      System content blocks. Text-only.

      - `type: "text"`

      - `text: string`

        The text content.

        minLength: 1

    - `processed_at: optional string or null`

      Timestamp when this system message was processed.

      format: date-time

  - `BetaManagedAgentsSessionUsageEvent object`

    Periodic snapshot of the session's cumulative usage and tracked list cost.

    - `type: "session.usage"`

    - `id: string`

      Unique identifier for this event.

    - `processed_at: string`

      Timestamp when the snapshot was taken.

      format: date-time

    - `usage: BetaManagedAgentsSessionUsageSnapshot`

      The session's cumulative usage at the snapshot time.

      - `active_seconds: optional number`

        Cumulative time in seconds during which the session had at least one thread in running status. Overlapping activity from concurrent threads is counted once. This is the duration the session's runtime cost is priced on.

        format: double

      - `cache_creation: optional BetaManagedAgentsCacheCreationUsage`

        Tokens used to create prompt cache entries, broken down by cache TTL.

        - `ephemeral_1h_input_tokens: optional number`

          Tokens used to create 1-hour ephemeral cache entries.

          format: int64

        - `ephemeral_5m_input_tokens: optional number`

          Tokens used to create 5-minute ephemeral cache entries.

          format: int64

      - `cache_read_input_tokens: optional number`

        Total tokens read from prompt cache.

        format: int64

      - `input_tokens: optional number`

        Total input tokens consumed across all turns.

        format: int64

      - `list_cost: optional BetaMonetaryAmount`

        Cumulative list cost of the session across all turns, priced at public list rates.

      - `output_tokens: optional number`

        Total output tokens generated across all turns.

        format: int64

      - `server_tool_use: optional BetaManagedAgentsServerToolUsage`

        Cumulative server-executed tool usage across all turns.

        - `web_fetch_requests: optional number`

          Number of server-executed web fetch requests.

          format: int32

        - `web_search_requests: optional number`

          Number of server-executed web search requests.

          format: int32

    - `budget: optional BetaManagedAgentsBudgetLimit or null`

      The session's configured budget at the snapshot time, or null when the session has no budget.

  - `BetaManagedAgentsWorkflowRunCreatedEvent object`

    A workflow run was created. A workflow run is background work that the session's agent starts. Emitted once per run, before the run's other `workflow_run.*` events.

    - `type: "workflow_run.created"`

    - `id: string`

      Unique identifier for this event.

    - `description: string or null`

      Description that the agent gave the run, passed on as written, or `null` if it gave none.

    - `name: string`

      Name that the agent gave the run, passed on as written, or a name that the server assigned.

    - `phases: array of BetaManagedAgentsWorkflowRunPhase`

      The phases that the run's plan declares, in the plan's order. Can be empty.

      - `id: string`

        Unique identifier for the phase.

      - `description: string or null`

        Description that the agent gave the phase, passed on as written, or `null` if it gave none.

      - `name: string`

        Name that the agent gave the phase, passed on as written.

    - `processed_at: string`

      Timestamp when this event was processed.

      format: date-time

    - `workflow_run_id: string`

      Identifier of the run. The same value is on all of the run's `workflow_run.*` events.

  - `BetaManagedAgentsWorkflowRunStatusEndedEvent object`

    A workflow run ended. Emitted once per run, as the last of the run's `workflow_run.*` events.

    - `type: "workflow_run.status_ended"`

    - `id: string`

      Unique identifier for this event.

    - `processed_at: string`

      Timestamp when this event was processed.

      format: date-time

    - `result: BetaManagedAgentsWorkflowRunResult`

      How the run ended.

      - `BetaManagedAgentsWorkflowRunResultCompleted object`

        The run's plan, a program that the agent wrote, finished. This does not say whether the work succeeded.

        - `type: "completed"`

      - `BetaManagedAgentsWorkflowRunResultErrorObject object`

        The run failed or reached its time limit.

        - `type: "error"`

        - `error: BetaManagedAgentsWorkflowRunErrorObject`

          Why the run did not finish.

          - `BetaManagedAgentsTimeoutWorkflowRunErrorObject object`

            The run reached its time limit.

            - `type: "timeout_error"`

            - `message: string`

              Short explanation written by the server. It never contains content from the run or its agents.

          - `BetaManagedAgentsProgramWorkflowRunErrorObject object`

            The plan, a program that the agent wrote, failed, or the server refused it.

            - `type: "program_error"`

            - `message: string`

              Short explanation written by the server. It never contains content from the run or its agents.

          - `BetaManagedAgentsUnknownWorkflowRunErrorObject object`

            A failure that has no type of its own.

            - `type: "unknown_error"`

            - `message: string`

              Short explanation written by the server. It never contains content from the run or its agents.

          - `BetaManagedAgentsThreadLimitWorkflowRunErrorObject object`

            The run exceeded the limit on the number of threads that a run can create.

            - `type: "thread_limit_error"`

            - `message: string`

              Short explanation written by the server. It never contains content from the run or its agents.

          - `BetaManagedAgentsMaxWorkflowRunsWorkflowRunErrorObject object`

            No run was created, because the session was at its limit of open workflow runs, which are runs that have not ended. Only `workflow_run.error` carries this type.

            - `type: "max_workflow_runs_error"`

            - `message: string`

              Short explanation written by the server. It never contains content from the run or its agents.

      - `BetaManagedAgentsWorkflowRunResultStopped object`

        The agent stopped the run.

        - `type: "stopped"`

    - `workflow_run_id: string`

      Identifier of the run. The same value is on all of the run's `workflow_run.*` events.

  - `BetaManagedAgentsWorkflowRunPhaseStartedEvent object`

    A workflow run's plan entered a phase.

    - `type: "workflow_run.phase_started"`

    - `id: string`

      Unique identifier for this event.

    - `processed_at: string`

      Timestamp when this event was processed.

      format: date-time

    - `workflow_run_id: string`

      Identifier of the run. The same value is on all of the run's `workflow_run.*` events.

    - `workflow_run_phase_id: string`

      Identifier of the phase, as in `phases` on the run's `workflow_run.created` event.

  - `BetaManagedAgentsWorkflowRunPhaseEndedEvent object`

    A workflow run's plan left a phase, or the run's end closed it. Emitted once for every `workflow_run.phase_started` event, before the run's `workflow_run.status_ended` event. The event does not say whether the plan finished the phase's work, or why it left.

    - `type: "workflow_run.phase_ended"`

    - `id: string`

      Unique identifier for this event.

    - `phase_started_id: string`

      Identifier of the `workflow_run.phase_started` event that opened the phase.

    - `processed_at: string`

      Timestamp when this event was processed.

      format: date-time

    - `workflow_run_id: string`

      Identifier of the run. The same value is on all of the run's `workflow_run.*` events.

    - `workflow_run_phase_id: string`

      Identifier of the phase, as in `phases` on the run's `workflow_run.created` event.

  - `BetaManagedAgentsWorkflowRunStatusRunningEvent object`

    A workflow run is running. Emitted when the run starts to execute, and each time it resumes after being idle. A run that starts idle emits `workflow_run.status_idle` first.

    - `type: "workflow_run.status_running"`

    - `id: string`

      Unique identifier for this event.

    - `processed_at: string`

      Timestamp when this event was processed.

      format: date-time

    - `workflow_run_id: string`

      Identifier of the run. The same value is on all of the run's `workflow_run.*` events.

  - `BetaManagedAgentsWorkflowRunStatusIdleEvent object`

    A workflow run is idle. Emitted each time the run goes idle, whatever the cause. If the run ends while idle, no `workflow_run.status_running` comes between this event and its `workflow_run.status_ended`.

    - `type: "workflow_run.status_idle"`

    - `id: string`

      Unique identifier for this event.

    - `processed_at: string`

      Timestamp when this event was processed.

      format: date-time

    - `workflow_run_id: string`

      Identifier of the run. The same value is on all of the run's `workflow_run.*` events.

  - `BetaManagedAgentsWorkflowRunErrorEvent object`

    A workflow run met an error, or an error kept a run from being created. A run that ends with a `result.type` of `error` emits this event before its `workflow_run.status_ended`, with the same `error`.

    - `type: "workflow_run.error"`

    - `id: string`

      Unique identifier for this event.

    - `error: BetaManagedAgentsWorkflowRunErrorObject`

      Why the run did not finish, or was not created.

    - `processed_at: string`

      Timestamp when this event was processed.

      format: date-time

    - `workflow_run_id: string or null`

      Identifier of the run that met the error, or `null` when the error kept a run from being created.

## Threads › Events

### List Session Thread Events

**GET** `/v1/sessions/{session_id}/threads/{thread_id}/events`

List Session Thread Events

#### Path parameters

- `session_id: string`

- `thread_id: string`

#### Query parameters

- `limit: optional number`

  format: int32, maximum: 1000

- `page: optional string`

#### Headers

- `"anthropic-version": optional string`

  The version of the Claude API you want to use.

  Read more about versioning and our version history [here](https://platform.claude.com/docs/en/api/versioning?sdk=http).

- `"anthropic-beta": optional array of AnthropicBeta`

  This endpoint is in beta: requests must send `managed-agents-2026-04-01` in this header.

  - `string`

  - `"computer-use-2024-10-22"`

  - `"computer-use-2025-01-24"`

  - `"output-128k-2025-02-19"`

  - `"mcp-client-2025-04-04"`

  - `"mcp-client-2025-11-20"`

  - `"dev-full-thinking-2025-05-14"`

  - `"interleaved-thinking-2025-05-14"`

  - `"code-execution-2025-05-22"`

  - `"context-1m-2025-08-07"`

  - `"context-management-2025-06-27"`

  - `"model-context-window-exceeded-2025-08-26"`

  - `"fast-mode-2026-02-01"`

  - `"output-300k-2026-03-24"`

  - `"user-profiles-2026-03-24"`

  - `"user-profiles-2026-08-18"`

  - `"user-profiles-2026-09-04"`

  - `"advisor-tool-2026-03-01"`

  - `"managed-agents-2026-04-01"`

  - `"dreaming-2026-04-21"`

  - `"thinking-token-count-2026-05-13"`

  - `"server-side-fallback-2026-06-01"`

  - `"server-side-fallback-2026-07-01"`

  - `"fallback-credit-2026-06-01"`

  - `"fallback-credit-2026-07-01"`

  - `"agent-memory-2026-07-22"`

  - `"mid-conversation-tool-changes-2026-07-01"`

  - `"compact-2026-01-12"`

  - `"computer-use-2025-11-24"`

  - `"mcp-tunnels-2026-06-22"`

  - `"structured-outputs-2025-11-13"`

  - `"task-budgets-2026-03-13"`

  - `"thinking-display-updates-2026-08-18"`

  - `"mid-conversation-output-config-2026-07-01"`

  - `"thinking-binding-controls-2026-08-01"`

  - `"mid-conversation-system-clear-at-2026-08-21"`

  - `"compact-2026-09-04"`

  - `"inline-tools-2026-09-15"`

  - `"mcp-client-2026-09-15"`

  - `"ce-plugins-2026-09-01"`

  - `"spend-limit-reads-2026-09-26"`

  - `"telemetry-destinations-2026-08-11"`

  - `"webhooks-2026-10-07"`

  - `"admin-user-sign-out-2026-10-08"`

  - `"message-threads-2026-08-12"`

  - `"analytics-usage-cost-2026-08-24"`

  - `"experimental-claude-tag-2026-10-21"`

  - `"admin-ip-allowlist-2026-10-22"`

  - `"ce-claude-code-managed-settings-2026-10-06"`

  - `"ce-connectors-2026-09-16"`

  - `"ce-project-tags-2026-10-09"`

  - `"efs-2026-10-01"`

  - `"google-managed-data-controls-2026-09-01"`

  - `"mcp-client-2026-11-21"`

  - `"platform-efs-attestation-2026-11-05"`

  - `"resumption-2026-10-08"`

  - `"thinking-display-titles-2026-12-01"`

  - `"user-profiles-billing-2026-10-01"`

- `"anthropic-workspace-id": optional string`

  Optional header to select the Workspace for this request. The value is a Workspace ID (for example, `wrkspc_011CZkZaBF1tNoB5wlCeusgy`).

  Only needed for credentials that can act on more than one Workspace. A credential that belongs to a specific Workspace may omit it; if sent, it must match that Workspace.

#### Returns

- `data: optional array of BetaManagedAgentsSessionEvent`

  Events for the thread, ordered by `processed_at`.

  - `BetaManagedAgentsUserMessageEvent object`

    A user message event in the session conversation.

    - `type: "user.message"`

    - `id: string`

      Unique identifier for this event.

    - `content: array of BetaManagedAgentsTextBlock or BetaManagedAgentsImageBlock or BetaManagedAgentsDocumentBlock or BetaManagedAgentsRedactedBlock`

      Array of content blocks comprising the user message.

      - `BetaManagedAgentsTextBlock object`

        Regular text content.

        - `type: "text"`

        - `text: string`

          The text content.

          minLength: 1

      - `BetaManagedAgentsImageBlock object`

        Image content specified directly as base64 data or as a reference via a URL.

        - `type: "image"`

        - `source: BetaManagedAgentsBase64ImageSource or BetaManagedAgentsURLImageSource or BetaManagedAgentsFileImageSource`

          The source of the image data.

          - `BetaManagedAgentsBase64ImageSource object`

            Base64-encoded image data.

            - `type: "base64"`

            - `data: string`

              Base64-encoded image data.

              minLength: 1

            - `media_type: string`

              MIME type of the image (e.g., "image/png", "image/jpeg", "image/gif", "image/webp").

              minLength: 1

          - `BetaManagedAgentsURLImageSource object`

            Image referenced by URL.

            - `type: "url"`

            - `url: string`

              URL of the image to fetch.

              minLength: 1

          - `BetaManagedAgentsFileImageSource object`

            Image referenced by file ID.

            - `type: "file"`

            - `file_id: string`

              ID of a previously uploaded file.

              minLength: 1

      - `BetaManagedAgentsDocumentBlock object`

        Document content, either specified directly as base64 data, as text, or as a reference via a URL.

        - `type: "document"`

        - `source: BetaManagedAgentsBase64DocumentSource or BetaManagedAgentsPlainTextDocumentSource or BetaManagedAgentsURLDocumentSource or BetaManagedAgentsFileDocumentSource`

          The source of the document data.

          - `BetaManagedAgentsBase64DocumentSource object`

            Base64-encoded document data.

            - `type: "base64"`

            - `data: string`

              Base64-encoded document data.

              minLength: 1

            - `media_type: string`

              MIME type of the document (e.g., "application/pdf").

              minLength: 1

          - `BetaManagedAgentsPlainTextDocumentSource object`

            Plain text document content.

            - `type: "text"`

            - `data: string`

              The plain text content.

              minLength: 1

            - `media_type: "text/plain"`

              MIME type of the text content. Must be "text/plain".

          - `BetaManagedAgentsURLDocumentSource object`

            Document referenced by URL.

            - `type: "url"`

            - `url: string`

              URL of the document to fetch.

              minLength: 1

          - `BetaManagedAgentsFileDocumentSource object`

            Document referenced by file ID.

            - `type: "file"`

            - `file_id: string`

              ID of a previously uploaded file.

              minLength: 1

        - `context: optional string or null`

          Additional context about the document for the model.

        - `title: optional string or null`

          The title of the document.

      - `BetaManagedAgentsRedactedBlock object`

        Placeholder for content withheld by Anthropic model policy.

        - `type: "redacted"`

    - `processed_at: optional string or null`

      Timestamp when the agent finished processing this message.

      format: date-time

  - `BetaManagedAgentsUserInterruptEvent object`

    An interrupt event that pauses agent execution and returns control to the user.

    - `type: "user.interrupt"`

    - `id: string`

      Unique identifier for this event.

    - `processed_at: optional string or null`

      Timestamp when the interrupt was processed.

      format: date-time

    - `session_thread_id: optional string or null`

      If absent, interrupts every non-archived thread in a multiagent session (or the primary alone in a single-agent session). If present, interrupts only the named thread.

  - `BetaManagedAgentsUserToolConfirmationEvent object`

    A tool confirmation event that approves or denies a pending tool execution.

    - `type: "user.tool_confirmation"`

    - `id: string`

      Unique identifier for this event.

    - `result: "allow" or "deny"`

      The confirmation result: 'allow' or 'deny'.

      - `"allow"`

      - `"deny"`

    - `tool_use_id: string`

      The id of the `agent.tool_use`, `agent.mcp_tool_use` or `agent.custom_tool_use` event this confirmation answers. That event has `evaluated_permission` `ask`. A `session.status_idle` [event's](https://platform.claude.com/docs/en/api/beta/sessions/events/list?sdk=http#beta_managed_agents_session_requires_action.event_ids) `stop_reason.event_ids` field can also list the id, but that event can come much later, or never.

    - `deny_message: optional string or null`

      Optional message providing context for a 'deny' decision. Only allowed when result is 'deny'.

      maxLength: 10000

    - `processed_at: optional string or null`

      Timestamp when the confirmation was processed.

      format: date-time

    - `session_thread_id: optional string or null`

      Set by the server to the subagent thread this confirmation was routed to. Omitted when it was routed to the primary thread.

  - `BetaManagedAgentsUserCustomToolResultEvent object`

    Event sent by the client providing the result of a custom tool execution.

    - `type: "user.custom_tool_result"`

    - `id: string`

      Unique identifier for this event.

    - `custom_tool_use_id: string`

      The id of the `agent.custom_tool_use` event this result corresponds to. A `session.status_idle` [event's](https://platform.claude.com/docs/en/api/beta/sessions/events/list?sdk=http#beta_managed_agents_session_requires_action.event_ids) `stop_reason.event_ids` field can also list the id, but that event can come much later, or never.

    - `content: optional array of BetaManagedAgentsTextBlock or BetaManagedAgentsImageBlock or BetaManagedAgentsDocumentBlock or BetaManagedAgentsSearchResultBlock`

      The result content returned by the tool.

      - `BetaManagedAgentsTextBlock object`

        Regular text content.

      - `BetaManagedAgentsImageBlock object`

        Image content specified directly as base64 data or as a reference via a URL.

      - `BetaManagedAgentsDocumentBlock object`

        Document content, either specified directly as base64 data, as text, or as a reference via a URL.

      - `BetaManagedAgentsSearchResultBlock object`

        A block containing a web search result.

        - `type: "search_result"`

        - `citations: BetaManagedAgentsSearchResultCitations`

          Citation settings for this search result.

          - `enabled: boolean`

            Whether citations are enabled for this search result.

        - `content: array of BetaManagedAgentsSearchResultContent`

          Array of text content blocks from the search result.

          - `type: "text"`

          - `text: string`

            The text content.

            minLength: 1

        - `source: string`

          The URL source of the search result.

          minLength: 1

        - `title: string`

          The title of the search result.

          minLength: 1

    - `is_error: optional boolean or null`

      Whether the tool execution resulted in an error.

    - `processed_at: optional string or null`

      Timestamp when this result was processed.

      format: date-time

    - `session_thread_id: optional string or null`

      Set by the server to the subagent thread this result was routed to. Omitted when it was routed to the primary thread.

  - `BetaManagedAgentsAgentCustomToolUseEvent object`

    Event emitted when the agent calls a custom tool. When `evaluated_permission` is present, act on it as soon as this event arrives, without waiting for `session.status_idle`: on `allow`, run the tool and send `user.custom_tool_result`; on `ask`, send `user.tool_confirmation`; on `deny`, do not run the tool. The session stays `running` while it has other work to do, so an idle event for this call can come much later, or never. When `evaluated_permission` is absent, no decision is shown and the server may have refused the call: run it only once a `session.status_idle` lists its id in `stop_reason.event_ids`, even if that takes a long time or never happens. In either case, the server can close a call before the client answers it, for example at an interrupt: a result for this event's id that the client did not send then appears on the thread that made the call. The call is then over: do not start the tool, stop it if it is running, and send nothing more for this id.

    - `type: "agent.custom_tool_use"`

    - `id: string`

      Unique identifier for this event.

    - `input: map[unknown]`

      Input parameters for the tool call.

    - `name: string`

      Name of the custom tool being called.

    - `processed_at: string`

      Timestamp when this tool use was processed.

      format: date-time

    - `evaluated_permission: optional BetaManagedAgentsAgentEvaluatedPermission`

      The server's permission decision for this call. allow: the call waits for the client to run the tool and send `user.custom_tool_result`. ask: the call waits for a `user.tool_confirmation` naming this event's id; if the client allows the call, it then runs the tool and sends `user.custom_tool_result` for the same id, and no new `agent.custom_tool_use` event comes for it. deny: the call is not for the client to run; the server closes it with an error result itself, and any result the client sends for this id has no effect. Can be absent, for example on events recorded before custom tools carried a permission policy. An absent value is not a decision, and the server may have refused the call: run such a call only once a `session.status_idle` lists its id in `stop_reason.event_ids`. If `evaluated_permission` is present, do not wait for an idle event.

      - `"allow"`

      - `"ask"`

      - `"deny"`

    - `evaluation: optional BetaManagedAgentsAgentToolEvaluation`

      Which resolved permission_policy produced evaluated_permission: always_allow, always_ask, or auto (with the server's per-invocation judgement). Absent when evaluated_permission is absent, and when the server refused the call before any policy applied (for example, the tool was removed from the session); such a refusal has evaluated_permission deny.

      - `BetaManagedAgentsAgentToolEvaluationAlwaysAllow object`

        The resolved permission_policy was always_allow; accompanies evaluated_permission "allow".

        - `type: "always_allow"`

      - `BetaManagedAgentsAgentToolEvaluationAlwaysAsk object`

        The resolved permission_policy was always_ask; accompanies evaluated_permission "ask".

        - `type: "always_ask"`

      - `BetaManagedAgentsAgentToolEvaluationAuto object`

        The resolved permission_policy was auto: the server judged this invocation individually.

        - `type: "auto"`

        - `evaluated_permission: BetaManagedAgentsAgentAutoEvaluatedPermission`

          The server's judgement for this invocation.

          - `BetaManagedAgentsAgentAutoEvaluatedPermissionAllow object`

            The server judged the invocation safe to execute without client approval.

            - `type: "allow"`

          - `BetaManagedAgentsAgentAutoEvaluatedPermissionAsk object`

            The server reached no judgement; the invocation is held for client approval.

            - `type: "ask"`

            - `reason_code: string`

              The judgement's grounds in registry-bound terms, for client branching and audit rather than end-user display. Open registry; currently "indeterminate" (no judgement was reached). Clients must tolerate values outside this set.

              maxLength: 64

          - `BetaManagedAgentsAgentAutoEvaluatedPermissionDeny object`

            The server judged the invocation high-risk, or reached no judgement and did not hold it for client approval (for example, because the organization is out of credits or has reached a spend limit): it is not executed, and an error tool result is appended in its place.

            - `type: "deny"`

            - `reason_code: string`

              The judgement's grounds in registry-bound terms. Open registry; currently "high_risk" (judged high-risk; the call does not run) and "indeterminate" (no judgement was reached; the call does not run). Clients must tolerate values outside this set.

              maxLength: 64

    - `session_thread_id: optional string or null`

      When set, this event was cross-posted from a subagent's thread to surface its custom tool use on the primary thread's stream. Empty on the thread's own events. Informational only: the server routes the matching `user.custom_tool_result` by `custom_tool_use_id`, so clients do not send it back.

  - `BetaManagedAgentsAgentMessageEvent object`

    An agent response event in the session conversation.

    - `type: "agent.message"`

    - `id: string`

      Unique identifier for this event.

    - `content: array of BetaManagedAgentsTextBlock or BetaManagedAgentsRedactedBlock`

      Array of text blocks comprising the agent response.

      - `BetaManagedAgentsTextBlock object`

        Regular text content.

      - `BetaManagedAgentsRedactedBlock object`

        Placeholder for content withheld by Anthropic model policy.

    - `processed_at: string`

      Timestamp when this response was generated.

      format: date-time

  - `BetaManagedAgentsAgentThinkingEvent object`

    Indicates the agent is making forward progress via extended thinking. A progress signal, not a content carrier.

    - `type: "agent.thinking"`

    - `id: string`

      Unique identifier for this event.

    - `processed_at: string`

      Timestamp when this thinking was produced.

      format: date-time

  - `BetaManagedAgentsAgentMCPToolUseEvent object`

    Event emitted when the agent invokes a tool provided by an MCP server.

    - `type: "agent.mcp_tool_use"`

    - `id: string`

      Unique identifier for this event.

    - `input: map[unknown]`

      Input parameters for the tool call.

    - `mcp_server_name: string`

      Name of the MCP server providing the tool.

    - `name: string`

      Name of the MCP tool being used.

    - `processed_at: string`

      Timestamp when this event was processed.

      format: date-time

    - `evaluated_permission: optional BetaManagedAgentsAgentEvaluatedPermission`

      The evaluated permission policy for this tool invocation.

    - `evaluation: optional BetaManagedAgentsAgentToolEvaluation`

      Which resolved permission_policy produced evaluated_permission: always_allow, always_ask, or auto (with the server's per-invocation judgement). Absent only when the server refused the call before any policy applied (for example, the named tool is not enabled in the session); such a refusal has evaluated_permission deny. An event recorded before this field existed reads as the arm its evaluated_permission implies (always_allow for allow, always_ask for ask).

    - `session_thread_id: optional string or null`

      When set, this event was cross-posted from a subagent's thread to surface its permission request on the primary thread's stream. Empty on the thread's own events. Informational only: the server routes the matching `user.tool_confirmation` by `tool_use_id`, so clients do not send it back.

  - `BetaManagedAgentsAgentMCPToolResultEvent object`

    Event representing the result of an MCP tool execution.

    - `type: "agent.mcp_tool_result"`

    - `id: string`

      Unique identifier for this event.

    - `mcp_tool_use_id: string`

      The id of the `agent.mcp_tool_use` event this result corresponds to.

    - `processed_at: string`

      Timestamp when this event was processed.

      format: date-time

    - `content: optional array of BetaManagedAgentsTextBlock or BetaManagedAgentsImageBlock or BetaManagedAgentsDocumentBlock or BetaManagedAgentsSearchResultBlock`

      The result content returned by the tool.

      - `BetaManagedAgentsTextBlock object`

        Regular text content.

      - `BetaManagedAgentsImageBlock object`

        Image content specified directly as base64 data or as a reference via a URL.

      - `BetaManagedAgentsDocumentBlock object`

        Document content, either specified directly as base64 data, as text, or as a reference via a URL.

      - `BetaManagedAgentsSearchResultBlock object`

        A block containing a web search result.

    - `is_error: optional boolean or null`

      Whether the tool execution resulted in an error.

  - `BetaManagedAgentsAgentToolUseEvent object`

    Event emitted when the agent invokes a built-in agent tool.

    - `type: "agent.tool_use"`

    - `id: string`

      Unique identifier for this event.

    - `input: map[unknown]`

      Input parameters for the tool call.

    - `name: string`

      Name of the agent tool being used.

    - `processed_at: string`

      Timestamp when this event was processed.

      format: date-time

    - `evaluated_permission: optional BetaManagedAgentsAgentEvaluatedPermission`

      The evaluated permission policy for this tool invocation.

    - `evaluation: optional BetaManagedAgentsAgentToolEvaluation`

      Which resolved permission_policy produced evaluated_permission: always_allow, always_ask, or auto (with the server's per-invocation judgement). Absent only when the server refused the call before any policy applied (for example, the named tool is not enabled in the session); such a refusal has evaluated_permission deny. An event recorded before this field existed reads as the arm its evaluated_permission implies (always_allow for allow, always_ask for ask).

    - `session_thread_id: optional string or null`

      When set, this event was cross-posted from a subagent's thread to surface its permission request on the primary thread's stream. Empty on the thread's own events. Informational only: the server routes the matching `user.tool_confirmation` or `user.tool_result` by `tool_use_id`, so clients do not send it back.

  - `BetaManagedAgentsAgentToolResultEvent object`

    Event representing the result of an agent tool execution.

    - `type: "agent.tool_result"`

    - `id: string`

      Unique identifier for this event.

    - `processed_at: string`

      Timestamp when this event was processed.

      format: date-time

    - `tool_use_id: string`

      The id of the `agent.tool_use` event this result corresponds to.

    - `content: optional array of BetaManagedAgentsTextBlock or BetaManagedAgentsImageBlock or BetaManagedAgentsDocumentBlock or BetaManagedAgentsSearchResultBlock`

      The result content returned by the tool.

      - `BetaManagedAgentsTextBlock object`

        Regular text content.

      - `BetaManagedAgentsImageBlock object`

        Image content specified directly as base64 data or as a reference via a URL.

      - `BetaManagedAgentsDocumentBlock object`

        Document content, either specified directly as base64 data, as text, or as a reference via a URL.

      - `BetaManagedAgentsSearchResultBlock object`

        A block containing a web search result.

    - `is_error: optional boolean or null`

      Whether the tool execution resulted in an error.

  - `BetaManagedAgentsAgentThreadMessageReceivedEvent object`

    Delivery event written to the target thread's input stream when an agent-to-agent message arrives.

    - `type: "agent.thread_message_received"`

    - `id: string`

      Unique identifier for this event.

    - `content: array of BetaManagedAgentsTextBlock or BetaManagedAgentsImageBlock or BetaManagedAgentsDocumentBlock or BetaManagedAgentsRedactedBlock`

      Message content blocks.

      - `BetaManagedAgentsTextBlock object`

        Regular text content.

      - `BetaManagedAgentsImageBlock object`

        Image content specified directly as base64 data or as a reference via a URL.

      - `BetaManagedAgentsDocumentBlock object`

        Document content, either specified directly as base64 data, as text, or as a reference via a URL.

      - `BetaManagedAgentsRedactedBlock object`

        Placeholder for content withheld by Anthropic model policy.

    - `from_session_thread_id: string`

      Public `sthr_` ID of the thread that sent the message.

    - `processed_at: string`

      Timestamp when the message was received.

      format: date-time

    - `from_agent_name: optional string or null`

      Name of the callable agent this message came from. Absent when received from the primary agent.

  - `BetaManagedAgentsAgentThreadMessageSentEvent object`

    Observability event emitted to the sender's output stream when an agent-to-agent message is sent.

    - `type: "agent.thread_message_sent"`

    - `id: string`

      Unique identifier for this event.

    - `content: array of BetaManagedAgentsTextBlock or BetaManagedAgentsImageBlock or BetaManagedAgentsDocumentBlock or BetaManagedAgentsRedactedBlock`

      Message content blocks.

      - `BetaManagedAgentsTextBlock object`

        Regular text content.

      - `BetaManagedAgentsImageBlock object`

        Image content specified directly as base64 data or as a reference via a URL.

      - `BetaManagedAgentsDocumentBlock object`

        Document content, either specified directly as base64 data, as text, or as a reference via a URL.

      - `BetaManagedAgentsRedactedBlock object`

        Placeholder for content withheld by Anthropic model policy.

    - `processed_at: string`

      Timestamp when the message was sent.

      format: date-time

    - `to_session_thread_id: string`

      Public `sthr_` ID of the thread the message was sent to.

    - `to_agent_name: optional string or null`

      Name of the callable agent this message was sent to. Absent when sent to the primary agent.

  - `BetaManagedAgentsAgentThreadContextCompactedEvent object`

    Indicates that context compaction (summarization) occurred during the session.

    - `type: "agent.thread_context_compacted"`

    - `id: string`

      Unique identifier for this event.

    - `processed_at: string`

      Timestamp when compaction was processed.

      format: date-time

  - `BetaManagedAgentsSessionErrorEvent object`

    An error event indicating a problem occurred during session execution.

    - `type: "session.error"`

    - `id: string`

      Unique identifier for this event.

    - `error: BetaManagedAgentsUnknownErrorObject or BetaManagedAgentsModelOverloadedErrorObject or BetaManagedAgentsModelRateLimitedErrorObject or 17 more`

      - `BetaManagedAgentsUnknownErrorObject object`

        An unknown or unexpected error occurred during session execution. A fallback variant; clients that don't recognize a new error code can match on `retry_status` and `message` alone.

        - `type: "unknown_error"`

        - `message: string`

          Human-readable error description.

        - `retry_status: BetaManagedAgentsRetryStatusRetrying or BetaManagedAgentsRetryStatusExhausted or BetaManagedAgentsRetryStatusTerminal`

          What the client should do next.

          - `BetaManagedAgentsRetryStatusRetrying object`

            The server is retrying automatically. Client should wait; the same error type may fire again as retrying, then once as exhausted when the retry budget runs out.

            - `type: "retrying"`

          - `BetaManagedAgentsRetryStatusExhausted object`

            This turn is dead and the session returns to idle. Client may send a new prompt. User messages that the agent has not yet read stay queued for a later turn. If the session has `async_tools` enabled, it can stay `running` with no time limit. The client can send a new prompt before it goes idle, which can end open tool calls. It can also go idle with `requires_action` if a tool call still waits on the client.

            - `type: "exhausted"`

          - `BetaManagedAgentsRetryStatusTerminal object`

            The session encountered a terminal error and will transition to `terminated` state.

            - `type: "terminal"`

      - `BetaManagedAgentsModelOverloadedErrorObject object`

        The model is currently overloaded. Emitted after automatic retries are exhausted.

        - `type: "model_overloaded_error"`

        - `message: string`

          Human-readable error description.

        - `retry_status: BetaManagedAgentsRetryStatusRetrying or BetaManagedAgentsRetryStatusExhausted or BetaManagedAgentsRetryStatusTerminal`

          What the client should do next.

          - `BetaManagedAgentsRetryStatusRetrying object`

            The server is retrying automatically. Client should wait; the same error type may fire again as retrying, then once as exhausted when the retry budget runs out.

          - `BetaManagedAgentsRetryStatusExhausted object`

            This turn is dead and the session returns to idle. Client may send a new prompt. User messages that the agent has not yet read stay queued for a later turn. If the session has `async_tools` enabled, it can stay `running` with no time limit. The client can send a new prompt before it goes idle, which can end open tool calls. It can also go idle with `requires_action` if a tool call still waits on the client.

          - `BetaManagedAgentsRetryStatusTerminal object`

            The session encountered a terminal error and will transition to `terminated` state.

      - `BetaManagedAgentsModelRateLimitedErrorObject object`

        The model request was rate-limited.

        - `type: "model_rate_limited_error"`

        - `message: string`

          Human-readable error description.

        - `retry_status: BetaManagedAgentsRetryStatusRetrying or BetaManagedAgentsRetryStatusExhausted or BetaManagedAgentsRetryStatusTerminal`

          What the client should do next.

          - `BetaManagedAgentsRetryStatusRetrying object`

            The server is retrying automatically. Client should wait; the same error type may fire again as retrying, then once as exhausted when the retry budget runs out.

          - `BetaManagedAgentsRetryStatusExhausted object`

            This turn is dead and the session returns to idle. Client may send a new prompt. User messages that the agent has not yet read stay queued for a later turn. If the session has `async_tools` enabled, it can stay `running` with no time limit. The client can send a new prompt before it goes idle, which can end open tool calls. It can also go idle with `requires_action` if a tool call still waits on the client.

          - `BetaManagedAgentsRetryStatusTerminal object`

            The session encountered a terminal error and will transition to `terminated` state.

      - `BetaManagedAgentsModelRequestFailedErrorObject object`

        A model request failed for a reason other than overload or rate-limiting.

        - `type: "model_request_failed_error"`

        - `message: string`

          Human-readable error description.

        - `retry_status: BetaManagedAgentsRetryStatusRetrying or BetaManagedAgentsRetryStatusExhausted or BetaManagedAgentsRetryStatusTerminal`

          What the client should do next.

          - `BetaManagedAgentsRetryStatusRetrying object`

            The server is retrying automatically. Client should wait; the same error type may fire again as retrying, then once as exhausted when the retry budget runs out.

          - `BetaManagedAgentsRetryStatusExhausted object`

            This turn is dead and the session returns to idle. Client may send a new prompt. User messages that the agent has not yet read stay queued for a later turn. If the session has `async_tools` enabled, it can stay `running` with no time limit. The client can send a new prompt before it goes idle, which can end open tool calls. It can also go idle with `requires_action` if a tool call still waits on the client.

          - `BetaManagedAgentsRetryStatusTerminal object`

            The session encountered a terminal error and will transition to `terminated` state.

      - `BetaManagedAgentsMCPConnectionFailedErrorObject object`

        Failed to connect to an MCP server.

        - `type: "mcp_connection_failed_error"`

        - `mcp_server_name: string`

          Name of the MCP server that failed to connect.

        - `message: string`

          Human-readable error description.

        - `retry_status: BetaManagedAgentsRetryStatusRetrying or BetaManagedAgentsRetryStatusExhausted or BetaManagedAgentsRetryStatusTerminal`

          What the client should do next.

          - `BetaManagedAgentsRetryStatusRetrying object`

            The server is retrying automatically. Client should wait; the same error type may fire again as retrying, then once as exhausted when the retry budget runs out.

          - `BetaManagedAgentsRetryStatusExhausted object`

            This turn is dead and the session returns to idle. Client may send a new prompt. User messages that the agent has not yet read stay queued for a later turn. If the session has `async_tools` enabled, it can stay `running` with no time limit. The client can send a new prompt before it goes idle, which can end open tool calls. It can also go idle with `requires_action` if a tool call still waits on the client.

          - `BetaManagedAgentsRetryStatusTerminal object`

            The session encountered a terminal error and will transition to `terminated` state.

      - `BetaManagedAgentsMCPAuthenticationFailedErrorObject object`

        Authentication to an MCP server failed.

        - `type: "mcp_authentication_failed_error"`

        - `mcp_server_name: string`

          Name of the MCP server that failed authentication.

        - `message: string`

          Human-readable error description.

        - `retry_status: BetaManagedAgentsRetryStatusRetrying or BetaManagedAgentsRetryStatusExhausted or BetaManagedAgentsRetryStatusTerminal`

          What the client should do next.

          - `BetaManagedAgentsRetryStatusRetrying object`

            The server is retrying automatically. Client should wait; the same error type may fire again as retrying, then once as exhausted when the retry budget runs out.

          - `BetaManagedAgentsRetryStatusExhausted object`

            This turn is dead and the session returns to idle. Client may send a new prompt. User messages that the agent has not yet read stay queued for a later turn. If the session has `async_tools` enabled, it can stay `running` with no time limit. The client can send a new prompt before it goes idle, which can end open tool calls. It can also go idle with `requires_action` if a tool call still waits on the client.

          - `BetaManagedAgentsRetryStatusTerminal object`

            The session encountered a terminal error and will transition to `terminated` state.

      - `BetaManagedAgentsBillingErrorObject object`

        The caller's organization or workspace cannot make model requests — out of credits or spend limit reached. Retrying with the same credentials will not succeed; the caller must resolve the billing state.

        - `type: "billing_error"`

        - `message: string`

          Human-readable error description.

        - `retry_status: BetaManagedAgentsRetryStatusRetrying or BetaManagedAgentsRetryStatusExhausted or BetaManagedAgentsRetryStatusTerminal`

          What the client should do next.

          - `BetaManagedAgentsRetryStatusRetrying object`

            The server is retrying automatically. Client should wait; the same error type may fire again as retrying, then once as exhausted when the retry budget runs out.

          - `BetaManagedAgentsRetryStatusExhausted object`

            This turn is dead and the session returns to idle. Client may send a new prompt. User messages that the agent has not yet read stay queued for a later turn. If the session has `async_tools` enabled, it can stay `running` with no time limit. The client can send a new prompt before it goes idle, which can end open tool calls. It can also go idle with `requires_action` if a tool call still waits on the client.

          - `BetaManagedAgentsRetryStatusTerminal object`

            The session encountered a terminal error and will transition to `terminated` state.

      - `BetaManagedAgentsCredentialHostUnreachableErrorObject object`

        An `environment_variable` credential's `auth.networking.allowed_hosts` includes a host the environment's network policy does not permit.

        - `type: "credential_host_unreachable_error"`

        - `credential_id: string`

          ID of the affected credential.

        - `message: string`

          Human-readable error description.

        - `retry_status: BetaManagedAgentsRetryStatusRetrying or BetaManagedAgentsRetryStatusExhausted or BetaManagedAgentsRetryStatusTerminal`

          What the client should do next.

          - `BetaManagedAgentsRetryStatusRetrying object`

            The server is retrying automatically. Client should wait; the same error type may fire again as retrying, then once as exhausted when the retry budget runs out.

          - `BetaManagedAgentsRetryStatusExhausted object`

            This turn is dead and the session returns to idle. Client may send a new prompt. User messages that the agent has not yet read stay queued for a later turn. If the session has `async_tools` enabled, it can stay `running` with no time limit. The client can send a new prompt before it goes idle, which can end open tool calls. It can also go idle with `requires_action` if a tool call still waits on the client.

          - `BetaManagedAgentsRetryStatusTerminal object`

            The session encountered a terminal error and will transition to `terminated` state.

        - `vault_id: string`

          ID of the vault containing the affected credential.

      - `BetaManagedAgentsToolUseLimitReachedErrorObject object`

        The turn stopped at one of two limits on tool use, not because a request failed. One limit is on tool-use rounds (one model response that calls tools, plus running those tools, is one round). The other is on model responses in a row that each request a single tool call and are cut off by the model's output or context limit before the call is complete. None of those calls runs. `message` states the limit that applied. The thread goes idle with `stop_reason: retries_exhausted` (a child thread then terminates); the next `user.message` starts a new turn. If the session has `async_tools` enabled, the thread can stay `running` first. It can also go idle with `requires_action`, without terminating, if a tool call still waits on the client.

        - `type: "tool_use_limit_reached_error"`

        - `message: string`

          Human-readable error description.

        - `retry_status: BetaManagedAgentsRetryStatusRetrying or BetaManagedAgentsRetryStatusExhausted or BetaManagedAgentsRetryStatusTerminal`

          What the client should do next.

          - `BetaManagedAgentsRetryStatusRetrying object`

            The server is retrying automatically. Client should wait; the same error type may fire again as retrying, then once as exhausted when the retry budget runs out.

          - `BetaManagedAgentsRetryStatusExhausted object`

            This turn is dead and the session returns to idle. Client may send a new prompt. User messages that the agent has not yet read stay queued for a later turn. If the session has `async_tools` enabled, it can stay `running` with no time limit. The client can send a new prompt before it goes idle, which can end open tool calls. It can also go idle with `requires_action` if a tool call still waits on the client.

          - `BetaManagedAgentsRetryStatusTerminal object`

            The session encountered a terminal error and will transition to `terminated` state.

      - `BetaManagedAgentsCompactionLimitReachedErrorObject object`

        The turn stopped because the context was compacted the maximum number of times in a row without the model producing a message or a tool call, not because a request failed. The thread goes idle with `stop_reason: retries_exhausted` (a child thread then terminates); the next `user.message` starts a new turn. If the session has `async_tools` enabled, the thread can stay `running` first. It can also go idle with `requires_action`, without terminating, if a tool call still waits on the client.

        - `type: "compaction_limit_reached_error"`

        - `message: string`

          Human-readable error description.

        - `retry_status: BetaManagedAgentsRetryStatusRetrying or BetaManagedAgentsRetryStatusExhausted or BetaManagedAgentsRetryStatusTerminal`

          What the client should do next.

          - `BetaManagedAgentsRetryStatusRetrying object`

            The server is retrying automatically. Client should wait; the same error type may fire again as retrying, then once as exhausted when the retry budget runs out.

          - `BetaManagedAgentsRetryStatusExhausted object`

            This turn is dead and the session returns to idle. Client may send a new prompt. User messages that the agent has not yet read stay queued for a later turn. If the session has `async_tools` enabled, it can stay `running` with no time limit. The client can send a new prompt before it goes idle, which can end open tool calls. It can also go idle with `requires_action` if a tool call still waits on the client.

          - `BetaManagedAgentsRetryStatusTerminal object`

            The session encountered a terminal error and will transition to `terminated` state.

      - `BetaManagedAgentsRepositoryAuthenticationErrorObject object`

        The repository host rejected the credentials, or required credentials and received none.

        - `type: "repository_authentication_error"`

        - `message: string`

          Human-readable error description.

        - `repository_url: string or null`

          URL of the repository that could not be cloned. Null when it could not be identified.

        - `retry_status: BetaManagedAgentsRetryStatusRetrying or BetaManagedAgentsRetryStatusExhausted or BetaManagedAgentsRetryStatusTerminal`

          What the client should do next. Always `retrying`: the session keeps running without the repository.

          - `BetaManagedAgentsRetryStatusRetrying object`

            The server is retrying automatically. Client should wait; the same error type may fire again as retrying, then once as exhausted when the retry budget runs out.

          - `BetaManagedAgentsRetryStatusExhausted object`

            This turn is dead and the session returns to idle. Client may send a new prompt. User messages that the agent has not yet read stay queued for a later turn. If the session has `async_tools` enabled, it can stay `running` with no time limit. The client can send a new prompt before it goes idle, which can end open tool calls. It can also go idle with `requires_action` if a tool call still waits on the client.

          - `BetaManagedAgentsRetryStatusTerminal object`

            The session encountered a terminal error and will transition to `terminated` state.

      - `BetaManagedAgentsRepositoryForbiddenErrorObject object`

        The repository host refused access to the repository.

        - `type: "repository_forbidden_error"`

        - `message: string`

          Human-readable error description.

        - `repository_url: string or null`

          URL of the repository that could not be cloned. Null when it could not be identified.

        - `retry_status: BetaManagedAgentsRetryStatusRetrying or BetaManagedAgentsRetryStatusExhausted or BetaManagedAgentsRetryStatusTerminal`

          What the client should do next. Always `retrying`: the session keeps running without the repository.

          - `BetaManagedAgentsRetryStatusRetrying object`

            The server is retrying automatically. Client should wait; the same error type may fire again as retrying, then once as exhausted when the retry budget runs out.

          - `BetaManagedAgentsRetryStatusExhausted object`

            This turn is dead and the session returns to idle. Client may send a new prompt. User messages that the agent has not yet read stay queued for a later turn. If the session has `async_tools` enabled, it can stay `running` with no time limit. The client can send a new prompt before it goes idle, which can end open tool calls. It can also go idle with `requires_action` if a tool call still waits on the client.

          - `BetaManagedAgentsRetryStatusTerminal object`

            The session encountered a terminal error and will transition to `terminated` state.

      - `BetaManagedAgentsRepositoryNotFoundErrorObject object`

        The repository host reported the repository as not found.

        - `type: "repository_not_found_error"`

        - `message: string`

          Human-readable error description.

        - `repository_url: string or null`

          URL of the repository that could not be cloned. Null when it could not be identified.

        - `retry_status: BetaManagedAgentsRetryStatusRetrying or BetaManagedAgentsRetryStatusExhausted or BetaManagedAgentsRetryStatusTerminal`

          What the client should do next. Always `retrying`: the session keeps running without the repository.

          - `BetaManagedAgentsRetryStatusRetrying object`

            The server is retrying automatically. Client should wait; the same error type may fire again as retrying, then once as exhausted when the retry budget runs out.

          - `BetaManagedAgentsRetryStatusExhausted object`

            This turn is dead and the session returns to idle. Client may send a new prompt. User messages that the agent has not yet read stay queued for a later turn. If the session has `async_tools` enabled, it can stay `running` with no time limit. The client can send a new prompt before it goes idle, which can end open tool calls. It can also go idle with `requires_action` if a tool call still waits on the client.

          - `BetaManagedAgentsRetryStatusTerminal object`

            The session encountered a terminal error and will transition to `terminated` state.

      - `BetaManagedAgentsRepositoryCheckoutErrorObject object`

        The requested branch or commit does not exist in the repository.

        - `type: "repository_checkout_error"`

        - `message: string`

          Human-readable error description.

        - `repository_url: string or null`

          URL of the repository that could not be cloned. Null when it could not be identified.

        - `retry_status: BetaManagedAgentsRetryStatusRetrying or BetaManagedAgentsRetryStatusExhausted or BetaManagedAgentsRetryStatusTerminal`

          What the client should do next. Always `retrying`: the session keeps running without the repository.

          - `BetaManagedAgentsRetryStatusRetrying object`

            The server is retrying automatically. Client should wait; the same error type may fire again as retrying, then once as exhausted when the retry budget runs out.

          - `BetaManagedAgentsRetryStatusExhausted object`

            This turn is dead and the session returns to idle. Client may send a new prompt. User messages that the agent has not yet read stay queued for a later turn. If the session has `async_tools` enabled, it can stay `running` with no time limit. The client can send a new prompt before it goes idle, which can end open tool calls. It can also go idle with `requires_action` if a tool call still waits on the client.

          - `BetaManagedAgentsRetryStatusTerminal object`

            The session encountered a terminal error and will transition to `terminated` state.

      - `BetaManagedAgentsRepositoryCloneErrorObject object`

        The repository could not be cloned.

        - `type: "repository_clone_error"`

        - `message: string`

          Human-readable error description.

        - `repository_url: string or null`

          URL of the repository that could not be cloned. Null when it could not be identified.

        - `retry_status: BetaManagedAgentsRetryStatusRetrying or BetaManagedAgentsRetryStatusExhausted or BetaManagedAgentsRetryStatusTerminal`

          What the client should do next. Always `retrying`: the session keeps running without the repository.

          - `BetaManagedAgentsRetryStatusRetrying object`

            The server is retrying automatically. Client should wait; the same error type may fire again as retrying, then once as exhausted when the retry budget runs out.

          - `BetaManagedAgentsRetryStatusExhausted object`

            This turn is dead and the session returns to idle. Client may send a new prompt. User messages that the agent has not yet read stay queued for a later turn. If the session has `async_tools` enabled, it can stay `running` with no time limit. The client can send a new prompt before it goes idle, which can end open tool calls. It can also go idle with `requires_action` if a tool call still waits on the client.

          - `BetaManagedAgentsRetryStatusTerminal object`

            The session encountered a terminal error and will transition to `terminated` state.

      - `BetaManagedAgentsMediaDownloadFailedErrorObject object`

        The agent went on without an image or document, because its URL could not be downloaded.

        - `type: "media_download_failed_error"`

        - `content_index: number or null`

          The block's zero-based position in that event's `content`. Null when the position is not known.

          format: int32

        - `event_id: string or null`

          The `id` of the event whose `content` holds the block. Null when the event is not known.

        - `message: string`

          Human-readable error description.

        - `retry_status: BetaManagedAgentsRetryStatusRetrying or BetaManagedAgentsRetryStatusExhausted or BetaManagedAgentsRetryStatusTerminal`

          What the client should do next. Always `retrying`: the session keeps running without the content block.

          - `BetaManagedAgentsRetryStatusRetrying object`

            The server is retrying automatically. Client should wait; the same error type may fire again as retrying, then once as exhausted when the retry budget runs out.

          - `BetaManagedAgentsRetryStatusExhausted object`

            This turn is dead and the session returns to idle. Client may send a new prompt. User messages that the agent has not yet read stay queued for a later turn. If the session has `async_tools` enabled, it can stay `running` with no time limit. The client can send a new prompt before it goes idle, which can end open tool calls. It can also go idle with `requires_action` if a tool call still waits on the client.

          - `BetaManagedAgentsRetryStatusTerminal object`

            The session encountered a terminal error and will transition to `terminated` state.

      - `BetaManagedAgentsMediaProcessingFailedErrorObject object`

        The agent went on without an image or document, because its content could not be read.

        - `type: "media_processing_failed_error"`

        - `content_index: number or null`

          The block's zero-based position in that event's `content`. Null when the position is not known.

          format: int32

        - `event_id: string or null`

          The `id` of the event whose `content` holds the block. Null when the event is not known.

        - `message: string`

          Human-readable error description.

        - `retry_status: BetaManagedAgentsRetryStatusRetrying or BetaManagedAgentsRetryStatusExhausted or BetaManagedAgentsRetryStatusTerminal`

          What the client should do next. Always `retrying`: the session keeps running without the content block.

          - `BetaManagedAgentsRetryStatusRetrying object`

            The server is retrying automatically. Client should wait; the same error type may fire again as retrying, then once as exhausted when the retry budget runs out.

          - `BetaManagedAgentsRetryStatusExhausted object`

            This turn is dead and the session returns to idle. Client may send a new prompt. User messages that the agent has not yet read stay queued for a later turn. If the session has `async_tools` enabled, it can stay `running` with no time limit. The client can send a new prompt before it goes idle, which can end open tool calls. It can also go idle with `requires_action` if a tool call still waits on the client.

          - `BetaManagedAgentsRetryStatusTerminal object`

            The session encountered a terminal error and will transition to `terminated` state.

      - `BetaManagedAgentsImageDimensionsTooLargeErrorObject object`

        The agent went on without an image, because its width or height is over the limit. The limit is lower on a model request with many images.

        - `type: "image_dimensions_too_large_error"`

        - `content_index: number or null`

          The block's zero-based position in that event's `content`. Null when the position is not known.

          format: int32

        - `event_id: string or null`

          The `id` of the event whose `content` holds the block. Null when the event is not known.

        - `message: string`

          Human-readable error description.

        - `retry_status: BetaManagedAgentsRetryStatusRetrying or BetaManagedAgentsRetryStatusExhausted or BetaManagedAgentsRetryStatusTerminal`

          What the client should do next. Always `retrying`: the session keeps running without the content block.

          - `BetaManagedAgentsRetryStatusRetrying object`

            The server is retrying automatically. Client should wait; the same error type may fire again as retrying, then once as exhausted when the retry budget runs out.

          - `BetaManagedAgentsRetryStatusExhausted object`

            This turn is dead and the session returns to idle. Client may send a new prompt. User messages that the agent has not yet read stay queued for a later turn. If the session has `async_tools` enabled, it can stay `running` with no time limit. The client can send a new prompt before it goes idle, which can end open tool calls. It can also go idle with `requires_action` if a tool call still waits on the client.

          - `BetaManagedAgentsRetryStatusTerminal object`

            The session encountered a terminal error and will transition to `terminated` state.

      - `BetaManagedAgentsFileNotFoundErrorObject object`

        The agent went on without an image or document, because its File no longer exists or the session cannot access it.

        - `type: "file_not_found_error"`

        - `content_index: number or null`

          The block's zero-based position in that event's `content`. Null when the position is not known.

          format: int32

        - `event_id: string or null`

          The `id` of the event whose `content` holds the block. Null when the event is not known.

        - `message: string`

          Human-readable error description.

        - `retry_status: BetaManagedAgentsRetryStatusRetrying or BetaManagedAgentsRetryStatusExhausted or BetaManagedAgentsRetryStatusTerminal`

          What the client should do next. Always `retrying`: the session keeps running without the content block.

          - `BetaManagedAgentsRetryStatusRetrying object`

            The server is retrying automatically. Client should wait; the same error type may fire again as retrying, then once as exhausted when the retry budget runs out.

          - `BetaManagedAgentsRetryStatusExhausted object`

            This turn is dead and the session returns to idle. Client may send a new prompt. User messages that the agent has not yet read stay queued for a later turn. If the session has `async_tools` enabled, it can stay `running` with no time limit. The client can send a new prompt before it goes idle, which can end open tool calls. It can also go idle with `requires_action` if a tool call still waits on the client.

          - `BetaManagedAgentsRetryStatusTerminal object`

            The session encountered a terminal error and will transition to `terminated` state.

      - `BetaManagedAgentsMediaRejectedErrorObject object`

        The agent went on without an image or document, because a model request was rejected for a cause that has no type of its own. The image or document may be fine.

        - `type: "media_rejected_error"`

        - `content_index: number or null`

          The block's zero-based position in that event's `content`. Null when the position is not known.

          format: int32

        - `event_id: string or null`

          The `id` of the event whose `content` holds the block. Null when the event is not known.

        - `message: string`

          Human-readable error description.

        - `retry_status: BetaManagedAgentsRetryStatusRetrying or BetaManagedAgentsRetryStatusExhausted or BetaManagedAgentsRetryStatusTerminal`

          What the client should do next. Always `retrying`: the session keeps running without the content block.

          - `BetaManagedAgentsRetryStatusRetrying object`

            The server is retrying automatically. Client should wait; the same error type may fire again as retrying, then once as exhausted when the retry budget runs out.

          - `BetaManagedAgentsRetryStatusExhausted object`

            This turn is dead and the session returns to idle. Client may send a new prompt. User messages that the agent has not yet read stay queued for a later turn. If the session has `async_tools` enabled, it can stay `running` with no time limit. The client can send a new prompt before it goes idle, which can end open tool calls. It can also go idle with `requires_action` if a tool call still waits on the client.

          - `BetaManagedAgentsRetryStatusTerminal object`

            The session encountered a terminal error and will transition to `terminated` state.

    - `processed_at: string`

      Timestamp when the error occurred.

      format: date-time

  - `BetaManagedAgentsSessionStatusRescheduledEvent object`

    Indicates the session is recovering from an error state and is rescheduled for execution.

    - `type: "session.status_rescheduled"`

    - `id: string`

      Unique identifier for this event.

    - `processed_at: string`

      Timestamp of status change.

      format: date-time

  - `BetaManagedAgentsSessionStatusRunningEvent object`

    Indicates the session is actively running and the agent is working.

    - `type: "session.status_running"`

    - `id: string`

      Unique identifier for this event.

    - `processed_at: string`

      Timestamp of status change.

      format: date-time

  - `BetaManagedAgentsSessionStatusIdleEvent object`

    Indicates the agent has paused and is awaiting user input.

    - `type: "session.status_idle"`

    - `id: string`

      Unique identifier for this event.

    - `processed_at: string`

      Timestamp of status change.

      format: date-time

    - `stop_details: BetaManagedAgentsSessionRefusalStopDetails or null`

      Structured information about why the session stopped. `null` when there is nothing more to report.

      - `type: "refusal"`

      - `category: "cyber" or "bio" or "frontier_llm" or 3 more or null`

        The policy category that triggered the refusal, or `null` when there is no named category. New values can be added over time.

        - `"cyber"`

        - `"bio"`

        - `"frontier_llm"`

        - `"reasoning_extraction"`

        - `"general_harms"`

        - `"cryptanalysis"`

      - `explanation: string or null`

        Human-readable explanation of the refusal, or `null` when none is available. The wording can change, so do not parse it.

    - `stop_reason: BetaManagedAgentsSessionEndTurn or BetaManagedAgentsSessionRequiresAction or BetaManagedAgentsSessionRetriesExhausted or 2 more`

      - `BetaManagedAgentsSessionEndTurn object`

        The agent completed its turn naturally and is ready for the next user message.

        - `type: "end_turn"`

      - `BetaManagedAgentsSessionRequiresAction object`

        The agent is idle waiting on one or more blocking user-input events (tool confirmation, custom tool result, etc.). Resolving all of them transitions the session back to running. If the session has `async_tools` enabled, it can also go back to running after some of them are resolved, after an accepted `user.message`, or with no input from the client.

        - `type: "requires_action"`

        - `event_ids: array of string`

          The ids of events the agent is blocked on. Resolving fewer than all re-emits `session.status_idle` with the remainder. If the session has `async_tools` enabled, it can go to `running` first, and the next idle event can list other ids. Several idle events can list the same id, so execute each call only once.

      - `BetaManagedAgentsSessionRetriesExhausted object`

        The turn ended because repeated errors exhausted the retry budget or an error escalated to `retry_status: 'exhausted'`.

        - `type: "retries_exhausted"`

      - `BetaManagedAgentsSessionBudgetReached object`

        The agent stopped because the session's tracked list cost reached its budget, or because its usage includes a model with no list price (which the budget cannot measure). Raise the budget to continue — or, if raising is rejected because a model has no list price, remove the budget.

        - `type: "budget_reached"`

      - `BetaManagedAgentsSessionRefusal object`

        The turn ended because the model's response was refused, for example by a safety classifier.

        - `type: "refusal"`

  - `BetaManagedAgentsSessionStatusTerminatedEvent object`

    Indicates the session has terminated, either due to an error or completion.

    - `type: "session.status_terminated"`

    - `id: string`

      Unique identifier for this event.

    - `processed_at: string`

      Timestamp of status change.

      format: date-time

  - `BetaManagedAgentsSessionThreadCreatedEvent object`

    Emitted when a child thread is created. Written to the parent thread's output stream so clients observing the session see child creation.

    - `type: "session.thread_created"`

    - `id: string`

      Unique identifier for this event.

    - `agent_name: string`

      Name of the callable agent the thread runs.

    - `processed_at: string`

      Timestamp when the thread was created.

      format: date-time

    - `session_thread_id: string`

      Public `sthr_` ID of the newly created thread.

    - `workflow_run_id: string or null`

      Identifier of the workflow run that created the thread, or `null` for any other thread.

  - `BetaManagedAgentsSpanOutcomeEvaluationStartEvent object`

    Emitted when an outcome evaluation cycle begins.

    - `type: "span.outcome_evaluation_start"`

    - `id: string`

      Unique identifier for this event.

    - `iteration: number`

      0-indexed revision cycle. 0 is the first evaluation; 1 is the re-evaluation after the first revision; etc.

      format: int32

    - `outcome_id: string`

      The `outc_` ID of the outcome being evaluated.

    - `processed_at: string`

      Timestamp when outcome evaluation started.

      format: date-time

  - `BetaManagedAgentsSpanOutcomeEvaluationEndEvent object`

    Emitted when an outcome evaluation cycle completes. Carries the verdict and aggregate token usage. A verdict of `needs_revision` means another evaluation cycle follows; `satisfied`, `max_iterations_reached`, `failed`, or `interrupted` are terminal — no further evaluation cycles follow.

    - `type: "span.outcome_evaluation_end"`

    - `id: string`

      Unique identifier for this event.

    - `explanation: string`

      Human-readable explanation of the verdict. For `needs_revision`, describes which criteria failed and why.

    - `iteration: number`

      0-indexed revision cycle, matching the corresponding `span.outcome_evaluation_start`.

      format: int32

    - `outcome_evaluation_start_id: string`

      The id of the corresponding `span.outcome_evaluation_start` event.

    - `outcome_id: string`

      The `outc_` ID of the outcome being evaluated.

    - `processed_at: string`

      Timestamp when outcome evaluation ended.

      format: date-time

    - `result: string`

      Evaluation verdict. 'satisfied': criteria met, session goes idle. 'needs_revision': criteria not met, another revision cycle follows. 'max_iterations_reached': evaluation budget exhausted with criteria still unmet — one final acknowledgment turn follows before the session goes idle, but no further evaluation runs. 'failed': grader determined the rubric does not apply to the deliverables. 'interrupted': user sent an interrupt while evaluation was in progress.

    - `usage: BetaManagedAgentsSpanModelUsage`

      Aggregate token usage for this evaluation cycle. Sums across all grader model requests within the cycle.

      - `cache_creation_input_tokens: number`

        Tokens used to create prompt cache in this request.

        format: int32

      - `cache_read_input_tokens: number`

        Tokens read from prompt cache in this request.

        format: int32

      - `input_tokens: number`

        Input tokens consumed by this request.

        format: int32

      - `output_tokens: number`

        Output tokens generated by this request.

        format: int32

      - `speed: optional "standard" or "fast" or null`

        Inference speed tier this request actually ran at. Mirrors `usage.speed` on /v1/messages. Only present when the fast-mode beta is active.

        - `"standard"`

        - `"fast"`

  - `BetaManagedAgentsSpanModelRequestStartEvent object`

    Emitted when a model request is initiated by the agent.

    - `type: "span.model_request_start"`

    - `id: string`

      Unique identifier for this event.

    - `processed_at: string`

      Timestamp when the model request started.

      format: date-time

  - `BetaManagedAgentsSpanModelRequestEndEvent object`

    Emitted when a model request completes.

    - `type: "span.model_request_end"`

    - `id: string`

      Unique identifier for this event.

    - `is_error: boolean or null`

      Whether the model request resulted in an error.

    - `model_request_start_id: string`

      The id of the corresponding `span.model_request_start` event.

    - `model_usage: BetaManagedAgentsSpanModelUsage`

      Token usage for this model request.

    - `processed_at: string`

      Timestamp when the model request completed.

      format: date-time

  - `BetaManagedAgentsSpanOutcomeEvaluationOngoingEvent object`

    Periodic heartbeat emitted while an outcome evaluation cycle is in progress. Distinguishes 'evaluation is actively running' from 'evaluation is stuck' between the corresponding `span.outcome_evaluation_start` and `span.outcome_evaluation_end` events.

    - `type: "span.outcome_evaluation_ongoing"`

    - `id: string`

      Unique identifier for this event.

    - `iteration: number`

      0-indexed revision cycle, matching the corresponding `span.outcome_evaluation_start`.

      format: int32

    - `outcome_id: string`

      The `outc_` ID of the outcome being evaluated.

    - `processed_at: string`

      Timestamp when this heartbeat was emitted.

      format: date-time

  - `BetaManagedAgentsUserDefineOutcomeEvent object`

    Echo of a `user.define_outcome` input event. Carries the server-generated `outcome_id` that subsequent `span.outcome_evaluation_*` events reference.

    - `type: "user.define_outcome"`

    - `id: string`

      Unique identifier for this event.

    - `description: string`

      What the agent should produce. Copied from the input event.

    - `max_iterations: number or null`

      Evaluate-then-revise cycles before giving up. Default 3, max 20.

      format: int32

    - `outcome_id: string`

      Server-generated `outc_` ID for this outcome. Referenced by `span.outcome_evaluation_*` events and the session's `outcome_evaluations` list.

    - `processed_at: string`

      Timestamp when the outcome was accepted.

      format: date-time

    - `rubric: BetaManagedAgentsFileRubric or BetaManagedAgentsTextRubric`

      How to grade the outcome. File rubrics are currently resolved to their text content; clients should handle both variants.

      - `BetaManagedAgentsFileRubric object`

        Rubric referenced by a file uploaded via the Files API.

        - `type: "file"`

        - `file_id: string`

          ID of the rubric file.

      - `BetaManagedAgentsTextRubric object`

        Rubric content provided inline as text.

        - `type: "text"`

        - `content: string`

          Rubric content. Plain text or markdown — the grader treats it as freeform text.

  - `BetaManagedAgentsSessionDeletedEvent object`

    Emitted when a session has been deleted. Terminates any active event stream — no further events will be emitted for this session.

    - `type: "session.deleted"`

    - `id: string`

      Unique identifier for this event.

    - `processed_at: string`

      Timestamp when the session was deleted.

      format: date-time

  - `BetaManagedAgentsSessionThreadStatusRunningEvent object`

    A session thread has begun executing. Emitted on the thread's own stream and cross-posted to the primary stream for child threads.

    - `type: "session.thread_status_running"`

    - `id: string`

      Unique identifier for this event.

    - `agent_name: string`

      Name of the agent the thread runs.

    - `processed_at: string`

      Timestamp of the status transition.

      format: date-time

    - `session_thread_id: string`

      Public sthr_ ID of the thread that started running.

  - `BetaManagedAgentsSessionThreadStatusIdleEvent object`

    A session thread has yielded and is awaiting input. Emitted on the thread's own stream and cross-posted to the primary stream for child threads.

    - `type: "session.thread_status_idle"`

    - `id: string`

      Unique identifier for this event.

    - `agent_name: string`

      Name of the agent the thread runs.

    - `processed_at: string`

      Timestamp of the status transition.

      format: date-time

    - `session_thread_id: string`

      Public sthr_ ID of the thread that went idle.

    - `stop_details: BetaManagedAgentsSessionRefusalStopDetails or null`

      Structured information about why the thread stopped. `null` when there is nothing more to report.

    - `stop_reason: BetaManagedAgentsSessionEndTurn or BetaManagedAgentsSessionRequiresAction or BetaManagedAgentsSessionRetriesExhausted or 2 more`

      - `BetaManagedAgentsSessionEndTurn object`

        The agent completed its turn naturally and is ready for the next user message.

      - `BetaManagedAgentsSessionRequiresAction object`

        The agent is idle waiting on one or more blocking user-input events (tool confirmation, custom tool result, etc.). Resolving all of them transitions the session back to running. If the session has `async_tools` enabled, it can also go back to running after some of them are resolved, after an accepted `user.message`, or with no input from the client.

      - `BetaManagedAgentsSessionRetriesExhausted object`

        The turn ended because repeated errors exhausted the retry budget or an error escalated to `retry_status: 'exhausted'`.

      - `BetaManagedAgentsSessionBudgetReached object`

        The agent stopped because the session's tracked list cost reached its budget, or because its usage includes a model with no list price (which the budget cannot measure). Raise the budget to continue — or, if raising is rejected because a model has no list price, remove the budget.

      - `BetaManagedAgentsSessionRefusal object`

        The turn ended because the model's response was refused, for example by a safety classifier.

  - `BetaManagedAgentsSessionThreadStatusTerminatedEvent object`

    A session thread has terminated and will accept no further input. Emitted on the thread's own stream and cross-posted to the primary stream for child threads.

    - `type: "session.thread_status_terminated"`

    - `id: string`

      Unique identifier for this event.

    - `agent_name: string`

      Name of the agent the thread runs.

    - `processed_at: string`

      Timestamp of the status transition.

      format: date-time

    - `session_thread_id: string`

      Public sthr_ ID of the thread that terminated.

  - `BetaManagedAgentsUserToolResultEvent object`

    Event sent by the client providing the result of an agent-toolset tool execution. Only valid on `self_hosted` environments, where sandbox-routed tools are executed by the client rather than the server.

    - `type: "user.tool_result"`

    - `id: string`

      Unique identifier for this event.

    - `tool_use_id: string`

      The id of the `agent.tool_use` event this result corresponds to, which can be found in the last `session.status_idle` [event's](https://platform.claude.com/docs/en/api/beta/sessions/events/list?sdk=http#beta_managed_agents_session_requires_action.event_ids) `stop_reason.event_ids` field. If the session has `async_tools` enabled, the session may never enter the idle state, so watch for `agent.tool_use` events and not session status. Run a call only if its `evaluated_permission` is `allow`, or after a `user.tool_confirmation` allows it.

    - `content: optional array of BetaManagedAgentsTextBlock or BetaManagedAgentsImageBlock or BetaManagedAgentsDocumentBlock or BetaManagedAgentsSearchResultBlock`

      The result content returned by the tool.

      - `BetaManagedAgentsTextBlock object`

        Regular text content.

      - `BetaManagedAgentsImageBlock object`

        Image content specified directly as base64 data or as a reference via a URL.

      - `BetaManagedAgentsDocumentBlock object`

        Document content, either specified directly as base64 data, as text, or as a reference via a URL.

      - `BetaManagedAgentsSearchResultBlock object`

        A block containing a web search result.

    - `is_error: optional boolean or null`

      Whether the tool execution resulted in an error.

    - `processed_at: optional string or null`

      Timestamp when this result was processed.

      format: date-time

    - `session_thread_id: optional string or null`

      Set by the server to the subagent thread this result was routed to. Omitted when it was routed to the primary thread.

  - `BetaManagedAgentsSessionThreadStatusRescheduledEvent object`

    A session thread hit a transient error and is retrying automatically. Emitted on the thread's own stream and cross-posted to the primary stream for child threads.

    - `type: "session.thread_status_rescheduled"`

    - `id: string`

      Unique identifier for this event.

    - `agent_name: string`

      Name of the agent the thread runs.

    - `processed_at: string`

      Timestamp of the status transition.

      format: date-time

    - `session_thread_id: string`

      Public sthr_ ID of the thread that is retrying.

  - `BetaManagedAgentsSessionUpdatedEvent object`

    Emitted when an UpdateSession request changed at least one field. Carries only the fields that changed; absent fields were not part of the update. The new configuration applies from the next turn.

    - `type: "session.updated"`

    - `id: string`

      Unique identifier for this event.

    - `processed_at: string`

      Timestamp when the update was applied.

      format: date-time

    - `agent: optional BetaManagedAgentsSessionAgent or null`

      The session's effective agent configuration after the update. Present only when the update changed `agent` (tools or mcp_servers); when present it is the full materialised snapshot, not a diff.

      - `type: "agent"`

      - `id: string`

      - `description: string or null`

      - `execution_identity: BetaManagedAgentsExecutionIdentity`

        Execution principal snapshotted from the agent at session creation. Always present; `{"type": "service_account"}` when runs carry no customer-named principal.

        - `BetaManagedAgentsAWSRoleExecutionIdentity object`

          An AWS IAM role principal as returned in API responses.

          - `type: "aws_role"`

          - `role_arn: string`

            The IAM role's ARN.

        - `BetaManagedAgentsServiceAccountExecutionIdentity object`

          The Anthropic-managed service account as returned in API responses.

          - `type: "service_account"`

      - `mcp_servers: array of BetaManagedAgentsMCPServerURLDefinition`

        - `type: "url"`

        - `name: string`

        - `url: string`

      - `model: BetaManagedAgentsModelConfig`

        Model identifier and configuration.

        - `id: BetaManagedAgentsModel`

          The model that will power your agent.

          See [models](https://docs.anthropic.com/en/docs/models-overview) for additional details and options.

          - `"claude-opus-5-6"`

            Powerful intelligence for coding, knowledge work, and long-running agents

          - `"claude-sonnet-5-6"`

            Efficient model for coding and agents

          - `"claude-fable-5-2"`

            Built for the most ambitious work in coding, enterprise workflows, and the sciences

          - `"claude-haiku-5-5"`

            Fastest model for high-volume, real-time tasks

          - `"claude-sonnet-5-5"`

            Efficient model for coding and agents

          - `"claude-opus-5-5"`

            Powerful intelligence for coding, knowledge work, and long-running agents

          - `"claude-fable-5-1"`

            Frontier intelligence for ambitious tasks across coding, scientific discovery, and enterprise workflows

          - `"claude-sonnet-5"`

            Efficient model for coding and agents

          - `"claude-fable-5"`

            Next generation of intelligence for the hardest knowledge work and coding problems

          - `"claude-opus-5"`

            Powerful intelligence for long-running agents and coding

          - `"claude-opus-4-8"`

            Powerful intelligence for long-running agents and coding

          - `"claude-opus-4-7"`

            Powerful intelligence for long-running agents and coding

          - `"claude-opus-4-6"`

            Powerful intelligence for long-running agents and coding

          - `"claude-sonnet-4-6"`

            Best combination of speed and intelligence

          - `"claude-haiku-4-5"`

          - `"claude-haiku-4-5-20251001"`

          - `"claude-opus-4-5"`

            **Deprecated**: Will reach end-of-life on January 22, 2027. Please migrate to claude-opus-5-5. Visit https://docs.anthropic.com/en/docs/resources/model-deprecations for more information.

            Powerful intelligence for long-running agents and coding

          - `"claude-opus-4-5-20251101"`

            **Deprecated**: Will reach end-of-life on January 22, 2027. Please migrate to claude-opus-5-5. Visit https://docs.anthropic.com/en/docs/resources/model-deprecations for more information.

            Powerful intelligence for long-running agents and coding

          - `string`

        - `effort: optional BetaManagedAgentsEffortLow or BetaManagedAgentsEffortMedium or BetaManagedAgentsEffortHigh or 2 more`

          How hard Claude works on each inference call. One of `low`, `medium`, `high`, `xhigh`, `max`. Always present; resolved to the per-model default at save time when not supplied.

          - `BetaManagedAgentsEffortLow object`

            Low effort. Favors latency over reasoning depth.

            - `type: "low"`

          - `BetaManagedAgentsEffortMedium object`

            Medium effort. Balances latency and reasoning depth.

            - `type: "medium"`

          - `BetaManagedAgentsEffortHigh object`

            High effort. Favors reasoning depth.

            - `type: "high"`

          - `BetaManagedAgentsEffortXHigh object`

            Extra-high effort. Not all models accept this level.

            - `type: "xhigh"`

          - `BetaManagedAgentsEffortMax object`

            Maximum effort. Favors reasoning depth over latency.

            - `type: "max"`

        - `inference_geo: optional string`

          Geographic region for model inference. When unset, requests fall through to the workspace's default_inference_geo.

        - `speed: optional "standard" or "fast"`

          Inference speed mode. `fast` provides significantly faster output token generation at premium pricing. Defaults to `standard`. Not all models support `fast`; invalid combinations are rejected at create time.

          - `"standard"`

          - `"fast"`

      - `multiagent: BetaManagedAgentsSessionMultiagent or null`

        Resolved multiagent orchestration configuration. Null when the agent is single-threaded.

        - `BetaManagedAgentsSessionMultiagentCoordinator object`

          Resolved coordinator topology with full agent definitions for each roster member.

          - `type: "coordinator"`

          - `agents: array of BetaManagedAgentsSessionThreadAgent or BetaManagedAgentsAdvisor`

            Full `agent` definitions the coordinator may spawn as session threads.

            - `BetaManagedAgentsSessionThreadAgent object`

              Resolved `agent` definition for a single `session_thread`. Snapshot of the agent at thread creation time. The multiagent roster is not repeated here; read it from `Session.agent`.

              - `type: "agent"`

              - `id: string`

              - `description: string or null`

              - `execution_identity: BetaManagedAgentsExecutionIdentity`

                Execution principal snapshotted from the agent at session creation. Always present; `{"type": "service_account"}` when runs carry no customer-named principal.

              - `mcp_servers: array of BetaManagedAgentsMCPServerURLDefinition`

                - `type: "url"`

                - `name: string`

                - `url: string`

              - `model: BetaManagedAgentsModelConfig`

                Model identifier and configuration.

              - `name: string`

              - `skills: array of BetaManagedAgentsAnthropicSkill or BetaManagedAgentsCustomSkill`

                - `BetaManagedAgentsAnthropicSkill object`

                  A resolved Anthropic-managed skill.

                  - `type: "anthropic"`

                  - `skill_id: string`

                  - `version: string`

                - `BetaManagedAgentsCustomSkill object`

                  A resolved user-created custom skill.

                  - `type: "custom"`

                  - `skill_id: string`

                  - `version: string`

              - `system: string or null`

              - `tools: array of BetaManagedAgentsAgentToolset20260401 or BetaManagedAgentsMCPToolset or BetaManagedAgentsCustomTool`

                - `BetaManagedAgentsAgentToolset20260401 object`

                  - `type: "agent_toolset_20260401"`

                  - `configs: array of BetaManagedAgentsAgentToolConfig`

                    - `BetaManagedAgentsBashToolConfig object`

                      Configuration for the bash tool.

                      - `type: "bash"`

                      - `enabled: boolean`

                      - `name: "bash"`

                      - `permission_policy: BetaManagedAgentsAlwaysAllowPolicy or BetaManagedAgentsAlwaysAskPolicy or BetaManagedAgentsAutoPolicy`

                        Permission policy for tool execution.

                        - `BetaManagedAgentsAlwaysAllowPolicy object`

                          Tool calls are automatically approved without user confirmation.

                          - `type: "always_allow"`

                        - `BetaManagedAgentsAlwaysAskPolicy object`

                          Tool calls require user confirmation before execution.

                          - `type: "always_ask"`

                        - `BetaManagedAgentsAutoPolicy object`

                          The server decides each tool call individually: it judges, from the tool, its input, and the session content so far, whether the call is safe to execute or high-risk, and evaluates it to allow when judged safe and to deny when judged high-risk. A call the server cannot reach a judgement on evaluates to ask, or for some causes to deny, for example when the organization is out of credits or has reached a spend limit.

                          - `type: "auto"`

                    - `BetaManagedAgentsEditToolConfig object`

                      Configuration for the edit tool.

                      - `type: "edit"`

                      - `enabled: boolean`

                      - `name: "edit"`

                      - `permission_policy: BetaManagedAgentsAlwaysAllowPolicy or BetaManagedAgentsAlwaysAskPolicy or BetaManagedAgentsAutoPolicy`

                        Permission policy for tool execution.

                        - `BetaManagedAgentsAlwaysAllowPolicy object`

                          Tool calls are automatically approved without user confirmation.

                        - `BetaManagedAgentsAlwaysAskPolicy object`

                          Tool calls require user confirmation before execution.

                        - `BetaManagedAgentsAutoPolicy object`

                          The server decides each tool call individually: it judges, from the tool, its input, and the session content so far, whether the call is safe to execute or high-risk, and evaluates it to allow when judged safe and to deny when judged high-risk. A call the server cannot reach a judgement on evaluates to ask, or for some causes to deny, for example when the organization is out of credits or has reached a spend limit.

                    - `BetaManagedAgentsReadToolConfig object`

                      Configuration for the read tool.

                      - `type: "read"`

                      - `enabled: boolean`

                      - `name: "read"`

                      - `permission_policy: BetaManagedAgentsAlwaysAllowPolicy or BetaManagedAgentsAlwaysAskPolicy or BetaManagedAgentsAutoPolicy`

                        Permission policy for tool execution.

                        - `BetaManagedAgentsAlwaysAllowPolicy object`

                          Tool calls are automatically approved without user confirmation.

                        - `BetaManagedAgentsAlwaysAskPolicy object`

                          Tool calls require user confirmation before execution.

                        - `BetaManagedAgentsAutoPolicy object`

                          The server decides each tool call individually: it judges, from the tool, its input, and the session content so far, whether the call is safe to execute or high-risk, and evaluates it to allow when judged safe and to deny when judged high-risk. A call the server cannot reach a judgement on evaluates to ask, or for some causes to deny, for example when the organization is out of credits or has reached a spend limit.

                    - `BetaManagedAgentsWriteToolConfig object`

                      Configuration for the write tool.

                      - `type: "write"`

                      - `enabled: boolean`

                      - `name: "write"`

                      - `permission_policy: BetaManagedAgentsAlwaysAllowPolicy or BetaManagedAgentsAlwaysAskPolicy or BetaManagedAgentsAutoPolicy`

                        Permission policy for tool execution.

                        - `BetaManagedAgentsAlwaysAllowPolicy object`

                          Tool calls are automatically approved without user confirmation.

                        - `BetaManagedAgentsAlwaysAskPolicy object`

                          Tool calls require user confirmation before execution.

                        - `BetaManagedAgentsAutoPolicy object`

                          The server decides each tool call individually: it judges, from the tool, its input, and the session content so far, whether the call is safe to execute or high-risk, and evaluates it to allow when judged safe and to deny when judged high-risk. A call the server cannot reach a judgement on evaluates to ask, or for some causes to deny, for example when the organization is out of credits or has reached a spend limit.

                    - `BetaManagedAgentsGlobToolConfig object`

                      Configuration for the glob tool.

                      - `type: "glob"`

                      - `enabled: boolean`

                      - `name: "glob"`

                      - `permission_policy: BetaManagedAgentsAlwaysAllowPolicy or BetaManagedAgentsAlwaysAskPolicy or BetaManagedAgentsAutoPolicy`

                        Permission policy for tool execution.

                        - `BetaManagedAgentsAlwaysAllowPolicy object`

                          Tool calls are automatically approved without user confirmation.

                        - `BetaManagedAgentsAlwaysAskPolicy object`

                          Tool calls require user confirmation before execution.

                        - `BetaManagedAgentsAutoPolicy object`

                          The server decides each tool call individually: it judges, from the tool, its input, and the session content so far, whether the call is safe to execute or high-risk, and evaluates it to allow when judged safe and to deny when judged high-risk. A call the server cannot reach a judgement on evaluates to ask, or for some causes to deny, for example when the organization is out of credits or has reached a spend limit.

                    - `BetaManagedAgentsGrepToolConfig object`

                      Configuration for the grep tool.

                      - `type: "grep"`

                      - `enabled: boolean`

                      - `name: "grep"`

                      - `permission_policy: BetaManagedAgentsAlwaysAllowPolicy or BetaManagedAgentsAlwaysAskPolicy or BetaManagedAgentsAutoPolicy`

                        Permission policy for tool execution.

                        - `BetaManagedAgentsAlwaysAllowPolicy object`

                          Tool calls are automatically approved without user confirmation.

                        - `BetaManagedAgentsAlwaysAskPolicy object`

                          Tool calls require user confirmation before execution.

                        - `BetaManagedAgentsAutoPolicy object`

                          The server decides each tool call individually: it judges, from the tool, its input, and the session content so far, whether the call is safe to execute or high-risk, and evaluates it to allow when judged safe and to deny when judged high-risk. A call the server cannot reach a judgement on evaluates to ask, or for some causes to deny, for example when the organization is out of credits or has reached a spend limit.

                    - `BetaManagedAgentsWebFetchToolConfig object`

                      Configuration for the web_fetch tool.

                      - `type: "web_fetch"`

                      - `enabled: boolean`

                      - `name: "web_fetch"`

                      - `permission_policy: BetaManagedAgentsAlwaysAllowPolicy or BetaManagedAgentsAlwaysAskPolicy or BetaManagedAgentsAutoPolicy`

                        Permission policy for tool execution.

                        - `BetaManagedAgentsAlwaysAllowPolicy object`

                          Tool calls are automatically approved without user confirmation.

                        - `BetaManagedAgentsAlwaysAskPolicy object`

                          Tool calls require user confirmation before execution.

                        - `BetaManagedAgentsAutoPolicy object`

                          The server decides each tool call individually: it judges, from the tool, its input, and the session content so far, whether the call is safe to execute or high-risk, and evaluates it to allow when judged safe and to deny when judged high-risk. A call the server cannot reach a judgement on evaluates to ask, or for some causes to deny, for example when the organization is out of credits or has reached a spend limit.

                      - `url_sources: BetaManagedAgentsWebFetchURLSources or null`

                        Which sources contribute URLs the tool may fetch, always in the object form. Null when not set, which allows every source.

                        - `client_tool_results: BetaManagedAgentsWebFetchURLSourceToolFilter or null`

                          Which custom tools' results contribute URLs that may be fetched. Null when not set, which allows every custom tool's results.

                          - `BetaManagedAgentsWebFetchURLSourceAll object`

                            Every URL from this source may be fetched. This is the default.

                            - `type: "all"`

                          - `BetaManagedAgentsWebFetchURLSourceNone object`

                            This source contributes no URLs that may be fetched.

                            - `type: "none"`

                          - `BetaManagedAgentsWebFetchURLSourceOnly object`

                            Only the named tools' results contribute URLs that may be fetched.

                            - `type: "only"`

                            - `tools: array of BetaManagedAgentsWebFetchURLSourceToolReference`

                              The tools whose results contribute. Between 1 and 128 entries, each with a different name. An empty list is rejected; use "none" to allow no tool's results.

                              - `type: "tool_reference"`

                                Must be "tool_reference".

                              - `name: string`

                                Name of the tool. Compared exactly, so upper and lower case letters are different.

                                minLength: 1, maxLength: 128

                          - `BetaManagedAgentsWebFetchURLSourceExcept object`

                            Every tool's results contribute URLs that may be fetched, except the named tools' results.

                            - `type: "except"`

                            - `tools: array of BetaManagedAgentsWebFetchURLSourceToolReference`

                              The tools whose results do not contribute. Between 1 and 128 entries, each with a different name. An empty list is rejected; use "all" to leave out no tool's results.

                              - `type: "tool_reference"`

                                Must be "tool_reference".

                              - `name: string`

                                Name of the tool. Compared exactly, so upper and lower case letters are different.

                                minLength: 1, maxLength: 128

                        - `server_tool_results: BetaManagedAgentsWebFetchURLSourceToolFilter or null`

                          Which of the web_search and web_fetch tools' results contribute URLs that may be fetched. Null when not set, which allows both.

                        - `user_input: BetaManagedAgentsWebFetchURLSourceUserInput or null`

                          Whether URLs in the text of user messages may be fetched. Null when not set, which allows them.

                          - `BetaManagedAgentsWebFetchURLSourceAll object`

                            Every URL from this source may be fetched. This is the default.

                          - `BetaManagedAgentsWebFetchURLSourceNone object`

                            This source contributes no URLs that may be fetched.

                      - `allowed_domains: optional array of string`

                      - `blocked_domains: optional array of string`

                      - `max_content_tokens: optional number or null`

                        format: int32

                    - `BetaManagedAgentsWebSearchToolConfig object`

                      Configuration for the web_search tool.

                      - `type: "web_search"`

                      - `enabled: boolean`

                      - `name: "web_search"`

                      - `permission_policy: BetaManagedAgentsAlwaysAllowPolicy or BetaManagedAgentsAlwaysAskPolicy or BetaManagedAgentsAutoPolicy`

                        Permission policy for tool execution.

                        - `BetaManagedAgentsAlwaysAllowPolicy object`

                          Tool calls are automatically approved without user confirmation.

                        - `BetaManagedAgentsAlwaysAskPolicy object`

                          Tool calls require user confirmation before execution.

                        - `BetaManagedAgentsAutoPolicy object`

                          The server decides each tool call individually: it judges, from the tool, its input, and the session content so far, whether the call is safe to execute or high-risk, and evaluates it to allow when judged safe and to deny when judged high-risk. A call the server cannot reach a judgement on evaluates to ask, or for some causes to deny, for example when the organization is out of credits or has reached a spend limit.

                      - `allowed_domains: optional array of string`

                      - `blocked_domains: optional array of string`

                      - `user_location: optional BetaManagedAgentsUserLocation or null`

                        Approximate user location for search result localization.

                        - `type: "approximate"`

                          Location precision. Only "approximate" is supported.

                        - `city: optional string or null`

                          City name.

                          minLength: 1, maxLength: 255

                        - `country: optional string or null`

                          Two-letter ISO 3166-1 country code, uppercase.

                          pattern: ^[A-Z]{2}$

                        - `region: optional string or null`

                          Region or state name.

                          minLength: 1, maxLength: 255

                        - `timezone: optional string or null`

                          IANA timezone identifier, e.g. "America/Los_Angeles".

                          minLength: 1, maxLength: 255

                  - `default_config: BetaManagedAgentsAgentToolsetDefaultConfig`

                    Resolved default configuration for agent tools.

                    - `enabled: boolean`

                    - `permission_policy: BetaManagedAgentsAlwaysAllowPolicy or BetaManagedAgentsAlwaysAskPolicy or BetaManagedAgentsAutoPolicy`

                      Permission policy for tool execution.

                      - `BetaManagedAgentsAlwaysAllowPolicy object`

                        Tool calls are automatically approved without user confirmation.

                      - `BetaManagedAgentsAlwaysAskPolicy object`

                        Tool calls require user confirmation before execution.

                      - `BetaManagedAgentsAutoPolicy object`

                        The server decides each tool call individually: it judges, from the tool, its input, and the session content so far, whether the call is safe to execute or high-risk, and evaluates it to allow when judged safe and to deny when judged high-risk. A call the server cannot reach a judgement on evaluates to ask, or for some causes to deny, for example when the organization is out of credits or has reached a spend limit.

                - `BetaManagedAgentsMCPToolset object`

                  - `type: "mcp_toolset"`

                  - `configs: array of BetaManagedAgentsMCPToolConfig`

                    - `enabled: boolean`

                    - `name: string`

                    - `permission_policy: BetaManagedAgentsAlwaysAllowPolicy or BetaManagedAgentsAlwaysAskPolicy or BetaManagedAgentsAutoPolicy`

                      Permission policy for tool execution.

                      - `BetaManagedAgentsAlwaysAllowPolicy object`

                        Tool calls are automatically approved without user confirmation.

                      - `BetaManagedAgentsAlwaysAskPolicy object`

                        Tool calls require user confirmation before execution.

                      - `BetaManagedAgentsAutoPolicy object`

                        The server decides each tool call individually: it judges, from the tool, its input, and the session content so far, whether the call is safe to execute or high-risk, and evaluates it to allow when judged safe and to deny when judged high-risk. A call the server cannot reach a judgement on evaluates to ask, or for some causes to deny, for example when the organization is out of credits or has reached a spend limit.

                  - `default_config: BetaManagedAgentsMCPToolsetDefaultConfig`

                    Resolved default configuration for all tools from an MCP server.

                    - `enabled: boolean`

                    - `permission_policy: BetaManagedAgentsAlwaysAllowPolicy or BetaManagedAgentsAlwaysAskPolicy or BetaManagedAgentsAutoPolicy`

                      Permission policy for tool execution.

                      - `BetaManagedAgentsAlwaysAllowPolicy object`

                        Tool calls are automatically approved without user confirmation.

                      - `BetaManagedAgentsAlwaysAskPolicy object`

                        Tool calls require user confirmation before execution.

                      - `BetaManagedAgentsAutoPolicy object`

                        The server decides each tool call individually: it judges, from the tool, its input, and the session content so far, whether the call is safe to execute or high-risk, and evaluates it to allow when judged safe and to deny when judged high-risk. A call the server cannot reach a judgement on evaluates to ask, or for some causes to deny, for example when the organization is out of credits or has reached a spend limit.

                  - `mcp_server_name: string`

                - `BetaManagedAgentsCustomTool object`

                  A custom tool as returned in API responses.

                  - `type: "custom"`

                  - `description: string`

                  - `input_schema: BetaManagedAgentsCustomToolInputSchema`

                    JSON Schema for custom tool input parameters.

                    - `type: "object"`

                    - `properties: optional map[unknown] or null`

                    - `required: optional array of string or null`

                  - `name: string`

                  - `permission_policy: optional BetaManagedAgentsAlwaysAllowPolicy or BetaManagedAgentsAlwaysAskPolicy or BetaManagedAgentsAutoPolicy`

                    Permission policy for this tool. Can be absent when none was set, which means always_allow.

                    - `BetaManagedAgentsAlwaysAllowPolicy object`

                      Tool calls are automatically approved without user confirmation.

                    - `BetaManagedAgentsAlwaysAskPolicy object`

                      Tool calls require user confirmation before execution.

                    - `BetaManagedAgentsAutoPolicy object`

                      The server decides each tool call individually: it judges, from the tool, its input, and the session content so far, whether the call is safe to execute or high-risk, and evaluates it to allow when judged safe and to deny when judged high-risk. A call the server cannot reach a judgement on evaluates to ask, or for some causes to deny, for example when the organization is out of credits or has reached a spend limit.

              - `version: number`

                format: int32

            - `BetaManagedAgentsAdvisor object`

              Platform advisor roster entry: a model the session's primary thread may consult mid-turn.

              - `type: "advisor"`

              - `model: string`

                The advisor model id.

        - `BetaManagedAgentsSessionMultiagent20261001 object`

          Resolved multiagent configuration with three members, as copied to the `session` at creation.

          - `type: "multiagent_20261001"`

          - `advisor: BetaManagedAgentsMultiagentAdvisor`

            Whether the session's primary thread can consult an advisor model.

            - `BetaManagedAgentsMultiagentAdvisorEnabled object`

              The session's primary thread can consult `model` mid-turn.

              - `type: "enabled"`

              - `model: string`

                The advisor model id.

            - `BetaManagedAgentsMultiagentAdvisorDisabled object`

              The agent has no advisor.

              - `type: "disabled"`

          - `subagents: BetaManagedAgentsSessionMultiagentSubagents`

            Whether the agent can spawn session threads.

            - `BetaManagedAgentsSessionMultiagentSubagentsEnabled object`

              The agent can spawn session threads.

              - `type: "enabled"`

              - `inline_agents: BetaManagedAgentsMultiagentInlineAgents`

                Whether the agent can define inline agents, which are not saved, when it spawns session threads.

                - `BetaManagedAgentsMultiagentInlineAgentsEnabled object`

                  The agent can define inline agents.

                  - `type: "enabled"`

                - `BetaManagedAgentsMultiagentInlineAgentsDisabled object`

                  The agent cannot define inline agents.

                  - `type: "disabled"`

              - `predefined_agents: array of BetaManagedAgentsSessionThreadAgent`

                Full `agent` definitions of the predefined agents, which are saved agents that this agent can spawn as session threads.

                - `type: "agent"`

                - `id: string`

                - `description: string or null`

                - `execution_identity: BetaManagedAgentsExecutionIdentity`

                  Execution principal snapshotted from the agent at session creation. Always present; `{"type": "service_account"}` when runs carry no customer-named principal.

                - `mcp_servers: array of BetaManagedAgentsMCPServerURLDefinition`

                - `model: BetaManagedAgentsModelConfig`

                  Model identifier and configuration.

                - `name: string`

                - `skills: array of BetaManagedAgentsAnthropicSkill or BetaManagedAgentsCustomSkill`

                - `system: string or null`

                - `tools: array of BetaManagedAgentsAgentToolset20260401 or BetaManagedAgentsMCPToolset or BetaManagedAgentsCustomTool`

                - `version: number`

                  format: int32

            - `BetaManagedAgentsMultiagentSubagentsDisabled object`

              The agent cannot spawn session threads.

              - `type: "disabled"`

          - `workflows: BetaManagedAgentsSessionMultiagentWorkflows`

            Whether the agent can start workflow runs.

            - `BetaManagedAgentsSessionMultiagentWorkflowsEnabled object`

              The agent can start workflow runs.

              - `type: "enabled"`

              - `inline_agents: BetaManagedAgentsMultiagentInlineAgents`

                Whether a run's plan can define inline agents, which are not saved.

              - `predefined_agents: array of BetaManagedAgentsSessionThreadAgent`

                Full `agent` definitions of the predefined agents, which are saved agents that a run's plan can use.

                - `type: "agent"`

                - `id: string`

                - `description: string or null`

                - `execution_identity: BetaManagedAgentsExecutionIdentity`

                  Execution principal snapshotted from the agent at session creation. Always present; `{"type": "service_account"}` when runs carry no customer-named principal.

                - `mcp_servers: array of BetaManagedAgentsMCPServerURLDefinition`

                - `model: BetaManagedAgentsModelConfig`

                  Model identifier and configuration.

                - `name: string`

                - `skills: array of BetaManagedAgentsAnthropicSkill or BetaManagedAgentsCustomSkill`

                - `system: string or null`

                - `tools: array of BetaManagedAgentsAgentToolset20260401 or BetaManagedAgentsMCPToolset or BetaManagedAgentsCustomTool`

                - `version: number`

                  format: int32

            - `BetaManagedAgentsMultiagentWorkflowsDisabled object`

              The agent cannot start workflow runs.

              - `type: "disabled"`

      - `name: string`

      - `skills: array of BetaManagedAgentsAnthropicSkill or BetaManagedAgentsCustomSkill`

        - `BetaManagedAgentsAnthropicSkill object`

          A resolved Anthropic-managed skill.

        - `BetaManagedAgentsCustomSkill object`

          A resolved user-created custom skill.

      - `system: string or null`

      - `tools: array of BetaManagedAgentsAgentToolset20260401 or BetaManagedAgentsMCPToolset or BetaManagedAgentsCustomTool`

        - `BetaManagedAgentsAgentToolset20260401 object`

        - `BetaManagedAgentsMCPToolset object`

        - `BetaManagedAgentsCustomTool object`

          A custom tool as returned in API responses.

      - `version: number`

        format: int32

    - `budget: optional BetaManagedAgentsBudgetLimit or null`

      The session's budget after the update: the new budget when set or replaced, or null when the update removed it. Present only when the update changed the budget.

      - `type: "limit"`

      - `max_list_cost: BetaMonetaryAmount`

        Maximum list cost the session may accrue. List price is used regardless of any negotiated discount, so the cap fires at or before the actual charge.

        - `amount: string`

          Amount in minor units of the currency, as an integer decimal string with no leading zeros: "2500" is $25.00 and "50" is fifty cents. A string rather than a number so no float rounding is ever applied.

          maxLength: 19, pattern: ^(0|[1-9]\d*)$

        - `currency: BetaCurrency`

          Uppercase ISO-4217 currency code. `USD` is the only currency currently supported; the accepted set is closed and grows only when a new currency is priced.

    - `metadata: optional map[string]`

      The session's full metadata bag after the update. Present when the update set non-empty metadata; absent when metadata was unchanged or cleared to empty.

    - `title: optional string or null`

      The session's new title. Present only when the update changed it.

  - `BetaManagedAgentsSystemMessageEvent object`

    A mid-conversation system message event. Carries system-role content that is appended to the session as a `role: "system"` turn.

    - `type: "system.message"`

    - `id: string`

      Unique identifier for this event.

    - `content: array of BetaManagedAgentsSystemContentBlock`

      System content blocks. Text-only.

      - `type: "text"`

      - `text: string`

        The text content.

        minLength: 1

    - `processed_at: optional string or null`

      Timestamp when this system message was processed.

      format: date-time

  - `BetaManagedAgentsSessionUsageEvent object`

    Periodic snapshot of the session's cumulative usage and tracked list cost.

    - `type: "session.usage"`

    - `id: string`

      Unique identifier for this event.

    - `processed_at: string`

      Timestamp when the snapshot was taken.

      format: date-time

    - `usage: BetaManagedAgentsSessionUsageSnapshot`

      The session's cumulative usage at the snapshot time.

      - `active_seconds: optional number`

        Cumulative time in seconds during which the session had at least one thread in running status. Overlapping activity from concurrent threads is counted once. This is the duration the session's runtime cost is priced on.

        format: double

      - `cache_creation: optional BetaManagedAgentsCacheCreationUsage`

        Tokens used to create prompt cache entries, broken down by cache TTL.

        - `ephemeral_1h_input_tokens: optional number`

          Tokens used to create 1-hour ephemeral cache entries.

          format: int64

        - `ephemeral_5m_input_tokens: optional number`

          Tokens used to create 5-minute ephemeral cache entries.

          format: int64

      - `cache_read_input_tokens: optional number`

        Total tokens read from prompt cache.

        format: int64

      - `input_tokens: optional number`

        Total input tokens consumed across all turns.

        format: int64

      - `list_cost: optional BetaMonetaryAmount`

        Cumulative list cost of the session across all turns, priced at public list rates.

      - `output_tokens: optional number`

        Total output tokens generated across all turns.

        format: int64

      - `server_tool_use: optional BetaManagedAgentsServerToolUsage`

        Cumulative server-executed tool usage across all turns.

        - `web_fetch_requests: optional number`

          Number of server-executed web fetch requests.

          format: int32

        - `web_search_requests: optional number`

          Number of server-executed web search requests.

          format: int32

    - `budget: optional BetaManagedAgentsBudgetLimit or null`

      The session's configured budget at the snapshot time, or null when the session has no budget.

  - `BetaManagedAgentsWorkflowRunCreatedEvent object`

    A workflow run was created. A workflow run is background work that the session's agent starts. Emitted once per run, before the run's other `workflow_run.*` events.

    - `type: "workflow_run.created"`

    - `id: string`

      Unique identifier for this event.

    - `description: string or null`

      Description that the agent gave the run, passed on as written, or `null` if it gave none.

    - `name: string`

      Name that the agent gave the run, passed on as written, or a name that the server assigned.

    - `phases: array of BetaManagedAgentsWorkflowRunPhase`

      The phases that the run's plan declares, in the plan's order. Can be empty.

      - `id: string`

        Unique identifier for the phase.

      - `description: string or null`

        Description that the agent gave the phase, passed on as written, or `null` if it gave none.

      - `name: string`

        Name that the agent gave the phase, passed on as written.

    - `processed_at: string`

      Timestamp when this event was processed.

      format: date-time

    - `workflow_run_id: string`

      Identifier of the run. The same value is on all of the run's `workflow_run.*` events.

  - `BetaManagedAgentsWorkflowRunStatusEndedEvent object`

    A workflow run ended. Emitted once per run, as the last of the run's `workflow_run.*` events.

    - `type: "workflow_run.status_ended"`

    - `id: string`

      Unique identifier for this event.

    - `processed_at: string`

      Timestamp when this event was processed.

      format: date-time

    - `result: BetaManagedAgentsWorkflowRunResult`

      How the run ended.

      - `BetaManagedAgentsWorkflowRunResultCompleted object`

        The run's plan, a program that the agent wrote, finished. This does not say whether the work succeeded.

        - `type: "completed"`

      - `BetaManagedAgentsWorkflowRunResultErrorObject object`

        The run failed or reached its time limit.

        - `type: "error"`

        - `error: BetaManagedAgentsWorkflowRunErrorObject`

          Why the run did not finish.

          - `BetaManagedAgentsTimeoutWorkflowRunErrorObject object`

            The run reached its time limit.

            - `type: "timeout_error"`

            - `message: string`

              Short explanation written by the server. It never contains content from the run or its agents.

          - `BetaManagedAgentsProgramWorkflowRunErrorObject object`

            The plan, a program that the agent wrote, failed, or the server refused it.

            - `type: "program_error"`

            - `message: string`

              Short explanation written by the server. It never contains content from the run or its agents.

          - `BetaManagedAgentsUnknownWorkflowRunErrorObject object`

            A failure that has no type of its own.

            - `type: "unknown_error"`

            - `message: string`

              Short explanation written by the server. It never contains content from the run or its agents.

          - `BetaManagedAgentsThreadLimitWorkflowRunErrorObject object`

            The run exceeded the limit on the number of threads that a run can create.

            - `type: "thread_limit_error"`

            - `message: string`

              Short explanation written by the server. It never contains content from the run or its agents.

          - `BetaManagedAgentsMaxWorkflowRunsWorkflowRunErrorObject object`

            No run was created, because the session was at its limit of open workflow runs, which are runs that have not ended. Only `workflow_run.error` carries this type.

            - `type: "max_workflow_runs_error"`

            - `message: string`

              Short explanation written by the server. It never contains content from the run or its agents.

      - `BetaManagedAgentsWorkflowRunResultStopped object`

        The agent stopped the run.

        - `type: "stopped"`

    - `workflow_run_id: string`

      Identifier of the run. The same value is on all of the run's `workflow_run.*` events.

  - `BetaManagedAgentsWorkflowRunPhaseStartedEvent object`

    A workflow run's plan entered a phase.

    - `type: "workflow_run.phase_started"`

    - `id: string`

      Unique identifier for this event.

    - `processed_at: string`

      Timestamp when this event was processed.

      format: date-time

    - `workflow_run_id: string`

      Identifier of the run. The same value is on all of the run's `workflow_run.*` events.

    - `workflow_run_phase_id: string`

      Identifier of the phase, as in `phases` on the run's `workflow_run.created` event.

  - `BetaManagedAgentsWorkflowRunPhaseEndedEvent object`

    A workflow run's plan left a phase, or the run's end closed it. Emitted once for every `workflow_run.phase_started` event, before the run's `workflow_run.status_ended` event. The event does not say whether the plan finished the phase's work, or why it left.

    - `type: "workflow_run.phase_ended"`

    - `id: string`

      Unique identifier for this event.

    - `phase_started_id: string`

      Identifier of the `workflow_run.phase_started` event that opened the phase.

    - `processed_at: string`

      Timestamp when this event was processed.

      format: date-time

    - `workflow_run_id: string`

      Identifier of the run. The same value is on all of the run's `workflow_run.*` events.

    - `workflow_run_phase_id: string`

      Identifier of the phase, as in `phases` on the run's `workflow_run.created` event.

  - `BetaManagedAgentsWorkflowRunStatusRunningEvent object`

    A workflow run is running. Emitted when the run starts to execute, and each time it resumes after being idle. A run that starts idle emits `workflow_run.status_idle` first.

    - `type: "workflow_run.status_running"`

    - `id: string`

      Unique identifier for this event.

    - `processed_at: string`

      Timestamp when this event was processed.

      format: date-time

    - `workflow_run_id: string`

      Identifier of the run. The same value is on all of the run's `workflow_run.*` events.

  - `BetaManagedAgentsWorkflowRunStatusIdleEvent object`

    A workflow run is idle. Emitted each time the run goes idle, whatever the cause. If the run ends while idle, no `workflow_run.status_running` comes between this event and its `workflow_run.status_ended`.

    - `type: "workflow_run.status_idle"`

    - `id: string`

      Unique identifier for this event.

    - `processed_at: string`

      Timestamp when this event was processed.

      format: date-time

    - `workflow_run_id: string`

      Identifier of the run. The same value is on all of the run's `workflow_run.*` events.

  - `BetaManagedAgentsWorkflowRunErrorEvent object`

    A workflow run met an error, or an error kept a run from being created. A run that ends with a `result.type` of `error` emits this event before its `workflow_run.status_ended`, with the same `error`.

    - `type: "workflow_run.error"`

    - `id: string`

      Unique identifier for this event.

    - `error: BetaManagedAgentsWorkflowRunErrorObject`

      Why the run did not finish, or was not created.

    - `processed_at: string`

      Timestamp when this event was processed.

      format: date-time

    - `workflow_run_id: string or null`

      Identifier of the run that met the error, or `null` when the error kept a run from being created.

- `next_page: optional string or null`

  Opaque cursor for the next page. Null when no more results.

#### Example

```bash
curl https://api.anthropic.com/v1/sessions/$SESSION_ID/threads/$THREAD_ID/events \
    -H 'anthropic-version: 2026-10-21' \
    -H 'anthropic-beta: managed-agents-2026-04-01' \
    -H "Authorization: Bearer $ANTHROPIC_API_KEY"
```

##### Response (200)

```json
{
  "data": [
    {
      "id": "sevt_011CZkZGPp1iBcp4kaQSihUm",
      "content": [
        {
          "text": "Where is my order #1234?",
          "type": "text"
        }
      ],
      "type": "user.message",
      "processed_at": "2026-03-15T10:00:00Z"
    },
    {
      "id": "sevt_011CZkZHPq1jCdq5mbRTjiVn",
      "content": [
        {
          "text": "Let me look up order #1234 for you.",
          "type": "text"
        }
      ],
      "processed_at": "2026-03-15T10:00:00Z",
      "type": "agent.message"
    }
  ],
  "next_page": "page_MjAyNS0wNS0xNFQwMDowMDowMFo="
}
```

#### Example (Claude Platform on AWS)

```bash
curl https://aws-external-anthropic.$AWS_REGION.api.aws/v1/sessions/$SESSION_ID/threads/$THREAD_ID/events \
    -H 'anthropic-version: 2026-10-21' \
    -H 'anthropic-beta: managed-agents-2026-04-01' \
    --aws-sigv4 "aws:amz:$AWS_REGION:aws-external-anthropic" \
    --user "$AWS_ACCESS_KEY_ID:$AWS_SECRET_ACCESS_KEY" \
    -H "x-amz-security-token: $AWS_SESSION_TOKEN" \
    -H "anthropic-workspace-id: $ANTHROPIC_AWS_WORKSPACE_ID"
```

#### Example (Google Cloud, Anthropic managed)

```bash
curl https://claude.googleapis.com/v1/projects/$ANTHROPIC_GOOGLE_CLOUD_PROJECT/locations/global/workspaces/$ANTHROPIC_GOOGLE_CLOUD_WORKSPACE_ID/invoke/v1/sessions/$SESSION_ID/threads/$THREAD_ID/events \
    -H 'anthropic-version: 2026-10-21' \
    -H 'anthropic-beta: managed-agents-2026-04-01' \
    -H "Authorization: Bearer $(gcloud auth application-default print-access-token)"
```

### Stream Session Thread Events

**GET** `/v1/sessions/{session_id}/threads/{thread_id}/stream`

Stream Session Thread Events

#### Path parameters

- `session_id: string`

- `thread_id: string`

#### Query parameters

- `"event_deltas[]": optional array of BetaManagedAgentsDeltaType`

  When set, this connection also receives streaming deltas (`event_start`, `event_delta`) while an event is being produced, before the event itself arrives. Deltas are best-effort; when the final event is produced it carries the complete content. A model request that ends early (an error or interrupt) produces no final event — its terminal `span.model_request_end` closes the preview. Accepts one or more event types to preview and may be repeated: `agent.message` streams `content_delta` fragments; `agent.thinking` is start-only — a signal that the agent has begun extended thinking, concluded by the `agent.thinking` event itself. Only previews of the requested event types are sent.

  - `"agent.message"`

  - `"agent.thinking"`

#### Headers

- `"anthropic-version": optional string`

  The version of the Claude API you want to use.

  Read more about versioning and our version history [here](https://platform.claude.com/docs/en/api/versioning?sdk=http).

- `"anthropic-beta": optional array of AnthropicBeta`

  This endpoint is in beta: requests must send `managed-agents-2026-04-01` in this header.

  - `string`

  - `"computer-use-2024-10-22"`

  - `"computer-use-2025-01-24"`

  - `"output-128k-2025-02-19"`

  - `"mcp-client-2025-04-04"`

  - `"mcp-client-2025-11-20"`

  - `"dev-full-thinking-2025-05-14"`

  - `"interleaved-thinking-2025-05-14"`

  - `"code-execution-2025-05-22"`

  - `"context-1m-2025-08-07"`

  - `"context-management-2025-06-27"`

  - `"model-context-window-exceeded-2025-08-26"`

  - `"fast-mode-2026-02-01"`

  - `"output-300k-2026-03-24"`

  - `"user-profiles-2026-03-24"`

  - `"user-profiles-2026-08-18"`

  - `"user-profiles-2026-09-04"`

  - `"advisor-tool-2026-03-01"`

  - `"managed-agents-2026-04-01"`

  - `"dreaming-2026-04-21"`

  - `"thinking-token-count-2026-05-13"`

  - `"server-side-fallback-2026-06-01"`

  - `"server-side-fallback-2026-07-01"`

  - `"fallback-credit-2026-06-01"`

  - `"fallback-credit-2026-07-01"`

  - `"agent-memory-2026-07-22"`

  - `"mid-conversation-tool-changes-2026-07-01"`

  - `"compact-2026-01-12"`

  - `"computer-use-2025-11-24"`

  - `"mcp-tunnels-2026-06-22"`

  - `"structured-outputs-2025-11-13"`

  - `"task-budgets-2026-03-13"`

  - `"thinking-display-updates-2026-08-18"`

  - `"mid-conversation-output-config-2026-07-01"`

  - `"thinking-binding-controls-2026-08-01"`

  - `"mid-conversation-system-clear-at-2026-08-21"`

  - `"compact-2026-09-04"`

  - `"inline-tools-2026-09-15"`

  - `"mcp-client-2026-09-15"`

  - `"ce-plugins-2026-09-01"`

  - `"spend-limit-reads-2026-09-26"`

  - `"telemetry-destinations-2026-08-11"`

  - `"webhooks-2026-10-07"`

  - `"admin-user-sign-out-2026-10-08"`

  - `"message-threads-2026-08-12"`

  - `"analytics-usage-cost-2026-08-24"`

  - `"experimental-claude-tag-2026-10-21"`

  - `"admin-ip-allowlist-2026-10-22"`

  - `"ce-claude-code-managed-settings-2026-10-06"`

  - `"ce-connectors-2026-09-16"`

  - `"ce-project-tags-2026-10-09"`

  - `"efs-2026-10-01"`

  - `"google-managed-data-controls-2026-09-01"`

  - `"mcp-client-2026-11-21"`

  - `"platform-efs-attestation-2026-11-05"`

  - `"resumption-2026-10-08"`

  - `"thinking-display-titles-2026-12-01"`

  - `"user-profiles-billing-2026-10-01"`

- `"anthropic-workspace-id": optional string`

  Optional header to select the Workspace for this request. The value is a Workspace ID (for example, `wrkspc_011CZkZaBF1tNoB5wlCeusgy`).

  Only needed for credentials that can act on more than one Workspace. A credential that belongs to a specific Workspace may omit it; if sent, it must match that Workspace.

#### Returns

- `BetaManagedAgentsStreamSessionThreadEvents = BetaManagedAgentsUserMessageEvent or BetaManagedAgentsUserInterruptEvent or BetaManagedAgentsUserToolConfirmationEvent or 41 more`

  Server-sent event in a single thread's stream.

  - `BetaManagedAgentsUserMessageEvent object`

    A user message event in the session conversation.

    - `type: "user.message"`

    - `id: string`

      Unique identifier for this event.

    - `content: array of BetaManagedAgentsTextBlock or BetaManagedAgentsImageBlock or BetaManagedAgentsDocumentBlock or BetaManagedAgentsRedactedBlock`

      Array of content blocks comprising the user message.

      - `BetaManagedAgentsTextBlock object`

        Regular text content.

        - `type: "text"`

        - `text: string`

          The text content.

          minLength: 1

      - `BetaManagedAgentsImageBlock object`

        Image content specified directly as base64 data or as a reference via a URL.

        - `type: "image"`

        - `source: BetaManagedAgentsBase64ImageSource or BetaManagedAgentsURLImageSource or BetaManagedAgentsFileImageSource`

          The source of the image data.

          - `BetaManagedAgentsBase64ImageSource object`

            Base64-encoded image data.

            - `type: "base64"`

            - `data: string`

              Base64-encoded image data.

              minLength: 1

            - `media_type: string`

              MIME type of the image (e.g., "image/png", "image/jpeg", "image/gif", "image/webp").

              minLength: 1

          - `BetaManagedAgentsURLImageSource object`

            Image referenced by URL.

            - `type: "url"`

            - `url: string`

              URL of the image to fetch.

              minLength: 1

          - `BetaManagedAgentsFileImageSource object`

            Image referenced by file ID.

            - `type: "file"`

            - `file_id: string`

              ID of a previously uploaded file.

              minLength: 1

      - `BetaManagedAgentsDocumentBlock object`

        Document content, either specified directly as base64 data, as text, or as a reference via a URL.

        - `type: "document"`

        - `source: BetaManagedAgentsBase64DocumentSource or BetaManagedAgentsPlainTextDocumentSource or BetaManagedAgentsURLDocumentSource or BetaManagedAgentsFileDocumentSource`

          The source of the document data.

          - `BetaManagedAgentsBase64DocumentSource object`

            Base64-encoded document data.

            - `type: "base64"`

            - `data: string`

              Base64-encoded document data.

              minLength: 1

            - `media_type: string`

              MIME type of the document (e.g., "application/pdf").

              minLength: 1

          - `BetaManagedAgentsPlainTextDocumentSource object`

            Plain text document content.

            - `type: "text"`

            - `data: string`

              The plain text content.

              minLength: 1

            - `media_type: "text/plain"`

              MIME type of the text content. Must be "text/plain".

          - `BetaManagedAgentsURLDocumentSource object`

            Document referenced by URL.

            - `type: "url"`

            - `url: string`

              URL of the document to fetch.

              minLength: 1

          - `BetaManagedAgentsFileDocumentSource object`

            Document referenced by file ID.

            - `type: "file"`

            - `file_id: string`

              ID of a previously uploaded file.

              minLength: 1

        - `context: optional string or null`

          Additional context about the document for the model.

        - `title: optional string or null`

          The title of the document.

      - `BetaManagedAgentsRedactedBlock object`

        Placeholder for content withheld by Anthropic model policy.

        - `type: "redacted"`

    - `processed_at: optional string or null`

      Timestamp when the agent finished processing this message.

      format: date-time

  - `BetaManagedAgentsUserInterruptEvent object`

    An interrupt event that pauses agent execution and returns control to the user.

    - `type: "user.interrupt"`

    - `id: string`

      Unique identifier for this event.

    - `processed_at: optional string or null`

      Timestamp when the interrupt was processed.

      format: date-time

    - `session_thread_id: optional string or null`

      If absent, interrupts every non-archived thread in a multiagent session (or the primary alone in a single-agent session). If present, interrupts only the named thread.

  - `BetaManagedAgentsUserToolConfirmationEvent object`

    A tool confirmation event that approves or denies a pending tool execution.

    - `type: "user.tool_confirmation"`

    - `id: string`

      Unique identifier for this event.

    - `result: "allow" or "deny"`

      The confirmation result: 'allow' or 'deny'.

      - `"allow"`

      - `"deny"`

    - `tool_use_id: string`

      The id of the `agent.tool_use`, `agent.mcp_tool_use` or `agent.custom_tool_use` event this confirmation answers. That event has `evaluated_permission` `ask`. A `session.status_idle` [event's](https://platform.claude.com/docs/en/api/beta/sessions/events/list?sdk=http#beta_managed_agents_session_requires_action.event_ids) `stop_reason.event_ids` field can also list the id, but that event can come much later, or never.

    - `deny_message: optional string or null`

      Optional message providing context for a 'deny' decision. Only allowed when result is 'deny'.

      maxLength: 10000

    - `processed_at: optional string or null`

      Timestamp when the confirmation was processed.

      format: date-time

    - `session_thread_id: optional string or null`

      Set by the server to the subagent thread this confirmation was routed to. Omitted when it was routed to the primary thread.

  - `BetaManagedAgentsUserCustomToolResultEvent object`

    Event sent by the client providing the result of a custom tool execution.

    - `type: "user.custom_tool_result"`

    - `id: string`

      Unique identifier for this event.

    - `custom_tool_use_id: string`

      The id of the `agent.custom_tool_use` event this result corresponds to. A `session.status_idle` [event's](https://platform.claude.com/docs/en/api/beta/sessions/events/list?sdk=http#beta_managed_agents_session_requires_action.event_ids) `stop_reason.event_ids` field can also list the id, but that event can come much later, or never.

    - `content: optional array of BetaManagedAgentsTextBlock or BetaManagedAgentsImageBlock or BetaManagedAgentsDocumentBlock or BetaManagedAgentsSearchResultBlock`

      The result content returned by the tool.

      - `BetaManagedAgentsTextBlock object`

        Regular text content.

      - `BetaManagedAgentsImageBlock object`

        Image content specified directly as base64 data or as a reference via a URL.

      - `BetaManagedAgentsDocumentBlock object`

        Document content, either specified directly as base64 data, as text, or as a reference via a URL.

      - `BetaManagedAgentsSearchResultBlock object`

        A block containing a web search result.

        - `type: "search_result"`

        - `citations: BetaManagedAgentsSearchResultCitations`

          Citation settings for this search result.

          - `enabled: boolean`

            Whether citations are enabled for this search result.

        - `content: array of BetaManagedAgentsSearchResultContent`

          Array of text content blocks from the search result.

          - `type: "text"`

          - `text: string`

            The text content.

            minLength: 1

        - `source: string`

          The URL source of the search result.

          minLength: 1

        - `title: string`

          The title of the search result.

          minLength: 1

    - `is_error: optional boolean or null`

      Whether the tool execution resulted in an error.

    - `processed_at: optional string or null`

      Timestamp when this result was processed.

      format: date-time

    - `session_thread_id: optional string or null`

      Set by the server to the subagent thread this result was routed to. Omitted when it was routed to the primary thread.

  - `BetaManagedAgentsAgentCustomToolUseEvent object`

    Event emitted when the agent calls a custom tool. When `evaluated_permission` is present, act on it as soon as this event arrives, without waiting for `session.status_idle`: on `allow`, run the tool and send `user.custom_tool_result`; on `ask`, send `user.tool_confirmation`; on `deny`, do not run the tool. The session stays `running` while it has other work to do, so an idle event for this call can come much later, or never. When `evaluated_permission` is absent, no decision is shown and the server may have refused the call: run it only once a `session.status_idle` lists its id in `stop_reason.event_ids`, even if that takes a long time or never happens. In either case, the server can close a call before the client answers it, for example at an interrupt: a result for this event's id that the client did not send then appears on the thread that made the call. The call is then over: do not start the tool, stop it if it is running, and send nothing more for this id.

    - `type: "agent.custom_tool_use"`

    - `id: string`

      Unique identifier for this event.

    - `input: map[unknown]`

      Input parameters for the tool call.

    - `name: string`

      Name of the custom tool being called.

    - `processed_at: string`

      Timestamp when this tool use was processed.

      format: date-time

    - `evaluated_permission: optional BetaManagedAgentsAgentEvaluatedPermission`

      The server's permission decision for this call. allow: the call waits for the client to run the tool and send `user.custom_tool_result`. ask: the call waits for a `user.tool_confirmation` naming this event's id; if the client allows the call, it then runs the tool and sends `user.custom_tool_result` for the same id, and no new `agent.custom_tool_use` event comes for it. deny: the call is not for the client to run; the server closes it with an error result itself, and any result the client sends for this id has no effect. Can be absent, for example on events recorded before custom tools carried a permission policy. An absent value is not a decision, and the server may have refused the call: run such a call only once a `session.status_idle` lists its id in `stop_reason.event_ids`. If `evaluated_permission` is present, do not wait for an idle event.

      - `"allow"`

      - `"ask"`

      - `"deny"`

    - `evaluation: optional BetaManagedAgentsAgentToolEvaluation`

      Which resolved permission_policy produced evaluated_permission: always_allow, always_ask, or auto (with the server's per-invocation judgement). Absent when evaluated_permission is absent, and when the server refused the call before any policy applied (for example, the tool was removed from the session); such a refusal has evaluated_permission deny.

      - `BetaManagedAgentsAgentToolEvaluationAlwaysAllow object`

        The resolved permission_policy was always_allow; accompanies evaluated_permission "allow".

        - `type: "always_allow"`

      - `BetaManagedAgentsAgentToolEvaluationAlwaysAsk object`

        The resolved permission_policy was always_ask; accompanies evaluated_permission "ask".

        - `type: "always_ask"`

      - `BetaManagedAgentsAgentToolEvaluationAuto object`

        The resolved permission_policy was auto: the server judged this invocation individually.

        - `type: "auto"`

        - `evaluated_permission: BetaManagedAgentsAgentAutoEvaluatedPermission`

          The server's judgement for this invocation.

          - `BetaManagedAgentsAgentAutoEvaluatedPermissionAllow object`

            The server judged the invocation safe to execute without client approval.

            - `type: "allow"`

          - `BetaManagedAgentsAgentAutoEvaluatedPermissionAsk object`

            The server reached no judgement; the invocation is held for client approval.

            - `type: "ask"`

            - `reason_code: string`

              The judgement's grounds in registry-bound terms, for client branching and audit rather than end-user display. Open registry; currently "indeterminate" (no judgement was reached). Clients must tolerate values outside this set.

              maxLength: 64

          - `BetaManagedAgentsAgentAutoEvaluatedPermissionDeny object`

            The server judged the invocation high-risk, or reached no judgement and did not hold it for client approval (for example, because the organization is out of credits or has reached a spend limit): it is not executed, and an error tool result is appended in its place.

            - `type: "deny"`

            - `reason_code: string`

              The judgement's grounds in registry-bound terms. Open registry; currently "high_risk" (judged high-risk; the call does not run) and "indeterminate" (no judgement was reached; the call does not run). Clients must tolerate values outside this set.

              maxLength: 64

    - `session_thread_id: optional string or null`

      When set, this event was cross-posted from a subagent's thread to surface its custom tool use on the primary thread's stream. Empty on the thread's own events. Informational only: the server routes the matching `user.custom_tool_result` by `custom_tool_use_id`, so clients do not send it back.

  - `BetaManagedAgentsAgentMessageEvent object`

    An agent response event in the session conversation.

    - `type: "agent.message"`

    - `id: string`

      Unique identifier for this event.

    - `content: array of BetaManagedAgentsTextBlock or BetaManagedAgentsRedactedBlock`

      Array of text blocks comprising the agent response.

      - `BetaManagedAgentsTextBlock object`

        Regular text content.

      - `BetaManagedAgentsRedactedBlock object`

        Placeholder for content withheld by Anthropic model policy.

    - `processed_at: string`

      Timestamp when this response was generated.

      format: date-time

  - `BetaManagedAgentsAgentThinkingEvent object`

    Indicates the agent is making forward progress via extended thinking. A progress signal, not a content carrier.

    - `type: "agent.thinking"`

    - `id: string`

      Unique identifier for this event.

    - `processed_at: string`

      Timestamp when this thinking was produced.

      format: date-time

  - `BetaManagedAgentsAgentMCPToolUseEvent object`

    Event emitted when the agent invokes a tool provided by an MCP server.

    - `type: "agent.mcp_tool_use"`

    - `id: string`

      Unique identifier for this event.

    - `input: map[unknown]`

      Input parameters for the tool call.

    - `mcp_server_name: string`

      Name of the MCP server providing the tool.

    - `name: string`

      Name of the MCP tool being used.

    - `processed_at: string`

      Timestamp when this event was processed.

      format: date-time

    - `evaluated_permission: optional BetaManagedAgentsAgentEvaluatedPermission`

      The evaluated permission policy for this tool invocation.

    - `evaluation: optional BetaManagedAgentsAgentToolEvaluation`

      Which resolved permission_policy produced evaluated_permission: always_allow, always_ask, or auto (with the server's per-invocation judgement). Absent only when the server refused the call before any policy applied (for example, the named tool is not enabled in the session); such a refusal has evaluated_permission deny. An event recorded before this field existed reads as the arm its evaluated_permission implies (always_allow for allow, always_ask for ask).

    - `session_thread_id: optional string or null`

      When set, this event was cross-posted from a subagent's thread to surface its permission request on the primary thread's stream. Empty on the thread's own events. Informational only: the server routes the matching `user.tool_confirmation` by `tool_use_id`, so clients do not send it back.

  - `BetaManagedAgentsAgentMCPToolResultEvent object`

    Event representing the result of an MCP tool execution.

    - `type: "agent.mcp_tool_result"`

    - `id: string`

      Unique identifier for this event.

    - `mcp_tool_use_id: string`

      The id of the `agent.mcp_tool_use` event this result corresponds to.

    - `processed_at: string`

      Timestamp when this event was processed.

      format: date-time

    - `content: optional array of BetaManagedAgentsTextBlock or BetaManagedAgentsImageBlock or BetaManagedAgentsDocumentBlock or BetaManagedAgentsSearchResultBlock`

      The result content returned by the tool.

      - `BetaManagedAgentsTextBlock object`

        Regular text content.

      - `BetaManagedAgentsImageBlock object`

        Image content specified directly as base64 data or as a reference via a URL.

      - `BetaManagedAgentsDocumentBlock object`

        Document content, either specified directly as base64 data, as text, or as a reference via a URL.

      - `BetaManagedAgentsSearchResultBlock object`

        A block containing a web search result.

    - `is_error: optional boolean or null`

      Whether the tool execution resulted in an error.

  - `BetaManagedAgentsAgentToolUseEvent object`

    Event emitted when the agent invokes a built-in agent tool.

    - `type: "agent.tool_use"`

    - `id: string`

      Unique identifier for this event.

    - `input: map[unknown]`

      Input parameters for the tool call.

    - `name: string`

      Name of the agent tool being used.

    - `processed_at: string`

      Timestamp when this event was processed.

      format: date-time

    - `evaluated_permission: optional BetaManagedAgentsAgentEvaluatedPermission`

      The evaluated permission policy for this tool invocation.

    - `evaluation: optional BetaManagedAgentsAgentToolEvaluation`

      Which resolved permission_policy produced evaluated_permission: always_allow, always_ask, or auto (with the server's per-invocation judgement). Absent only when the server refused the call before any policy applied (for example, the named tool is not enabled in the session); such a refusal has evaluated_permission deny. An event recorded before this field existed reads as the arm its evaluated_permission implies (always_allow for allow, always_ask for ask).

    - `session_thread_id: optional string or null`

      When set, this event was cross-posted from a subagent's thread to surface its permission request on the primary thread's stream. Empty on the thread's own events. Informational only: the server routes the matching `user.tool_confirmation` or `user.tool_result` by `tool_use_id`, so clients do not send it back.

  - `BetaManagedAgentsAgentToolResultEvent object`

    Event representing the result of an agent tool execution.

    - `type: "agent.tool_result"`

    - `id: string`

      Unique identifier for this event.

    - `processed_at: string`

      Timestamp when this event was processed.

      format: date-time

    - `tool_use_id: string`

      The id of the `agent.tool_use` event this result corresponds to.

    - `content: optional array of BetaManagedAgentsTextBlock or BetaManagedAgentsImageBlock or BetaManagedAgentsDocumentBlock or BetaManagedAgentsSearchResultBlock`

      The result content returned by the tool.

      - `BetaManagedAgentsTextBlock object`

        Regular text content.

      - `BetaManagedAgentsImageBlock object`

        Image content specified directly as base64 data or as a reference via a URL.

      - `BetaManagedAgentsDocumentBlock object`

        Document content, either specified directly as base64 data, as text, or as a reference via a URL.

      - `BetaManagedAgentsSearchResultBlock object`

        A block containing a web search result.

    - `is_error: optional boolean or null`

      Whether the tool execution resulted in an error.

  - `BetaManagedAgentsAgentThreadMessageReceivedEvent object`

    Delivery event written to the target thread's input stream when an agent-to-agent message arrives.

    - `type: "agent.thread_message_received"`

    - `id: string`

      Unique identifier for this event.

    - `content: array of BetaManagedAgentsTextBlock or BetaManagedAgentsImageBlock or BetaManagedAgentsDocumentBlock or BetaManagedAgentsRedactedBlock`

      Message content blocks.

      - `BetaManagedAgentsTextBlock object`

        Regular text content.

      - `BetaManagedAgentsImageBlock object`

        Image content specified directly as base64 data or as a reference via a URL.

      - `BetaManagedAgentsDocumentBlock object`

        Document content, either specified directly as base64 data, as text, or as a reference via a URL.

      - `BetaManagedAgentsRedactedBlock object`

        Placeholder for content withheld by Anthropic model policy.

    - `from_session_thread_id: string`

      Public `sthr_` ID of the thread that sent the message.

    - `processed_at: string`

      Timestamp when the message was received.

      format: date-time

    - `from_agent_name: optional string or null`

      Name of the callable agent this message came from. Absent when received from the primary agent.

  - `BetaManagedAgentsAgentThreadMessageSentEvent object`

    Observability event emitted to the sender's output stream when an agent-to-agent message is sent.

    - `type: "agent.thread_message_sent"`

    - `id: string`

      Unique identifier for this event.

    - `content: array of BetaManagedAgentsTextBlock or BetaManagedAgentsImageBlock or BetaManagedAgentsDocumentBlock or BetaManagedAgentsRedactedBlock`

      Message content blocks.

      - `BetaManagedAgentsTextBlock object`

        Regular text content.

      - `BetaManagedAgentsImageBlock object`

        Image content specified directly as base64 data or as a reference via a URL.

      - `BetaManagedAgentsDocumentBlock object`

        Document content, either specified directly as base64 data, as text, or as a reference via a URL.

      - `BetaManagedAgentsRedactedBlock object`

        Placeholder for content withheld by Anthropic model policy.

    - `processed_at: string`

      Timestamp when the message was sent.

      format: date-time

    - `to_session_thread_id: string`

      Public `sthr_` ID of the thread the message was sent to.

    - `to_agent_name: optional string or null`

      Name of the callable agent this message was sent to. Absent when sent to the primary agent.

  - `BetaManagedAgentsAgentThreadContextCompactedEvent object`

    Indicates that context compaction (summarization) occurred during the session.

    - `type: "agent.thread_context_compacted"`

    - `id: string`

      Unique identifier for this event.

    - `processed_at: string`

      Timestamp when compaction was processed.

      format: date-time

  - `BetaManagedAgentsSessionErrorEvent object`

    An error event indicating a problem occurred during session execution.

    - `type: "session.error"`

    - `id: string`

      Unique identifier for this event.

    - `error: BetaManagedAgentsUnknownErrorObject or BetaManagedAgentsModelOverloadedErrorObject or BetaManagedAgentsModelRateLimitedErrorObject or 17 more`

      - `BetaManagedAgentsUnknownErrorObject object`

        An unknown or unexpected error occurred during session execution. A fallback variant; clients that don't recognize a new error code can match on `retry_status` and `message` alone.

        - `type: "unknown_error"`

        - `message: string`

          Human-readable error description.

        - `retry_status: BetaManagedAgentsRetryStatusRetrying or BetaManagedAgentsRetryStatusExhausted or BetaManagedAgentsRetryStatusTerminal`

          What the client should do next.

          - `BetaManagedAgentsRetryStatusRetrying object`

            The server is retrying automatically. Client should wait; the same error type may fire again as retrying, then once as exhausted when the retry budget runs out.

            - `type: "retrying"`

          - `BetaManagedAgentsRetryStatusExhausted object`

            This turn is dead and the session returns to idle. Client may send a new prompt. User messages that the agent has not yet read stay queued for a later turn. If the session has `async_tools` enabled, it can stay `running` with no time limit. The client can send a new prompt before it goes idle, which can end open tool calls. It can also go idle with `requires_action` if a tool call still waits on the client.

            - `type: "exhausted"`

          - `BetaManagedAgentsRetryStatusTerminal object`

            The session encountered a terminal error and will transition to `terminated` state.

            - `type: "terminal"`

      - `BetaManagedAgentsModelOverloadedErrorObject object`

        The model is currently overloaded. Emitted after automatic retries are exhausted.

        - `type: "model_overloaded_error"`

        - `message: string`

          Human-readable error description.

        - `retry_status: BetaManagedAgentsRetryStatusRetrying or BetaManagedAgentsRetryStatusExhausted or BetaManagedAgentsRetryStatusTerminal`

          What the client should do next.

          - `BetaManagedAgentsRetryStatusRetrying object`

            The server is retrying automatically. Client should wait; the same error type may fire again as retrying, then once as exhausted when the retry budget runs out.

          - `BetaManagedAgentsRetryStatusExhausted object`

            This turn is dead and the session returns to idle. Client may send a new prompt. User messages that the agent has not yet read stay queued for a later turn. If the session has `async_tools` enabled, it can stay `running` with no time limit. The client can send a new prompt before it goes idle, which can end open tool calls. It can also go idle with `requires_action` if a tool call still waits on the client.

          - `BetaManagedAgentsRetryStatusTerminal object`

            The session encountered a terminal error and will transition to `terminated` state.

      - `BetaManagedAgentsModelRateLimitedErrorObject object`

        The model request was rate-limited.

        - `type: "model_rate_limited_error"`

        - `message: string`

          Human-readable error description.

        - `retry_status: BetaManagedAgentsRetryStatusRetrying or BetaManagedAgentsRetryStatusExhausted or BetaManagedAgentsRetryStatusTerminal`

          What the client should do next.

          - `BetaManagedAgentsRetryStatusRetrying object`

            The server is retrying automatically. Client should wait; the same error type may fire again as retrying, then once as exhausted when the retry budget runs out.

          - `BetaManagedAgentsRetryStatusExhausted object`

            This turn is dead and the session returns to idle. Client may send a new prompt. User messages that the agent has not yet read stay queued for a later turn. If the session has `async_tools` enabled, it can stay `running` with no time limit. The client can send a new prompt before it goes idle, which can end open tool calls. It can also go idle with `requires_action` if a tool call still waits on the client.

          - `BetaManagedAgentsRetryStatusTerminal object`

            The session encountered a terminal error and will transition to `terminated` state.

      - `BetaManagedAgentsModelRequestFailedErrorObject object`

        A model request failed for a reason other than overload or rate-limiting.

        - `type: "model_request_failed_error"`

        - `message: string`

          Human-readable error description.

        - `retry_status: BetaManagedAgentsRetryStatusRetrying or BetaManagedAgentsRetryStatusExhausted or BetaManagedAgentsRetryStatusTerminal`

          What the client should do next.

          - `BetaManagedAgentsRetryStatusRetrying object`

            The server is retrying automatically. Client should wait; the same error type may fire again as retrying, then once as exhausted when the retry budget runs out.

          - `BetaManagedAgentsRetryStatusExhausted object`

            This turn is dead and the session returns to idle. Client may send a new prompt. User messages that the agent has not yet read stay queued for a later turn. If the session has `async_tools` enabled, it can stay `running` with no time limit. The client can send a new prompt before it goes idle, which can end open tool calls. It can also go idle with `requires_action` if a tool call still waits on the client.

          - `BetaManagedAgentsRetryStatusTerminal object`

            The session encountered a terminal error and will transition to `terminated` state.

      - `BetaManagedAgentsMCPConnectionFailedErrorObject object`

        Failed to connect to an MCP server.

        - `type: "mcp_connection_failed_error"`

        - `mcp_server_name: string`

          Name of the MCP server that failed to connect.

        - `message: string`

          Human-readable error description.

        - `retry_status: BetaManagedAgentsRetryStatusRetrying or BetaManagedAgentsRetryStatusExhausted or BetaManagedAgentsRetryStatusTerminal`

          What the client should do next.

          - `BetaManagedAgentsRetryStatusRetrying object`

            The server is retrying automatically. Client should wait; the same error type may fire again as retrying, then once as exhausted when the retry budget runs out.

          - `BetaManagedAgentsRetryStatusExhausted object`

            This turn is dead and the session returns to idle. Client may send a new prompt. User messages that the agent has not yet read stay queued for a later turn. If the session has `async_tools` enabled, it can stay `running` with no time limit. The client can send a new prompt before it goes idle, which can end open tool calls. It can also go idle with `requires_action` if a tool call still waits on the client.

          - `BetaManagedAgentsRetryStatusTerminal object`

            The session encountered a terminal error and will transition to `terminated` state.

      - `BetaManagedAgentsMCPAuthenticationFailedErrorObject object`

        Authentication to an MCP server failed.

        - `type: "mcp_authentication_failed_error"`

        - `mcp_server_name: string`

          Name of the MCP server that failed authentication.

        - `message: string`

          Human-readable error description.

        - `retry_status: BetaManagedAgentsRetryStatusRetrying or BetaManagedAgentsRetryStatusExhausted or BetaManagedAgentsRetryStatusTerminal`

          What the client should do next.

          - `BetaManagedAgentsRetryStatusRetrying object`

            The server is retrying automatically. Client should wait; the same error type may fire again as retrying, then once as exhausted when the retry budget runs out.

          - `BetaManagedAgentsRetryStatusExhausted object`

            This turn is dead and the session returns to idle. Client may send a new prompt. User messages that the agent has not yet read stay queued for a later turn. If the session has `async_tools` enabled, it can stay `running` with no time limit. The client can send a new prompt before it goes idle, which can end open tool calls. It can also go idle with `requires_action` if a tool call still waits on the client.

          - `BetaManagedAgentsRetryStatusTerminal object`

            The session encountered a terminal error and will transition to `terminated` state.

      - `BetaManagedAgentsBillingErrorObject object`

        The caller's organization or workspace cannot make model requests — out of credits or spend limit reached. Retrying with the same credentials will not succeed; the caller must resolve the billing state.

        - `type: "billing_error"`

        - `message: string`

          Human-readable error description.

        - `retry_status: BetaManagedAgentsRetryStatusRetrying or BetaManagedAgentsRetryStatusExhausted or BetaManagedAgentsRetryStatusTerminal`

          What the client should do next.

          - `BetaManagedAgentsRetryStatusRetrying object`

            The server is retrying automatically. Client should wait; the same error type may fire again as retrying, then once as exhausted when the retry budget runs out.

          - `BetaManagedAgentsRetryStatusExhausted object`

            This turn is dead and the session returns to idle. Client may send a new prompt. User messages that the agent has not yet read stay queued for a later turn. If the session has `async_tools` enabled, it can stay `running` with no time limit. The client can send a new prompt before it goes idle, which can end open tool calls. It can also go idle with `requires_action` if a tool call still waits on the client.

          - `BetaManagedAgentsRetryStatusTerminal object`

            The session encountered a terminal error and will transition to `terminated` state.

      - `BetaManagedAgentsCredentialHostUnreachableErrorObject object`

        An `environment_variable` credential's `auth.networking.allowed_hosts` includes a host the environment's network policy does not permit.

        - `type: "credential_host_unreachable_error"`

        - `credential_id: string`

          ID of the affected credential.

        - `message: string`

          Human-readable error description.

        - `retry_status: BetaManagedAgentsRetryStatusRetrying or BetaManagedAgentsRetryStatusExhausted or BetaManagedAgentsRetryStatusTerminal`

          What the client should do next.

          - `BetaManagedAgentsRetryStatusRetrying object`

            The server is retrying automatically. Client should wait; the same error type may fire again as retrying, then once as exhausted when the retry budget runs out.

          - `BetaManagedAgentsRetryStatusExhausted object`

            This turn is dead and the session returns to idle. Client may send a new prompt. User messages that the agent has not yet read stay queued for a later turn. If the session has `async_tools` enabled, it can stay `running` with no time limit. The client can send a new prompt before it goes idle, which can end open tool calls. It can also go idle with `requires_action` if a tool call still waits on the client.

          - `BetaManagedAgentsRetryStatusTerminal object`

            The session encountered a terminal error and will transition to `terminated` state.

        - `vault_id: string`

          ID of the vault containing the affected credential.

      - `BetaManagedAgentsToolUseLimitReachedErrorObject object`

        The turn stopped at one of two limits on tool use, not because a request failed. One limit is on tool-use rounds (one model response that calls tools, plus running those tools, is one round). The other is on model responses in a row that each request a single tool call and are cut off by the model's output or context limit before the call is complete. None of those calls runs. `message` states the limit that applied. The thread goes idle with `stop_reason: retries_exhausted` (a child thread then terminates); the next `user.message` starts a new turn. If the session has `async_tools` enabled, the thread can stay `running` first. It can also go idle with `requires_action`, without terminating, if a tool call still waits on the client.

        - `type: "tool_use_limit_reached_error"`

        - `message: string`

          Human-readable error description.

        - `retry_status: BetaManagedAgentsRetryStatusRetrying or BetaManagedAgentsRetryStatusExhausted or BetaManagedAgentsRetryStatusTerminal`

          What the client should do next.

          - `BetaManagedAgentsRetryStatusRetrying object`

            The server is retrying automatically. Client should wait; the same error type may fire again as retrying, then once as exhausted when the retry budget runs out.

          - `BetaManagedAgentsRetryStatusExhausted object`

            This turn is dead and the session returns to idle. Client may send a new prompt. User messages that the agent has not yet read stay queued for a later turn. If the session has `async_tools` enabled, it can stay `running` with no time limit. The client can send a new prompt before it goes idle, which can end open tool calls. It can also go idle with `requires_action` if a tool call still waits on the client.

          - `BetaManagedAgentsRetryStatusTerminal object`

            The session encountered a terminal error and will transition to `terminated` state.

      - `BetaManagedAgentsCompactionLimitReachedErrorObject object`

        The turn stopped because the context was compacted the maximum number of times in a row without the model producing a message or a tool call, not because a request failed. The thread goes idle with `stop_reason: retries_exhausted` (a child thread then terminates); the next `user.message` starts a new turn. If the session has `async_tools` enabled, the thread can stay `running` first. It can also go idle with `requires_action`, without terminating, if a tool call still waits on the client.

        - `type: "compaction_limit_reached_error"`

        - `message: string`

          Human-readable error description.

        - `retry_status: BetaManagedAgentsRetryStatusRetrying or BetaManagedAgentsRetryStatusExhausted or BetaManagedAgentsRetryStatusTerminal`

          What the client should do next.

          - `BetaManagedAgentsRetryStatusRetrying object`

            The server is retrying automatically. Client should wait; the same error type may fire again as retrying, then once as exhausted when the retry budget runs out.

          - `BetaManagedAgentsRetryStatusExhausted object`

            This turn is dead and the session returns to idle. Client may send a new prompt. User messages that the agent has not yet read stay queued for a later turn. If the session has `async_tools` enabled, it can stay `running` with no time limit. The client can send a new prompt before it goes idle, which can end open tool calls. It can also go idle with `requires_action` if a tool call still waits on the client.

          - `BetaManagedAgentsRetryStatusTerminal object`

            The session encountered a terminal error and will transition to `terminated` state.

      - `BetaManagedAgentsRepositoryAuthenticationErrorObject object`

        The repository host rejected the credentials, or required credentials and received none.

        - `type: "repository_authentication_error"`

        - `message: string`

          Human-readable error description.

        - `repository_url: string or null`

          URL of the repository that could not be cloned. Null when it could not be identified.

        - `retry_status: BetaManagedAgentsRetryStatusRetrying or BetaManagedAgentsRetryStatusExhausted or BetaManagedAgentsRetryStatusTerminal`

          What the client should do next. Always `retrying`: the session keeps running without the repository.

          - `BetaManagedAgentsRetryStatusRetrying object`

            The server is retrying automatically. Client should wait; the same error type may fire again as retrying, then once as exhausted when the retry budget runs out.

          - `BetaManagedAgentsRetryStatusExhausted object`

            This turn is dead and the session returns to idle. Client may send a new prompt. User messages that the agent has not yet read stay queued for a later turn. If the session has `async_tools` enabled, it can stay `running` with no time limit. The client can send a new prompt before it goes idle, which can end open tool calls. It can also go idle with `requires_action` if a tool call still waits on the client.

          - `BetaManagedAgentsRetryStatusTerminal object`

            The session encountered a terminal error and will transition to `terminated` state.

      - `BetaManagedAgentsRepositoryForbiddenErrorObject object`

        The repository host refused access to the repository.

        - `type: "repository_forbidden_error"`

        - `message: string`

          Human-readable error description.

        - `repository_url: string or null`

          URL of the repository that could not be cloned. Null when it could not be identified.

        - `retry_status: BetaManagedAgentsRetryStatusRetrying or BetaManagedAgentsRetryStatusExhausted or BetaManagedAgentsRetryStatusTerminal`

          What the client should do next. Always `retrying`: the session keeps running without the repository.

          - `BetaManagedAgentsRetryStatusRetrying object`

            The server is retrying automatically. Client should wait; the same error type may fire again as retrying, then once as exhausted when the retry budget runs out.

          - `BetaManagedAgentsRetryStatusExhausted object`

            This turn is dead and the session returns to idle. Client may send a new prompt. User messages that the agent has not yet read stay queued for a later turn. If the session has `async_tools` enabled, it can stay `running` with no time limit. The client can send a new prompt before it goes idle, which can end open tool calls. It can also go idle with `requires_action` if a tool call still waits on the client.

          - `BetaManagedAgentsRetryStatusTerminal object`

            The session encountered a terminal error and will transition to `terminated` state.

      - `BetaManagedAgentsRepositoryNotFoundErrorObject object`

        The repository host reported the repository as not found.

        - `type: "repository_not_found_error"`

        - `message: string`

          Human-readable error description.

        - `repository_url: string or null`

          URL of the repository that could not be cloned. Null when it could not be identified.

        - `retry_status: BetaManagedAgentsRetryStatusRetrying or BetaManagedAgentsRetryStatusExhausted or BetaManagedAgentsRetryStatusTerminal`

          What the client should do next. Always `retrying`: the session keeps running without the repository.

          - `BetaManagedAgentsRetryStatusRetrying object`

            The server is retrying automatically. Client should wait; the same error type may fire again as retrying, then once as exhausted when the retry budget runs out.

          - `BetaManagedAgentsRetryStatusExhausted object`

            This turn is dead and the session returns to idle. Client may send a new prompt. User messages that the agent has not yet read stay queued for a later turn. If the session has `async_tools` enabled, it can stay `running` with no time limit. The client can send a new prompt before it goes idle, which can end open tool calls. It can also go idle with `requires_action` if a tool call still waits on the client.

          - `BetaManagedAgentsRetryStatusTerminal object`

            The session encountered a terminal error and will transition to `terminated` state.

      - `BetaManagedAgentsRepositoryCheckoutErrorObject object`

        The requested branch or commit does not exist in the repository.

        - `type: "repository_checkout_error"`

        - `message: string`

          Human-readable error description.

        - `repository_url: string or null`

          URL of the repository that could not be cloned. Null when it could not be identified.

        - `retry_status: BetaManagedAgentsRetryStatusRetrying or BetaManagedAgentsRetryStatusExhausted or BetaManagedAgentsRetryStatusTerminal`

          What the client should do next. Always `retrying`: the session keeps running without the repository.

          - `BetaManagedAgentsRetryStatusRetrying object`

            The server is retrying automatically. Client should wait; the same error type may fire again as retrying, then once as exhausted when the retry budget runs out.

          - `BetaManagedAgentsRetryStatusExhausted object`

            This turn is dead and the session returns to idle. Client may send a new prompt. User messages that the agent has not yet read stay queued for a later turn. If the session has `async_tools` enabled, it can stay `running` with no time limit. The client can send a new prompt before it goes idle, which can end open tool calls. It can also go idle with `requires_action` if a tool call still waits on the client.

          - `BetaManagedAgentsRetryStatusTerminal object`

            The session encountered a terminal error and will transition to `terminated` state.

      - `BetaManagedAgentsRepositoryCloneErrorObject object`

        The repository could not be cloned.

        - `type: "repository_clone_error"`

        - `message: string`

          Human-readable error description.

        - `repository_url: string or null`

          URL of the repository that could not be cloned. Null when it could not be identified.

        - `retry_status: BetaManagedAgentsRetryStatusRetrying or BetaManagedAgentsRetryStatusExhausted or BetaManagedAgentsRetryStatusTerminal`

          What the client should do next. Always `retrying`: the session keeps running without the repository.

          - `BetaManagedAgentsRetryStatusRetrying object`

            The server is retrying automatically. Client should wait; the same error type may fire again as retrying, then once as exhausted when the retry budget runs out.

          - `BetaManagedAgentsRetryStatusExhausted object`

            This turn is dead and the session returns to idle. Client may send a new prompt. User messages that the agent has not yet read stay queued for a later turn. If the session has `async_tools` enabled, it can stay `running` with no time limit. The client can send a new prompt before it goes idle, which can end open tool calls. It can also go idle with `requires_action` if a tool call still waits on the client.

          - `BetaManagedAgentsRetryStatusTerminal object`

            The session encountered a terminal error and will transition to `terminated` state.

      - `BetaManagedAgentsMediaDownloadFailedErrorObject object`

        The agent went on without an image or document, because its URL could not be downloaded.

        - `type: "media_download_failed_error"`

        - `content_index: number or null`

          The block's zero-based position in that event's `content`. Null when the position is not known.

          format: int32

        - `event_id: string or null`

          The `id` of the event whose `content` holds the block. Null when the event is not known.

        - `message: string`

          Human-readable error description.

        - `retry_status: BetaManagedAgentsRetryStatusRetrying or BetaManagedAgentsRetryStatusExhausted or BetaManagedAgentsRetryStatusTerminal`

          What the client should do next. Always `retrying`: the session keeps running without the content block.

          - `BetaManagedAgentsRetryStatusRetrying object`

            The server is retrying automatically. Client should wait; the same error type may fire again as retrying, then once as exhausted when the retry budget runs out.

          - `BetaManagedAgentsRetryStatusExhausted object`

            This turn is dead and the session returns to idle. Client may send a new prompt. User messages that the agent has not yet read stay queued for a later turn. If the session has `async_tools` enabled, it can stay `running` with no time limit. The client can send a new prompt before it goes idle, which can end open tool calls. It can also go idle with `requires_action` if a tool call still waits on the client.

          - `BetaManagedAgentsRetryStatusTerminal object`

            The session encountered a terminal error and will transition to `terminated` state.

      - `BetaManagedAgentsMediaProcessingFailedErrorObject object`

        The agent went on without an image or document, because its content could not be read.

        - `type: "media_processing_failed_error"`

        - `content_index: number or null`

          The block's zero-based position in that event's `content`. Null when the position is not known.

          format: int32

        - `event_id: string or null`

          The `id` of the event whose `content` holds the block. Null when the event is not known.

        - `message: string`

          Human-readable error description.

        - `retry_status: BetaManagedAgentsRetryStatusRetrying or BetaManagedAgentsRetryStatusExhausted or BetaManagedAgentsRetryStatusTerminal`

          What the client should do next. Always `retrying`: the session keeps running without the content block.

          - `BetaManagedAgentsRetryStatusRetrying object`

            The server is retrying automatically. Client should wait; the same error type may fire again as retrying, then once as exhausted when the retry budget runs out.

          - `BetaManagedAgentsRetryStatusExhausted object`

            This turn is dead and the session returns to idle. Client may send a new prompt. User messages that the agent has not yet read stay queued for a later turn. If the session has `async_tools` enabled, it can stay `running` with no time limit. The client can send a new prompt before it goes idle, which can end open tool calls. It can also go idle with `requires_action` if a tool call still waits on the client.

          - `BetaManagedAgentsRetryStatusTerminal object`

            The session encountered a terminal error and will transition to `terminated` state.

      - `BetaManagedAgentsImageDimensionsTooLargeErrorObject object`

        The agent went on without an image, because its width or height is over the limit. The limit is lower on a model request with many images.

        - `type: "image_dimensions_too_large_error"`

        - `content_index: number or null`

          The block's zero-based position in that event's `content`. Null when the position is not known.

          format: int32

        - `event_id: string or null`

          The `id` of the event whose `content` holds the block. Null when the event is not known.

        - `message: string`

          Human-readable error description.

        - `retry_status: BetaManagedAgentsRetryStatusRetrying or BetaManagedAgentsRetryStatusExhausted or BetaManagedAgentsRetryStatusTerminal`

          What the client should do next. Always `retrying`: the session keeps running without the content block.

          - `BetaManagedAgentsRetryStatusRetrying object`

            The server is retrying automatically. Client should wait; the same error type may fire again as retrying, then once as exhausted when the retry budget runs out.

          - `BetaManagedAgentsRetryStatusExhausted object`

            This turn is dead and the session returns to idle. Client may send a new prompt. User messages that the agent has not yet read stay queued for a later turn. If the session has `async_tools` enabled, it can stay `running` with no time limit. The client can send a new prompt before it goes idle, which can end open tool calls. It can also go idle with `requires_action` if a tool call still waits on the client.

          - `BetaManagedAgentsRetryStatusTerminal object`

            The session encountered a terminal error and will transition to `terminated` state.

      - `BetaManagedAgentsFileNotFoundErrorObject object`

        The agent went on without an image or document, because its File no longer exists or the session cannot access it.

        - `type: "file_not_found_error"`

        - `content_index: number or null`

          The block's zero-based position in that event's `content`. Null when the position is not known.

          format: int32

        - `event_id: string or null`

          The `id` of the event whose `content` holds the block. Null when the event is not known.

        - `message: string`

          Human-readable error description.

        - `retry_status: BetaManagedAgentsRetryStatusRetrying or BetaManagedAgentsRetryStatusExhausted or BetaManagedAgentsRetryStatusTerminal`

          What the client should do next. Always `retrying`: the session keeps running without the content block.

          - `BetaManagedAgentsRetryStatusRetrying object`

            The server is retrying automatically. Client should wait; the same error type may fire again as retrying, then once as exhausted when the retry budget runs out.

          - `BetaManagedAgentsRetryStatusExhausted object`

            This turn is dead and the session returns to idle. Client may send a new prompt. User messages that the agent has not yet read stay queued for a later turn. If the session has `async_tools` enabled, it can stay `running` with no time limit. The client can send a new prompt before it goes idle, which can end open tool calls. It can also go idle with `requires_action` if a tool call still waits on the client.

          - `BetaManagedAgentsRetryStatusTerminal object`

            The session encountered a terminal error and will transition to `terminated` state.

      - `BetaManagedAgentsMediaRejectedErrorObject object`

        The agent went on without an image or document, because a model request was rejected for a cause that has no type of its own. The image or document may be fine.

        - `type: "media_rejected_error"`

        - `content_index: number or null`

          The block's zero-based position in that event's `content`. Null when the position is not known.

          format: int32

        - `event_id: string or null`

          The `id` of the event whose `content` holds the block. Null when the event is not known.

        - `message: string`

          Human-readable error description.

        - `retry_status: BetaManagedAgentsRetryStatusRetrying or BetaManagedAgentsRetryStatusExhausted or BetaManagedAgentsRetryStatusTerminal`

          What the client should do next. Always `retrying`: the session keeps running without the content block.

          - `BetaManagedAgentsRetryStatusRetrying object`

            The server is retrying automatically. Client should wait; the same error type may fire again as retrying, then once as exhausted when the retry budget runs out.

          - `BetaManagedAgentsRetryStatusExhausted object`

            This turn is dead and the session returns to idle. Client may send a new prompt. User messages that the agent has not yet read stay queued for a later turn. If the session has `async_tools` enabled, it can stay `running` with no time limit. The client can send a new prompt before it goes idle, which can end open tool calls. It can also go idle with `requires_action` if a tool call still waits on the client.

          - `BetaManagedAgentsRetryStatusTerminal object`

            The session encountered a terminal error and will transition to `terminated` state.

    - `processed_at: string`

      Timestamp when the error occurred.

      format: date-time

  - `BetaManagedAgentsSessionStatusRescheduledEvent object`

    Indicates the session is recovering from an error state and is rescheduled for execution.

    - `type: "session.status_rescheduled"`

    - `id: string`

      Unique identifier for this event.

    - `processed_at: string`

      Timestamp of status change.

      format: date-time

  - `BetaManagedAgentsSessionStatusRunningEvent object`

    Indicates the session is actively running and the agent is working.

    - `type: "session.status_running"`

    - `id: string`

      Unique identifier for this event.

    - `processed_at: string`

      Timestamp of status change.

      format: date-time

  - `BetaManagedAgentsSessionStatusIdleEvent object`

    Indicates the agent has paused and is awaiting user input.

    - `type: "session.status_idle"`

    - `id: string`

      Unique identifier for this event.

    - `processed_at: string`

      Timestamp of status change.

      format: date-time

    - `stop_details: BetaManagedAgentsSessionRefusalStopDetails or null`

      Structured information about why the session stopped. `null` when there is nothing more to report.

      - `type: "refusal"`

      - `category: "cyber" or "bio" or "frontier_llm" or 3 more or null`

        The policy category that triggered the refusal, or `null` when there is no named category. New values can be added over time.

        - `"cyber"`

        - `"bio"`

        - `"frontier_llm"`

        - `"reasoning_extraction"`

        - `"general_harms"`

        - `"cryptanalysis"`

      - `explanation: string or null`

        Human-readable explanation of the refusal, or `null` when none is available. The wording can change, so do not parse it.

    - `stop_reason: BetaManagedAgentsSessionEndTurn or BetaManagedAgentsSessionRequiresAction or BetaManagedAgentsSessionRetriesExhausted or 2 more`

      - `BetaManagedAgentsSessionEndTurn object`

        The agent completed its turn naturally and is ready for the next user message.

        - `type: "end_turn"`

      - `BetaManagedAgentsSessionRequiresAction object`

        The agent is idle waiting on one or more blocking user-input events (tool confirmation, custom tool result, etc.). Resolving all of them transitions the session back to running. If the session has `async_tools` enabled, it can also go back to running after some of them are resolved, after an accepted `user.message`, or with no input from the client.

        - `type: "requires_action"`

        - `event_ids: array of string`

          The ids of events the agent is blocked on. Resolving fewer than all re-emits `session.status_idle` with the remainder. If the session has `async_tools` enabled, it can go to `running` first, and the next idle event can list other ids. Several idle events can list the same id, so execute each call only once.

      - `BetaManagedAgentsSessionRetriesExhausted object`

        The turn ended because repeated errors exhausted the retry budget or an error escalated to `retry_status: 'exhausted'`.

        - `type: "retries_exhausted"`

      - `BetaManagedAgentsSessionBudgetReached object`

        The agent stopped because the session's tracked list cost reached its budget, or because its usage includes a model with no list price (which the budget cannot measure). Raise the budget to continue — or, if raising is rejected because a model has no list price, remove the budget.

        - `type: "budget_reached"`

      - `BetaManagedAgentsSessionRefusal object`

        The turn ended because the model's response was refused, for example by a safety classifier.

        - `type: "refusal"`

  - `BetaManagedAgentsSessionStatusTerminatedEvent object`

    Indicates the session has terminated, either due to an error or completion.

    - `type: "session.status_terminated"`

    - `id: string`

      Unique identifier for this event.

    - `processed_at: string`

      Timestamp of status change.

      format: date-time

  - `BetaManagedAgentsSessionThreadCreatedEvent object`

    Emitted when a child thread is created. Written to the parent thread's output stream so clients observing the session see child creation.

    - `type: "session.thread_created"`

    - `id: string`

      Unique identifier for this event.

    - `agent_name: string`

      Name of the callable agent the thread runs.

    - `processed_at: string`

      Timestamp when the thread was created.

      format: date-time

    - `session_thread_id: string`

      Public `sthr_` ID of the newly created thread.

    - `workflow_run_id: string or null`

      Identifier of the workflow run that created the thread, or `null` for any other thread.

  - `BetaManagedAgentsSpanOutcomeEvaluationStartEvent object`

    Emitted when an outcome evaluation cycle begins.

    - `type: "span.outcome_evaluation_start"`

    - `id: string`

      Unique identifier for this event.

    - `iteration: number`

      0-indexed revision cycle. 0 is the first evaluation; 1 is the re-evaluation after the first revision; etc.

      format: int32

    - `outcome_id: string`

      The `outc_` ID of the outcome being evaluated.

    - `processed_at: string`

      Timestamp when outcome evaluation started.

      format: date-time

  - `BetaManagedAgentsSpanOutcomeEvaluationEndEvent object`

    Emitted when an outcome evaluation cycle completes. Carries the verdict and aggregate token usage. A verdict of `needs_revision` means another evaluation cycle follows; `satisfied`, `max_iterations_reached`, `failed`, or `interrupted` are terminal — no further evaluation cycles follow.

    - `type: "span.outcome_evaluation_end"`

    - `id: string`

      Unique identifier for this event.

    - `explanation: string`

      Human-readable explanation of the verdict. For `needs_revision`, describes which criteria failed and why.

    - `iteration: number`

      0-indexed revision cycle, matching the corresponding `span.outcome_evaluation_start`.

      format: int32

    - `outcome_evaluation_start_id: string`

      The id of the corresponding `span.outcome_evaluation_start` event.

    - `outcome_id: string`

      The `outc_` ID of the outcome being evaluated.

    - `processed_at: string`

      Timestamp when outcome evaluation ended.

      format: date-time

    - `result: string`

      Evaluation verdict. 'satisfied': criteria met, session goes idle. 'needs_revision': criteria not met, another revision cycle follows. 'max_iterations_reached': evaluation budget exhausted with criteria still unmet — one final acknowledgment turn follows before the session goes idle, but no further evaluation runs. 'failed': grader determined the rubric does not apply to the deliverables. 'interrupted': user sent an interrupt while evaluation was in progress.

    - `usage: BetaManagedAgentsSpanModelUsage`

      Aggregate token usage for this evaluation cycle. Sums across all grader model requests within the cycle.

      - `cache_creation_input_tokens: number`

        Tokens used to create prompt cache in this request.

        format: int32

      - `cache_read_input_tokens: number`

        Tokens read from prompt cache in this request.

        format: int32

      - `input_tokens: number`

        Input tokens consumed by this request.

        format: int32

      - `output_tokens: number`

        Output tokens generated by this request.

        format: int32

      - `speed: optional "standard" or "fast" or null`

        Inference speed tier this request actually ran at. Mirrors `usage.speed` on /v1/messages. Only present when the fast-mode beta is active.

        - `"standard"`

        - `"fast"`

  - `BetaManagedAgentsSpanModelRequestStartEvent object`

    Emitted when a model request is initiated by the agent.

    - `type: "span.model_request_start"`

    - `id: string`

      Unique identifier for this event.

    - `processed_at: string`

      Timestamp when the model request started.

      format: date-time

  - `BetaManagedAgentsSpanModelRequestEndEvent object`

    Emitted when a model request completes.

    - `type: "span.model_request_end"`

    - `id: string`

      Unique identifier for this event.

    - `is_error: boolean or null`

      Whether the model request resulted in an error.

    - `model_request_start_id: string`

      The id of the corresponding `span.model_request_start` event.

    - `model_usage: BetaManagedAgentsSpanModelUsage`

      Token usage for this model request.

    - `processed_at: string`

      Timestamp when the model request completed.

      format: date-time

  - `BetaManagedAgentsSpanOutcomeEvaluationOngoingEvent object`

    Periodic heartbeat emitted while an outcome evaluation cycle is in progress. Distinguishes 'evaluation is actively running' from 'evaluation is stuck' between the corresponding `span.outcome_evaluation_start` and `span.outcome_evaluation_end` events.

    - `type: "span.outcome_evaluation_ongoing"`

    - `id: string`

      Unique identifier for this event.

    - `iteration: number`

      0-indexed revision cycle, matching the corresponding `span.outcome_evaluation_start`.

      format: int32

    - `outcome_id: string`

      The `outc_` ID of the outcome being evaluated.

    - `processed_at: string`

      Timestamp when this heartbeat was emitted.

      format: date-time

  - `BetaManagedAgentsUserDefineOutcomeEvent object`

    Echo of a `user.define_outcome` input event. Carries the server-generated `outcome_id` that subsequent `span.outcome_evaluation_*` events reference.

    - `type: "user.define_outcome"`

    - `id: string`

      Unique identifier for this event.

    - `description: string`

      What the agent should produce. Copied from the input event.

    - `max_iterations: number or null`

      Evaluate-then-revise cycles before giving up. Default 3, max 20.

      format: int32

    - `outcome_id: string`

      Server-generated `outc_` ID for this outcome. Referenced by `span.outcome_evaluation_*` events and the session's `outcome_evaluations` list.

    - `processed_at: string`

      Timestamp when the outcome was accepted.

      format: date-time

    - `rubric: BetaManagedAgentsFileRubric or BetaManagedAgentsTextRubric`

      How to grade the outcome. File rubrics are currently resolved to their text content; clients should handle both variants.

      - `BetaManagedAgentsFileRubric object`

        Rubric referenced by a file uploaded via the Files API.

        - `type: "file"`

        - `file_id: string`

          ID of the rubric file.

      - `BetaManagedAgentsTextRubric object`

        Rubric content provided inline as text.

        - `type: "text"`

        - `content: string`

          Rubric content. Plain text or markdown — the grader treats it as freeform text.

  - `BetaManagedAgentsSessionDeletedEvent object`

    Emitted when a session has been deleted. Terminates any active event stream — no further events will be emitted for this session.

    - `type: "session.deleted"`

    - `id: string`

      Unique identifier for this event.

    - `processed_at: string`

      Timestamp when the session was deleted.

      format: date-time

  - `BetaManagedAgentsSessionThreadStatusRunningEvent object`

    A session thread has begun executing. Emitted on the thread's own stream and cross-posted to the primary stream for child threads.

    - `type: "session.thread_status_running"`

    - `id: string`

      Unique identifier for this event.

    - `agent_name: string`

      Name of the agent the thread runs.

    - `processed_at: string`

      Timestamp of the status transition.

      format: date-time

    - `session_thread_id: string`

      Public sthr_ ID of the thread that started running.

  - `BetaManagedAgentsSessionThreadStatusIdleEvent object`

    A session thread has yielded and is awaiting input. Emitted on the thread's own stream and cross-posted to the primary stream for child threads.

    - `type: "session.thread_status_idle"`

    - `id: string`

      Unique identifier for this event.

    - `agent_name: string`

      Name of the agent the thread runs.

    - `processed_at: string`

      Timestamp of the status transition.

      format: date-time

    - `session_thread_id: string`

      Public sthr_ ID of the thread that went idle.

    - `stop_details: BetaManagedAgentsSessionRefusalStopDetails or null`

      Structured information about why the thread stopped. `null` when there is nothing more to report.

    - `stop_reason: BetaManagedAgentsSessionEndTurn or BetaManagedAgentsSessionRequiresAction or BetaManagedAgentsSessionRetriesExhausted or 2 more`

      - `BetaManagedAgentsSessionEndTurn object`

        The agent completed its turn naturally and is ready for the next user message.

      - `BetaManagedAgentsSessionRequiresAction object`

        The agent is idle waiting on one or more blocking user-input events (tool confirmation, custom tool result, etc.). Resolving all of them transitions the session back to running. If the session has `async_tools` enabled, it can also go back to running after some of them are resolved, after an accepted `user.message`, or with no input from the client.

      - `BetaManagedAgentsSessionRetriesExhausted object`

        The turn ended because repeated errors exhausted the retry budget or an error escalated to `retry_status: 'exhausted'`.

      - `BetaManagedAgentsSessionBudgetReached object`

        The agent stopped because the session's tracked list cost reached its budget, or because its usage includes a model with no list price (which the budget cannot measure). Raise the budget to continue — or, if raising is rejected because a model has no list price, remove the budget.

      - `BetaManagedAgentsSessionRefusal object`

        The turn ended because the model's response was refused, for example by a safety classifier.

  - `BetaManagedAgentsSessionThreadStatusTerminatedEvent object`

    A session thread has terminated and will accept no further input. Emitted on the thread's own stream and cross-posted to the primary stream for child threads.

    - `type: "session.thread_status_terminated"`

    - `id: string`

      Unique identifier for this event.

    - `agent_name: string`

      Name of the agent the thread runs.

    - `processed_at: string`

      Timestamp of the status transition.

      format: date-time

    - `session_thread_id: string`

      Public sthr_ ID of the thread that terminated.

  - `BetaManagedAgentsUserToolResultEvent object`

    Event sent by the client providing the result of an agent-toolset tool execution. Only valid on `self_hosted` environments, where sandbox-routed tools are executed by the client rather than the server.

    - `type: "user.tool_result"`

    - `id: string`

      Unique identifier for this event.

    - `tool_use_id: string`

      The id of the `agent.tool_use` event this result corresponds to, which can be found in the last `session.status_idle` [event's](https://platform.claude.com/docs/en/api/beta/sessions/events/list?sdk=http#beta_managed_agents_session_requires_action.event_ids) `stop_reason.event_ids` field. If the session has `async_tools` enabled, the session may never enter the idle state, so watch for `agent.tool_use` events and not session status. Run a call only if its `evaluated_permission` is `allow`, or after a `user.tool_confirmation` allows it.

    - `content: optional array of BetaManagedAgentsTextBlock or BetaManagedAgentsImageBlock or BetaManagedAgentsDocumentBlock or BetaManagedAgentsSearchResultBlock`

      The result content returned by the tool.

      - `BetaManagedAgentsTextBlock object`

        Regular text content.

      - `BetaManagedAgentsImageBlock object`

        Image content specified directly as base64 data or as a reference via a URL.

      - `BetaManagedAgentsDocumentBlock object`

        Document content, either specified directly as base64 data, as text, or as a reference via a URL.

      - `BetaManagedAgentsSearchResultBlock object`

        A block containing a web search result.

    - `is_error: optional boolean or null`

      Whether the tool execution resulted in an error.

    - `processed_at: optional string or null`

      Timestamp when this result was processed.

      format: date-time

    - `session_thread_id: optional string or null`

      Set by the server to the subagent thread this result was routed to. Omitted when it was routed to the primary thread.

  - `BetaManagedAgentsSessionThreadStatusRescheduledEvent object`

    A session thread hit a transient error and is retrying automatically. Emitted on the thread's own stream and cross-posted to the primary stream for child threads.

    - `type: "session.thread_status_rescheduled"`

    - `id: string`

      Unique identifier for this event.

    - `agent_name: string`

      Name of the agent the thread runs.

    - `processed_at: string`

      Timestamp of the status transition.

      format: date-time

    - `session_thread_id: string`

      Public sthr_ ID of the thread that is retrying.

  - `BetaManagedAgentsSessionUpdatedEvent object`

    Emitted when an UpdateSession request changed at least one field. Carries only the fields that changed; absent fields were not part of the update. The new configuration applies from the next turn.

    - `type: "session.updated"`

    - `id: string`

      Unique identifier for this event.

    - `processed_at: string`

      Timestamp when the update was applied.

      format: date-time

    - `agent: optional BetaManagedAgentsSessionAgent or null`

      The session's effective agent configuration after the update. Present only when the update changed `agent` (tools or mcp_servers); when present it is the full materialised snapshot, not a diff.

      - `type: "agent"`

      - `id: string`

      - `description: string or null`

      - `execution_identity: BetaManagedAgentsExecutionIdentity`

        Execution principal snapshotted from the agent at session creation. Always present; `{"type": "service_account"}` when runs carry no customer-named principal.

        - `BetaManagedAgentsAWSRoleExecutionIdentity object`

          An AWS IAM role principal as returned in API responses.

          - `type: "aws_role"`

          - `role_arn: string`

            The IAM role's ARN.

        - `BetaManagedAgentsServiceAccountExecutionIdentity object`

          The Anthropic-managed service account as returned in API responses.

          - `type: "service_account"`

      - `mcp_servers: array of BetaManagedAgentsMCPServerURLDefinition`

        - `type: "url"`

        - `name: string`

        - `url: string`

      - `model: BetaManagedAgentsModelConfig`

        Model identifier and configuration.

        - `id: BetaManagedAgentsModel`

          The model that will power your agent.

          See [models](https://docs.anthropic.com/en/docs/models-overview) for additional details and options.

          - `"claude-opus-5-6"`

            Powerful intelligence for coding, knowledge work, and long-running agents

          - `"claude-sonnet-5-6"`

            Efficient model for coding and agents

          - `"claude-fable-5-2"`

            Built for the most ambitious work in coding, enterprise workflows, and the sciences

          - `"claude-haiku-5-5"`

            Fastest model for high-volume, real-time tasks

          - `"claude-sonnet-5-5"`

            Efficient model for coding and agents

          - `"claude-opus-5-5"`

            Powerful intelligence for coding, knowledge work, and long-running agents

          - `"claude-fable-5-1"`

            Frontier intelligence for ambitious tasks across coding, scientific discovery, and enterprise workflows

          - `"claude-sonnet-5"`

            Efficient model for coding and agents

          - `"claude-fable-5"`

            Next generation of intelligence for the hardest knowledge work and coding problems

          - `"claude-opus-5"`

            Powerful intelligence for long-running agents and coding

          - `"claude-opus-4-8"`

            Powerful intelligence for long-running agents and coding

          - `"claude-opus-4-7"`

            Powerful intelligence for long-running agents and coding

          - `"claude-opus-4-6"`

            Powerful intelligence for long-running agents and coding

          - `"claude-sonnet-4-6"`

            Best combination of speed and intelligence

          - `"claude-haiku-4-5"`

          - `"claude-haiku-4-5-20251001"`

          - `"claude-opus-4-5"`

            **Deprecated**: Will reach end-of-life on January 22, 2027. Please migrate to claude-opus-5-5. Visit https://docs.anthropic.com/en/docs/resources/model-deprecations for more information.

            Powerful intelligence for long-running agents and coding

          - `"claude-opus-4-5-20251101"`

            **Deprecated**: Will reach end-of-life on January 22, 2027. Please migrate to claude-opus-5-5. Visit https://docs.anthropic.com/en/docs/resources/model-deprecations for more information.

            Powerful intelligence for long-running agents and coding

          - `string`

        - `effort: optional BetaManagedAgentsEffortLow or BetaManagedAgentsEffortMedium or BetaManagedAgentsEffortHigh or 2 more`

          How hard Claude works on each inference call. One of `low`, `medium`, `high`, `xhigh`, `max`. Always present; resolved to the per-model default at save time when not supplied.

          - `BetaManagedAgentsEffortLow object`

            Low effort. Favors latency over reasoning depth.

            - `type: "low"`

          - `BetaManagedAgentsEffortMedium object`

            Medium effort. Balances latency and reasoning depth.

            - `type: "medium"`

          - `BetaManagedAgentsEffortHigh object`

            High effort. Favors reasoning depth.

            - `type: "high"`

          - `BetaManagedAgentsEffortXHigh object`

            Extra-high effort. Not all models accept this level.

            - `type: "xhigh"`

          - `BetaManagedAgentsEffortMax object`

            Maximum effort. Favors reasoning depth over latency.

            - `type: "max"`

        - `inference_geo: optional string`

          Geographic region for model inference. When unset, requests fall through to the workspace's default_inference_geo.

        - `speed: optional "standard" or "fast"`

          Inference speed mode. `fast` provides significantly faster output token generation at premium pricing. Defaults to `standard`. Not all models support `fast`; invalid combinations are rejected at create time.

          - `"standard"`

          - `"fast"`

      - `multiagent: BetaManagedAgentsSessionMultiagent or null`

        Resolved multiagent orchestration configuration. Null when the agent is single-threaded.

        - `BetaManagedAgentsSessionMultiagentCoordinator object`

          Resolved coordinator topology with full agent definitions for each roster member.

          - `type: "coordinator"`

          - `agents: array of BetaManagedAgentsSessionThreadAgent or BetaManagedAgentsAdvisor`

            Full `agent` definitions the coordinator may spawn as session threads.

            - `BetaManagedAgentsSessionThreadAgent object`

              Resolved `agent` definition for a single `session_thread`. Snapshot of the agent at thread creation time. The multiagent roster is not repeated here; read it from `Session.agent`.

              - `type: "agent"`

              - `id: string`

              - `description: string or null`

              - `execution_identity: BetaManagedAgentsExecutionIdentity`

                Execution principal snapshotted from the agent at session creation. Always present; `{"type": "service_account"}` when runs carry no customer-named principal.

              - `mcp_servers: array of BetaManagedAgentsMCPServerURLDefinition`

                - `type: "url"`

                - `name: string`

                - `url: string`

              - `model: BetaManagedAgentsModelConfig`

                Model identifier and configuration.

              - `name: string`

              - `skills: array of BetaManagedAgentsAnthropicSkill or BetaManagedAgentsCustomSkill`

                - `BetaManagedAgentsAnthropicSkill object`

                  A resolved Anthropic-managed skill.

                  - `type: "anthropic"`

                  - `skill_id: string`

                  - `version: string`

                - `BetaManagedAgentsCustomSkill object`

                  A resolved user-created custom skill.

                  - `type: "custom"`

                  - `skill_id: string`

                  - `version: string`

              - `system: string or null`

              - `tools: array of BetaManagedAgentsAgentToolset20260401 or BetaManagedAgentsMCPToolset or BetaManagedAgentsCustomTool`

                - `BetaManagedAgentsAgentToolset20260401 object`

                  - `type: "agent_toolset_20260401"`

                  - `configs: array of BetaManagedAgentsAgentToolConfig`

                    - `BetaManagedAgentsBashToolConfig object`

                      Configuration for the bash tool.

                      - `type: "bash"`

                      - `enabled: boolean`

                      - `name: "bash"`

                      - `permission_policy: BetaManagedAgentsAlwaysAllowPolicy or BetaManagedAgentsAlwaysAskPolicy or BetaManagedAgentsAutoPolicy`

                        Permission policy for tool execution.

                        - `BetaManagedAgentsAlwaysAllowPolicy object`

                          Tool calls are automatically approved without user confirmation.

                          - `type: "always_allow"`

                        - `BetaManagedAgentsAlwaysAskPolicy object`

                          Tool calls require user confirmation before execution.

                          - `type: "always_ask"`

                        - `BetaManagedAgentsAutoPolicy object`

                          The server decides each tool call individually: it judges, from the tool, its input, and the session content so far, whether the call is safe to execute or high-risk, and evaluates it to allow when judged safe and to deny when judged high-risk. A call the server cannot reach a judgement on evaluates to ask, or for some causes to deny, for example when the organization is out of credits or has reached a spend limit.

                          - `type: "auto"`

                    - `BetaManagedAgentsEditToolConfig object`

                      Configuration for the edit tool.

                      - `type: "edit"`

                      - `enabled: boolean`

                      - `name: "edit"`

                      - `permission_policy: BetaManagedAgentsAlwaysAllowPolicy or BetaManagedAgentsAlwaysAskPolicy or BetaManagedAgentsAutoPolicy`

                        Permission policy for tool execution.

                        - `BetaManagedAgentsAlwaysAllowPolicy object`

                          Tool calls are automatically approved without user confirmation.

                        - `BetaManagedAgentsAlwaysAskPolicy object`

                          Tool calls require user confirmation before execution.

                        - `BetaManagedAgentsAutoPolicy object`

                          The server decides each tool call individually: it judges, from the tool, its input, and the session content so far, whether the call is safe to execute or high-risk, and evaluates it to allow when judged safe and to deny when judged high-risk. A call the server cannot reach a judgement on evaluates to ask, or for some causes to deny, for example when the organization is out of credits or has reached a spend limit.

                    - `BetaManagedAgentsReadToolConfig object`

                      Configuration for the read tool.

                      - `type: "read"`

                      - `enabled: boolean`

                      - `name: "read"`

                      - `permission_policy: BetaManagedAgentsAlwaysAllowPolicy or BetaManagedAgentsAlwaysAskPolicy or BetaManagedAgentsAutoPolicy`

                        Permission policy for tool execution.

                        - `BetaManagedAgentsAlwaysAllowPolicy object`

                          Tool calls are automatically approved without user confirmation.

                        - `BetaManagedAgentsAlwaysAskPolicy object`

                          Tool calls require user confirmation before execution.

                        - `BetaManagedAgentsAutoPolicy object`

                          The server decides each tool call individually: it judges, from the tool, its input, and the session content so far, whether the call is safe to execute or high-risk, and evaluates it to allow when judged safe and to deny when judged high-risk. A call the server cannot reach a judgement on evaluates to ask, or for some causes to deny, for example when the organization is out of credits or has reached a spend limit.

                    - `BetaManagedAgentsWriteToolConfig object`

                      Configuration for the write tool.

                      - `type: "write"`

                      - `enabled: boolean`

                      - `name: "write"`

                      - `permission_policy: BetaManagedAgentsAlwaysAllowPolicy or BetaManagedAgentsAlwaysAskPolicy or BetaManagedAgentsAutoPolicy`

                        Permission policy for tool execution.

                        - `BetaManagedAgentsAlwaysAllowPolicy object`

                          Tool calls are automatically approved without user confirmation.

                        - `BetaManagedAgentsAlwaysAskPolicy object`

                          Tool calls require user confirmation before execution.

                        - `BetaManagedAgentsAutoPolicy object`

                          The server decides each tool call individually: it judges, from the tool, its input, and the session content so far, whether the call is safe to execute or high-risk, and evaluates it to allow when judged safe and to deny when judged high-risk. A call the server cannot reach a judgement on evaluates to ask, or for some causes to deny, for example when the organization is out of credits or has reached a spend limit.

                    - `BetaManagedAgentsGlobToolConfig object`

                      Configuration for the glob tool.

                      - `type: "glob"`

                      - `enabled: boolean`

                      - `name: "glob"`

                      - `permission_policy: BetaManagedAgentsAlwaysAllowPolicy or BetaManagedAgentsAlwaysAskPolicy or BetaManagedAgentsAutoPolicy`

                        Permission policy for tool execution.

                        - `BetaManagedAgentsAlwaysAllowPolicy object`

                          Tool calls are automatically approved without user confirmation.

                        - `BetaManagedAgentsAlwaysAskPolicy object`

                          Tool calls require user confirmation before execution.

                        - `BetaManagedAgentsAutoPolicy object`

                          The server decides each tool call individually: it judges, from the tool, its input, and the session content so far, whether the call is safe to execute or high-risk, and evaluates it to allow when judged safe and to deny when judged high-risk. A call the server cannot reach a judgement on evaluates to ask, or for some causes to deny, for example when the organization is out of credits or has reached a spend limit.

                    - `BetaManagedAgentsGrepToolConfig object`

                      Configuration for the grep tool.

                      - `type: "grep"`

                      - `enabled: boolean`

                      - `name: "grep"`

                      - `permission_policy: BetaManagedAgentsAlwaysAllowPolicy or BetaManagedAgentsAlwaysAskPolicy or BetaManagedAgentsAutoPolicy`

                        Permission policy for tool execution.

                        - `BetaManagedAgentsAlwaysAllowPolicy object`

                          Tool calls are automatically approved without user confirmation.

                        - `BetaManagedAgentsAlwaysAskPolicy object`

                          Tool calls require user confirmation before execution.

                        - `BetaManagedAgentsAutoPolicy object`

                          The server decides each tool call individually: it judges, from the tool, its input, and the session content so far, whether the call is safe to execute or high-risk, and evaluates it to allow when judged safe and to deny when judged high-risk. A call the server cannot reach a judgement on evaluates to ask, or for some causes to deny, for example when the organization is out of credits or has reached a spend limit.

                    - `BetaManagedAgentsWebFetchToolConfig object`

                      Configuration for the web_fetch tool.

                      - `type: "web_fetch"`

                      - `enabled: boolean`

                      - `name: "web_fetch"`

                      - `permission_policy: BetaManagedAgentsAlwaysAllowPolicy or BetaManagedAgentsAlwaysAskPolicy or BetaManagedAgentsAutoPolicy`

                        Permission policy for tool execution.

                        - `BetaManagedAgentsAlwaysAllowPolicy object`

                          Tool calls are automatically approved without user confirmation.

                        - `BetaManagedAgentsAlwaysAskPolicy object`

                          Tool calls require user confirmation before execution.

                        - `BetaManagedAgentsAutoPolicy object`

                          The server decides each tool call individually: it judges, from the tool, its input, and the session content so far, whether the call is safe to execute or high-risk, and evaluates it to allow when judged safe and to deny when judged high-risk. A call the server cannot reach a judgement on evaluates to ask, or for some causes to deny, for example when the organization is out of credits or has reached a spend limit.

                      - `url_sources: BetaManagedAgentsWebFetchURLSources or null`

                        Which sources contribute URLs the tool may fetch, always in the object form. Null when not set, which allows every source.

                        - `client_tool_results: BetaManagedAgentsWebFetchURLSourceToolFilter or null`

                          Which custom tools' results contribute URLs that may be fetched. Null when not set, which allows every custom tool's results.

                          - `BetaManagedAgentsWebFetchURLSourceAll object`

                            Every URL from this source may be fetched. This is the default.

                            - `type: "all"`

                          - `BetaManagedAgentsWebFetchURLSourceNone object`

                            This source contributes no URLs that may be fetched.

                            - `type: "none"`

                          - `BetaManagedAgentsWebFetchURLSourceOnly object`

                            Only the named tools' results contribute URLs that may be fetched.

                            - `type: "only"`

                            - `tools: array of BetaManagedAgentsWebFetchURLSourceToolReference`

                              The tools whose results contribute. Between 1 and 128 entries, each with a different name. An empty list is rejected; use "none" to allow no tool's results.

                              - `type: "tool_reference"`

                                Must be "tool_reference".

                              - `name: string`

                                Name of the tool. Compared exactly, so upper and lower case letters are different.

                                minLength: 1, maxLength: 128

                          - `BetaManagedAgentsWebFetchURLSourceExcept object`

                            Every tool's results contribute URLs that may be fetched, except the named tools' results.

                            - `type: "except"`

                            - `tools: array of BetaManagedAgentsWebFetchURLSourceToolReference`

                              The tools whose results do not contribute. Between 1 and 128 entries, each with a different name. An empty list is rejected; use "all" to leave out no tool's results.

                              - `type: "tool_reference"`

                                Must be "tool_reference".

                              - `name: string`

                                Name of the tool. Compared exactly, so upper and lower case letters are different.

                                minLength: 1, maxLength: 128

                        - `server_tool_results: BetaManagedAgentsWebFetchURLSourceToolFilter or null`

                          Which of the web_search and web_fetch tools' results contribute URLs that may be fetched. Null when not set, which allows both.

                        - `user_input: BetaManagedAgentsWebFetchURLSourceUserInput or null`

                          Whether URLs in the text of user messages may be fetched. Null when not set, which allows them.

                          - `BetaManagedAgentsWebFetchURLSourceAll object`

                            Every URL from this source may be fetched. This is the default.

                          - `BetaManagedAgentsWebFetchURLSourceNone object`

                            This source contributes no URLs that may be fetched.

                      - `allowed_domains: optional array of string`

                      - `blocked_domains: optional array of string`

                      - `max_content_tokens: optional number or null`

                        format: int32

                    - `BetaManagedAgentsWebSearchToolConfig object`

                      Configuration for the web_search tool.

                      - `type: "web_search"`

                      - `enabled: boolean`

                      - `name: "web_search"`

                      - `permission_policy: BetaManagedAgentsAlwaysAllowPolicy or BetaManagedAgentsAlwaysAskPolicy or BetaManagedAgentsAutoPolicy`

                        Permission policy for tool execution.

                        - `BetaManagedAgentsAlwaysAllowPolicy object`

                          Tool calls are automatically approved without user confirmation.

                        - `BetaManagedAgentsAlwaysAskPolicy object`

                          Tool calls require user confirmation before execution.

                        - `BetaManagedAgentsAutoPolicy object`

                          The server decides each tool call individually: it judges, from the tool, its input, and the session content so far, whether the call is safe to execute or high-risk, and evaluates it to allow when judged safe and to deny when judged high-risk. A call the server cannot reach a judgement on evaluates to ask, or for some causes to deny, for example when the organization is out of credits or has reached a spend limit.

                      - `allowed_domains: optional array of string`

                      - `blocked_domains: optional array of string`

                      - `user_location: optional BetaManagedAgentsUserLocation or null`

                        Approximate user location for search result localization.

                        - `type: "approximate"`

                          Location precision. Only "approximate" is supported.

                        - `city: optional string or null`

                          City name.

                          minLength: 1, maxLength: 255

                        - `country: optional string or null`

                          Two-letter ISO 3166-1 country code, uppercase.

                          pattern: ^[A-Z]{2}$

                        - `region: optional string or null`

                          Region or state name.

                          minLength: 1, maxLength: 255

                        - `timezone: optional string or null`

                          IANA timezone identifier, e.g. "America/Los_Angeles".

                          minLength: 1, maxLength: 255

                  - `default_config: BetaManagedAgentsAgentToolsetDefaultConfig`

                    Resolved default configuration for agent tools.

                    - `enabled: boolean`

                    - `permission_policy: BetaManagedAgentsAlwaysAllowPolicy or BetaManagedAgentsAlwaysAskPolicy or BetaManagedAgentsAutoPolicy`

                      Permission policy for tool execution.

                      - `BetaManagedAgentsAlwaysAllowPolicy object`

                        Tool calls are automatically approved without user confirmation.

                      - `BetaManagedAgentsAlwaysAskPolicy object`

                        Tool calls require user confirmation before execution.

                      - `BetaManagedAgentsAutoPolicy object`

                        The server decides each tool call individually: it judges, from the tool, its input, and the session content so far, whether the call is safe to execute or high-risk, and evaluates it to allow when judged safe and to deny when judged high-risk. A call the server cannot reach a judgement on evaluates to ask, or for some causes to deny, for example when the organization is out of credits or has reached a spend limit.

                - `BetaManagedAgentsMCPToolset object`

                  - `type: "mcp_toolset"`

                  - `configs: array of BetaManagedAgentsMCPToolConfig`

                    - `enabled: boolean`

                    - `name: string`

                    - `permission_policy: BetaManagedAgentsAlwaysAllowPolicy or BetaManagedAgentsAlwaysAskPolicy or BetaManagedAgentsAutoPolicy`

                      Permission policy for tool execution.

                      - `BetaManagedAgentsAlwaysAllowPolicy object`

                        Tool calls are automatically approved without user confirmation.

                      - `BetaManagedAgentsAlwaysAskPolicy object`

                        Tool calls require user confirmation before execution.

                      - `BetaManagedAgentsAutoPolicy object`

                        The server decides each tool call individually: it judges, from the tool, its input, and the session content so far, whether the call is safe to execute or high-risk, and evaluates it to allow when judged safe and to deny when judged high-risk. A call the server cannot reach a judgement on evaluates to ask, or for some causes to deny, for example when the organization is out of credits or has reached a spend limit.

                  - `default_config: BetaManagedAgentsMCPToolsetDefaultConfig`

                    Resolved default configuration for all tools from an MCP server.

                    - `enabled: boolean`

                    - `permission_policy: BetaManagedAgentsAlwaysAllowPolicy or BetaManagedAgentsAlwaysAskPolicy or BetaManagedAgentsAutoPolicy`

                      Permission policy for tool execution.

                      - `BetaManagedAgentsAlwaysAllowPolicy object`

                        Tool calls are automatically approved without user confirmation.

                      - `BetaManagedAgentsAlwaysAskPolicy object`

                        Tool calls require user confirmation before execution.

                      - `BetaManagedAgentsAutoPolicy object`

                        The server decides each tool call individually: it judges, from the tool, its input, and the session content so far, whether the call is safe to execute or high-risk, and evaluates it to allow when judged safe and to deny when judged high-risk. A call the server cannot reach a judgement on evaluates to ask, or for some causes to deny, for example when the organization is out of credits or has reached a spend limit.

                  - `mcp_server_name: string`

                - `BetaManagedAgentsCustomTool object`

                  A custom tool as returned in API responses.

                  - `type: "custom"`

                  - `description: string`

                  - `input_schema: BetaManagedAgentsCustomToolInputSchema`

                    JSON Schema for custom tool input parameters.

                    - `type: "object"`

                    - `properties: optional map[unknown] or null`

                    - `required: optional array of string or null`

                  - `name: string`

                  - `permission_policy: optional BetaManagedAgentsAlwaysAllowPolicy or BetaManagedAgentsAlwaysAskPolicy or BetaManagedAgentsAutoPolicy`

                    Permission policy for this tool. Can be absent when none was set, which means always_allow.

                    - `BetaManagedAgentsAlwaysAllowPolicy object`

                      Tool calls are automatically approved without user confirmation.

                    - `BetaManagedAgentsAlwaysAskPolicy object`

                      Tool calls require user confirmation before execution.

                    - `BetaManagedAgentsAutoPolicy object`

                      The server decides each tool call individually: it judges, from the tool, its input, and the session content so far, whether the call is safe to execute or high-risk, and evaluates it to allow when judged safe and to deny when judged high-risk. A call the server cannot reach a judgement on evaluates to ask, or for some causes to deny, for example when the organization is out of credits or has reached a spend limit.

              - `version: number`

                format: int32

            - `BetaManagedAgentsAdvisor object`

              Platform advisor roster entry: a model the session's primary thread may consult mid-turn.

              - `type: "advisor"`

              - `model: string`

                The advisor model id.

        - `BetaManagedAgentsSessionMultiagent20261001 object`

          Resolved multiagent configuration with three members, as copied to the `session` at creation.

          - `type: "multiagent_20261001"`

          - `advisor: BetaManagedAgentsMultiagentAdvisor`

            Whether the session's primary thread can consult an advisor model.

            - `BetaManagedAgentsMultiagentAdvisorEnabled object`

              The session's primary thread can consult `model` mid-turn.

              - `type: "enabled"`

              - `model: string`

                The advisor model id.

            - `BetaManagedAgentsMultiagentAdvisorDisabled object`

              The agent has no advisor.

              - `type: "disabled"`

          - `subagents: BetaManagedAgentsSessionMultiagentSubagents`

            Whether the agent can spawn session threads.

            - `BetaManagedAgentsSessionMultiagentSubagentsEnabled object`

              The agent can spawn session threads.

              - `type: "enabled"`

              - `inline_agents: BetaManagedAgentsMultiagentInlineAgents`

                Whether the agent can define inline agents, which are not saved, when it spawns session threads.

                - `BetaManagedAgentsMultiagentInlineAgentsEnabled object`

                  The agent can define inline agents.

                  - `type: "enabled"`

                - `BetaManagedAgentsMultiagentInlineAgentsDisabled object`

                  The agent cannot define inline agents.

                  - `type: "disabled"`

              - `predefined_agents: array of BetaManagedAgentsSessionThreadAgent`

                Full `agent` definitions of the predefined agents, which are saved agents that this agent can spawn as session threads.

                - `type: "agent"`

                - `id: string`

                - `description: string or null`

                - `execution_identity: BetaManagedAgentsExecutionIdentity`

                  Execution principal snapshotted from the agent at session creation. Always present; `{"type": "service_account"}` when runs carry no customer-named principal.

                - `mcp_servers: array of BetaManagedAgentsMCPServerURLDefinition`

                - `model: BetaManagedAgentsModelConfig`

                  Model identifier and configuration.

                - `name: string`

                - `skills: array of BetaManagedAgentsAnthropicSkill or BetaManagedAgentsCustomSkill`

                - `system: string or null`

                - `tools: array of BetaManagedAgentsAgentToolset20260401 or BetaManagedAgentsMCPToolset or BetaManagedAgentsCustomTool`

                - `version: number`

                  format: int32

            - `BetaManagedAgentsMultiagentSubagentsDisabled object`

              The agent cannot spawn session threads.

              - `type: "disabled"`

          - `workflows: BetaManagedAgentsSessionMultiagentWorkflows`

            Whether the agent can start workflow runs.

            - `BetaManagedAgentsSessionMultiagentWorkflowsEnabled object`

              The agent can start workflow runs.

              - `type: "enabled"`

              - `inline_agents: BetaManagedAgentsMultiagentInlineAgents`

                Whether a run's plan can define inline agents, which are not saved.

              - `predefined_agents: array of BetaManagedAgentsSessionThreadAgent`

                Full `agent` definitions of the predefined agents, which are saved agents that a run's plan can use.

                - `type: "agent"`

                - `id: string`

                - `description: string or null`

                - `execution_identity: BetaManagedAgentsExecutionIdentity`

                  Execution principal snapshotted from the agent at session creation. Always present; `{"type": "service_account"}` when runs carry no customer-named principal.

                - `mcp_servers: array of BetaManagedAgentsMCPServerURLDefinition`

                - `model: BetaManagedAgentsModelConfig`

                  Model identifier and configuration.

                - `name: string`

                - `skills: array of BetaManagedAgentsAnthropicSkill or BetaManagedAgentsCustomSkill`

                - `system: string or null`

                - `tools: array of BetaManagedAgentsAgentToolset20260401 or BetaManagedAgentsMCPToolset or BetaManagedAgentsCustomTool`

                - `version: number`

                  format: int32

            - `BetaManagedAgentsMultiagentWorkflowsDisabled object`

              The agent cannot start workflow runs.

              - `type: "disabled"`

      - `name: string`

      - `skills: array of BetaManagedAgentsAnthropicSkill or BetaManagedAgentsCustomSkill`

        - `BetaManagedAgentsAnthropicSkill object`

          A resolved Anthropic-managed skill.

        - `BetaManagedAgentsCustomSkill object`

          A resolved user-created custom skill.

      - `system: string or null`

      - `tools: array of BetaManagedAgentsAgentToolset20260401 or BetaManagedAgentsMCPToolset or BetaManagedAgentsCustomTool`

        - `BetaManagedAgentsAgentToolset20260401 object`

        - `BetaManagedAgentsMCPToolset object`

        - `BetaManagedAgentsCustomTool object`

          A custom tool as returned in API responses.

      - `version: number`

        format: int32

    - `budget: optional BetaManagedAgentsBudgetLimit or null`

      The session's budget after the update: the new budget when set or replaced, or null when the update removed it. Present only when the update changed the budget.

      - `type: "limit"`

      - `max_list_cost: BetaMonetaryAmount`

        Maximum list cost the session may accrue. List price is used regardless of any negotiated discount, so the cap fires at or before the actual charge.

        - `amount: string`

          Amount in minor units of the currency, as an integer decimal string with no leading zeros: "2500" is $25.00 and "50" is fifty cents. A string rather than a number so no float rounding is ever applied.

          maxLength: 19, pattern: ^(0|[1-9]\d*)$

        - `currency: BetaCurrency`

          Uppercase ISO-4217 currency code. `USD` is the only currency currently supported; the accepted set is closed and grows only when a new currency is priced.

    - `metadata: optional map[string]`

      The session's full metadata bag after the update. Present when the update set non-empty metadata; absent when metadata was unchanged or cleared to empty.

    - `title: optional string or null`

      The session's new title. Present only when the update changed it.

  - `BetaManagedAgentsStartEvent object`

    Opens a preview of a buffered event. Carries the previewed event's type and id only. Followed by zero or more event_delta events with the same event id, normally concluded by the buffered event carrying that id. If the producing model request ends without that event (an error or interrupt mid-stream), its terminal span.model_request_end closes the preview. Only sent on stream connections that opt in via event_deltas; never appears in event history.

    - `type: "event_start"`

    - `event: BetaManagedAgentsStartEventPreview`

      The previewed event's type and id. The event type determines which delta types the preview's event_delta events carry: agent.message events stream content_delta fragments; agent.thinking previews are start-only — no deltas follow, and the buffered agent.thinking with the same id concludes them.

      - `BetaManagedAgentsAgentMessagePreview object`

        - `type: "agent.message"`

        - `id: string`

          The id the buffered agent.message will carry if it is emitted. Matches the event_id on this preview's event_delta events.

      - `BetaManagedAgentsAgentThinkingPreview object`

        - `type: "agent.thinking"`

        - `id: string`

          The id the buffered agent.thinking will carry if it is emitted. Start-only — no event_delta events follow.

  - `BetaManagedAgentsDeltaEvent object`

    An incremental update to an event that is still being streamed. Deltas are best-effort and may stop early; when the buffered event with id == event_id is produced it carries the complete content. A model request that ends early (an error or interrupt) produces no buffered event — its terminal span.model_request_end closes the preview. Only sent on stream connections that opt in via event_deltas; never appears in event history.

    - `type: "event_delta"`

    - `delta: BetaManagedAgentsDeltaContent`

      One fragment of the previewed event. The delta type is named for the previewed event's field it streams into: agent.message events stream content_delta fragments, each a partial element of the content array.

      - `type: "content_delta"`

      - `content: BetaManagedAgentsTextBlock`

        A partial element of the content array at index, typed like the element itself — the same shape the buffered agent.message carries in content.

      - `index: optional number`

        Which entry in the previewed event's content array this fragment lands in. Insert content as that entry when the index is new; append to the existing entry otherwise.

    - `event_id: string`

      The id of the event being previewed. Matches event.id on the corresponding event_start and the buffered event that reconciles the preview.

  - `BetaManagedAgentsSystemMessageEvent object`

    A mid-conversation system message event. Carries system-role content that is appended to the session as a `role: "system"` turn.

    - `type: "system.message"`

    - `id: string`

      Unique identifier for this event.

    - `content: array of BetaManagedAgentsSystemContentBlock`

      System content blocks. Text-only.

      - `type: "text"`

      - `text: string`

        The text content.

        minLength: 1

    - `processed_at: optional string or null`

      Timestamp when this system message was processed.

      format: date-time

  - `BetaManagedAgentsSessionUsageEvent object`

    Periodic snapshot of the session's cumulative usage and tracked list cost.

    - `type: "session.usage"`

    - `id: string`

      Unique identifier for this event.

    - `processed_at: string`

      Timestamp when the snapshot was taken.

      format: date-time

    - `usage: BetaManagedAgentsSessionUsageSnapshot`

      The session's cumulative usage at the snapshot time.

      - `active_seconds: optional number`

        Cumulative time in seconds during which the session had at least one thread in running status. Overlapping activity from concurrent threads is counted once. This is the duration the session's runtime cost is priced on.

        format: double

      - `cache_creation: optional BetaManagedAgentsCacheCreationUsage`

        Tokens used to create prompt cache entries, broken down by cache TTL.

        - `ephemeral_1h_input_tokens: optional number`

          Tokens used to create 1-hour ephemeral cache entries.

          format: int64

        - `ephemeral_5m_input_tokens: optional number`

          Tokens used to create 5-minute ephemeral cache entries.

          format: int64

      - `cache_read_input_tokens: optional number`

        Total tokens read from prompt cache.

        format: int64

      - `input_tokens: optional number`

        Total input tokens consumed across all turns.

        format: int64

      - `list_cost: optional BetaMonetaryAmount`

        Cumulative list cost of the session across all turns, priced at public list rates.

      - `output_tokens: optional number`

        Total output tokens generated across all turns.

        format: int64

      - `server_tool_use: optional BetaManagedAgentsServerToolUsage`

        Cumulative server-executed tool usage across all turns.

        - `web_fetch_requests: optional number`

          Number of server-executed web fetch requests.

          format: int32

        - `web_search_requests: optional number`

          Number of server-executed web search requests.

          format: int32

    - `budget: optional BetaManagedAgentsBudgetLimit or null`

      The session's configured budget at the snapshot time, or null when the session has no budget.

  - `BetaManagedAgentsWorkflowRunCreatedEvent object`

    A workflow run was created. A workflow run is background work that the session's agent starts. Emitted once per run, before the run's other `workflow_run.*` events.

    - `type: "workflow_run.created"`

    - `id: string`

      Unique identifier for this event.

    - `description: string or null`

      Description that the agent gave the run, passed on as written, or `null` if it gave none.

    - `name: string`

      Name that the agent gave the run, passed on as written, or a name that the server assigned.

    - `phases: array of BetaManagedAgentsWorkflowRunPhase`

      The phases that the run's plan declares, in the plan's order. Can be empty.

      - `id: string`

        Unique identifier for the phase.

      - `description: string or null`

        Description that the agent gave the phase, passed on as written, or `null` if it gave none.

      - `name: string`

        Name that the agent gave the phase, passed on as written.

    - `processed_at: string`

      Timestamp when this event was processed.

      format: date-time

    - `workflow_run_id: string`

      Identifier of the run. The same value is on all of the run's `workflow_run.*` events.

  - `BetaManagedAgentsWorkflowRunStatusEndedEvent object`

    A workflow run ended. Emitted once per run, as the last of the run's `workflow_run.*` events.

    - `type: "workflow_run.status_ended"`

    - `id: string`

      Unique identifier for this event.

    - `processed_at: string`

      Timestamp when this event was processed.

      format: date-time

    - `result: BetaManagedAgentsWorkflowRunResult`

      How the run ended.

      - `BetaManagedAgentsWorkflowRunResultCompleted object`

        The run's plan, a program that the agent wrote, finished. This does not say whether the work succeeded.

        - `type: "completed"`

      - `BetaManagedAgentsWorkflowRunResultErrorObject object`

        The run failed or reached its time limit.

        - `type: "error"`

        - `error: BetaManagedAgentsWorkflowRunErrorObject`

          Why the run did not finish.

          - `BetaManagedAgentsTimeoutWorkflowRunErrorObject object`

            The run reached its time limit.

            - `type: "timeout_error"`

            - `message: string`

              Short explanation written by the server. It never contains content from the run or its agents.

          - `BetaManagedAgentsProgramWorkflowRunErrorObject object`

            The plan, a program that the agent wrote, failed, or the server refused it.

            - `type: "program_error"`

            - `message: string`

              Short explanation written by the server. It never contains content from the run or its agents.

          - `BetaManagedAgentsUnknownWorkflowRunErrorObject object`

            A failure that has no type of its own.

            - `type: "unknown_error"`

            - `message: string`

              Short explanation written by the server. It never contains content from the run or its agents.

          - `BetaManagedAgentsThreadLimitWorkflowRunErrorObject object`

            The run exceeded the limit on the number of threads that a run can create.

            - `type: "thread_limit_error"`

            - `message: string`

              Short explanation written by the server. It never contains content from the run or its agents.

          - `BetaManagedAgentsMaxWorkflowRunsWorkflowRunErrorObject object`

            No run was created, because the session was at its limit of open workflow runs, which are runs that have not ended. Only `workflow_run.error` carries this type.

            - `type: "max_workflow_runs_error"`

            - `message: string`

              Short explanation written by the server. It never contains content from the run or its agents.

      - `BetaManagedAgentsWorkflowRunResultStopped object`

        The agent stopped the run.

        - `type: "stopped"`

    - `workflow_run_id: string`

      Identifier of the run. The same value is on all of the run's `workflow_run.*` events.

  - `BetaManagedAgentsWorkflowRunPhaseStartedEvent object`

    A workflow run's plan entered a phase.

    - `type: "workflow_run.phase_started"`

    - `id: string`

      Unique identifier for this event.

    - `processed_at: string`

      Timestamp when this event was processed.

      format: date-time

    - `workflow_run_id: string`

      Identifier of the run. The same value is on all of the run's `workflow_run.*` events.

    - `workflow_run_phase_id: string`

      Identifier of the phase, as in `phases` on the run's `workflow_run.created` event.

  - `BetaManagedAgentsWorkflowRunPhaseEndedEvent object`

    A workflow run's plan left a phase, or the run's end closed it. Emitted once for every `workflow_run.phase_started` event, before the run's `workflow_run.status_ended` event. The event does not say whether the plan finished the phase's work, or why it left.

    - `type: "workflow_run.phase_ended"`

    - `id: string`

      Unique identifier for this event.

    - `phase_started_id: string`

      Identifier of the `workflow_run.phase_started` event that opened the phase.

    - `processed_at: string`

      Timestamp when this event was processed.

      format: date-time

    - `workflow_run_id: string`

      Identifier of the run. The same value is on all of the run's `workflow_run.*` events.

    - `workflow_run_phase_id: string`

      Identifier of the phase, as in `phases` on the run's `workflow_run.created` event.

  - `BetaManagedAgentsWorkflowRunStatusRunningEvent object`

    A workflow run is running. Emitted when the run starts to execute, and each time it resumes after being idle. A run that starts idle emits `workflow_run.status_idle` first.

    - `type: "workflow_run.status_running"`

    - `id: string`

      Unique identifier for this event.

    - `processed_at: string`

      Timestamp when this event was processed.

      format: date-time

    - `workflow_run_id: string`

      Identifier of the run. The same value is on all of the run's `workflow_run.*` events.

  - `BetaManagedAgentsWorkflowRunStatusIdleEvent object`

    A workflow run is idle. Emitted each time the run goes idle, whatever the cause. If the run ends while idle, no `workflow_run.status_running` comes between this event and its `workflow_run.status_ended`.

    - `type: "workflow_run.status_idle"`

    - `id: string`

      Unique identifier for this event.

    - `processed_at: string`

      Timestamp when this event was processed.

      format: date-time

    - `workflow_run_id: string`

      Identifier of the run. The same value is on all of the run's `workflow_run.*` events.

  - `BetaManagedAgentsWorkflowRunErrorEvent object`

    A workflow run met an error, or an error kept a run from being created. A run that ends with a `result.type` of `error` emits this event before its `workflow_run.status_ended`, with the same `error`.

    - `type: "workflow_run.error"`

    - `id: string`

      Unique identifier for this event.

    - `error: BetaManagedAgentsWorkflowRunErrorObject`

      Why the run did not finish, or was not created.

    - `processed_at: string`

      Timestamp when this event was processed.

      format: date-time

    - `workflow_run_id: string or null`

      Identifier of the run that met the error, or `null` when the error kept a run from being created.

#### Example

```bash
curl https://api.anthropic.com/v1/sessions/$SESSION_ID/threads/$THREAD_ID/stream \
    -H 'anthropic-version: 2026-10-21' \
    -H 'anthropic-beta: managed-agents-2026-04-01' \
    -H "Authorization: Bearer $ANTHROPIC_API_KEY"
```

##### Response (200)

```json
{
  "id": "sevt_011CZkZGPp1iBcp4kaQSihUm",
  "content": [
    {
      "text": "Where is my order #1234?",
      "type": "text"
    }
  ],
  "type": "user.message",
  "processed_at": "2026-03-15T10:00:00Z"
}
```

#### Example (Claude Platform on AWS)

```bash
curl https://aws-external-anthropic.$AWS_REGION.api.aws/v1/sessions/$SESSION_ID/threads/$THREAD_ID/stream \
    -H 'anthropic-version: 2026-10-21' \
    -H 'anthropic-beta: managed-agents-2026-04-01' \
    --aws-sigv4 "aws:amz:$AWS_REGION:aws-external-anthropic" \
    --user "$AWS_ACCESS_KEY_ID:$AWS_SECRET_ACCESS_KEY" \
    -H "x-amz-security-token: $AWS_SESSION_TOKEN" \
    -H "anthropic-workspace-id: $ANTHROPIC_AWS_WORKSPACE_ID"
```

#### Example (Google Cloud, Anthropic managed)

```bash
curl https://claude.googleapis.com/v1/projects/$ANTHROPIC_GOOGLE_CLOUD_PROJECT/locations/global/workspaces/$ANTHROPIC_GOOGLE_CLOUD_WORKSPACE_ID/invoke/v1/sessions/$SESSION_ID/threads/$THREAD_ID/stream \
    -H 'anthropic-version: 2026-10-21' \
    -H 'anthropic-beta: managed-agents-2026-04-01' \
    -H "Authorization: Bearer $(gcloud auth application-default print-access-token)"
```