---
title: Tunnel Certificates
url: https://platform.claude.com/docs/en/api/beta/organization/mcp_tunnels/tunnel_certificates
---

# Tunnel Certificates

## Create Tunnel Certificate

**POST** `/v1/organizations/tunnels/{tunnel_id}/certificates`

**Deprecated**

**Deprecated.** This Admin API endpoint is superseded by `/v1/tunnels` on the Claude API and will be removed after a migration window. New integrations should use [`/v1/tunnels`](https://platform.claude.com/docs/en/api/beta/tunnels?sdk=http) with the `anthropic-beta: mcp-tunnels-2026-06-22` header and a WIF token carrying the `workspace:manage_tunnels` scope. Existing integrations continue to work with the `mcp-tunnels-2026-05-19` header and `org:manage_tunnels` scope during the migration window.

Register a public CA certificate for the tunnel.

Anthropic verifies the gateway's server certificate against this CA
when it terminates the inner TLS session. The PEM body must contain
exactly one X.509 certificate and no private-key material. A tunnel
holds at most two non-archived certificates.

### Path parameters

- `tunnel_id: string`

  ID of the Tunnel.

### Headers

- `"anthropic-version": optional string`

  The version of the Claude API you want to use.

  Read more about versioning and our version history [here](https://platform.claude.com/docs/en/api/versioning?sdk=http).

- `"anthropic-beta": array of AnthropicBeta`

  This endpoint is in beta: requests must send `mcp-tunnels-2026-05-19` in this header.

  - `string`

  - `"computer-use-2024-10-22"`

  - `"computer-use-2025-01-24"`

  - `"output-128k-2025-02-19"`

  - `"mcp-client-2025-04-04"`

  - `"mcp-client-2025-11-20"`

  - `"dev-full-thinking-2025-05-14"`

  - `"interleaved-thinking-2025-05-14"`

  - `"code-execution-2025-05-22"`

  - `"context-1m-2025-08-07"`

  - `"context-management-2025-06-27"`

  - `"model-context-window-exceeded-2025-08-26"`

  - `"fast-mode-2026-02-01"`

  - `"output-300k-2026-03-24"`

  - `"user-profiles-2026-03-24"`

  - `"user-profiles-2026-08-18"`

  - `"user-profiles-2026-09-04"`

  - `"advisor-tool-2026-03-01"`

  - `"managed-agents-2026-04-01"`

  - `"dreaming-2026-04-21"`

  - `"thinking-token-count-2026-05-13"`

  - `"server-side-fallback-2026-06-01"`

  - `"server-side-fallback-2026-07-01"`

  - `"fallback-credit-2026-06-01"`

  - `"fallback-credit-2026-07-01"`

  - `"agent-memory-2026-07-22"`

  - `"mid-conversation-tool-changes-2026-07-01"`

  - `"compact-2026-01-12"`

  - `"computer-use-2025-11-24"`

  - `"mcp-tunnels-2026-06-22"`

  - `"structured-outputs-2025-11-13"`

  - `"task-budgets-2026-03-13"`

  - `"thinking-display-updates-2026-08-18"`

  - `"mid-conversation-output-config-2026-07-01"`

  - `"thinking-binding-controls-2026-08-01"`

  - `"mid-conversation-system-clear-at-2026-08-21"`

  - `"compact-2026-09-04"`

  - `"inline-tools-2026-09-15"`

  - `"mcp-client-2026-09-15"`

  - `"ce-plugins-2026-09-01"`

  - `"spend-limit-reads-2026-09-26"`

  - `"telemetry-destinations-2026-08-11"`

  - `"webhooks-2026-10-07"`

  - `"admin-user-sign-out-2026-10-08"`

  - `"message-threads-2026-08-12"`

  - `"analytics-usage-cost-2026-08-24"`

  - `"experimental-claude-tag-2026-10-21"`

  - `"admin-ip-allowlist-2026-10-22"`

  - `"ce-claude-code-managed-settings-2026-10-06"`

  - `"ce-connectors-2026-09-16"`

  - `"ce-project-tags-2026-10-09"`

  - `"efs-2026-10-01"`

  - `"google-managed-data-controls-2026-09-01"`

  - `"mcp-client-2026-11-21"`

  - `"platform-efs-attestation-2026-11-05"`

  - `"resumption-2026-10-08"`

  - `"thinking-display-titles-2026-12-01"`

  - `"user-profiles-billing-2026-10-01"`

### Body parameters

- `ca_certificate_pem: string`

  PEM-encoded X.509 CA certificate. Must contain exactly one certificate and
  no private-key material.

  maxLength: 8192

### Returns

- `BetaOrganizationTunnelCertificate object`

  - `type: "tunnel_certificate"`

    Object type. Always `tunnel_certificate` for Tunnel Certificates.

    default: tunnel_certificate

  - `id: string`

    ID of the Tunnel Certificate.

  - `archived_at: string or null`

    RFC 3339 datetime string indicating when the certificate was archived, or
    `null` if it is not archived.

    format: date-time

  - `created_at: string`

    RFC 3339 datetime string indicating when the certificate was registered.

    format: date-time

  - `expires_at: string or null`

    RFC 3339 datetime string indicating when the certificate expires, or
    `null` if it does not expire.

    format: date-time

  - `fingerprint: string`

    The certificate's SHA-256 fingerprint, as a lowercase hex string.

  - `tunnel_id: string`

    ID of the Tunnel this certificate is registered against.

### Errors

Any method can also return the general [HTTP errors](https://platform.claude.com/docs/en/api/errors?sdk=http).

Each code below is the value of `error.details.error_code` in the response body.

- `sandbox_egress_restricted` (HTTP status 403)

  The request came from a Claude sandbox with restricted network access, which is not allowed to make this request. Send it from outside the sandbox, or from a sandbox with unrestricted network access.

### Example

```bash
curl https://api.anthropic.com/v1/organizations/tunnels/$TUNNEL_ID/certificates \
    -H 'Content-Type: application/json' \
    -H 'anthropic-version: 2026-10-21' \
    -H 'anthropic-beta: mcp-tunnels-2026-05-19' \
    -H "Authorization: Bearer $ANTHROPIC_API_KEY" \
    -d '{
          "ca_certificate_pem": "-----BEGIN CERTIFICATE-----\nMIIBexampleEXAMPLEexampleEXAMPLEexampleEXAMPLEexampleEXAMPLEexa\n...illustrative placeholder, not a real certificate...\n-----END CERTIFICATE-----\n"
        }'
```

#### Response (200)

```json
{
  "id": "tcrt_01JmWq4ZxnBvR7tKpY2sLdH9",
  "archived_at": "2024-11-01T23:59:27.427722Z",
  "created_at": "2024-10-30T23:58:27.427722Z",
  "expires_at": "2024-10-30T23:58:27.427722Z",
  "fingerprint": "9f86d081884c7d659a2feaa0c55ad015a3bf4f1b2b0b822cd15d6c15b0f00a08",
  "tunnel_id": "tnl_01Hx9Kp2RtQvMn3sWbYdLcF8",
  "type": "tunnel_certificate"
}
```

## List Tunnel Certificates

**GET** `/v1/organizations/tunnels/{tunnel_id}/certificates`

**Deprecated**

**Deprecated.** This Admin API endpoint is superseded by `/v1/tunnels` on the Claude API and will be removed after a migration window. New integrations should use [`/v1/tunnels`](https://platform.claude.com/docs/en/api/beta/tunnels?sdk=http) with the `anthropic-beta: mcp-tunnels-2026-06-22` header and a WIF token carrying the `workspace:manage_tunnels` scope. Existing integrations continue to work with the `mcp-tunnels-2026-05-19` header and `org:manage_tunnels` scope during the migration window.

List the certificates registered on a tunnel.

Archived certificates are excluded unless `include_archived` is set.

### Path parameters

- `tunnel_id: string`

  ID of the Tunnel.

### Query parameters

- `include_archived: optional boolean`

  Include archived certificates in the results. Archived certificates are
  excluded by default.

  default: false

- `limit: optional number`

  Maximum number of certificates to return.

  default: 20, minimum: 1, maximum: 1000

- `page: optional string`

  A tunnel has at most two active certificates, so this list is not
  paginated.

### Headers

- `"anthropic-version": optional string`

  The version of the Claude API you want to use.

  Read more about versioning and our version history [here](https://platform.claude.com/docs/en/api/versioning?sdk=http).

- `"anthropic-beta": array of AnthropicBeta`

  This endpoint is in beta: requests must send `mcp-tunnels-2026-05-19` in this header.

  - `string`

  - `"computer-use-2024-10-22"`

  - `"computer-use-2025-01-24"`

  - `"output-128k-2025-02-19"`

  - `"mcp-client-2025-04-04"`

  - `"mcp-client-2025-11-20"`

  - `"dev-full-thinking-2025-05-14"`

  - `"interleaved-thinking-2025-05-14"`

  - `"code-execution-2025-05-22"`

  - `"context-1m-2025-08-07"`

  - `"context-management-2025-06-27"`

  - `"model-context-window-exceeded-2025-08-26"`

  - `"fast-mode-2026-02-01"`

  - `"output-300k-2026-03-24"`

  - `"user-profiles-2026-03-24"`

  - `"user-profiles-2026-08-18"`

  - `"user-profiles-2026-09-04"`

  - `"advisor-tool-2026-03-01"`

  - `"managed-agents-2026-04-01"`

  - `"dreaming-2026-04-21"`

  - `"thinking-token-count-2026-05-13"`

  - `"server-side-fallback-2026-06-01"`

  - `"server-side-fallback-2026-07-01"`

  - `"fallback-credit-2026-06-01"`

  - `"fallback-credit-2026-07-01"`

  - `"agent-memory-2026-07-22"`

  - `"mid-conversation-tool-changes-2026-07-01"`

  - `"compact-2026-01-12"`

  - `"computer-use-2025-11-24"`

  - `"mcp-tunnels-2026-06-22"`

  - `"structured-outputs-2025-11-13"`

  - `"task-budgets-2026-03-13"`

  - `"thinking-display-updates-2026-08-18"`

  - `"mid-conversation-output-config-2026-07-01"`

  - `"thinking-binding-controls-2026-08-01"`

  - `"mid-conversation-system-clear-at-2026-08-21"`

  - `"compact-2026-09-04"`

  - `"inline-tools-2026-09-15"`

  - `"mcp-client-2026-09-15"`

  - `"ce-plugins-2026-09-01"`

  - `"spend-limit-reads-2026-09-26"`

  - `"telemetry-destinations-2026-08-11"`

  - `"webhooks-2026-10-07"`

  - `"admin-user-sign-out-2026-10-08"`

  - `"message-threads-2026-08-12"`

  - `"analytics-usage-cost-2026-08-24"`

  - `"experimental-claude-tag-2026-10-21"`

  - `"admin-ip-allowlist-2026-10-22"`

  - `"ce-claude-code-managed-settings-2026-10-06"`

  - `"ce-connectors-2026-09-16"`

  - `"ce-project-tags-2026-10-09"`

  - `"efs-2026-10-01"`

  - `"google-managed-data-controls-2026-09-01"`

  - `"mcp-client-2026-11-21"`

  - `"platform-efs-attestation-2026-11-05"`

  - `"resumption-2026-10-08"`

  - `"thinking-display-titles-2026-12-01"`

  - `"user-profiles-billing-2026-10-01"`

### Returns

- `data: array of BetaOrganizationTunnelCertificate`

  - `type: "tunnel_certificate"`

    Object type. Always `tunnel_certificate` for Tunnel Certificates.

    default: tunnel_certificate

  - `id: string`

    ID of the Tunnel Certificate.

  - `archived_at: string or null`

    RFC 3339 datetime string indicating when the certificate was archived, or
    `null` if it is not archived.

    format: date-time

  - `created_at: string`

    RFC 3339 datetime string indicating when the certificate was registered.

    format: date-time

  - `expires_at: string or null`

    RFC 3339 datetime string indicating when the certificate expires, or
    `null` if it does not expire.

    format: date-time

  - `fingerprint: string`

    The certificate's SHA-256 fingerprint, as a lowercase hex string.

  - `tunnel_id: string`

    ID of the Tunnel this certificate is registered against.

- `next_page: string or null`

  Opaque cursor for the next page, or `null` if there are no more results.

### Errors

Any method can also return the general [HTTP errors](https://platform.claude.com/docs/en/api/errors?sdk=http).

Each code below is the value of `error.details.error_code` in the response body.

- `sandbox_egress_restricted` (HTTP status 403)

  The request came from a Claude sandbox with restricted network access, which is not allowed to make this request. Send it from outside the sandbox, or from a sandbox with unrestricted network access.

### Example

```bash
curl https://api.anthropic.com/v1/organizations/tunnels/$TUNNEL_ID/certificates \
    -H 'anthropic-version: 2026-10-21' \
    -H 'anthropic-beta: mcp-tunnels-2026-05-19' \
    -H "Authorization: Bearer $ANTHROPIC_API_KEY"
```

#### Response (200)

```json
{
  "data": [
    {
      "id": "tcrt_01JmWq4ZxnBvR7tKpY2sLdH9",
      "archived_at": "2024-11-01T23:59:27.427722Z",
      "created_at": "2024-10-30T23:58:27.427722Z",
      "expires_at": "2024-10-30T23:58:27.427722Z",
      "fingerprint": "9f86d081884c7d659a2feaa0c55ad015a3bf4f1b2b0b822cd15d6c15b0f00a08",
      "tunnel_id": "tnl_01Hx9Kp2RtQvMn3sWbYdLcF8",
      "type": "tunnel_certificate"
    }
  ],
  "next_page": "page_MjAyNS0wNS0xNFQwMDowMDowMFo="
}
```

## Get Tunnel Certificate

**GET** `/v1/organizations/tunnels/{tunnel_id}/certificates/{certificate_id}`

**Deprecated**

**Deprecated.** This Admin API endpoint is superseded by `/v1/tunnels` on the Claude API and will be removed after a migration window. New integrations should use [`/v1/tunnels`](https://platform.claude.com/docs/en/api/beta/tunnels?sdk=http) with the `anthropic-beta: mcp-tunnels-2026-06-22` header and a WIF token carrying the `workspace:manage_tunnels` scope. Existing integrations continue to work with the `mcp-tunnels-2026-05-19` header and `org:manage_tunnels` scope during the migration window.

Retrieve a single certificate registered on a tunnel by ID.

### Path parameters

- `tunnel_id: string`

  ID of the Tunnel.

- `certificate_id: string`

  ID of the Tunnel Certificate.

### Headers

- `"anthropic-version": optional string`

  The version of the Claude API you want to use.

  Read more about versioning and our version history [here](https://platform.claude.com/docs/en/api/versioning?sdk=http).

- `"anthropic-beta": array of AnthropicBeta`

  This endpoint is in beta: requests must send `mcp-tunnels-2026-05-19` in this header.

  - `string`

  - `"computer-use-2024-10-22"`

  - `"computer-use-2025-01-24"`

  - `"output-128k-2025-02-19"`

  - `"mcp-client-2025-04-04"`

  - `"mcp-client-2025-11-20"`

  - `"dev-full-thinking-2025-05-14"`

  - `"interleaved-thinking-2025-05-14"`

  - `"code-execution-2025-05-22"`

  - `"context-1m-2025-08-07"`

  - `"context-management-2025-06-27"`

  - `"model-context-window-exceeded-2025-08-26"`

  - `"fast-mode-2026-02-01"`

  - `"output-300k-2026-03-24"`

  - `"user-profiles-2026-03-24"`

  - `"user-profiles-2026-08-18"`

  - `"user-profiles-2026-09-04"`

  - `"advisor-tool-2026-03-01"`

  - `"managed-agents-2026-04-01"`

  - `"dreaming-2026-04-21"`

  - `"thinking-token-count-2026-05-13"`

  - `"server-side-fallback-2026-06-01"`

  - `"server-side-fallback-2026-07-01"`

  - `"fallback-credit-2026-06-01"`

  - `"fallback-credit-2026-07-01"`

  - `"agent-memory-2026-07-22"`

  - `"mid-conversation-tool-changes-2026-07-01"`

  - `"compact-2026-01-12"`

  - `"computer-use-2025-11-24"`

  - `"mcp-tunnels-2026-06-22"`

  - `"structured-outputs-2025-11-13"`

  - `"task-budgets-2026-03-13"`

  - `"thinking-display-updates-2026-08-18"`

  - `"mid-conversation-output-config-2026-07-01"`

  - `"thinking-binding-controls-2026-08-01"`

  - `"mid-conversation-system-clear-at-2026-08-21"`

  - `"compact-2026-09-04"`

  - `"inline-tools-2026-09-15"`

  - `"mcp-client-2026-09-15"`

  - `"ce-plugins-2026-09-01"`

  - `"spend-limit-reads-2026-09-26"`

  - `"telemetry-destinations-2026-08-11"`

  - `"webhooks-2026-10-07"`

  - `"admin-user-sign-out-2026-10-08"`

  - `"message-threads-2026-08-12"`

  - `"analytics-usage-cost-2026-08-24"`

  - `"experimental-claude-tag-2026-10-21"`

  - `"admin-ip-allowlist-2026-10-22"`

  - `"ce-claude-code-managed-settings-2026-10-06"`

  - `"ce-connectors-2026-09-16"`

  - `"ce-project-tags-2026-10-09"`

  - `"efs-2026-10-01"`

  - `"google-managed-data-controls-2026-09-01"`

  - `"mcp-client-2026-11-21"`

  - `"platform-efs-attestation-2026-11-05"`

  - `"resumption-2026-10-08"`

  - `"thinking-display-titles-2026-12-01"`

  - `"user-profiles-billing-2026-10-01"`

### Returns

- `BetaOrganizationTunnelCertificate object`

  - `type: "tunnel_certificate"`

    Object type. Always `tunnel_certificate` for Tunnel Certificates.

    default: tunnel_certificate

  - `id: string`

    ID of the Tunnel Certificate.

  - `archived_at: string or null`

    RFC 3339 datetime string indicating when the certificate was archived, or
    `null` if it is not archived.

    format: date-time

  - `created_at: string`

    RFC 3339 datetime string indicating when the certificate was registered.

    format: date-time

  - `expires_at: string or null`

    RFC 3339 datetime string indicating when the certificate expires, or
    `null` if it does not expire.

    format: date-time

  - `fingerprint: string`

    The certificate's SHA-256 fingerprint, as a lowercase hex string.

  - `tunnel_id: string`

    ID of the Tunnel this certificate is registered against.

### Errors

Any method can also return the general [HTTP errors](https://platform.claude.com/docs/en/api/errors?sdk=http).

Each code below is the value of `error.details.error_code` in the response body.

- `sandbox_egress_restricted` (HTTP status 403)

  The request came from a Claude sandbox with restricted network access, which is not allowed to make this request. Send it from outside the sandbox, or from a sandbox with unrestricted network access.

### Example

```bash
curl https://api.anthropic.com/v1/organizations/tunnels/$TUNNEL_ID/certificates/$CERTIFICATE_ID \
    -H 'anthropic-version: 2026-10-21' \
    -H 'anthropic-beta: mcp-tunnels-2026-05-19' \
    -H "Authorization: Bearer $ANTHROPIC_API_KEY"
```

#### Response (200)

```json
{
  "id": "tcrt_01JmWq4ZxnBvR7tKpY2sLdH9",
  "archived_at": "2024-11-01T23:59:27.427722Z",
  "created_at": "2024-10-30T23:58:27.427722Z",
  "expires_at": "2024-10-30T23:58:27.427722Z",
  "fingerprint": "9f86d081884c7d659a2feaa0c55ad015a3bf4f1b2b0b822cd15d6c15b0f00a08",
  "tunnel_id": "tnl_01Hx9Kp2RtQvMn3sWbYdLcF8",
  "type": "tunnel_certificate"
}
```

## Archive Tunnel Certificate

**POST** `/v1/organizations/tunnels/{tunnel_id}/certificates/{certificate_id}/archive`

**Deprecated**

**Deprecated.** This Admin API endpoint is superseded by `/v1/tunnels` on the Claude API and will be removed after a migration window. New integrations should use [`/v1/tunnels`](https://platform.claude.com/docs/en/api/beta/tunnels?sdk=http) with the `anthropic-beta: mcp-tunnels-2026-06-22` header and a WIF token carrying the `workspace:manage_tunnels` scope. Existing integrations continue to work with the `mcp-tunnels-2026-05-19` header and `org:manage_tunnels` scope during the migration window.

Archive a certificate, removing it from the set Anthropic trusts for this tunnel.

The certificate record is retained. Archiving the last non-archived
certificate is permitted; the tunnel rejects MCP traffic until a new
certificate is added.

### Path parameters

- `tunnel_id: string`

  ID of the Tunnel.

- `certificate_id: string`

  ID of the Tunnel Certificate.

### Headers

- `"anthropic-version": optional string`

  The version of the Claude API you want to use.

  Read more about versioning and our version history [here](https://platform.claude.com/docs/en/api/versioning?sdk=http).

- `"anthropic-beta": array of AnthropicBeta`

  This endpoint is in beta: requests must send `mcp-tunnels-2026-05-19` in this header.

  - `string`

  - `"computer-use-2024-10-22"`

  - `"computer-use-2025-01-24"`

  - `"output-128k-2025-02-19"`

  - `"mcp-client-2025-04-04"`

  - `"mcp-client-2025-11-20"`

  - `"dev-full-thinking-2025-05-14"`

  - `"interleaved-thinking-2025-05-14"`

  - `"code-execution-2025-05-22"`

  - `"context-1m-2025-08-07"`

  - `"context-management-2025-06-27"`

  - `"model-context-window-exceeded-2025-08-26"`

  - `"fast-mode-2026-02-01"`

  - `"output-300k-2026-03-24"`

  - `"user-profiles-2026-03-24"`

  - `"user-profiles-2026-08-18"`

  - `"user-profiles-2026-09-04"`

  - `"advisor-tool-2026-03-01"`

  - `"managed-agents-2026-04-01"`

  - `"dreaming-2026-04-21"`

  - `"thinking-token-count-2026-05-13"`

  - `"server-side-fallback-2026-06-01"`

  - `"server-side-fallback-2026-07-01"`

  - `"fallback-credit-2026-06-01"`

  - `"fallback-credit-2026-07-01"`

  - `"agent-memory-2026-07-22"`

  - `"mid-conversation-tool-changes-2026-07-01"`

  - `"compact-2026-01-12"`

  - `"computer-use-2025-11-24"`

  - `"mcp-tunnels-2026-06-22"`

  - `"structured-outputs-2025-11-13"`

  - `"task-budgets-2026-03-13"`

  - `"thinking-display-updates-2026-08-18"`

  - `"mid-conversation-output-config-2026-07-01"`

  - `"thinking-binding-controls-2026-08-01"`

  - `"mid-conversation-system-clear-at-2026-08-21"`

  - `"compact-2026-09-04"`

  - `"inline-tools-2026-09-15"`

  - `"mcp-client-2026-09-15"`

  - `"ce-plugins-2026-09-01"`

  - `"spend-limit-reads-2026-09-26"`

  - `"telemetry-destinations-2026-08-11"`

  - `"webhooks-2026-10-07"`

  - `"admin-user-sign-out-2026-10-08"`

  - `"message-threads-2026-08-12"`

  - `"analytics-usage-cost-2026-08-24"`

  - `"experimental-claude-tag-2026-10-21"`

  - `"admin-ip-allowlist-2026-10-22"`

  - `"ce-claude-code-managed-settings-2026-10-06"`

  - `"ce-connectors-2026-09-16"`

  - `"ce-project-tags-2026-10-09"`

  - `"efs-2026-10-01"`

  - `"google-managed-data-controls-2026-09-01"`

  - `"mcp-client-2026-11-21"`

  - `"platform-efs-attestation-2026-11-05"`

  - `"resumption-2026-10-08"`

  - `"thinking-display-titles-2026-12-01"`

  - `"user-profiles-billing-2026-10-01"`

### Returns

- `BetaOrganizationTunnelCertificate object`

  - `type: "tunnel_certificate"`

    Object type. Always `tunnel_certificate` for Tunnel Certificates.

    default: tunnel_certificate

  - `id: string`

    ID of the Tunnel Certificate.

  - `archived_at: string or null`

    RFC 3339 datetime string indicating when the certificate was archived, or
    `null` if it is not archived.

    format: date-time

  - `created_at: string`

    RFC 3339 datetime string indicating when the certificate was registered.

    format: date-time

  - `expires_at: string or null`

    RFC 3339 datetime string indicating when the certificate expires, or
    `null` if it does not expire.

    format: date-time

  - `fingerprint: string`

    The certificate's SHA-256 fingerprint, as a lowercase hex string.

  - `tunnel_id: string`

    ID of the Tunnel this certificate is registered against.

### Errors

Any method can also return the general [HTTP errors](https://platform.claude.com/docs/en/api/errors?sdk=http).

Each code below is the value of `error.details.error_code` in the response body.

- `sandbox_egress_restricted` (HTTP status 403)

  The request came from a Claude sandbox with restricted network access, which is not allowed to make this request. Send it from outside the sandbox, or from a sandbox with unrestricted network access.

### Example

```bash
curl https://api.anthropic.com/v1/organizations/tunnels/$TUNNEL_ID/certificates/$CERTIFICATE_ID/archive \
    -X POST \
    -H 'Content-Length: 0' \
    -H 'anthropic-version: 2026-10-21' \
    -H 'anthropic-beta: mcp-tunnels-2026-05-19' \
    -H "Authorization: Bearer $ANTHROPIC_API_KEY"
```

#### Response (200)

```json
{
  "id": "tcrt_01JmWq4ZxnBvR7tKpY2sLdH9",
  "archived_at": "2024-11-01T23:59:27.427722Z",
  "created_at": "2024-10-30T23:58:27.427722Z",
  "expires_at": "2024-10-30T23:58:27.427722Z",
  "fingerprint": "9f86d081884c7d659a2feaa0c55ad015a3bf4f1b2b0b822cd15d6c15b0f00a08",
  "tunnel_id": "tnl_01Hx9Kp2RtQvMn3sWbYdLcF8",
  "type": "tunnel_certificate"
}
```

## Domain types

### Beta Organization Tunnel Certificate

- `BetaOrganizationTunnelCertificate object`

  - `type: "tunnel_certificate"`

    Object type. Always `tunnel_certificate` for Tunnel Certificates.

    default: tunnel_certificate

  - `id: string`

    ID of the Tunnel Certificate.

  - `archived_at: string or null`

    RFC 3339 datetime string indicating when the certificate was archived, or
    `null` if it is not archived.

    format: date-time

  - `created_at: string`

    RFC 3339 datetime string indicating when the certificate was registered.

    format: date-time

  - `expires_at: string or null`

    RFC 3339 datetime string indicating when the certificate expires, or
    `null` if it does not expire.

    format: date-time

  - `fingerprint: string`

    The certificate's SHA-256 fingerprint, as a lowercase hex string.

  - `tunnel_id: string`

    ID of the Tunnel this certificate is registered against.