---
title: Tunnels
url: https://platform.claude.com/docs/en/api/beta/tunnels
---

# Tunnels

## Create Tunnel

**POST** `/v1/tunnels`

The Tunnels API is in research preview. It requires the `anthropic-beta: mcp-tunnels-2026-06-22` header and may change without a deprecation period. It supersedes the Admin API endpoints at `/v1/organizations/tunnels`, which remain available during a migration window.

Creates a tunnel. Creation allocates a fresh hostname and provisions the tunnel; it is not idempotent. The new tunnel rejects MCP traffic until at least one CA certificate is added.

### Headers

- `"anthropic-version": optional string`

  The version of the Claude API you want to use.

  Read more about versioning and our version history [here](https://platform.claude.com/docs/en/api/versioning?sdk=http).

- `"anthropic-beta": optional array of AnthropicBeta`

  This endpoint is in beta: requests must send `mcp-tunnels-2026-06-22` in this header.

  - `string`

  - `"computer-use-2024-10-22"`

  - `"computer-use-2025-01-24"`

  - `"output-128k-2025-02-19"`

  - `"mcp-client-2025-04-04"`

  - `"mcp-client-2025-11-20"`

  - `"dev-full-thinking-2025-05-14"`

  - `"interleaved-thinking-2025-05-14"`

  - `"code-execution-2025-05-22"`

  - `"context-1m-2025-08-07"`

  - `"context-management-2025-06-27"`

  - `"model-context-window-exceeded-2025-08-26"`

  - `"fast-mode-2026-02-01"`

  - `"output-300k-2026-03-24"`

  - `"user-profiles-2026-03-24"`

  - `"user-profiles-2026-08-18"`

  - `"user-profiles-2026-09-04"`

  - `"advisor-tool-2026-03-01"`

  - `"managed-agents-2026-04-01"`

  - `"dreaming-2026-04-21"`

  - `"thinking-token-count-2026-05-13"`

  - `"server-side-fallback-2026-06-01"`

  - `"server-side-fallback-2026-07-01"`

  - `"fallback-credit-2026-06-01"`

  - `"fallback-credit-2026-07-01"`

  - `"agent-memory-2026-07-22"`

  - `"mid-conversation-tool-changes-2026-07-01"`

  - `"compact-2026-01-12"`

  - `"computer-use-2025-11-24"`

  - `"mcp-tunnels-2026-06-22"`

  - `"structured-outputs-2025-11-13"`

  - `"task-budgets-2026-03-13"`

  - `"thinking-display-updates-2026-08-18"`

  - `"mid-conversation-output-config-2026-07-01"`

  - `"thinking-binding-controls-2026-08-01"`

  - `"mid-conversation-system-clear-at-2026-08-21"`

  - `"compact-2026-09-04"`

  - `"inline-tools-2026-09-15"`

  - `"mcp-client-2026-09-15"`

  - `"ce-plugins-2026-09-01"`

  - `"spend-limit-reads-2026-09-26"`

  - `"telemetry-destinations-2026-08-11"`

  - `"webhooks-2026-10-07"`

  - `"admin-user-sign-out-2026-10-08"`

  - `"message-threads-2026-08-12"`

  - `"analytics-usage-cost-2026-08-24"`

  - `"experimental-claude-tag-2026-10-21"`

  - `"admin-ip-allowlist-2026-10-22"`

  - `"ce-claude-code-managed-settings-2026-10-06"`

  - `"ce-connectors-2026-09-16"`

  - `"ce-project-tags-2026-10-09"`

  - `"efs-2026-10-01"`

  - `"google-managed-data-controls-2026-09-01"`

  - `"mcp-client-2026-11-21"`

  - `"platform-efs-attestation-2026-11-05"`

  - `"resumption-2026-10-08"`

  - `"thinking-display-titles-2026-12-01"`

  - `"user-profiles-billing-2026-10-01"`

- `"anthropic-workspace-id": optional string`

  Optional header to select the Workspace for this request. The value is a Workspace ID (for example, `wrkspc_011CZkZaBF1tNoB5wlCeusgy`).

  Only needed for credentials that can act on more than one Workspace. A credential that belongs to a specific Workspace may omit it; if sent, it must match that Workspace.

### Body parameters

- `display_name: optional string or null`

  Optional human-readable name for the tunnel (1-255 characters).

  minLength: 1, maxLength: 255

### Returns

- `BetaTunnel object`

  An MCP tunnel.

  - `type: "tunnel"`

  - `id: string`

    Unique identifier for the tunnel, prefixed with `tnl_`.

  - `archived_at: string or null`

    RFC 3339 datetime string indicating when the tunnel was archived. Null if it is not archived.

    format: date-time

  - `created_at: string`

    RFC 3339 datetime string indicating when the tunnel was created.

    format: date-time

  - `display_name: string or null`

    Human-readable name for the tunnel (1-255 characters). Null if unset or withheld.

  - `domain: string`

    Anthropic-assigned hostname for the tunnel. MCP server URLs whose host is a subdomain of this value are routed through the tunnel. Globally unique and never reused, even after the tunnel is archived.

### Example

```bash
curl https://api.anthropic.com/v1/tunnels \
    -H 'Content-Type: application/json' \
    -H 'anthropic-version: 2026-10-21' \
    -H 'anthropic-beta: mcp-tunnels-2026-06-22' \
    -H "Authorization: Bearer $ANTHROPIC_API_KEY" \
    -d '{
          "display_name": "Internal MCP servers"
        }'
```

#### Response (200)

```json
{
  "id": "id",
  "archived_at": "2019-12-27T18:11:19.117Z",
  "created_at": "2019-12-27T18:11:19.117Z",
  "display_name": "display_name",
  "domain": "domain",
  "type": "tunnel"
}
```

## Get Tunnel

**GET** `/v1/tunnels/{tunnel_id}`

The Tunnels API is in research preview. It requires the `anthropic-beta: mcp-tunnels-2026-06-22` header and may change without a deprecation period. It supersedes the Admin API endpoints at `/v1/organizations/tunnels`, which remain available during a migration window.

Fetches a tunnel by ID.

### Path parameters

- `tunnel_id: string`

  ID of the tunnel (`tnl_...`).

### Headers

- `"anthropic-version": optional string`

  The version of the Claude API you want to use.

  Read more about versioning and our version history [here](https://platform.claude.com/docs/en/api/versioning?sdk=http).

- `"anthropic-beta": optional array of AnthropicBeta`

  This endpoint is in beta: requests must send `mcp-tunnels-2026-06-22` in this header.

  - `string`

  - `"computer-use-2024-10-22"`

  - `"computer-use-2025-01-24"`

  - `"output-128k-2025-02-19"`

  - `"mcp-client-2025-04-04"`

  - `"mcp-client-2025-11-20"`

  - `"dev-full-thinking-2025-05-14"`

  - `"interleaved-thinking-2025-05-14"`

  - `"code-execution-2025-05-22"`

  - `"context-1m-2025-08-07"`

  - `"context-management-2025-06-27"`

  - `"model-context-window-exceeded-2025-08-26"`

  - `"fast-mode-2026-02-01"`

  - `"output-300k-2026-03-24"`

  - `"user-profiles-2026-03-24"`

  - `"user-profiles-2026-08-18"`

  - `"user-profiles-2026-09-04"`

  - `"advisor-tool-2026-03-01"`

  - `"managed-agents-2026-04-01"`

  - `"dreaming-2026-04-21"`

  - `"thinking-token-count-2026-05-13"`

  - `"server-side-fallback-2026-06-01"`

  - `"server-side-fallback-2026-07-01"`

  - `"fallback-credit-2026-06-01"`

  - `"fallback-credit-2026-07-01"`

  - `"agent-memory-2026-07-22"`

  - `"mid-conversation-tool-changes-2026-07-01"`

  - `"compact-2026-01-12"`

  - `"computer-use-2025-11-24"`

  - `"mcp-tunnels-2026-06-22"`

  - `"structured-outputs-2025-11-13"`

  - `"task-budgets-2026-03-13"`

  - `"thinking-display-updates-2026-08-18"`

  - `"mid-conversation-output-config-2026-07-01"`

  - `"thinking-binding-controls-2026-08-01"`

  - `"mid-conversation-system-clear-at-2026-08-21"`

  - `"compact-2026-09-04"`

  - `"inline-tools-2026-09-15"`

  - `"mcp-client-2026-09-15"`

  - `"ce-plugins-2026-09-01"`

  - `"spend-limit-reads-2026-09-26"`

  - `"telemetry-destinations-2026-08-11"`

  - `"webhooks-2026-10-07"`

  - `"admin-user-sign-out-2026-10-08"`

  - `"message-threads-2026-08-12"`

  - `"analytics-usage-cost-2026-08-24"`

  - `"experimental-claude-tag-2026-10-21"`

  - `"admin-ip-allowlist-2026-10-22"`

  - `"ce-claude-code-managed-settings-2026-10-06"`

  - `"ce-connectors-2026-09-16"`

  - `"ce-project-tags-2026-10-09"`

  - `"efs-2026-10-01"`

  - `"google-managed-data-controls-2026-09-01"`

  - `"mcp-client-2026-11-21"`

  - `"platform-efs-attestation-2026-11-05"`

  - `"resumption-2026-10-08"`

  - `"thinking-display-titles-2026-12-01"`

  - `"user-profiles-billing-2026-10-01"`

- `"anthropic-workspace-id": optional string`

  Optional header to select the Workspace for this request. The value is a Workspace ID (for example, `wrkspc_011CZkZaBF1tNoB5wlCeusgy`).

  Only needed for credentials that can act on more than one Workspace. A credential that belongs to a specific Workspace may omit it; if sent, it must match that Workspace.

### Returns

- `BetaTunnel object`

  An MCP tunnel.

  - `type: "tunnel"`

  - `id: string`

    Unique identifier for the tunnel, prefixed with `tnl_`.

  - `archived_at: string or null`

    RFC 3339 datetime string indicating when the tunnel was archived. Null if it is not archived.

    format: date-time

  - `created_at: string`

    RFC 3339 datetime string indicating when the tunnel was created.

    format: date-time

  - `display_name: string or null`

    Human-readable name for the tunnel (1-255 characters). Null if unset or withheld.

  - `domain: string`

    Anthropic-assigned hostname for the tunnel. MCP server URLs whose host is a subdomain of this value are routed through the tunnel. Globally unique and never reused, even after the tunnel is archived.

### Example

```bash
curl https://api.anthropic.com/v1/tunnels/$TUNNEL_ID \
    -H 'anthropic-version: 2026-10-21' \
    -H 'anthropic-beta: mcp-tunnels-2026-06-22' \
    -H "Authorization: Bearer $ANTHROPIC_API_KEY"
```

#### Response (200)

```json
{
  "id": "id",
  "archived_at": "2019-12-27T18:11:19.117Z",
  "created_at": "2019-12-27T18:11:19.117Z",
  "display_name": "display_name",
  "domain": "domain",
  "type": "tunnel"
}
```

## List Tunnels

**GET** `/v1/tunnels`

The Tunnels API is in research preview. It requires the `anthropic-beta: mcp-tunnels-2026-06-22` header and may change without a deprecation period. It supersedes the Admin API endpoints at `/v1/organizations/tunnels`, which remain available during a migration window.

Lists tunnels. Results are ordered by creation time, newest first; archived tunnels are excluded unless include_archived is set.

### Query parameters

- `include_archived: optional boolean`

  Whether to include archived tunnels in the results. Defaults to false.

- `limit: optional number`

  Maximum number of tunnels to return per page. Defaults to 20, maximum 1000.

  format: int32, maximum: 1000

- `page: optional string`

  Opaque pagination cursor from a previous `list_tunnels` response.

### Headers

- `"anthropic-version": optional string`

  The version of the Claude API you want to use.

  Read more about versioning and our version history [here](https://platform.claude.com/docs/en/api/versioning?sdk=http).

- `"anthropic-beta": optional array of AnthropicBeta`

  This endpoint is in beta: requests must send `mcp-tunnels-2026-06-22` in this header.

  - `string`

  - `"computer-use-2024-10-22"`

  - `"computer-use-2025-01-24"`

  - `"output-128k-2025-02-19"`

  - `"mcp-client-2025-04-04"`

  - `"mcp-client-2025-11-20"`

  - `"dev-full-thinking-2025-05-14"`

  - `"interleaved-thinking-2025-05-14"`

  - `"code-execution-2025-05-22"`

  - `"context-1m-2025-08-07"`

  - `"context-management-2025-06-27"`

  - `"model-context-window-exceeded-2025-08-26"`

  - `"fast-mode-2026-02-01"`

  - `"output-300k-2026-03-24"`

  - `"user-profiles-2026-03-24"`

  - `"user-profiles-2026-08-18"`

  - `"user-profiles-2026-09-04"`

  - `"advisor-tool-2026-03-01"`

  - `"managed-agents-2026-04-01"`

  - `"dreaming-2026-04-21"`

  - `"thinking-token-count-2026-05-13"`

  - `"server-side-fallback-2026-06-01"`

  - `"server-side-fallback-2026-07-01"`

  - `"fallback-credit-2026-06-01"`

  - `"fallback-credit-2026-07-01"`

  - `"agent-memory-2026-07-22"`

  - `"mid-conversation-tool-changes-2026-07-01"`

  - `"compact-2026-01-12"`

  - `"computer-use-2025-11-24"`

  - `"mcp-tunnels-2026-06-22"`

  - `"structured-outputs-2025-11-13"`

  - `"task-budgets-2026-03-13"`

  - `"thinking-display-updates-2026-08-18"`

  - `"mid-conversation-output-config-2026-07-01"`

  - `"thinking-binding-controls-2026-08-01"`

  - `"mid-conversation-system-clear-at-2026-08-21"`

  - `"compact-2026-09-04"`

  - `"inline-tools-2026-09-15"`

  - `"mcp-client-2026-09-15"`

  - `"ce-plugins-2026-09-01"`

  - `"spend-limit-reads-2026-09-26"`

  - `"telemetry-destinations-2026-08-11"`

  - `"webhooks-2026-10-07"`

  - `"admin-user-sign-out-2026-10-08"`

  - `"message-threads-2026-08-12"`

  - `"analytics-usage-cost-2026-08-24"`

  - `"experimental-claude-tag-2026-10-21"`

  - `"admin-ip-allowlist-2026-10-22"`

  - `"ce-claude-code-managed-settings-2026-10-06"`

  - `"ce-connectors-2026-09-16"`

  - `"ce-project-tags-2026-10-09"`

  - `"efs-2026-10-01"`

  - `"google-managed-data-controls-2026-09-01"`

  - `"mcp-client-2026-11-21"`

  - `"platform-efs-attestation-2026-11-05"`

  - `"resumption-2026-10-08"`

  - `"thinking-display-titles-2026-12-01"`

  - `"user-profiles-billing-2026-10-01"`

- `"anthropic-workspace-id": optional string`

  Optional header to select the Workspace for this request. The value is a Workspace ID (for example, `wrkspc_011CZkZaBF1tNoB5wlCeusgy`).

  Only needed for credentials that can act on more than one Workspace. A credential that belongs to a specific Workspace may omit it; if sent, it must match that Workspace.

### Returns

- `data: array of BetaTunnel`

  List of tunnels, ordered by created_at descending.

  - `type: "tunnel"`

  - `id: string`

    Unique identifier for the tunnel, prefixed with `tnl_`.

  - `archived_at: string or null`

    RFC 3339 datetime string indicating when the tunnel was archived. Null if it is not archived.

    format: date-time

  - `created_at: string`

    RFC 3339 datetime string indicating when the tunnel was created.

    format: date-time

  - `display_name: string or null`

    Human-readable name for the tunnel (1-255 characters). Null if unset or withheld.

  - `domain: string`

    Anthropic-assigned hostname for the tunnel. MCP server URLs whose host is a subdomain of this value are routed through the tunnel. Globally unique and never reused, even after the tunnel is archived.

- `next_page: string or null`

  Pagination cursor for the next page, or null if no more results.

### Example

```bash
curl https://api.anthropic.com/v1/tunnels \
    -H 'anthropic-version: 2026-10-21' \
    -H 'anthropic-beta: mcp-tunnels-2026-06-22' \
    -H "Authorization: Bearer $ANTHROPIC_API_KEY"
```

#### Response (200)

```json
{
  "data": [
    {
      "id": "id",
      "archived_at": "2019-12-27T18:11:19.117Z",
      "created_at": "2019-12-27T18:11:19.117Z",
      "display_name": "display_name",
      "domain": "domain",
      "type": "tunnel"
    }
  ],
  "next_page": "next_page"
}
```

## Archive Tunnel

**POST** `/v1/tunnels/{tunnel_id}/archive`

The Tunnels API is in research preview. It requires the `anthropic-beta: mcp-tunnels-2026-06-22` header and may change without a deprecation period. It supersedes the Admin API endpoints at `/v1/organizations/tunnels`, which remain available during a migration window.

Archives a tunnel. Archival is irreversible: every non-archived certificate on the tunnel is archived in the same operation, the hostname is retired and never re-allocated, and the tunnel token is invalidated. Retrying against an already-archived tunnel changes nothing and returns the tunnel.

### Path parameters

- `tunnel_id: string`

  ID of the tunnel (`tnl_...`).

### Headers

- `"anthropic-version": optional string`

  The version of the Claude API you want to use.

  Read more about versioning and our version history [here](https://platform.claude.com/docs/en/api/versioning?sdk=http).

- `"anthropic-beta": optional array of AnthropicBeta`

  This endpoint is in beta: requests must send `mcp-tunnels-2026-06-22` in this header.

  - `string`

  - `"computer-use-2024-10-22"`

  - `"computer-use-2025-01-24"`

  - `"output-128k-2025-02-19"`

  - `"mcp-client-2025-04-04"`

  - `"mcp-client-2025-11-20"`

  - `"dev-full-thinking-2025-05-14"`

  - `"interleaved-thinking-2025-05-14"`

  - `"code-execution-2025-05-22"`

  - `"context-1m-2025-08-07"`

  - `"context-management-2025-06-27"`

  - `"model-context-window-exceeded-2025-08-26"`

  - `"fast-mode-2026-02-01"`

  - `"output-300k-2026-03-24"`

  - `"user-profiles-2026-03-24"`

  - `"user-profiles-2026-08-18"`

  - `"user-profiles-2026-09-04"`

  - `"advisor-tool-2026-03-01"`

  - `"managed-agents-2026-04-01"`

  - `"dreaming-2026-04-21"`

  - `"thinking-token-count-2026-05-13"`

  - `"server-side-fallback-2026-06-01"`

  - `"server-side-fallback-2026-07-01"`

  - `"fallback-credit-2026-06-01"`

  - `"fallback-credit-2026-07-01"`

  - `"agent-memory-2026-07-22"`

  - `"mid-conversation-tool-changes-2026-07-01"`

  - `"compact-2026-01-12"`

  - `"computer-use-2025-11-24"`

  - `"mcp-tunnels-2026-06-22"`

  - `"structured-outputs-2025-11-13"`

  - `"task-budgets-2026-03-13"`

  - `"thinking-display-updates-2026-08-18"`

  - `"mid-conversation-output-config-2026-07-01"`

  - `"thinking-binding-controls-2026-08-01"`

  - `"mid-conversation-system-clear-at-2026-08-21"`

  - `"compact-2026-09-04"`

  - `"inline-tools-2026-09-15"`

  - `"mcp-client-2026-09-15"`

  - `"ce-plugins-2026-09-01"`

  - `"spend-limit-reads-2026-09-26"`

  - `"telemetry-destinations-2026-08-11"`

  - `"webhooks-2026-10-07"`

  - `"admin-user-sign-out-2026-10-08"`

  - `"message-threads-2026-08-12"`

  - `"analytics-usage-cost-2026-08-24"`

  - `"experimental-claude-tag-2026-10-21"`

  - `"admin-ip-allowlist-2026-10-22"`

  - `"ce-claude-code-managed-settings-2026-10-06"`

  - `"ce-connectors-2026-09-16"`

  - `"ce-project-tags-2026-10-09"`

  - `"efs-2026-10-01"`

  - `"google-managed-data-controls-2026-09-01"`

  - `"mcp-client-2026-11-21"`

  - `"platform-efs-attestation-2026-11-05"`

  - `"resumption-2026-10-08"`

  - `"thinking-display-titles-2026-12-01"`

  - `"user-profiles-billing-2026-10-01"`

- `"anthropic-workspace-id": optional string`

  Optional header to select the Workspace for this request. The value is a Workspace ID (for example, `wrkspc_011CZkZaBF1tNoB5wlCeusgy`).

  Only needed for credentials that can act on more than one Workspace. A credential that belongs to a specific Workspace may omit it; if sent, it must match that Workspace.

### Returns

- `BetaTunnel object`

  An MCP tunnel.

  - `type: "tunnel"`

  - `id: string`

    Unique identifier for the tunnel, prefixed with `tnl_`.

  - `archived_at: string or null`

    RFC 3339 datetime string indicating when the tunnel was archived. Null if it is not archived.

    format: date-time

  - `created_at: string`

    RFC 3339 datetime string indicating when the tunnel was created.

    format: date-time

  - `display_name: string or null`

    Human-readable name for the tunnel (1-255 characters). Null if unset or withheld.

  - `domain: string`

    Anthropic-assigned hostname for the tunnel. MCP server URLs whose host is a subdomain of this value are routed through the tunnel. Globally unique and never reused, even after the tunnel is archived.

### Example

```bash
curl https://api.anthropic.com/v1/tunnels/$TUNNEL_ID/archive \
    -X POST \
    -H 'Content-Length: 0' \
    -H 'anthropic-version: 2026-10-21' \
    -H 'anthropic-beta: mcp-tunnels-2026-06-22' \
    -H "Authorization: Bearer $ANTHROPIC_API_KEY"
```

#### Response (200)

```json
{
  "id": "id",
  "archived_at": "2019-12-27T18:11:19.117Z",
  "created_at": "2019-12-27T18:11:19.117Z",
  "display_name": "display_name",
  "domain": "domain",
  "type": "tunnel"
}
```

## Reveal Tunnel Token

**POST** `/v1/tunnels/{tunnel_id}/reveal_token`

The Tunnels API is in research preview. It requires the `anthropic-beta: mcp-tunnels-2026-06-22` header and may change without a deprecation period. It supersedes the Admin API endpoints at `/v1/organizations/tunnels`, which remain available during a migration window.

Reveals a tunnel's connector token. The value is fetched live on each call; Anthropic does not store it. Repeated calls return the same value until the token is rotated. Exposed as POST so the token does not appear in intermediary access logs.

### Path parameters

- `tunnel_id: string`

  ID of the tunnel (`tnl_...`).

### Headers

- `"anthropic-version": optional string`

  The version of the Claude API you want to use.

  Read more about versioning and our version history [here](https://platform.claude.com/docs/en/api/versioning?sdk=http).

- `"anthropic-beta": optional array of AnthropicBeta`

  This endpoint is in beta: requests must send `mcp-tunnels-2026-06-22` in this header.

  - `string`

  - `"computer-use-2024-10-22"`

  - `"computer-use-2025-01-24"`

  - `"output-128k-2025-02-19"`

  - `"mcp-client-2025-04-04"`

  - `"mcp-client-2025-11-20"`

  - `"dev-full-thinking-2025-05-14"`

  - `"interleaved-thinking-2025-05-14"`

  - `"code-execution-2025-05-22"`

  - `"context-1m-2025-08-07"`

  - `"context-management-2025-06-27"`

  - `"model-context-window-exceeded-2025-08-26"`

  - `"fast-mode-2026-02-01"`

  - `"output-300k-2026-03-24"`

  - `"user-profiles-2026-03-24"`

  - `"user-profiles-2026-08-18"`

  - `"user-profiles-2026-09-04"`

  - `"advisor-tool-2026-03-01"`

  - `"managed-agents-2026-04-01"`

  - `"dreaming-2026-04-21"`

  - `"thinking-token-count-2026-05-13"`

  - `"server-side-fallback-2026-06-01"`

  - `"server-side-fallback-2026-07-01"`

  - `"fallback-credit-2026-06-01"`

  - `"fallback-credit-2026-07-01"`

  - `"agent-memory-2026-07-22"`

  - `"mid-conversation-tool-changes-2026-07-01"`

  - `"compact-2026-01-12"`

  - `"computer-use-2025-11-24"`

  - `"mcp-tunnels-2026-06-22"`

  - `"structured-outputs-2025-11-13"`

  - `"task-budgets-2026-03-13"`

  - `"thinking-display-updates-2026-08-18"`

  - `"mid-conversation-output-config-2026-07-01"`

  - `"thinking-binding-controls-2026-08-01"`

  - `"mid-conversation-system-clear-at-2026-08-21"`

  - `"compact-2026-09-04"`

  - `"inline-tools-2026-09-15"`

  - `"mcp-client-2026-09-15"`

  - `"ce-plugins-2026-09-01"`

  - `"spend-limit-reads-2026-09-26"`

  - `"telemetry-destinations-2026-08-11"`

  - `"webhooks-2026-10-07"`

  - `"admin-user-sign-out-2026-10-08"`

  - `"message-threads-2026-08-12"`

  - `"analytics-usage-cost-2026-08-24"`

  - `"experimental-claude-tag-2026-10-21"`

  - `"admin-ip-allowlist-2026-10-22"`

  - `"ce-claude-code-managed-settings-2026-10-06"`

  - `"ce-connectors-2026-09-16"`

  - `"ce-project-tags-2026-10-09"`

  - `"efs-2026-10-01"`

  - `"google-managed-data-controls-2026-09-01"`

  - `"mcp-client-2026-11-21"`

  - `"platform-efs-attestation-2026-11-05"`

  - `"resumption-2026-10-08"`

  - `"thinking-display-titles-2026-12-01"`

  - `"user-profiles-billing-2026-10-01"`

- `"anthropic-workspace-id": optional string`

  Optional header to select the Workspace for this request. The value is a Workspace ID (for example, `wrkspc_011CZkZaBF1tNoB5wlCeusgy`).

  Only needed for credentials that can act on more than one Workspace. A credential that belongs to a specific Workspace may omit it; if sent, it must match that Workspace.

### Returns

- `BetaTunnelToken object`

  A tunnel's connector token.

  - `type: "tunnel_token"`

  - `id: string`

    Stable identifier for the current token value. Changes when the token is rotated.

  - `tunnel_token: string`

    The connector token used to run the tunnel. Treat as a credential.

### Example

```bash
curl https://api.anthropic.com/v1/tunnels/$TUNNEL_ID/reveal_token \
    -X POST \
    -H 'Content-Length: 0' \
    -H 'anthropic-version: 2026-10-21' \
    -H 'anthropic-beta: mcp-tunnels-2026-06-22' \
    -H "Authorization: Bearer $ANTHROPIC_API_KEY"
```

#### Response (200)

```json
{
  "id": "id",
  "tunnel_token": "tunnel_token",
  "type": "tunnel_token"
}
```

## Rotate Tunnel Token

**POST** `/v1/tunnels/{tunnel_id}/rotate_token`

The Tunnels API is in research preview. It requires the `anthropic-beta: mcp-tunnels-2026-06-22` header and may change without a deprecation period. It supersedes the Admin API endpoints at `/v1/organizations/tunnels`, which remain available during a migration window.

Rotates a tunnel's connector token. Rotation invalidates the current token for new connections and returns a fresh value; established connections are not severed. A connector restarted after rotation must use the new value.

### Path parameters

- `tunnel_id: string`

  ID of the tunnel (`tnl_...`).

### Headers

- `"anthropic-version": optional string`

  The version of the Claude API you want to use.

  Read more about versioning and our version history [here](https://platform.claude.com/docs/en/api/versioning?sdk=http).

- `"anthropic-beta": optional array of AnthropicBeta`

  This endpoint is in beta: requests must send `mcp-tunnels-2026-06-22` in this header.

  - `string`

  - `"computer-use-2024-10-22"`

  - `"computer-use-2025-01-24"`

  - `"output-128k-2025-02-19"`

  - `"mcp-client-2025-04-04"`

  - `"mcp-client-2025-11-20"`

  - `"dev-full-thinking-2025-05-14"`

  - `"interleaved-thinking-2025-05-14"`

  - `"code-execution-2025-05-22"`

  - `"context-1m-2025-08-07"`

  - `"context-management-2025-06-27"`

  - `"model-context-window-exceeded-2025-08-26"`

  - `"fast-mode-2026-02-01"`

  - `"output-300k-2026-03-24"`

  - `"user-profiles-2026-03-24"`

  - `"user-profiles-2026-08-18"`

  - `"user-profiles-2026-09-04"`

  - `"advisor-tool-2026-03-01"`

  - `"managed-agents-2026-04-01"`

  - `"dreaming-2026-04-21"`

  - `"thinking-token-count-2026-05-13"`

  - `"server-side-fallback-2026-06-01"`

  - `"server-side-fallback-2026-07-01"`

  - `"fallback-credit-2026-06-01"`

  - `"fallback-credit-2026-07-01"`

  - `"agent-memory-2026-07-22"`

  - `"mid-conversation-tool-changes-2026-07-01"`

  - `"compact-2026-01-12"`

  - `"computer-use-2025-11-24"`

  - `"mcp-tunnels-2026-06-22"`

  - `"structured-outputs-2025-11-13"`

  - `"task-budgets-2026-03-13"`

  - `"thinking-display-updates-2026-08-18"`

  - `"mid-conversation-output-config-2026-07-01"`

  - `"thinking-binding-controls-2026-08-01"`

  - `"mid-conversation-system-clear-at-2026-08-21"`

  - `"compact-2026-09-04"`

  - `"inline-tools-2026-09-15"`

  - `"mcp-client-2026-09-15"`

  - `"ce-plugins-2026-09-01"`

  - `"spend-limit-reads-2026-09-26"`

  - `"telemetry-destinations-2026-08-11"`

  - `"webhooks-2026-10-07"`

  - `"admin-user-sign-out-2026-10-08"`

  - `"message-threads-2026-08-12"`

  - `"analytics-usage-cost-2026-08-24"`

  - `"experimental-claude-tag-2026-10-21"`

  - `"admin-ip-allowlist-2026-10-22"`

  - `"ce-claude-code-managed-settings-2026-10-06"`

  - `"ce-connectors-2026-09-16"`

  - `"ce-project-tags-2026-10-09"`

  - `"efs-2026-10-01"`

  - `"google-managed-data-controls-2026-09-01"`

  - `"mcp-client-2026-11-21"`

  - `"platform-efs-attestation-2026-11-05"`

  - `"resumption-2026-10-08"`

  - `"thinking-display-titles-2026-12-01"`

  - `"user-profiles-billing-2026-10-01"`

- `"anthropic-workspace-id": optional string`

  Optional header to select the Workspace for this request. The value is a Workspace ID (for example, `wrkspc_011CZkZaBF1tNoB5wlCeusgy`).

  Only needed for credentials that can act on more than one Workspace. A credential that belongs to a specific Workspace may omit it; if sent, it must match that Workspace.

### Body parameters

- `reason: optional string or null`

  Optional free-text reason for the rotation, recorded for audit.

  maxLength: 1024

### Returns

- `BetaTunnelToken object`

  A tunnel's connector token.

  - `type: "tunnel_token"`

  - `id: string`

    Stable identifier for the current token value. Changes when the token is rotated.

  - `tunnel_token: string`

    The connector token used to run the tunnel. Treat as a credential.

### Example

```bash
curl https://api.anthropic.com/v1/tunnels/$TUNNEL_ID/rotate_token \
    -H 'Content-Type: application/json' \
    -H 'anthropic-version: 2026-10-21' \
    -H 'anthropic-beta: mcp-tunnels-2026-06-22' \
    -H "Authorization: Bearer $ANTHROPIC_API_KEY" \
    -d '{}'
```

#### Response (200)

```json
{
  "id": "id",
  "tunnel_token": "tunnel_token",
  "type": "tunnel_token"
}
```

## Domain types

### Beta Tunnel

- `BetaTunnel object`

  An MCP tunnel.

  - `type: "tunnel"`

  - `id: string`

    Unique identifier for the tunnel, prefixed with `tnl_`.

  - `archived_at: string or null`

    RFC 3339 datetime string indicating when the tunnel was archived. Null if it is not archived.

    format: date-time

  - `created_at: string`

    RFC 3339 datetime string indicating when the tunnel was created.

    format: date-time

  - `display_name: string or null`

    Human-readable name for the tunnel (1-255 characters). Null if unset or withheld.

  - `domain: string`

    Anthropic-assigned hostname for the tunnel. MCP server URLs whose host is a subdomain of this value are routed through the tunnel. Globally unique and never reused, even after the tunnel is archived.

### Beta Tunnel Token

- `BetaTunnelToken object`

  A tunnel's connector token.

  - `type: "tunnel_token"`

  - `id: string`

    Stable identifier for the current token value. Changes when the token is rotated.

  - `tunnel_token: string`

    The connector token used to run the tunnel. Treat as a credential.

## Tunnels › Certificates

### Create Tunnel Certificate

**POST** `/v1/tunnels/{tunnel_id}/certificates`

The Tunnels API is in research preview. It requires the `anthropic-beta: mcp-tunnels-2026-06-22` header and may change without a deprecation period. It supersedes the Admin API endpoints at `/v1/organizations/tunnels`, which remain available during a migration window.

Registers a public CA certificate on a tunnel. Anthropic verifies the gateway's server certificate against this CA when it terminates the inner TLS session. A tunnel holds at most two non-archived certificates.

#### Path parameters

- `tunnel_id: string`

  ID of the tunnel (`tnl_...`).

#### Headers

- `"anthropic-version": optional string`

  The version of the Claude API you want to use.

  Read more about versioning and our version history [here](https://platform.claude.com/docs/en/api/versioning?sdk=http).

- `"anthropic-beta": optional array of AnthropicBeta`

  This endpoint is in beta: requests must send `mcp-tunnels-2026-06-22` in this header.

  - `string`

  - `"computer-use-2024-10-22"`

  - `"computer-use-2025-01-24"`

  - `"output-128k-2025-02-19"`

  - `"mcp-client-2025-04-04"`

  - `"mcp-client-2025-11-20"`

  - `"dev-full-thinking-2025-05-14"`

  - `"interleaved-thinking-2025-05-14"`

  - `"code-execution-2025-05-22"`

  - `"context-1m-2025-08-07"`

  - `"context-management-2025-06-27"`

  - `"model-context-window-exceeded-2025-08-26"`

  - `"fast-mode-2026-02-01"`

  - `"output-300k-2026-03-24"`

  - `"user-profiles-2026-03-24"`

  - `"user-profiles-2026-08-18"`

  - `"user-profiles-2026-09-04"`

  - `"advisor-tool-2026-03-01"`

  - `"managed-agents-2026-04-01"`

  - `"dreaming-2026-04-21"`

  - `"thinking-token-count-2026-05-13"`

  - `"server-side-fallback-2026-06-01"`

  - `"server-side-fallback-2026-07-01"`

  - `"fallback-credit-2026-06-01"`

  - `"fallback-credit-2026-07-01"`

  - `"agent-memory-2026-07-22"`

  - `"mid-conversation-tool-changes-2026-07-01"`

  - `"compact-2026-01-12"`

  - `"computer-use-2025-11-24"`

  - `"mcp-tunnels-2026-06-22"`

  - `"structured-outputs-2025-11-13"`

  - `"task-budgets-2026-03-13"`

  - `"thinking-display-updates-2026-08-18"`

  - `"mid-conversation-output-config-2026-07-01"`

  - `"thinking-binding-controls-2026-08-01"`

  - `"mid-conversation-system-clear-at-2026-08-21"`

  - `"compact-2026-09-04"`

  - `"inline-tools-2026-09-15"`

  - `"mcp-client-2026-09-15"`

  - `"ce-plugins-2026-09-01"`

  - `"spend-limit-reads-2026-09-26"`

  - `"telemetry-destinations-2026-08-11"`

  - `"webhooks-2026-10-07"`

  - `"admin-user-sign-out-2026-10-08"`

  - `"message-threads-2026-08-12"`

  - `"analytics-usage-cost-2026-08-24"`

  - `"experimental-claude-tag-2026-10-21"`

  - `"admin-ip-allowlist-2026-10-22"`

  - `"ce-claude-code-managed-settings-2026-10-06"`

  - `"ce-connectors-2026-09-16"`

  - `"ce-project-tags-2026-10-09"`

  - `"efs-2026-10-01"`

  - `"google-managed-data-controls-2026-09-01"`

  - `"mcp-client-2026-11-21"`

  - `"platform-efs-attestation-2026-11-05"`

  - `"resumption-2026-10-08"`

  - `"thinking-display-titles-2026-12-01"`

  - `"user-profiles-billing-2026-10-01"`

- `"anthropic-workspace-id": optional string`

  Optional header to select the Workspace for this request. The value is a Workspace ID (for example, `wrkspc_011CZkZaBF1tNoB5wlCeusgy`).

  Only needed for credentials that can act on more than one Workspace. A credential that belongs to a specific Workspace may omit it; if sent, it must match that Workspace.

#### Body parameters

- `ca_certificate_pem: string`

  PEM-encoded X.509 CA certificate. Must contain exactly one certificate and no private-key material. Maximum 8KB.

  maxLength: 8192

#### Returns

- `BetaTunnelCertificate object`

  A CA certificate attached to a tunnel.

  - `type: "tunnel_certificate"`

  - `id: string`

    Unique identifier for the certificate, prefixed with `tcrt_`.

  - `archived_at: string or null`

    RFC 3339 datetime string indicating when the certificate was archived. Null if it is still in the trusted set.

    format: date-time

  - `created_at: string`

    RFC 3339 datetime string indicating when the certificate was registered.

    format: date-time

  - `expires_at: string or null`

    RFC 3339 datetime string indicating when the certificate expires, or `null` if it does not expire.

    format: date-time

  - `fingerprint: string`

    Lowercase hex SHA-256 fingerprint of the certificate's DER encoding.

  - `tunnel_id: string`

    ID of the tunnel the certificate is registered against.

#### Example

```bash
curl https://api.anthropic.com/v1/tunnels/$TUNNEL_ID/certificates \
    -H 'Content-Type: application/json' \
    -H 'anthropic-version: 2026-10-21' \
    -H 'anthropic-beta: mcp-tunnels-2026-06-22' \
    -H "Authorization: Bearer $ANTHROPIC_API_KEY" \
    -d '{
          "ca_certificate_pem": "ca_certificate_pem"
        }'
```

##### Response (200)

```json
{
  "id": "id",
  "archived_at": "2019-12-27T18:11:19.117Z",
  "created_at": "2019-12-27T18:11:19.117Z",
  "expires_at": "2019-12-27T18:11:19.117Z",
  "fingerprint": "fingerprint",
  "tunnel_id": "tunnel_id",
  "type": "tunnel_certificate"
}
```

### Get Tunnel Certificate

**GET** `/v1/tunnels/{tunnel_id}/certificates/{certificate_id}`

The Tunnels API is in research preview. It requires the `anthropic-beta: mcp-tunnels-2026-06-22` header and may change without a deprecation period. It supersedes the Admin API endpoints at `/v1/organizations/tunnels`, which remain available during a migration window.

Fetches a tunnel certificate by ID.

#### Path parameters

- `tunnel_id: string`

  ID of the tunnel (`tnl_...`).

- `certificate_id: string`

  ID of the certificate (`tcrt_...`).

#### Headers

- `"anthropic-version": optional string`

  The version of the Claude API you want to use.

  Read more about versioning and our version history [here](https://platform.claude.com/docs/en/api/versioning?sdk=http).

- `"anthropic-beta": optional array of AnthropicBeta`

  This endpoint is in beta: requests must send `mcp-tunnels-2026-06-22` in this header.

  - `string`

  - `"computer-use-2024-10-22"`

  - `"computer-use-2025-01-24"`

  - `"output-128k-2025-02-19"`

  - `"mcp-client-2025-04-04"`

  - `"mcp-client-2025-11-20"`

  - `"dev-full-thinking-2025-05-14"`

  - `"interleaved-thinking-2025-05-14"`

  - `"code-execution-2025-05-22"`

  - `"context-1m-2025-08-07"`

  - `"context-management-2025-06-27"`

  - `"model-context-window-exceeded-2025-08-26"`

  - `"fast-mode-2026-02-01"`

  - `"output-300k-2026-03-24"`

  - `"user-profiles-2026-03-24"`

  - `"user-profiles-2026-08-18"`

  - `"user-profiles-2026-09-04"`

  - `"advisor-tool-2026-03-01"`

  - `"managed-agents-2026-04-01"`

  - `"dreaming-2026-04-21"`

  - `"thinking-token-count-2026-05-13"`

  - `"server-side-fallback-2026-06-01"`

  - `"server-side-fallback-2026-07-01"`

  - `"fallback-credit-2026-06-01"`

  - `"fallback-credit-2026-07-01"`

  - `"agent-memory-2026-07-22"`

  - `"mid-conversation-tool-changes-2026-07-01"`

  - `"compact-2026-01-12"`

  - `"computer-use-2025-11-24"`

  - `"mcp-tunnels-2026-06-22"`

  - `"structured-outputs-2025-11-13"`

  - `"task-budgets-2026-03-13"`

  - `"thinking-display-updates-2026-08-18"`

  - `"mid-conversation-output-config-2026-07-01"`

  - `"thinking-binding-controls-2026-08-01"`

  - `"mid-conversation-system-clear-at-2026-08-21"`

  - `"compact-2026-09-04"`

  - `"inline-tools-2026-09-15"`

  - `"mcp-client-2026-09-15"`

  - `"ce-plugins-2026-09-01"`

  - `"spend-limit-reads-2026-09-26"`

  - `"telemetry-destinations-2026-08-11"`

  - `"webhooks-2026-10-07"`

  - `"admin-user-sign-out-2026-10-08"`

  - `"message-threads-2026-08-12"`

  - `"analytics-usage-cost-2026-08-24"`

  - `"experimental-claude-tag-2026-10-21"`

  - `"admin-ip-allowlist-2026-10-22"`

  - `"ce-claude-code-managed-settings-2026-10-06"`

  - `"ce-connectors-2026-09-16"`

  - `"ce-project-tags-2026-10-09"`

  - `"efs-2026-10-01"`

  - `"google-managed-data-controls-2026-09-01"`

  - `"mcp-client-2026-11-21"`

  - `"platform-efs-attestation-2026-11-05"`

  - `"resumption-2026-10-08"`

  - `"thinking-display-titles-2026-12-01"`

  - `"user-profiles-billing-2026-10-01"`

- `"anthropic-workspace-id": optional string`

  Optional header to select the Workspace for this request. The value is a Workspace ID (for example, `wrkspc_011CZkZaBF1tNoB5wlCeusgy`).

  Only needed for credentials that can act on more than one Workspace. A credential that belongs to a specific Workspace may omit it; if sent, it must match that Workspace.

#### Returns

- `BetaTunnelCertificate object`

  A CA certificate attached to a tunnel.

  - `type: "tunnel_certificate"`

  - `id: string`

    Unique identifier for the certificate, prefixed with `tcrt_`.

  - `archived_at: string or null`

    RFC 3339 datetime string indicating when the certificate was archived. Null if it is still in the trusted set.

    format: date-time

  - `created_at: string`

    RFC 3339 datetime string indicating when the certificate was registered.

    format: date-time

  - `expires_at: string or null`

    RFC 3339 datetime string indicating when the certificate expires, or `null` if it does not expire.

    format: date-time

  - `fingerprint: string`

    Lowercase hex SHA-256 fingerprint of the certificate's DER encoding.

  - `tunnel_id: string`

    ID of the tunnel the certificate is registered against.

#### Example

```bash
curl https://api.anthropic.com/v1/tunnels/$TUNNEL_ID/certificates/$CERTIFICATE_ID \
    -H 'anthropic-version: 2026-10-21' \
    -H 'anthropic-beta: mcp-tunnels-2026-06-22' \
    -H "Authorization: Bearer $ANTHROPIC_API_KEY"
```

##### Response (200)

```json
{
  "id": "id",
  "archived_at": "2019-12-27T18:11:19.117Z",
  "created_at": "2019-12-27T18:11:19.117Z",
  "expires_at": "2019-12-27T18:11:19.117Z",
  "fingerprint": "fingerprint",
  "tunnel_id": "tunnel_id",
  "type": "tunnel_certificate"
}
```

### List Tunnel Certificates

**GET** `/v1/tunnels/{tunnel_id}/certificates`

The Tunnels API is in research preview. It requires the `anthropic-beta: mcp-tunnels-2026-06-22` header and may change without a deprecation period. It supersedes the Admin API endpoints at `/v1/organizations/tunnels`, which remain available during a migration window.

Lists the certificates registered on a tunnel. Archived certificates are excluded unless include_archived is set.

#### Path parameters

- `tunnel_id: string`

  ID of the tunnel (`tnl_...`).

#### Query parameters

- `include_archived: optional boolean`

  Whether to include archived certificates in the results. Defaults to false.

- `limit: optional number`

  Maximum number of certificates to return per page. Defaults to 20, maximum 1000.

  format: int32, maximum: 1000

- `page: optional string`

  Opaque pagination cursor from a previous `list_tunnel_certificates` response.

#### Headers

- `"anthropic-version": optional string`

  The version of the Claude API you want to use.

  Read more about versioning and our version history [here](https://platform.claude.com/docs/en/api/versioning?sdk=http).

- `"anthropic-beta": optional array of AnthropicBeta`

  This endpoint is in beta: requests must send `mcp-tunnels-2026-06-22` in this header.

  - `string`

  - `"computer-use-2024-10-22"`

  - `"computer-use-2025-01-24"`

  - `"output-128k-2025-02-19"`

  - `"mcp-client-2025-04-04"`

  - `"mcp-client-2025-11-20"`

  - `"dev-full-thinking-2025-05-14"`

  - `"interleaved-thinking-2025-05-14"`

  - `"code-execution-2025-05-22"`

  - `"context-1m-2025-08-07"`

  - `"context-management-2025-06-27"`

  - `"model-context-window-exceeded-2025-08-26"`

  - `"fast-mode-2026-02-01"`

  - `"output-300k-2026-03-24"`

  - `"user-profiles-2026-03-24"`

  - `"user-profiles-2026-08-18"`

  - `"user-profiles-2026-09-04"`

  - `"advisor-tool-2026-03-01"`

  - `"managed-agents-2026-04-01"`

  - `"dreaming-2026-04-21"`

  - `"thinking-token-count-2026-05-13"`

  - `"server-side-fallback-2026-06-01"`

  - `"server-side-fallback-2026-07-01"`

  - `"fallback-credit-2026-06-01"`

  - `"fallback-credit-2026-07-01"`

  - `"agent-memory-2026-07-22"`

  - `"mid-conversation-tool-changes-2026-07-01"`

  - `"compact-2026-01-12"`

  - `"computer-use-2025-11-24"`

  - `"mcp-tunnels-2026-06-22"`

  - `"structured-outputs-2025-11-13"`

  - `"task-budgets-2026-03-13"`

  - `"thinking-display-updates-2026-08-18"`

  - `"mid-conversation-output-config-2026-07-01"`

  - `"thinking-binding-controls-2026-08-01"`

  - `"mid-conversation-system-clear-at-2026-08-21"`

  - `"compact-2026-09-04"`

  - `"inline-tools-2026-09-15"`

  - `"mcp-client-2026-09-15"`

  - `"ce-plugins-2026-09-01"`

  - `"spend-limit-reads-2026-09-26"`

  - `"telemetry-destinations-2026-08-11"`

  - `"webhooks-2026-10-07"`

  - `"admin-user-sign-out-2026-10-08"`

  - `"message-threads-2026-08-12"`

  - `"analytics-usage-cost-2026-08-24"`

  - `"experimental-claude-tag-2026-10-21"`

  - `"admin-ip-allowlist-2026-10-22"`

  - `"ce-claude-code-managed-settings-2026-10-06"`

  - `"ce-connectors-2026-09-16"`

  - `"ce-project-tags-2026-10-09"`

  - `"efs-2026-10-01"`

  - `"google-managed-data-controls-2026-09-01"`

  - `"mcp-client-2026-11-21"`

  - `"platform-efs-attestation-2026-11-05"`

  - `"resumption-2026-10-08"`

  - `"thinking-display-titles-2026-12-01"`

  - `"user-profiles-billing-2026-10-01"`

- `"anthropic-workspace-id": optional string`

  Optional header to select the Workspace for this request. The value is a Workspace ID (for example, `wrkspc_011CZkZaBF1tNoB5wlCeusgy`).

  Only needed for credentials that can act on more than one Workspace. A credential that belongs to a specific Workspace may omit it; if sent, it must match that Workspace.

#### Returns

- `data: array of BetaTunnelCertificate`

  List of certificates, ordered by created_at descending.

  - `type: "tunnel_certificate"`

  - `id: string`

    Unique identifier for the certificate, prefixed with `tcrt_`.

  - `archived_at: string or null`

    RFC 3339 datetime string indicating when the certificate was archived. Null if it is still in the trusted set.

    format: date-time

  - `created_at: string`

    RFC 3339 datetime string indicating when the certificate was registered.

    format: date-time

  - `expires_at: string or null`

    RFC 3339 datetime string indicating when the certificate expires, or `null` if it does not expire.

    format: date-time

  - `fingerprint: string`

    Lowercase hex SHA-256 fingerprint of the certificate's DER encoding.

  - `tunnel_id: string`

    ID of the tunnel the certificate is registered against.

- `next_page: string or null`

  Pagination cursor for the next page, or null if no more results.

#### Example

```bash
curl https://api.anthropic.com/v1/tunnels/$TUNNEL_ID/certificates \
    -H 'anthropic-version: 2026-10-21' \
    -H 'anthropic-beta: mcp-tunnels-2026-06-22' \
    -H "Authorization: Bearer $ANTHROPIC_API_KEY"
```

##### Response (200)

```json
{
  "data": [
    {
      "id": "id",
      "archived_at": "2019-12-27T18:11:19.117Z",
      "created_at": "2019-12-27T18:11:19.117Z",
      "expires_at": "2019-12-27T18:11:19.117Z",
      "fingerprint": "fingerprint",
      "tunnel_id": "tunnel_id",
      "type": "tunnel_certificate"
    }
  ],
  "next_page": "next_page"
}
```

### Archive Tunnel Certificate

**POST** `/v1/tunnels/{tunnel_id}/certificates/{certificate_id}/archive`

The Tunnels API is in research preview. It requires the `anthropic-beta: mcp-tunnels-2026-06-22` header and may change without a deprecation period. It supersedes the Admin API endpoints at `/v1/organizations/tunnels`, which remain available during a migration window.

Archives a tunnel certificate, removing it from the set Anthropic trusts for the tunnel. The certificate record is retained. Archiving the last non-archived certificate is permitted; the tunnel rejects MCP traffic until a new certificate is added.

#### Path parameters

- `tunnel_id: string`

  ID of the tunnel (`tnl_...`).

- `certificate_id: string`

  ID of the certificate to archive (`tcrt_...`).

#### Headers

- `"anthropic-version": optional string`

  The version of the Claude API you want to use.

  Read more about versioning and our version history [here](https://platform.claude.com/docs/en/api/versioning?sdk=http).

- `"anthropic-beta": optional array of AnthropicBeta`

  This endpoint is in beta: requests must send `mcp-tunnels-2026-06-22` in this header.

  - `string`

  - `"computer-use-2024-10-22"`

  - `"computer-use-2025-01-24"`

  - `"output-128k-2025-02-19"`

  - `"mcp-client-2025-04-04"`

  - `"mcp-client-2025-11-20"`

  - `"dev-full-thinking-2025-05-14"`

  - `"interleaved-thinking-2025-05-14"`

  - `"code-execution-2025-05-22"`

  - `"context-1m-2025-08-07"`

  - `"context-management-2025-06-27"`

  - `"model-context-window-exceeded-2025-08-26"`

  - `"fast-mode-2026-02-01"`

  - `"output-300k-2026-03-24"`

  - `"user-profiles-2026-03-24"`

  - `"user-profiles-2026-08-18"`

  - `"user-profiles-2026-09-04"`

  - `"advisor-tool-2026-03-01"`

  - `"managed-agents-2026-04-01"`

  - `"dreaming-2026-04-21"`

  - `"thinking-token-count-2026-05-13"`

  - `"server-side-fallback-2026-06-01"`

  - `"server-side-fallback-2026-07-01"`

  - `"fallback-credit-2026-06-01"`

  - `"fallback-credit-2026-07-01"`

  - `"agent-memory-2026-07-22"`

  - `"mid-conversation-tool-changes-2026-07-01"`

  - `"compact-2026-01-12"`

  - `"computer-use-2025-11-24"`

  - `"mcp-tunnels-2026-06-22"`

  - `"structured-outputs-2025-11-13"`

  - `"task-budgets-2026-03-13"`

  - `"thinking-display-updates-2026-08-18"`

  - `"mid-conversation-output-config-2026-07-01"`

  - `"thinking-binding-controls-2026-08-01"`

  - `"mid-conversation-system-clear-at-2026-08-21"`

  - `"compact-2026-09-04"`

  - `"inline-tools-2026-09-15"`

  - `"mcp-client-2026-09-15"`

  - `"ce-plugins-2026-09-01"`

  - `"spend-limit-reads-2026-09-26"`

  - `"telemetry-destinations-2026-08-11"`

  - `"webhooks-2026-10-07"`

  - `"admin-user-sign-out-2026-10-08"`

  - `"message-threads-2026-08-12"`

  - `"analytics-usage-cost-2026-08-24"`

  - `"experimental-claude-tag-2026-10-21"`

  - `"admin-ip-allowlist-2026-10-22"`

  - `"ce-claude-code-managed-settings-2026-10-06"`

  - `"ce-connectors-2026-09-16"`

  - `"ce-project-tags-2026-10-09"`

  - `"efs-2026-10-01"`

  - `"google-managed-data-controls-2026-09-01"`

  - `"mcp-client-2026-11-21"`

  - `"platform-efs-attestation-2026-11-05"`

  - `"resumption-2026-10-08"`

  - `"thinking-display-titles-2026-12-01"`

  - `"user-profiles-billing-2026-10-01"`

- `"anthropic-workspace-id": optional string`

  Optional header to select the Workspace for this request. The value is a Workspace ID (for example, `wrkspc_011CZkZaBF1tNoB5wlCeusgy`).

  Only needed for credentials that can act on more than one Workspace. A credential that belongs to a specific Workspace may omit it; if sent, it must match that Workspace.

#### Returns

- `BetaTunnelCertificate object`

  A CA certificate attached to a tunnel.

  - `type: "tunnel_certificate"`

  - `id: string`

    Unique identifier for the certificate, prefixed with `tcrt_`.

  - `archived_at: string or null`

    RFC 3339 datetime string indicating when the certificate was archived. Null if it is still in the trusted set.

    format: date-time

  - `created_at: string`

    RFC 3339 datetime string indicating when the certificate was registered.

    format: date-time

  - `expires_at: string or null`

    RFC 3339 datetime string indicating when the certificate expires, or `null` if it does not expire.

    format: date-time

  - `fingerprint: string`

    Lowercase hex SHA-256 fingerprint of the certificate's DER encoding.

  - `tunnel_id: string`

    ID of the tunnel the certificate is registered against.

#### Example

```bash
curl https://api.anthropic.com/v1/tunnels/$TUNNEL_ID/certificates/$CERTIFICATE_ID/archive \
    -X POST \
    -H 'Content-Length: 0' \
    -H 'anthropic-version: 2026-10-21' \
    -H 'anthropic-beta: mcp-tunnels-2026-06-22' \
    -H "Authorization: Bearer $ANTHROPIC_API_KEY"
```

##### Response (200)

```json
{
  "id": "id",
  "archived_at": "2019-12-27T18:11:19.117Z",
  "created_at": "2019-12-27T18:11:19.117Z",
  "expires_at": "2019-12-27T18:11:19.117Z",
  "fingerprint": "fingerprint",
  "tunnel_id": "tunnel_id",
  "type": "tunnel_certificate"
}
```