---
title: Unpause Deployment
url: https://platform.claude.com/docs/en/api/beta/deployments/unpause
---

# Unpause Deployment

**POST** `/v1/deployments/{deployment_id}/unpause`

Unpause Deployment

## Path parameters

- `deployment_id: string`

  Unique identifier of the deployment to unpause.

## Headers

- `"anthropic-version": optional string`

  The version of the Claude API you want to use.

  Read more about versioning and our version history [here](https://platform.claude.com/docs/en/api/versioning?sdk=http).

- `"anthropic-beta": optional array of AnthropicBeta`

  This endpoint is in beta: requests must send `managed-agents-2026-04-01` in this header.

  - `string`

  - `"computer-use-2024-10-22"`

  - `"computer-use-2025-01-24"`

  - `"output-128k-2025-02-19"`

  - `"mcp-client-2025-04-04"`

  - `"mcp-client-2025-11-20"`

  - `"dev-full-thinking-2025-05-14"`

  - `"interleaved-thinking-2025-05-14"`

  - `"code-execution-2025-05-22"`

  - `"context-1m-2025-08-07"`

  - `"context-management-2025-06-27"`

  - `"model-context-window-exceeded-2025-08-26"`

  - `"fast-mode-2026-02-01"`

  - `"output-300k-2026-03-24"`

  - `"user-profiles-2026-03-24"`

  - `"user-profiles-2026-08-18"`

  - `"user-profiles-2026-09-04"`

  - `"advisor-tool-2026-03-01"`

  - `"managed-agents-2026-04-01"`

  - `"dreaming-2026-04-21"`

  - `"thinking-token-count-2026-05-13"`

  - `"server-side-fallback-2026-06-01"`

  - `"server-side-fallback-2026-07-01"`

  - `"fallback-credit-2026-06-01"`

  - `"fallback-credit-2026-07-01"`

  - `"agent-memory-2026-07-22"`

  - `"mid-conversation-tool-changes-2026-07-01"`

  - `"compact-2026-01-12"`

  - `"computer-use-2025-11-24"`

  - `"mcp-tunnels-2026-06-22"`

  - `"structured-outputs-2025-11-13"`

  - `"task-budgets-2026-03-13"`

  - `"thinking-display-updates-2026-08-18"`

  - `"mid-conversation-output-config-2026-07-01"`

  - `"thinking-binding-controls-2026-08-01"`

  - `"mid-conversation-system-clear-at-2026-08-21"`

  - `"compact-2026-09-04"`

  - `"inline-tools-2026-09-15"`

  - `"mcp-client-2026-09-15"`

  - `"ce-plugins-2026-09-01"`

  - `"spend-limit-reads-2026-09-26"`

  - `"telemetry-destinations-2026-08-11"`

  - `"webhooks-2026-10-07"`

  - `"admin-user-sign-out-2026-10-08"`

  - `"message-threads-2026-08-12"`

  - `"analytics-usage-cost-2026-08-24"`

  - `"experimental-claude-tag-2026-10-21"`

  - `"admin-ip-allowlist-2026-10-22"`

  - `"ce-claude-code-managed-settings-2026-10-06"`

  - `"ce-connectors-2026-09-16"`

  - `"ce-project-tags-2026-10-09"`

  - `"efs-2026-10-01"`

  - `"google-managed-data-controls-2026-09-01"`

  - `"mcp-client-2026-11-21"`

  - `"platform-efs-attestation-2026-11-05"`

  - `"resumption-2026-10-08"`

  - `"thinking-display-titles-2026-12-01"`

  - `"user-profiles-billing-2026-10-01"`

- `"anthropic-workspace-id": optional string`

  Optional header to select the Workspace for this request. The value is a Workspace ID (for example, `wrkspc_011CZkZaBF1tNoB5wlCeusgy`).

  Only needed for credentials that can act on more than one Workspace. A credential that belongs to a specific Workspace may omit it; if sent, it must match that Workspace.

## Returns

- `BetaManagedAgentsDeployment object`

  A deployment is a configured instance of an agent — it binds the agent to everything needed to run it autonomously: an environment, credentials, initial events, and an optional schedule.

  - `type: "deployment"`

  - `id: string`

    Unique identifier for this deployment.

  - `agent: BetaManagedAgentsAgentReference`

    Reference to the agent this deployment runs, resolved to a concrete version.

    - `type: "agent"`

    - `id: string`

    - `version: number`

      format: int32

  - `archived_at: string or null`

    Time the deployment was archived. Null if not archived.

    format: date-time

  - `async_tools: BetaManagedAgentsSessionAsyncTools`

    Whether the agent can keep working and respond to messages while its tool calls run. Applies to each session created from this deployment.

    - `BetaManagedAgentsSessionAsyncToolsEnabled object`

      The agent can keep working while its tool calls run.

      - `type: "enabled"`

    - `BetaManagedAgentsSessionAsyncToolsDisabled object`

      The agent waits for the results of its tool calls before resuming work.

      - `type: "disabled"`

  - `created_at: string`

    Time the deployment was created.

    format: date-time

  - `description: string or null`

    Description of what the deployment does.

  - `environment_id: string`

    ID of the `environment` where sessions run.

  - `initial_events: array of BetaManagedAgentsDeploymentInitialEvent`

    Events sent to each session immediately after creation.

    - `BetaManagedAgentsDeploymentUserMessageEvent object`

      A user message sent to the session.

      - `type: "user.message"`

      - `content: array of BetaManagedAgentsTextBlock or BetaManagedAgentsImageBlock or BetaManagedAgentsDocumentBlock or BetaManagedAgentsRedactedBlock`

        Array of content blocks for the user message.

        - `BetaManagedAgentsTextBlock object`

          Regular text content.

          - `type: "text"`

          - `text: string`

            The text content.

            minLength: 1

        - `BetaManagedAgentsImageBlock object`

          Image content specified directly as base64 data or as a reference via a URL.

          - `type: "image"`

          - `source: BetaManagedAgentsBase64ImageSource or BetaManagedAgentsURLImageSource or BetaManagedAgentsFileImageSource`

            The source of the image data.

            - `BetaManagedAgentsBase64ImageSource object`

              Base64-encoded image data.

              - `type: "base64"`

              - `data: string`

                Base64-encoded image data.

                minLength: 1

              - `media_type: string`

                MIME type of the image (e.g., "image/png", "image/jpeg", "image/gif", "image/webp").

                minLength: 1

            - `BetaManagedAgentsURLImageSource object`

              Image referenced by URL.

              - `type: "url"`

              - `url: string`

                URL of the image to fetch.

                minLength: 1

            - `BetaManagedAgentsFileImageSource object`

              Image referenced by file ID.

              - `type: "file"`

              - `file_id: string`

                ID of a previously uploaded file.

                minLength: 1

        - `BetaManagedAgentsDocumentBlock object`

          Document content, either specified directly as base64 data, as text, or as a reference via a URL.

          - `type: "document"`

          - `source: BetaManagedAgentsBase64DocumentSource or BetaManagedAgentsPlainTextDocumentSource or BetaManagedAgentsURLDocumentSource or BetaManagedAgentsFileDocumentSource`

            The source of the document data.

            - `BetaManagedAgentsBase64DocumentSource object`

              Base64-encoded document data.

              - `type: "base64"`

              - `data: string`

                Base64-encoded document data.

                minLength: 1

              - `media_type: string`

                MIME type of the document (e.g., "application/pdf").

                minLength: 1

            - `BetaManagedAgentsPlainTextDocumentSource object`

              Plain text document content.

              - `type: "text"`

              - `data: string`

                The plain text content.

                minLength: 1

              - `media_type: "text/plain"`

                MIME type of the text content. Must be "text/plain".

            - `BetaManagedAgentsURLDocumentSource object`

              Document referenced by URL.

              - `type: "url"`

              - `url: string`

                URL of the document to fetch.

                minLength: 1

            - `BetaManagedAgentsFileDocumentSource object`

              Document referenced by file ID.

              - `type: "file"`

              - `file_id: string`

                ID of a previously uploaded file.

                minLength: 1

          - `context: optional string or null`

            Additional context about the document for the model.

          - `title: optional string or null`

            The title of the document.

        - `BetaManagedAgentsRedactedBlock object`

          Placeholder for content withheld by Anthropic model policy.

          - `type: "redacted"`

    - `BetaManagedAgentsDeploymentUserDefineOutcomeEvent object`

      An outcome the agent should work toward. The agent begins work on receipt.

      - `type: "user.define_outcome"`

      - `description: string`

        What the agent should produce. This is the task specification.

      - `rubric: BetaManagedAgentsFileRubric or BetaManagedAgentsTextRubric`

        How to grade the outcome. Text or file reference.

        - `BetaManagedAgentsFileRubric object`

          Rubric referenced by a file uploaded via the Files API.

          - `type: "file"`

          - `file_id: string`

            ID of the rubric file.

        - `BetaManagedAgentsTextRubric object`

          Rubric content provided inline as text.

          - `type: "text"`

          - `content: string`

            Rubric content. Plain text or markdown — the grader treats it as freeform text.

      - `max_iterations: optional number or null`

        Eval→revision cycles before giving up. Default 3, max 20.

        format: int32

    - `BetaManagedAgentsDeploymentSystemMessageEvent object`

      Privileged context for the accompanying turn and all subsequent turns, appended to the session's system context as a `role: "system"` turn rather than replacing the top-level system prompt.

      - `type: "system.message"`

      - `content: array of BetaManagedAgentsSystemContentBlock`

        System content blocks to append. Text-only.

        - `type: "text"`

        - `text: string`

          The text content.

          minLength: 1

  - `metadata: map[string]`

    Arbitrary key-value metadata. Maximum 16 pairs.

  - `name: string`

    Human-readable name.

  - `paused_reason: BetaManagedAgentsDeploymentPausedReason or null`

    Why the deployment is `paused`. Non-null exactly when `status` is `paused`; null otherwise.

    - `BetaManagedAgentsManualDeploymentPausedReason object`

      The caller invoked the pause endpoint on the deployment.

      - `type: "manual"`

    - `BetaManagedAgentsErrorDeploymentPausedReason object`

      A scheduled fire recorded a failed run whose error auto-pauses the deployment.

      - `type: "error"`

      - `error: BetaManagedAgentsDeploymentPausedReasonErrorObject`

        The failed run's error.

        - `BetaManagedAgentsEnvironmentArchivedDeploymentPausedReasonErrorObject object`

          The deployment's environment was archived.

          - `type: "environment_archived_error"`

        - `BetaManagedAgentsAgentArchivedDeploymentPausedReasonErrorObject object`

          The deployment's agent was archived.

          - `type: "agent_archived_error"`

        - `BetaManagedAgentsEnvironmentNotFoundDeploymentPausedReasonErrorObject object`

          The deployment's environment no longer exists.

          - `type: "environment_not_found_error"`

        - `BetaManagedAgentsVaultNotFoundDeploymentPausedReasonErrorObject object`

          A vault referenced by the deployment no longer exists.

          - `type: "vault_not_found_error"`

        - `BetaManagedAgentsFileNotFoundDeploymentPausedReasonErrorObject object`

          A file resource referenced by the deployment no longer exists.

          - `type: "file_not_found_error"`

        - `BetaManagedAgentsSessionResourceNotFoundDeploymentPausedReasonErrorObject object`

          A referenced resource no longer exists and its kind was not reported.

          - `type: "session_resource_not_found_error"`

        - `BetaManagedAgentsWorkspaceArchivedDeploymentPausedReasonErrorObject object`

          The deployment's workspace was archived.

          - `type: "workspace_archived_error"`

        - `BetaManagedAgentsOrganizationDisabledDeploymentPausedReasonErrorObject object`

          The deployment's organization is disabled.

          - `type: "organization_disabled_error"`

        - `BetaManagedAgentsMemoryStoreArchivedDeploymentPausedReasonErrorObject object`

          A memory store referenced by the deployment is archived.

          - `type: "memory_store_archived_error"`

        - `BetaManagedAgentsSkillNotFoundDeploymentPausedReasonErrorObject object`

          A skill referenced by the deployment's agent no longer exists.

          - `type: "skill_not_found_error"`

        - `BetaManagedAgentsVaultArchivedDeploymentPausedReasonErrorObject object`

          A vault referenced by the deployment is archived.

          - `type: "vault_archived_error"`

        - `BetaManagedAgentsUnknownDeploymentPausedReasonErrorObject object`

          An unrecognized error auto-paused the deployment. A fallback variant; matches a run whose `error.type` is `unknown_error`.

          - `type: "unknown_error"`

        - `BetaManagedAgentsSelfHostedResourcesUnsupportedDeploymentPausedReasonErrorObject object`

          The deployment configures resources, but its environment is self-hosted and cannot mount them.

          - `type: "self_hosted_resources_unsupported_error"`

        - `BetaManagedAgentsMCPEgressBlockedDeploymentPausedReasonErrorObject object`

          An MCP server host used by the deployment's agent is blocked by the environment's network policy.

          - `type: "mcp_egress_blocked_error"`

  - `resources: array of BetaManagedAgentsSessionResourceConfig`

    Resources attached to sessions created from this deployment. Echoes the input minus write-only credentials.

    - `BetaManagedAgentsGitHubRepositoryResourceConfig object`

      A GitHub repository mounted into each session's container. The authorization token is write-only and never returned.

      - `type: "github_repository"`

      - `url: string`

        Github URL of the repository

      - `checkout: optional BetaManagedAgentsBranchCheckout or BetaManagedAgentsCommitCheckout or null`

        Branch or commit to check out. Defaults to the repository's default branch.

        - `BetaManagedAgentsBranchCheckout object`

          - `type: "branch"`

          - `name: string`

            Branch name to check out.

            minLength: 1, maxLength: 255

        - `BetaManagedAgentsCommitCheckout object`

          - `type: "commit"`

          - `sha: string`

            Full commit SHA to check out.

            minLength: 7, maxLength: 64, pattern: ^[0-9a-fA-F]+$

      - `mount_path: optional string or null`

        Mount path in the container. Defaults to `/workspace/<repo-name>`.

    - `BetaManagedAgentsFileResourceConfig object`

      A file mounted into each session's container.

      - `type: "file"`

      - `file_id: string`

        ID of a previously uploaded file.

      - `mount_path: optional string or null`

        Mount path in the container. Defaults to `/mnt/session/uploads/<file_id>`.

    - `BetaManagedAgentsMemoryStoreResourceConfig object`

      A memory store attached to each session created from this deployment.

      - `type: "memory_store"`

      - `memory_store_id: string`

        The memory store ID (memstore_...). Must belong to the caller's organization and workspace.

      - `access: optional "read_write" or "read_only" or null`

        Access mode for the mounted store. Defaults to `read_write`. `read_only` mounts the store as a read-only filesystem.

        - `"read_write"`

        - `"read_only"`

      - `instructions: optional string or null`

        Per-attachment guidance for the agent on how to use this store. Rendered into the memory section of the system prompt. Max 4096 chars.

  - `schedule: BetaManagedAgentsSchedule or null`

    Recurring cron schedule. Presence enables scheduled execution; null means manual-only. Includes computed timestamps (next fire times, last run) on the cron variant.

    - `type: "cron"`

    - `expression: string`

      5-field POSIX cron expression: minute hour day-of-month month day-of-week (e.g., "0 9 * * 1-5" for weekdays at 9am). Day-of-week is 0-7 where 0 and 7 both mean Sunday. Extended cron syntax - seconds or year fields, and the special characters L, W, #, and ? - is not supported, nor are predefined shortcuts (@daily).

      minLength: 1, maxLength: 256

    - `timezone: string`

      IANA timezone identifier (e.g., "America/Los_Angeles", "UTC").

      minLength: 1

    - `last_run_at: optional string or null`

      Time the most recent scheduled run actually started. Null until one completes; preserved after the deployment is archived. Manual runs do not update this.

      format: date-time

    - `upcoming_runs_at: optional array of string`

      Up to 5 timestamps of upcoming cron occurrences. Non-empty for active and paused deployments (reflects what the schedule would do if unpaused); empty once the deployment is archived (`archived_at` set). Each fire is offset by a small per-schedule jitter, so a run will actually start at or shortly after its listed time.

  - `status: BetaManagedAgentsDeploymentStatus`

    Computed status of the deployment: `active` or `paused`. Archived deployments report `active` with `archived_at` set.

    - `"active"`

      The deployment is active and can run sessions. Archived deployments also report this status; check `archived_at` to distinguish them.

    - `"paused"`

      The deployment is paused. Autonomous triggers are suppressed; manual runs are still permitted.

  - `updated_at: string`

    Time the deployment was last updated.

    format: date-time

  - `vault_ids: array of string`

    Vault IDs supplying stored credentials for sessions created from this deployment.

  - `budget: optional BetaManagedAgentsBudgetLimit or null`

    Spend ceiling stamped onto each session created from this deployment. Absent when no budget is set.

    - `type: "limit"`

    - `max_list_cost: BetaMonetaryAmount`

      Maximum list cost the session may accrue. List price is used regardless of any negotiated discount, so the cap fires at or before the actual charge.

      - `amount: string`

        Amount in minor units of the currency, as an integer decimal string with no leading zeros: "2500" is $25.00 and "50" is fifty cents. A string rather than a number so no float rounding is ever applied.

        maxLength: 19, pattern: ^(0|[1-9]\d*)$

      - `currency: BetaCurrency`

        Uppercase ISO-4217 currency code. `USD` is the only currency currently supported; the accepted set is closed and grows only when a new currency is priced.

## Example

```bash
curl https://api.anthropic.com/v1/deployments/$DEPLOYMENT_ID/unpause \
    -X POST \
    -H 'Content-Length: 0' \
    -H 'anthropic-version: 2026-10-21' \
    -H 'anthropic-beta: managed-agents-2026-04-01' \
    -H "Authorization: Bearer $ANTHROPIC_API_KEY"
```

### Response (200)

```json
{
  "id": "depl_011CZkZcDH3vPqd7xnEfwTai",
  "agent": {
    "id": "agent_011CZkYpogX7uDKUyvBTophP",
    "type": "agent",
    "version": 1
  },
  "archived_at": null,
  "async_tools": {
    "type": "disabled"
  },
  "created_at": "2026-03-15T10:00:00Z",
  "description": "Compiles yesterday's orders into a report every weekday morning.",
  "environment_id": "env_011CZkZ9X2dpNyB7HsEFoRfW",
  "initial_events": [
    {
      "content": [
        {
          "text": "Compile yesterday's orders into report.md.",
          "type": "text"
        }
      ],
      "type": "user.message"
    }
  ],
  "metadata": {},
  "name": "Daily order report",
  "paused_reason": null,
  "resources": [],
  "schedule": {
    "expression": "0 9 * * 1-5",
    "timezone": "America/Los_Angeles",
    "type": "cron",
    "last_run_at": "2026-03-16T16:00:09Z",
    "upcoming_runs_at": [
      "2026-03-17T16:00:00Z",
      "2026-03-18T16:00:00Z"
    ]
  },
  "status": "active",
  "type": "deployment",
  "updated_at": "2026-03-15T10:00:00Z",
  "vault_ids": [
    "vlt_011CZkZDLs7fYzm1hXNPeRjv"
  ],
  "budget": {
    "max_list_cost": {
      "amount": "2500",
      "currency": "USD"
    },
    "type": "limit"
  }
}
```

## Example (Claude Platform on AWS)

```bash
curl https://aws-external-anthropic.$AWS_REGION.api.aws/v1/deployments/$DEPLOYMENT_ID/unpause \
    -X POST \
    -H 'anthropic-version: 2026-10-21' \
    -H 'anthropic-beta: managed-agents-2026-04-01' \
    --aws-sigv4 "aws:amz:$AWS_REGION:aws-external-anthropic" \
    --user "$AWS_ACCESS_KEY_ID:$AWS_SECRET_ACCESS_KEY" \
    -H "x-amz-security-token: $AWS_SESSION_TOKEN" \
    -H "anthropic-workspace-id: $ANTHROPIC_AWS_WORKSPACE_ID"
```

## Example (Google Cloud, Anthropic managed)

```bash
curl https://claude.googleapis.com/v1/projects/$ANTHROPIC_GOOGLE_CLOUD_PROJECT/locations/global/workspaces/$ANTHROPIC_GOOGLE_CLOUD_WORKSPACE_ID/invoke/v1/deployments/$DEPLOYMENT_ID/unpause \
    -X POST \
    -H 'Content-Length: 0' \
    -H 'anthropic-version: 2026-10-21' \
    -H 'anthropic-beta: managed-agents-2026-04-01' \
    -H "Authorization: Bearer $(gcloud auth application-default print-access-token)"
```