---
title: Update a Credential
url: https://platform.claude.com/docs/en/api/beta/vaults/credentials/update
---

# Update a Credential

**POST** `/v1/vaults/{vault_id}/credentials/{credential_id}`

Update a Credential

## Path parameters

- `vault_id: string`

  Identifier of the vault containing the credential.

- `credential_id: string`

  Unique identifier of the credential to update.

## Headers

- `"anthropic-version": optional string`

  The version of the Claude API you want to use.

  Read more about versioning and our version history [here](https://platform.claude.com/docs/en/api/versioning?sdk=http).

- `"anthropic-beta": optional array of AnthropicBeta`

  This endpoint is in beta: requests must send `managed-agents-2026-04-01` in this header.

  - `string`

  - `"computer-use-2024-10-22"`

  - `"computer-use-2025-01-24"`

  - `"output-128k-2025-02-19"`

  - `"mcp-client-2025-04-04"`

  - `"mcp-client-2025-11-20"`

  - `"dev-full-thinking-2025-05-14"`

  - `"interleaved-thinking-2025-05-14"`

  - `"code-execution-2025-05-22"`

  - `"context-1m-2025-08-07"`

  - `"context-management-2025-06-27"`

  - `"model-context-window-exceeded-2025-08-26"`

  - `"fast-mode-2026-02-01"`

  - `"output-300k-2026-03-24"`

  - `"user-profiles-2026-03-24"`

  - `"user-profiles-2026-08-18"`

  - `"user-profiles-2026-09-04"`

  - `"advisor-tool-2026-03-01"`

  - `"managed-agents-2026-04-01"`

  - `"dreaming-2026-04-21"`

  - `"thinking-token-count-2026-05-13"`

  - `"server-side-fallback-2026-06-01"`

  - `"server-side-fallback-2026-07-01"`

  - `"fallback-credit-2026-06-01"`

  - `"fallback-credit-2026-07-01"`

  - `"agent-memory-2026-07-22"`

  - `"mid-conversation-tool-changes-2026-07-01"`

  - `"compact-2026-01-12"`

  - `"computer-use-2025-11-24"`

  - `"mcp-tunnels-2026-06-22"`

  - `"structured-outputs-2025-11-13"`

  - `"task-budgets-2026-03-13"`

  - `"thinking-display-updates-2026-08-18"`

  - `"mid-conversation-output-config-2026-07-01"`

  - `"thinking-binding-controls-2026-08-01"`

  - `"mid-conversation-system-clear-at-2026-08-21"`

  - `"compact-2026-09-04"`

  - `"inline-tools-2026-09-15"`

  - `"mcp-client-2026-09-15"`

  - `"ce-plugins-2026-09-01"`

  - `"spend-limit-reads-2026-09-26"`

  - `"telemetry-destinations-2026-08-11"`

  - `"webhooks-2026-10-07"`

  - `"admin-user-sign-out-2026-10-08"`

  - `"message-threads-2026-08-12"`

  - `"analytics-usage-cost-2026-08-24"`

  - `"experimental-claude-tag-2026-10-21"`

  - `"admin-ip-allowlist-2026-10-22"`

  - `"ce-claude-code-managed-settings-2026-10-06"`

  - `"ce-connectors-2026-09-16"`

  - `"ce-project-tags-2026-10-09"`

  - `"efs-2026-10-01"`

  - `"google-managed-data-controls-2026-09-01"`

  - `"mcp-client-2026-11-21"`

  - `"platform-efs-attestation-2026-11-05"`

  - `"resumption-2026-10-08"`

  - `"thinking-display-titles-2026-12-01"`

  - `"user-profiles-billing-2026-10-01"`

- `"anthropic-workspace-id": optional string`

  Optional header to select the Workspace for this request. The value is a Workspace ID (for example, `wrkspc_011CZkZaBF1tNoB5wlCeusgy`).

  Only needed for credentials that can act on more than one Workspace. A credential that belongs to a specific Workspace may omit it; if sent, it must match that Workspace.

## Body parameters

- `auth: optional BetaManagedAgentsMCPOAuthUpdateParams or BetaManagedAgentsStaticBearerUpdateParams or BetaManagedAgentsEnvironmentVariableUpdateParams`

  New authentication settings for the credential. The `type` must match the credential's current type, which can't be changed.

  - `BetaManagedAgentsMCPOAuthUpdateParams object`

    Parameters for updating an MCP OAuth credential. The `mcp_server_url` is immutable.

    - `type: "mcp_oauth"`

    - `access_token: optional string or null`

      The new OAuth access token to replace the stored one.

      minLength: 1, maxLength: 8192, pattern: ^[^\x00-\x1f\x7f]*$

    - `expires_at: optional string or null`

      When the credential's access token expires, in RFC 3339. Leave it out to keep the stored expiry.

      If you send a new `access_token`, send its `expires_at` too, or the new token keeps the old expiry.

      Must be in the future.

      format: date-time

    - `refresh: optional BetaManagedAgentsMCPOAuthRefreshUpdateParams or null`

      Updated refresh token configuration.

      - `refresh_token: optional string or null`

        The new OAuth refresh token to replace the stored one.

        minLength: 1, maxLength: 8192

      - `scope: optional string or null`

        The new OAuth scope for refresh requests. Send an empty string to clear the stored scope.

        maxLength: 8192

      - `token_endpoint_auth: optional BetaManagedAgentsTokenEndpointAuthBasicUpdateParam or BetaManagedAgentsTokenEndpointAuthPostUpdateParam`

        - `BetaManagedAgentsTokenEndpointAuthBasicUpdateParam object`

          Updated HTTP Basic authentication parameters for the token endpoint.

          - `type: "client_secret_basic"`

          - `client_secret: optional string or null`

            A new OAuth client secret to replace the stored one.

            The credential must already use `client_secret_basic` or `client_secret_post`. It keeps its current `token_endpoint_auth` type, even if the `type` sent with this secret is the other one.

            minLength: 1, maxLength: 512

        - `BetaManagedAgentsTokenEndpointAuthPostUpdateParam object`

          Updated POST body authentication parameters for the token endpoint.

          - `type: "client_secret_post"`

          - `client_secret: optional string or null`

            A new OAuth client secret to replace the stored one.

            The credential must already use `client_secret_basic` or `client_secret_post`. It keeps its current `token_endpoint_auth` type, even if the `type` sent with this secret is the other one.

            minLength: 1, maxLength: 512

  - `BetaManagedAgentsStaticBearerUpdateParams object`

    Parameters for updating a static bearer token credential. The `mcp_server_url` is immutable.

    - `type: "static_bearer"`

    - `token: optional string or null`

      The new static bearer token to replace the stored one.

      minLength: 1, maxLength: 8192, pattern: ^[^\x00-\x1f\x7f]*$

  - `BetaManagedAgentsEnvironmentVariableUpdateParams object`

    Parameters for updating an environment variable credential. `secret_name` is immutable.

    - `type: "environment_variable"`

    - `injection_location: optional BetaManagedAgentsInjectionLocationUpdateParams`

      Updated injection location.

      - `body: optional boolean`

        Substitute when the placeholder appears in the request body.

      - `header: optional boolean`

        Substitute when the placeholder appears in a request header value.

    - `networking: optional BetaManagedAgentsCredentialNetworkingParams or null`

      The new networking scope, which replaces the stored one as a whole.

      - `BetaManagedAgentsUnrestrictedCredentialNetworkingParams object`

        Substitute the secret on any host the session's Environment network policy permits egress to. The Environment's network policy is the only boundary on where the secret can reach.

        - `type: "unrestricted"`

      - `BetaManagedAgentsLimitedCredentialNetworkingParams object`

        Substitute the secret only on requests to the listed hosts.

        - `type: "limited"`

        - `allowed_hosts: array of string`

          The destination hosts of the outbound requests that the credential's secret is substituted into.

          Each entry is a bare hostname (`api.example.com`), an IPv4 address (`192.0.2.1`), or a `*.` wildcard (`*.example.com`). URLs, ports, paths, and IPv6 addresses aren't accepted. The list can have up to 16 entries.

    - `secret_value: optional string or null`

      The new secret value to replace the stored one.

      minLength: 1, maxLength: 4096, pattern: ^[^\x00-\x1f\x7f]*$

- `display_name: optional string or null`

  Updated human-readable name for the credential. 1-255 characters.

  minLength: 1, maxLength: 255

- `metadata: optional map[string] or null`

  Metadata patch. Set a key to a string to upsert it, or to null to delete it. Omitted keys are preserved.

## Returns

- `BetaManagedAgentsCredential object`

  A credential stored in a vault. Sensitive fields are never returned in responses.

  - `type: "vault_credential"`

  - `id: string`

    The unique ID of the credential (`vcrd_...`).

  - `archived_at: string or null`

    When the credential was archived. Null if not archived.

    format: date-time

  - `auth: BetaManagedAgentsMCPOAuthAuthResponse or BetaManagedAgentsStaticBearerAuthResponse or BetaManagedAgentsEnvironmentVariableAuthResponse`

    Authentication configuration for this credential.

    - `BetaManagedAgentsMCPOAuthAuthResponse object`

      OAuth credential details for an MCP server.

      - `type: "mcp_oauth"`

      - `mcp_server_url: string`

        URL of the MCP server this credential authenticates against.

      - `expires_at: optional string or null`

        When the credential's access token expires, in RFC 3339. Absent if the expiry isn't known.

        format: date-time

      - `refresh: optional BetaManagedAgentsMCPOAuthRefreshResponse or null`

        Refresh token configuration, if the credential supports token refresh.

        - `client_id: string`

          The OAuth client ID used when refreshing the access token.

        - `token_endpoint: string`

          Token endpoint URL used to refresh the access token.

        - `token_endpoint_auth: BetaManagedAgentsTokenEndpointAuthNoneResponse or BetaManagedAgentsTokenEndpointAuthBasicResponse or BetaManagedAgentsTokenEndpointAuthPostResponse`

          - `BetaManagedAgentsTokenEndpointAuthNoneResponse object`

            Token endpoint requires no client authentication.

            - `type: "none"`

          - `BetaManagedAgentsTokenEndpointAuthBasicResponse object`

            Token endpoint uses HTTP Basic authentication with client credentials.

            - `type: "client_secret_basic"`

          - `BetaManagedAgentsTokenEndpointAuthPostResponse object`

            Token endpoint uses POST body authentication with client credentials.

            - `type: "client_secret_post"`

        - `resource: optional string or null`

          OAuth resource indicator.

        - `scope: optional string or null`

          OAuth scope for the refresh request.

    - `BetaManagedAgentsStaticBearerAuthResponse object`

      Static bearer token credential details for an MCP server.

      - `type: "static_bearer"`

      - `mcp_server_url: string`

        URL of the MCP server this credential authenticates against.

    - `BetaManagedAgentsEnvironmentVariableAuthResponse object`

      Environment variable credential details. The secret value is never returned.

      - `type: "environment_variable"`

      - `injection_location: BetaManagedAgentsInjectionLocationResponse`

        Where in the outbound request the secret value is substituted.

        - `body: boolean`

          Whether the placeholder is substituted in the request body.

        - `header: boolean`

          Whether the placeholder is substituted in request header values.

      - `networking: BetaManagedAgentsUnrestrictedCredentialNetworkingResponse or BetaManagedAgentsLimitedCredentialNetworkingResponse`

        Outbound hosts the secret value is substituted on.

        - `BetaManagedAgentsUnrestrictedCredentialNetworkingResponse object`

          The secret is substituted on any host the session's Environment network policy permits egress to.

          - `type: "unrestricted"`

        - `BetaManagedAgentsLimitedCredentialNetworkingResponse object`

          The secret is substituted only on requests to the listed hosts.

          - `type: "limited"`

          - `allowed_hosts: array of string`

            The destination hosts of the outbound requests that the credential's secret is substituted into.

            An entry matches the request host exactly. An entry such as `*.example.com` matches any subdomain of `example.com` but not `example.com` itself.

      - `secret_name: string`

        Name of the environment variable.

  - `created_at: string`

    A timestamp in RFC 3339 format

    format: date-time

  - `metadata: map[string]`

    Arbitrary key-value metadata attached to the credential.

  - `updated_at: string`

    A timestamp in RFC 3339 format

    format: date-time

  - `vault_id: string`

    Identifier of the vault this credential belongs to.

  - `display_name: optional string or null`

    Human-readable name for the credential.

## Example

```bash
curl https://api.anthropic.com/v1/vaults/$VAULT_ID/credentials/$CREDENTIAL_ID \
    -H 'Content-Type: application/json' \
    -H 'anthropic-version: 2026-10-21' \
    -H 'anthropic-beta: managed-agents-2026-04-01' \
    -H "Authorization: Bearer $ANTHROPIC_API_KEY" \
    -d '{
          "display_name": "Example credential",
          "metadata": {
            "environment": "production"
          }
        }'
```

### Response (200)

```json
{
  "id": "vcrd_011CZkZEMt8gZan2iYPQfSkw",
  "archived_at": null,
  "auth": {
    "mcp_server_url": "https://example-server.modelcontextprotocol.io/sse",
    "type": "static_bearer"
  },
  "created_at": "2026-03-15T10:00:00Z",
  "metadata": {
    "environment": "production"
  },
  "type": "vault_credential",
  "updated_at": "2026-03-15T10:00:00Z",
  "vault_id": "vlt_011CZkZDLs7fYzm1hXNPeRjv",
  "display_name": "Example credential"
}
```

## Example (Claude Platform on AWS)

```bash
curl https://aws-external-anthropic.$AWS_REGION.api.aws/v1/vaults/$VAULT_ID/credentials/$CREDENTIAL_ID \
    -H 'Content-Type: application/json' \
    -H 'anthropic-version: 2026-10-21' \
    -H 'anthropic-beta: managed-agents-2026-04-01' \
    --aws-sigv4 "aws:amz:$AWS_REGION:aws-external-anthropic" \
    --user "$AWS_ACCESS_KEY_ID:$AWS_SECRET_ACCESS_KEY" \
    -H "x-amz-security-token: $AWS_SESSION_TOKEN" \
    -H "anthropic-workspace-id: $ANTHROPIC_AWS_WORKSPACE_ID" \
    -d '{
          "display_name": "Example credential",
          "metadata": {
            "environment": "production"
          }
        }'
```

## Example (Google Cloud, Anthropic managed)

```bash
curl https://claude.googleapis.com/v1/projects/$ANTHROPIC_GOOGLE_CLOUD_PROJECT/locations/global/workspaces/$ANTHROPIC_GOOGLE_CLOUD_WORKSPACE_ID/invoke/v1/vaults/$VAULT_ID/credentials/$CREDENTIAL_ID \
    -H 'Content-Type: application/json' \
    -H 'anthropic-version: 2026-10-21' \
    -H 'anthropic-beta: managed-agents-2026-04-01' \
    -H "Authorization: Bearer $(gcloud auth application-default print-access-token)" \
    -d '{
          "display_name": "Example credential",
          "metadata": {
            "environment": "production"
          }
        }'
```