---
title: Update a Memory (Amazon Bedrock)
url: https://platform.claude.com/docs/en/api/beta/bedrock/memory_stores/memories/update
---

# Update a Memory (Amazon Bedrock)

**POST** `/anthropic/v1/memory_stores/{memory_store_id}/memories/{memory_id}`

Update a Memory

## Path parameters

- `memory_store_id: string`

  The ID of the memory store that holds the memory (`memstore_...`).

- `memory_id: string`

  The ID of the memory to update (`mem_...`).

## Query parameters

- `view: optional BetaManagedAgentsMemoryView`

  Whether a `memory` or `memory_version` in the response includes its `content`. Defaults to `full` on retrieve operations and to `basic` on list, create, and update operations.

  With `full`, list operations return at most 20 items per page.

  - `"basic"`

    Return the object with `content` set to `null`. The `content_size_bytes` and `content_sha256` fields remain populated, so sync clients can diff without fetching content.

  - `"full"`

    Return the object with `content` populated. On list endpoints, `view=full` caps `limit` at 20.

## Headers

- `"anthropic-version": optional string`

  The version of the Claude API you want to use.

  Read more about versioning and our version history [here](https://platform.claude.com/docs/en/api/versioning?sdk=http).

- `"anthropic-beta": optional array of AnthropicBeta`

  This endpoint is in beta: requests must send `managed-agents-2026-04-01` in this header.

  - `string`

  - `"computer-use-2024-10-22"`

  - `"computer-use-2025-01-24"`

  - `"output-128k-2025-02-19"`

  - `"mcp-client-2025-04-04"`

  - `"mcp-client-2025-11-20"`

  - `"dev-full-thinking-2025-05-14"`

  - `"interleaved-thinking-2025-05-14"`

  - `"code-execution-2025-05-22"`

  - `"context-1m-2025-08-07"`

  - `"context-management-2025-06-27"`

  - `"model-context-window-exceeded-2025-08-26"`

  - `"fast-mode-2026-02-01"`

  - `"output-300k-2026-03-24"`

  - `"user-profiles-2026-03-24"`

  - `"user-profiles-2026-08-18"`

  - `"user-profiles-2026-09-04"`

  - `"advisor-tool-2026-03-01"`

  - `"managed-agents-2026-04-01"`

  - `"dreaming-2026-04-21"`

  - `"thinking-token-count-2026-05-13"`

  - `"server-side-fallback-2026-06-01"`

  - `"server-side-fallback-2026-07-01"`

  - `"fallback-credit-2026-06-01"`

  - `"fallback-credit-2026-07-01"`

  - `"agent-memory-2026-07-22"`

  - `"mid-conversation-tool-changes-2026-07-01"`

  - `"compact-2026-01-12"`

  - `"computer-use-2025-11-24"`

  - `"mcp-tunnels-2026-06-22"`

  - `"structured-outputs-2025-11-13"`

  - `"task-budgets-2026-03-13"`

  - `"thinking-display-updates-2026-08-18"`

  - `"mid-conversation-output-config-2026-07-01"`

  - `"thinking-binding-controls-2026-08-01"`

  - `"mid-conversation-system-clear-at-2026-08-21"`

  - `"compact-2026-09-04"`

  - `"inline-tools-2026-09-15"`

  - `"mcp-client-2026-09-15"`

  - `"ce-plugins-2026-09-01"`

  - `"spend-limit-reads-2026-09-26"`

  - `"telemetry-destinations-2026-08-11"`

  - `"webhooks-2026-10-07"`

  - `"admin-user-sign-out-2026-10-08"`

  - `"message-threads-2026-08-12"`

  - `"analytics-usage-cost-2026-08-24"`

  - `"experimental-claude-tag-2026-10-21"`

  - `"admin-ip-allowlist-2026-10-22"`

  - `"ce-claude-code-managed-settings-2026-10-06"`

  - `"ce-connectors-2026-09-16"`

  - `"ce-project-tags-2026-10-09"`

  - `"efs-2026-10-01"`

  - `"google-managed-data-controls-2026-09-01"`

  - `"mcp-client-2026-11-21"`

  - `"platform-efs-attestation-2026-11-05"`

  - `"resumption-2026-10-08"`

  - `"thinking-display-titles-2026-12-01"`

  - `"user-profiles-billing-2026-10-01"`

## Body parameters

- `content: optional string or null`

  New UTF-8 text content for the memory. Maximum 100 kB (102,400 bytes). Omit to leave the content unchanged (e.g., for a rename-only update).

- `path: optional string or null`

  The new path of the memory, which renames it. Omit it to keep the current path.

  The memory keeps its `id`. A path starts with `/` and has 1 to 20 segments. A segment can't be empty and can't be `.` or `..`. A path can't contain control characters, format characters, or the line and paragraph separators U+2028 and U+2029. It must be in Unicode Normalization Form C and at most 1,024 bytes long. Paths are case-sensitive.

  minLength: 2, maxLength: 1024, pattern: ^(/[^/ ]+)+$

- `precondition: optional BetaManagedAgentsPrecondition`

  The condition that the memory must meet for the update to apply. Omit it to update unconditionally.

  If the condition fails, the request fails with HTTP status 409.

  - `type: "content_sha256"`

  - `content_sha256: optional string`

    Expected `content_sha256` of the stored memory (64 lowercase hexadecimal characters). Typically the `content_sha256` returned by a prior read or list call. Because the server applies no content normalization, clients can also compute this locally as the SHA-256 of the UTF-8 content bytes.

    pattern: ^[a-f0-9]{64}$

## Returns

- `BetaManagedAgentsMemory object`

  A text document at a path inside a memory store.

  `content` is `null` when the response uses `view=basic`. `content_size_bytes` and `content_sha256` are always set, so you can detect changes without fetching the content. To retrieve, update, or delete a memory, pass its ID, which stays the same when its path changes.

  See the [memory guide](https://platform.claude.com/docs/en/managed-agents/memory?sdk=http#view-and-edit-memories) to learn more about working with memories.

  - `type: "memory"`

  - `id: string`

    The unique ID of the memory (`mem_...`). It stays the same when the memory's path changes.

    To retrieve, update, or delete the memory, pass this ID.

  - `content_sha256: string`

    Lowercase hex SHA-256 digest of the UTF-8 `content` bytes (64 characters). The server applies no normalization, so clients can compute the same hash locally for staleness checks and as the value for a `content_sha256` precondition on update. Always populated, regardless of `view`.

  - `content_size_bytes: number`

    The size of the memory's `content` in UTF-8 bytes. It is set regardless of `view`.

    format: int32

  - `created_at: string`

    When this memory was created, in RFC 3339 format.

    format: date-time

  - `memory_store_id: string`

    ID of the memory store this memory belongs to (a `memstore_...` value).

  - `memory_version_id: string`

    The ID of the memory version that holds the memory's current content (`memver_...`).

    Memory versions don't have a flag that marks the latest one. Compare their IDs with this field instead.

    See the [memory guide](https://platform.claude.com/docs/en/managed-agents/memory?sdk=http#audit-memory-changes) to learn more about memory versions.

  - `path: string`

    Hierarchical path of the memory within the store, e.g. `/projects/foo/notes.md`. Always starts with `/`. Paths are case-sensitive and unique within a store. Maximum 1,024 bytes.

  - `updated_at: string`

    When the memory was last changed, in RFC 3339.

    To find out who made the change, look at `created_by` on the memory version that `memory_version_id` references.

    format: date-time

  - `content: optional string or null`

    The memory's UTF-8 text content, or `null` when the response uses `view=basic`.

    The maximum size is 100 kB (102,400 bytes).

## Example

```bash
curl https://bedrock.$AWS_REGION.amazonaws.com/anthropic/v1/memory_stores/$MEMORY_STORE_ID/memories/$MEMORY_ID \
    -H 'Content-Type: application/json' \
    -H 'anthropic-version: 2026-10-21' \
    -H 'anthropic-beta: managed-agents-2026-04-01' \
    --aws-sigv4 "aws:amz:$AWS_REGION:bedrock" \
    --user "$AWS_ACCESS_KEY_ID:$AWS_SECRET_ACCESS_KEY" \
    -H "x-amz-security-token: $AWS_SESSION_TOKEN" \
    -d '{}'
```

### Response (200)

```json
{
  "id": "id",
  "content_sha256": "content_sha256",
  "content_size_bytes": 0,
  "created_at": "2019-12-27T18:11:19.117Z",
  "memory_store_id": "memory_store_id",
  "memory_version_id": "memory_version_id",
  "path": "path",
  "type": "memory",
  "updated_at": "2019-12-27T18:11:19.117Z",
  "content": "content"
}
```