---
title: Update a Memory
url: https://platform.claude.com/docs/en/api/beta/memory_stores/memories/update
---

# Update a Memory

See the [Amazon Bedrock version](/docs/en/api/http/beta/bedrock/memory_stores/memories/update.md) of this page.

**POST** `/v1/memory_stores/{memory_store_id}/memories/{memory_id}`

Update a Memory

## Path parameters

- `memory_store_id: string`

  The ID of the memory store that holds the memory (`memstore_...`).

- `memory_id: string`

  The ID of the memory to update (`mem_...`).

## Query parameters

- `view: optional BetaManagedAgentsMemoryView`

  Whether a `memory` or `memory_version` in the response includes its `content`. Defaults to `full` on retrieve operations and to `basic` on list, create, and update operations.

  With `full`, list operations return at most 20 items per page.

  - `"basic"`

    Return the object with `content` set to `null`. The `content_size_bytes` and `content_sha256` fields remain populated, so sync clients can diff without fetching content.

  - `"full"`

    Return the object with `content` populated. On list endpoints, `view=full` caps `limit` at 20.

## Headers

- `"anthropic-version": optional string`

  The version of the Claude API you want to use.

  Read more about versioning and our version history [here](https://platform.claude.com/docs/en/api/versioning?sdk=http).

- `"anthropic-beta": optional array of AnthropicBeta`

  This endpoint is in beta: requests must send `agent-memory-2026-07-22` or `managed-agents-2026-04-01` in this header.

  - `string`

  - `"computer-use-2024-10-22"`

  - `"computer-use-2025-01-24"`

  - `"output-128k-2025-02-19"`

  - `"mcp-client-2025-04-04"`

  - `"mcp-client-2025-11-20"`

  - `"dev-full-thinking-2025-05-14"`

  - `"interleaved-thinking-2025-05-14"`

  - `"code-execution-2025-05-22"`

  - `"context-1m-2025-08-07"`

  - `"context-management-2025-06-27"`

  - `"model-context-window-exceeded-2025-08-26"`

  - `"fast-mode-2026-02-01"`

  - `"output-300k-2026-03-24"`

  - `"user-profiles-2026-03-24"`

  - `"user-profiles-2026-08-18"`

  - `"user-profiles-2026-09-04"`

  - `"advisor-tool-2026-03-01"`

  - `"managed-agents-2026-04-01"`

  - `"dreaming-2026-04-21"`

  - `"thinking-token-count-2026-05-13"`

  - `"server-side-fallback-2026-06-01"`

  - `"server-side-fallback-2026-07-01"`

  - `"fallback-credit-2026-06-01"`

  - `"fallback-credit-2026-07-01"`

  - `"agent-memory-2026-07-22"`

  - `"mid-conversation-tool-changes-2026-07-01"`

  - `"compact-2026-01-12"`

  - `"computer-use-2025-11-24"`

  - `"mcp-tunnels-2026-06-22"`

  - `"structured-outputs-2025-11-13"`

  - `"task-budgets-2026-03-13"`

  - `"thinking-display-updates-2026-08-18"`

  - `"mid-conversation-output-config-2026-07-01"`

  - `"thinking-binding-controls-2026-08-01"`

  - `"mid-conversation-system-clear-at-2026-08-21"`

  - `"compact-2026-09-04"`

  - `"inline-tools-2026-09-15"`

  - `"mcp-client-2026-09-15"`

  - `"ce-plugins-2026-09-01"`

  - `"spend-limit-reads-2026-09-26"`

  - `"telemetry-destinations-2026-08-11"`

  - `"webhooks-2026-10-07"`

  - `"admin-user-sign-out-2026-10-08"`

  - `"message-threads-2026-08-12"`

  - `"analytics-usage-cost-2026-08-24"`

  - `"experimental-claude-tag-2026-10-21"`

  - `"admin-ip-allowlist-2026-10-22"`

  - `"ce-claude-code-managed-settings-2026-10-06"`

  - `"ce-connectors-2026-09-16"`

  - `"ce-project-tags-2026-10-09"`

  - `"efs-2026-10-01"`

  - `"google-managed-data-controls-2026-09-01"`

  - `"mcp-client-2026-11-21"`

  - `"platform-efs-attestation-2026-11-05"`

  - `"resumption-2026-10-08"`

  - `"thinking-display-titles-2026-12-01"`

  - `"user-profiles-billing-2026-10-01"`

- `"anthropic-workspace-id": optional string`

  Optional header to select the Workspace for this request. The value is a Workspace ID (for example, `wrkspc_011CZkZaBF1tNoB5wlCeusgy`).

  Only needed for credentials that can act on more than one Workspace. A credential that belongs to a specific Workspace may omit it; if sent, it must match that Workspace.

## Body parameters

- `content: optional string or null`

  New UTF-8 text content for the memory. Maximum 100 kB (102,400 bytes). Omit to leave the content unchanged (e.g., for a rename-only update).

- `path: optional string or null`

  The new path of the memory, which renames it. Omit it to keep the current path.

  The memory keeps its `id`. A path starts with `/` and has 1 to 20 segments. A segment can't be empty and can't be `.` or `..`. A path can't contain control characters, format characters, or the line and paragraph separators U+2028 and U+2029. It must be in Unicode Normalization Form C and at most 1,024 bytes long. Paths are case-sensitive.

  minLength: 2, maxLength: 1024, pattern: ^(/[^/ ]+)+$

- `precondition: optional BetaManagedAgentsPrecondition`

  The condition that the memory must meet for the update to apply. Omit it to update unconditionally.

  If the condition fails, the request fails with HTTP status 409.

  - `type: "content_sha256"`

  - `content_sha256: optional string`

    Expected `content_sha256` of the stored memory (64 lowercase hexadecimal characters). Typically the `content_sha256` returned by a prior read or list call. Because the server applies no content normalization, clients can also compute this locally as the SHA-256 of the UTF-8 content bytes.

    pattern: ^[a-f0-9]{64}$

## Returns

- `BetaManagedAgentsMemory object`

  A text document at a path inside a memory store.

  `content` is `null` when the response uses `view=basic`. `content_size_bytes` and `content_sha256` are always set, so you can detect changes without fetching the content. To retrieve, update, or delete a memory, pass its ID, which stays the same when its path changes.

  See the [memory guide](https://platform.claude.com/docs/en/managed-agents/memory?sdk=http#view-and-edit-memories) to learn more about working with memories.

  - `type: "memory"`

  - `id: string`

    The unique ID of the memory (`mem_...`). It stays the same when the memory's path changes.

    To retrieve, update, or delete the memory, pass this ID.

  - `content_sha256: string`

    Lowercase hex SHA-256 digest of the UTF-8 `content` bytes (64 characters). The server applies no normalization, so clients can compute the same hash locally for staleness checks and as the value for a `content_sha256` precondition on update. Always populated, regardless of `view`.

  - `content_size_bytes: number`

    The size of the memory's `content` in UTF-8 bytes. It is set regardless of `view`.

    format: int32

  - `created_at: string`

    When this memory was created, in RFC 3339 format.

    format: date-time

  - `memory_store_id: string`

    ID of the memory store this memory belongs to (a `memstore_...` value).

  - `memory_version_id: string`

    The ID of the memory version that holds the memory's current content (`memver_...`).

    Memory versions don't have a flag that marks the latest one. Compare their IDs with this field instead.

    See the [memory guide](https://platform.claude.com/docs/en/managed-agents/memory?sdk=http#audit-memory-changes) to learn more about memory versions.

  - `path: string`

    Hierarchical path of the memory within the store, e.g. `/projects/foo/notes.md`. Always starts with `/`. Paths are case-sensitive and unique within a store. Maximum 1,024 bytes.

  - `updated_at: string`

    When the memory was last changed, in RFC 3339.

    To find out who made the change, look at `created_by` on the memory version that `memory_version_id` references.

    format: date-time

  - `content: optional string or null`

    The memory's UTF-8 text content, or `null` when the response uses `view=basic`.

    The maximum size is 100 kB (102,400 bytes).

## Example

```bash
curl https://api.anthropic.com/v1/memory_stores/$MEMORY_STORE_ID/memories/$MEMORY_ID \
    -H 'Content-Type: application/json' \
    -H 'anthropic-version: 2026-10-21' \
    -H 'anthropic-beta: agent-memory-2026-07-22' \
    -H "Authorization: Bearer $ANTHROPIC_API_KEY" \
    -d '{}'
```

### Response (200)

```json
{
  "id": "id",
  "content_sha256": "content_sha256",
  "content_size_bytes": 0,
  "created_at": "2019-12-27T18:11:19.117Z",
  "memory_store_id": "memory_store_id",
  "memory_version_id": "memory_version_id",
  "path": "path",
  "type": "memory",
  "updated_at": "2019-12-27T18:11:19.117Z",
  "content": "content"
}
```

## Example (Claude Platform on AWS)

```bash
curl https://aws-external-anthropic.$AWS_REGION.api.aws/v1/memory_stores/$MEMORY_STORE_ID/memories/$MEMORY_ID \
    -H 'Content-Type: application/json' \
    -H 'anthropic-version: 2026-10-21' \
    -H 'anthropic-beta: agent-memory-2026-07-22' \
    --aws-sigv4 "aws:amz:$AWS_REGION:aws-external-anthropic" \
    --user "$AWS_ACCESS_KEY_ID:$AWS_SECRET_ACCESS_KEY" \
    -H "x-amz-security-token: $AWS_SESSION_TOKEN" \
    -H "anthropic-workspace-id: $ANTHROPIC_AWS_WORKSPACE_ID" \
    -d '{}'
```

## Example (Google Cloud, Anthropic managed)

```bash
curl https://claude.googleapis.com/v1/projects/$ANTHROPIC_GOOGLE_CLOUD_PROJECT/locations/global/workspaces/$ANTHROPIC_GOOGLE_CLOUD_WORKSPACE_ID/invoke/v1/memory_stores/$MEMORY_STORE_ID/memories/$MEMORY_ID \
    -H 'Content-Type: application/json' \
    -H 'anthropic-version: 2026-10-21' \
    -H 'anthropic-beta: agent-memory-2026-07-22' \
    -H "Authorization: Bearer $(gcloud auth application-default print-access-token)" \
    -d '{}'
```