---
title: Update a Memory Store (Amazon Bedrock)
url: https://platform.claude.com/docs/en/api/beta/bedrock/memory_stores/update
---

# Update a Memory Store (Amazon Bedrock)

**POST** `/anthropic/v1/memory_stores/{memory_store_id}`

Update a Memory Store

## Path parameters

- `memory_store_id: string`

  The ID of the memory store to update (`memstore_...`). The request fails with HTTP status 400 if the store is archived.

## Headers

- `"anthropic-version": optional string`

  The version of the Claude API you want to use.

  Read more about versioning and our version history [here](https://platform.claude.com/docs/en/api/versioning?sdk=http).

- `"anthropic-beta": optional array of AnthropicBeta`

  This endpoint is in beta: requests must send `managed-agents-2026-04-01` in this header.

  - `string`

  - `"computer-use-2024-10-22"`

  - `"computer-use-2025-01-24"`

  - `"output-128k-2025-02-19"`

  - `"mcp-client-2025-04-04"`

  - `"mcp-client-2025-11-20"`

  - `"dev-full-thinking-2025-05-14"`

  - `"interleaved-thinking-2025-05-14"`

  - `"code-execution-2025-05-22"`

  - `"context-1m-2025-08-07"`

  - `"context-management-2025-06-27"`

  - `"model-context-window-exceeded-2025-08-26"`

  - `"fast-mode-2026-02-01"`

  - `"output-300k-2026-03-24"`

  - `"user-profiles-2026-03-24"`

  - `"user-profiles-2026-08-18"`

  - `"user-profiles-2026-09-04"`

  - `"advisor-tool-2026-03-01"`

  - `"managed-agents-2026-04-01"`

  - `"dreaming-2026-04-21"`

  - `"thinking-token-count-2026-05-13"`

  - `"server-side-fallback-2026-06-01"`

  - `"server-side-fallback-2026-07-01"`

  - `"fallback-credit-2026-06-01"`

  - `"fallback-credit-2026-07-01"`

  - `"agent-memory-2026-07-22"`

  - `"mid-conversation-tool-changes-2026-07-01"`

  - `"compact-2026-01-12"`

  - `"computer-use-2025-11-24"`

  - `"mcp-tunnels-2026-06-22"`

  - `"structured-outputs-2025-11-13"`

  - `"task-budgets-2026-03-13"`

  - `"thinking-display-updates-2026-08-18"`

  - `"mid-conversation-output-config-2026-07-01"`

  - `"thinking-binding-controls-2026-08-01"`

  - `"mid-conversation-system-clear-at-2026-08-21"`

  - `"compact-2026-09-04"`

  - `"inline-tools-2026-09-15"`

  - `"mcp-client-2026-09-15"`

  - `"ce-plugins-2026-09-01"`

  - `"spend-limit-reads-2026-09-26"`

  - `"telemetry-destinations-2026-08-11"`

  - `"webhooks-2026-10-07"`

  - `"admin-user-sign-out-2026-10-08"`

  - `"message-threads-2026-08-12"`

  - `"analytics-usage-cost-2026-08-24"`

  - `"experimental-claude-tag-2026-10-21"`

  - `"admin-ip-allowlist-2026-10-22"`

  - `"ce-claude-code-managed-settings-2026-10-06"`

  - `"ce-connectors-2026-09-16"`

  - `"ce-project-tags-2026-10-09"`

  - `"efs-2026-10-01"`

  - `"google-managed-data-controls-2026-09-01"`

  - `"mcp-client-2026-11-21"`

  - `"platform-efs-attestation-2026-11-05"`

  - `"resumption-2026-10-08"`

  - `"thinking-display-titles-2026-12-01"`

  - `"user-profiles-billing-2026-10-01"`

## Body parameters

- `description: optional string or null`

  New description for the store, up to 1,024 characters. Pass an empty string to clear it.

  maxLength: 1024

- `metadata: optional map[string] or null`

  Changes to apply to the memory store's metadata. Keys you leave out keep their values.

  Set a key to a string to add or replace it, or to `null` to remove it. After the change, the metadata can hold at most 16 key-value pairs. Keys are 1 to 64 characters long and values at most 512 characters.

- `name: optional string or null`

  The new name of the memory store, 1 to 255 characters long, without control characters.

  Sessions created after the change use the new name for the store's directory under `/mnt/memory/`.

  minLength: 1, maxLength: 255

## Returns

- `BetaManagedAgentsBedrockMemoryStore object`

  A `memory_store` on Amazon Bedrock: a named container for agent memories. Attach a store to a session via `resources[]`.

  - `type: "memory_store"`

  - `id: string`

    The unique ID of the memory store (`memstore_...`). Use it to attach the store to a session.

    pattern: ^memstore_(local_)?[0-9A-Za-z]{24}$

  - `archived_at: string or null`

    When the memory store was archived. Null if it hasn't been.

    format: date-time

  - `backend: BetaManagedAgentsMemoryStoreBackend`

    Where the store's memories are kept. It never changes.

    - `BetaManagedAgentsManagedMemoryStoreBackend object`

      The service manages the memories. You supply no S3 bucket, and nothing is mounted in the sandbox.

      - `type: "managed"`

  - `created_at: string`

    When the memory store was created.

    format: date-time

  - `created_by: BetaManagedAgentsCallerIdentity or null`

    The caller that created the memory store. Null when no creator was recorded.

    - `BetaManagedAgentsPersonActor object`

      A person who signed in through an identity provider.

      - `type: "person_actor"`

      - `issuer: string`

        The person's identity provider.

        maxLength: 512

      - `subject: string`

        The person's subject at that identity provider.

        maxLength: 1024

    - `BetaManagedAgentsRoleActor object`

      An IAM role.

      - `type: "role_actor"`

      - `arn: string`

        The IAM role's ARN.

        maxLength: 768

      - `role_id: string`

        The IAM role's unique ID.

        maxLength: 128

    - `BetaManagedAgentsIAMUserActor object`

      An IAM user.

      - `type: "iam_user_actor"`

      - `arn: string`

        The IAM user's ARN at the time of the request. Renaming the user changes its ARN and not its ID.

        maxLength: 768

      - `iam_user_id: string`

        The IAM user's unique ID.

        maxLength: 128

    - `BetaManagedAgentsRootUserActor object`

      The root user of an AWS account.

      - `type: "root_user_actor"`

      - `arn: string`

        The root user's ARN.

        maxLength: 768

  - `description: string`

    Free-text description of what the store contains. Empty string when unset.

  - `metadata: map[string]`

    Key-value pairs for your own use.

  - `name: string`

    Human-readable name for the store.

  - `resource_arn: string or null`

    ARN of the memory store itself, not of an IAM role. It never changes. Null for a store that was created without one.

    maxLength: 512

  - `updated_at: string`

    When the memory store was last changed. Archiving the store sets it too, the first time only.

    format: date-time

## Example

```bash
curl https://bedrock.$AWS_REGION.amazonaws.com/anthropic/v1/memory_stores/$MEMORY_STORE_ID \
    -H 'Content-Type: application/json' \
    -H 'anthropic-version: 2026-10-21' \
    -H 'anthropic-beta: managed-agents-2026-04-01' \
    --aws-sigv4 "aws:amz:$AWS_REGION:bedrock" \
    --user "$AWS_ACCESS_KEY_ID:$AWS_SECRET_ACCESS_KEY" \
    -H "x-amz-security-token: $AWS_SESSION_TOKEN" \
    -d '{}'
```

### Response (200)

```json
{
  "id": "memstore_01Wf3kQ8tZxB2mVr7HcJ4aNd",
  "archived_at": null,
  "backend": {
    "type": "managed"
  },
  "created_at": "2026-03-15T10:00:00Z",
  "created_by": {
    "arn": "arn:aws:iam::111122223333:role/ExampleRole",
    "role_id": "AROAEXAMPLEID",
    "type": "role_actor"
  },
  "description": "Per-user preferences and project context.",
  "metadata": {},
  "name": "User Preferences",
  "resource_arn": null,
  "type": "memory_store",
  "updated_at": "2026-03-15T10:00:00Z"
}
```