---
title: Update a Memory Store
url: https://platform.claude.com/docs/en/api/beta/memory_stores/update
---

# Update a Memory Store

See the [Amazon Bedrock version](/docs/en/api/http/beta/bedrock/memory_stores/update.md) of this page.

**POST** `/v1/memory_stores/{memory_store_id}`

Update a Memory Store

## Path parameters

- `memory_store_id: string`

  The ID of the memory store to update (`memstore_...`).

  The request fails with HTTP status 400 if the store is archived.

## Headers

- `"anthropic-version": optional string`

  The version of the Claude API you want to use.

  Read more about versioning and our version history [here](https://platform.claude.com/docs/en/api/versioning?sdk=http).

- `"anthropic-beta": optional array of AnthropicBeta`

  This endpoint is in beta: requests must send `agent-memory-2026-07-22` or `managed-agents-2026-04-01` in this header.

  - `string`

  - `"computer-use-2024-10-22"`

  - `"computer-use-2025-01-24"`

  - `"output-128k-2025-02-19"`

  - `"mcp-client-2025-04-04"`

  - `"mcp-client-2025-11-20"`

  - `"dev-full-thinking-2025-05-14"`

  - `"interleaved-thinking-2025-05-14"`

  - `"code-execution-2025-05-22"`

  - `"context-1m-2025-08-07"`

  - `"context-management-2025-06-27"`

  - `"model-context-window-exceeded-2025-08-26"`

  - `"fast-mode-2026-02-01"`

  - `"output-300k-2026-03-24"`

  - `"user-profiles-2026-03-24"`

  - `"user-profiles-2026-08-18"`

  - `"user-profiles-2026-09-04"`

  - `"advisor-tool-2026-03-01"`

  - `"managed-agents-2026-04-01"`

  - `"dreaming-2026-04-21"`

  - `"thinking-token-count-2026-05-13"`

  - `"server-side-fallback-2026-06-01"`

  - `"server-side-fallback-2026-07-01"`

  - `"fallback-credit-2026-06-01"`

  - `"fallback-credit-2026-07-01"`

  - `"agent-memory-2026-07-22"`

  - `"mid-conversation-tool-changes-2026-07-01"`

  - `"compact-2026-01-12"`

  - `"computer-use-2025-11-24"`

  - `"mcp-tunnels-2026-06-22"`

  - `"structured-outputs-2025-11-13"`

  - `"task-budgets-2026-03-13"`

  - `"thinking-display-updates-2026-08-18"`

  - `"mid-conversation-output-config-2026-07-01"`

  - `"thinking-binding-controls-2026-08-01"`

  - `"mid-conversation-system-clear-at-2026-08-21"`

  - `"compact-2026-09-04"`

  - `"inline-tools-2026-09-15"`

  - `"mcp-client-2026-09-15"`

  - `"ce-plugins-2026-09-01"`

  - `"spend-limit-reads-2026-09-26"`

  - `"telemetry-destinations-2026-08-11"`

  - `"webhooks-2026-10-07"`

  - `"admin-user-sign-out-2026-10-08"`

  - `"message-threads-2026-08-12"`

  - `"analytics-usage-cost-2026-08-24"`

  - `"experimental-claude-tag-2026-10-21"`

  - `"admin-ip-allowlist-2026-10-22"`

  - `"ce-claude-code-managed-settings-2026-10-06"`

  - `"ce-connectors-2026-09-16"`

  - `"ce-project-tags-2026-10-09"`

  - `"efs-2026-10-01"`

  - `"google-managed-data-controls-2026-09-01"`

  - `"mcp-client-2026-11-21"`

  - `"platform-efs-attestation-2026-11-05"`

  - `"resumption-2026-10-08"`

  - `"thinking-display-titles-2026-12-01"`

  - `"user-profiles-billing-2026-10-01"`

- `"anthropic-workspace-id": optional string`

  Optional header to select the Workspace for this request. The value is a Workspace ID (for example, `wrkspc_011CZkZaBF1tNoB5wlCeusgy`).

  Only needed for credentials that can act on more than one Workspace. A credential that belongs to a specific Workspace may omit it; if sent, it must match that Workspace.

## Body parameters

- `description: optional string or null`

  New description for the store, up to 1,024 characters. Pass an empty string to clear it.

  maxLength: 1024

- `metadata: optional map[string] or null`

  Changes to apply to the memory store's metadata. Keys you leave out keep their values.

  Set a key to a string to add or replace it, or to `null` to remove it. After the change, the metadata can hold at most 16 key-value pairs. Keys are 1 to 64 characters long and values at most 512 characters.

- `name: optional string or null`

  The new name of the memory store, 1 to 255 characters long, without control characters.

  Sessions created after the change use the new name for the store's directory under `/mnt/memory/`.

  minLength: 1, maxLength: 255

## Returns

- `BetaManagedAgentsMemoryStore object`

  A `memory_store`: a named container for agent memories, scoped to a workspace. Attach a store to a session via `resources[]` to mount it as a directory the agent can read and write.

  - `type: "memory_store"`

  - `id: string`

    The unique ID of the memory store (`memstore_...`). Use it to attach the store to a session.

  - `archived_at: string or null`

    When the memory store was archived, in RFC 3339, or `null` if it hasn't been.

    Archiving can't be undone. An archived store can't be attached to new sessions. You can't create or update its memories or update the store. You can still read and delete its memories, redact their versions, and delete the store.

    See the [memory guide](https://platform.claude.com/docs/en/managed-agents/memory?sdk=http#archive-a-store) to learn more about archiving.

    format: date-time

  - `created_at: string`

    When the memory store was created, in RFC 3339.

    format: date-time

  - `description: string`

    Free-text description of what the store contains, up to 1,024 characters. Included in the agent's system prompt when the store is attached, so word it to be useful to the agent. Empty string when unset.

  - `metadata: map[string]`

    Key-value pairs for your own use, such as the end user that the store belongs to.

    A store has at most 16 pairs. Keys are 1 to 64 characters long and values at most 512 characters. You can't filter lists by metadata.

  - `name: string`

    Human-readable name for the store. 1–255 characters. The store's mount-path slug under `/mnt/memory/` is derived from this name.

  - `updated_at: string`

    When the memory store was last changed, in RFC 3339.

    Changing its `name`, `description`, or `metadata` updates it. Archiving the store does too. Changes to the store's memories don't.

    format: date-time

## Example

```bash
curl https://api.anthropic.com/v1/memory_stores/$MEMORY_STORE_ID \
    -H 'Content-Type: application/json' \
    -H 'anthropic-version: 2026-10-21' \
    -H 'anthropic-beta: agent-memory-2026-07-22' \
    -H "Authorization: Bearer $ANTHROPIC_API_KEY" \
    -d '{}'
```

### Response (200)

```json
{
  "id": "id",
  "archived_at": "2019-12-27T18:11:19.117Z",
  "created_at": "2019-12-27T18:11:19.117Z",
  "description": "description",
  "metadata": {
    "foo": "string"
  },
  "name": "name",
  "type": "memory_store",
  "updated_at": "2019-12-27T18:11:19.117Z"
}
```

## Example (Claude Platform on AWS)

```bash
curl https://aws-external-anthropic.$AWS_REGION.api.aws/v1/memory_stores/$MEMORY_STORE_ID \
    -H 'Content-Type: application/json' \
    -H 'anthropic-version: 2026-10-21' \
    -H 'anthropic-beta: agent-memory-2026-07-22' \
    --aws-sigv4 "aws:amz:$AWS_REGION:aws-external-anthropic" \
    --user "$AWS_ACCESS_KEY_ID:$AWS_SECRET_ACCESS_KEY" \
    -H "x-amz-security-token: $AWS_SESSION_TOKEN" \
    -H "anthropic-workspace-id: $ANTHROPIC_AWS_WORKSPACE_ID" \
    -d '{}'
```

## Example (Google Cloud, Anthropic managed)

```bash
curl https://claude.googleapis.com/v1/projects/$ANTHROPIC_GOOGLE_CLOUD_PROJECT/locations/global/workspaces/$ANTHROPIC_GOOGLE_CLOUD_WORKSPACE_ID/invoke/v1/memory_stores/$MEMORY_STORE_ID \
    -H 'Content-Type: application/json' \
    -H 'anthropic-version: 2026-10-21' \
    -H 'anthropic-beta: agent-memory-2026-07-22' \
    -H "Authorization: Bearer $(gcloud auth application-default print-access-token)" \
    -d '{}'
```