---
title: Update a Telemetry Destination
url: https://platform.claude.com/docs/en/api/beta/organization/telemetry_destinations/update
---

# Update a Telemetry Destination

**POST** `/v1/organizations/telemetry_destinations/{destination_id}`

Change a telemetry destination's settings, its state, or which workspaces it covers.

Send at least one field. Omitted fields keep their stored values, except the registered headers, which a change of the endpoint's hostname or port removes. Only `display_name`, `traces`, `traces.endpoint_url`, `traces.content_mode`, `traces.max_content_bytes`, and individual `headers` values accept `null`.

If another request changes the destination while the update runs, the API returns a 409 `conflict_error`. Read the destination again, then retry the update.

See the [OpenTelemetry export guide](https://platform.claude.com/docs/en/manage-claude/opentelemetry/api?sdk=http#delivery-and-health) to learn more about changing a destination.

## Path parameters

- `destination_id: string`

  ID of the destination (`tdst_...`).

## Headers

- `"anthropic-version": optional string`

  The version of the Claude API you want to use.

  Read more about versioning and our version history [here](https://platform.claude.com/docs/en/api/versioning?sdk=http).

- `"anthropic-beta": optional array of AnthropicBeta`

  Optional header to specify the beta version(s) you want to use.

  - `string`

  - `"computer-use-2024-10-22"`

  - `"computer-use-2025-01-24"`

  - `"output-128k-2025-02-19"`

  - `"mcp-client-2025-04-04"`

  - `"mcp-client-2025-11-20"`

  - `"dev-full-thinking-2025-05-14"`

  - `"interleaved-thinking-2025-05-14"`

  - `"code-execution-2025-05-22"`

  - `"context-1m-2025-08-07"`

  - `"context-management-2025-06-27"`

  - `"model-context-window-exceeded-2025-08-26"`

  - `"fast-mode-2026-02-01"`

  - `"output-300k-2026-03-24"`

  - `"user-profiles-2026-03-24"`

  - `"user-profiles-2026-08-18"`

  - `"user-profiles-2026-09-04"`

  - `"advisor-tool-2026-03-01"`

  - `"managed-agents-2026-04-01"`

  - `"dreaming-2026-04-21"`

  - `"thinking-token-count-2026-05-13"`

  - `"server-side-fallback-2026-06-01"`

  - `"server-side-fallback-2026-07-01"`

  - `"fallback-credit-2026-06-01"`

  - `"fallback-credit-2026-07-01"`

  - `"agent-memory-2026-07-22"`

  - `"mid-conversation-tool-changes-2026-07-01"`

  - `"compact-2026-01-12"`

  - `"computer-use-2025-11-24"`

  - `"mcp-tunnels-2026-06-22"`

  - `"structured-outputs-2025-11-13"`

  - `"task-budgets-2026-03-13"`

  - `"thinking-display-updates-2026-08-18"`

  - `"mid-conversation-output-config-2026-07-01"`

  - `"thinking-binding-controls-2026-08-01"`

  - `"mid-conversation-system-clear-at-2026-08-21"`

  - `"compact-2026-09-04"`

  - `"inline-tools-2026-09-15"`

  - `"mcp-client-2026-09-15"`

  - `"ce-plugins-2026-09-01"`

  - `"spend-limit-reads-2026-09-26"`

  - `"telemetry-destinations-2026-08-11"`

  - `"webhooks-2026-10-07"`

  - `"admin-user-sign-out-2026-10-08"`

  - `"message-threads-2026-08-12"`

  - `"analytics-usage-cost-2026-08-24"`

  - `"experimental-claude-tag-2026-10-21"`

  - `"admin-ip-allowlist-2026-10-22"`

  - `"ce-claude-code-managed-settings-2026-10-06"`

  - `"ce-connectors-2026-09-16"`

  - `"ce-project-tags-2026-10-09"`

  - `"efs-2026-10-01"`

  - `"google-managed-data-controls-2026-09-01"`

  - `"mcp-client-2026-11-21"`

  - `"platform-efs-attestation-2026-11-05"`

  - `"resumption-2026-10-08"`

  - `"thinking-display-titles-2026-12-01"`

  - `"user-profiles-billing-2026-10-01"`

## Body parameters

- `display_name: optional string or null`

  New human-readable name, 1 to 255 characters. Null clears it.

- `endpoint_url: optional string`

  The new base URL of the destination's OTLP/HTTP endpoint. The same rules as on create apply.

  A change of hostname or port first removes every registered header, so send the headers for the new endpoint in the same request. When the destination has a `traces.endpoint_url`, such a change must also set `traces.endpoint_url` to a URL with the new hostname and port, or to `null`. A change of the path alone keeps the headers.

  maxLength: 2048

- `headers: optional map[string] or null`

  Headers to set or remove. The API merges them into the destination's headers by name.

  Names compare case-insensitively. A string value sets or replaces that header. A `null` value removes it. Headers that you omit don't change. The field itself can't be `null`.

  A request that sets a header value must also include `endpoint_url`. The current URL is accepted.

  The resulting set must stay within the same limits as on create. When the request sets a value, each stored value that it doesn't set counts as 4,096 bytes toward the 16,384-byte limit, because you can't read its real length. So to change one header of a destination that has four or more other headers, send the values of the others again in the same request.

- `state: optional BetaTelemetryDestinationStateParams`

  Whether the destination receives deliveries after the update. The field can't be `null`.

  - `BetaTelemetryDestinationStateEnabledParams object`

    Start deliveries to the telemetry destination again.

    This doesn't reset `delivery_health`.

    - `type: "enabled"`

  - `BetaTelemetryDestinationStateDisabledParams object`

    Stop deliveries to the telemetry destination.

    Spans produced while it is disabled aren't delivered later. A destination that is already disabled keeps its `reason`.

    - `type: "disabled"`

- `traces: optional BetaTelemetryDestinationTracesParams or null`

  The traces settings to change. Omitted settings keep their stored values.

  `null` sets every traces setting to its create default.

  - `content_mode: optional BetaTelemetryDestinationContentMode or null`

    What the exported spans contain. Defaults to `metadata_only` on create.

    On update, `null` sets `metadata_only`.

    - `"metadata_only"`

      The spans contain identifiers, timing, status, token counts, and similar metadata. They don't contain prompt text, completion text, or tool inputs and outputs.

    - `"content"`

      The spans contain the same metadata as `metadata_only`, plus message and tool content.

      An organization with a data-handling restriction, such as under HIPAA, can't choose this mode. The API exports only metadata for such an organization, even to a destination that already has `content`.

  - `enabled: optional boolean`

    Whether the destination receives traces. Defaults to true on create. It cannot be null.

  - `endpoint_url: optional string or null`

    The full URL of your collector's traces endpoint, for a collector that takes traces on a path other than `/v1/traces`. The API posts traces to it exactly as given and appends nothing.

    The same rules as for the destination's `endpoint_url` apply, except that any path is allowed. It must have the same scheme, host, and port as the destination's `endpoint_url`. At most 2,048 characters.

    On create, `null` is the same as leaving it out. On update, `null` removes it. The API then posts traces to the destination's `endpoint_url` with `/v1/traces` appended. A change of this URL alone keeps the registered headers.

    maxLength: 2048

  - `max_content_bytes: optional number or null`

    The most bytes of content that one exported span can contain, from 1 up to the API's maximum. `null` sets no bound, so only the API's maximum applies.

    On create, leaving it out is the same as `null`. The error for a value above the maximum states the maximum.

    format: int32

- `workspaces: optional BetaTelemetryDestinationWorkspacesParams`

  The new workspace scope, in the same form as on create. The field can't be `null`.

  The API refuses an update that changes the type or sends `workspace_ids` while the destination's list has more than 750 workspaces.

  - `BetaTelemetryDestinationWorkspacesAllParams object`

    Cover every workspace of the organization. Doesn't take `workspace_ids`.

    An update that sets `all` empties the destination's workspace list.

    - `type: "all"`

  - `BetaTelemetryDestinationWorkspacesIncludeParams object`

    Cover only the workspaces on the list.

    - `type: "include"`

    - `workspace_ids: optional array of string`

      The IDs of the workspaces on the destination's list (`wrkspc_...`). At most 100 per request.

      On create, these workspaces become the destination's list. If you leave `workspace_ids` out, the list starts empty. If the API refuses one of the IDs, it doesn't create the destination.

      On update, `workspace_ids` replaces the whole list. A workspace that stays on the list keeps its entry and its `created_at`. An empty array empties the list. If you leave `workspace_ids` out and the type stays the same, the list doesn't change. If you leave it out and the type changes, the new list starts empty. After a change to `include` without `workspace_ids`, the destination doesn't cover any workspace until one is added. After a change to `exclude` without `workspace_ids`, it covers every workspace.

      An ID sent more than once is added once. An archived workspace can't be added to a list. An update can keep an archived workspace that is already on the list.

  - `BetaTelemetryDestinationWorkspacesExcludeParams object`

    Cover every workspace of the organization except the workspaces on the list.

    - `type: "exclude"`

    - `workspace_ids: optional array of string`

      The IDs of the workspaces on the destination's list (`wrkspc_...`). At most 100 per request.

      On create, these workspaces become the destination's list. If you leave `workspace_ids` out, the list starts empty. If the API refuses one of the IDs, it doesn't create the destination.

      On update, `workspace_ids` replaces the whole list. A workspace that stays on the list keeps its entry and its `created_at`. An empty array empties the list. If you leave `workspace_ids` out and the type stays the same, the list doesn't change. If you leave it out and the type changes, the new list starts empty. After a change to `include` without `workspace_ids`, the destination doesn't cover any workspace until one is added. After a change to `exclude` without `workspace_ids`, it covers every workspace.

      An ID sent more than once is added once. An archived workspace can't be added to a list. An update can keep an archived workspace that is already on the list.

## Returns

- `BetaTelemetryDestination object`

  An OpenTelemetry destination: an OTLP/HTTP endpoint, the request headers sent with every delivery to it, what the exported spans contain, and which workspaces it covers. A destination belongs to an organization. A workspace's spans go to every enabled destination that covers it.

  - `type: "telemetry_destination"`

  - `id: string`

    The unique ID of the destination (`tdst_...`).

  - `created_at: string`

    Time the destination was created.

    format: date-time

  - `delivery_health: BetaTelemetryDestinationDeliveryHealth`

    The most recent delivery results for this destination.

    - `traces: BetaTelemetryDestinationSignalDeliveryHealth`

      The most recent results of the deliveries of spans to this destination.

      - `last_error: string or null`

        A message that describes the most recent failed delivery to the destination, or `null` if no delivery has failed yet.

        Examples are `temporary DNS failure`, `TLS failure`, `timeout`, `connection failure`, `invalid address`, `HTTP error (status 503)`, and `redirect (status 301)`. The message is `invalid address` both for a hostname that doesn't exist and for an address that isn't publicly routable. It never contains the endpoint's response body, a header value, a network address, or TLS details.

        `last_error` and `last_error_at` always change together. A later successful delivery doesn't clear them. If `last_success_at` is later than `last_error_at`, a delivery has succeeded since this failure.

        See the [OpenTelemetry export guide](https://platform.claude.com/docs/en/manage-claude/opentelemetry/api?sdk=http#delivery-errors) to learn the likely cause of each error.

      - `last_error_at: string or null`

        Time of the failure that `last_error` describes. Changes together with `last_error`. Null until a delivery first fails.

        format: date-time

      - `last_success_at: string or null`

        Time of the most recent successful delivery to the destination, or `null` if no delivery has succeeded yet.

        format: date-time

  - `display_name: string or null`

    Human-readable name for the destination. Null when none was set.

  - `endpoint_url: string`

    The base URL of the destination's OTLP/HTTP endpoint, exactly as registered.

    The API appends the per-signal path, such as `/v1/traces`, on delivery, unless `traces.endpoint_url` is set.

  - `header_names: array of string`

    Names of the registered request headers. Header values are write-only and are never returned.

  - `state: BetaTelemetryDestinationState`

    Whether the destination receives deliveries.

    - `BetaTelemetryDestinationStateEnabled object`

      The telemetry destination receives the spans of the workspaces that it covers.

      - `type: "enabled"`

    - `BetaTelemetryDestinationStateDisabled object`

      The API doesn't deliver anything to the telemetry destination.

      Spans produced while it is disabled aren't delivered later.

      - `type: "disabled"`

      - `reason: BetaTelemetryDestinationDisabledReason`

        Whether a caller or the API disabled the destination and, when the API did, why. Read-only.

        - `BetaTelemetryDestinationDisabledReasonCaller object`

          A caller disabled the destination with an update that set `state` to `disabled`.

          - `type: "caller"`

        - `BetaTelemetryDestinationDisabledReasonSustainedFailure object`

          The API disabled the destination because deliveries to it failed, with no successful delivery in between, for longer than a threshold that Anthropic configures and that is not part of this contract. The reason is `invalid_address` instead when the most recent failed delivery failed with an invalid address.

          - `type: "sustained_failure"`

        - `BetaTelemetryDestinationDisabledReasonInvalidAddress object`

          The API disabled the destination because deliveries to it failed for longer than the same threshold as for `sustained_failure`, and the most recent failed delivery failed with an invalid address: the DNS answer says that the endpoint's hostname doesn't exist or doesn't have an address, or the address that the API would connect to isn't publicly routable or is reserved, for example a loopback, link-local, private-network, or cloud-metadata address. The API doesn't connect to such an address, and retries the delivery a bounded number of times as it does after a timeout. A timeout or a server failure of the DNS lookup is a temporary DNS failure instead, not an invalid address.

          - `type: "invalid_address"`

        - `BetaTelemetryDestinationDisabledReasonRedirect object`

          The API disabled the destination because the endpoint answered a delivery with a 3xx status. Redirects are never followed, and one such answer disables the destination at once.

          - `type: "redirect"`

  - `traces: BetaTelemetryDestinationTraces`

    The destination's settings for the traces it receives.

    - `content_mode: BetaTelemetryDestinationContentMode`

      What the exported spans contain.

      - `"metadata_only"`

        The spans contain identifiers, timing, status, token counts, and similar metadata. They don't contain prompt text, completion text, or tool inputs and outputs.

      - `"content"`

        The spans contain the same metadata as `metadata_only`, plus message and tool content.

        An organization with a data-handling restriction, such as under HIPAA, can't choose this mode. The API exports only metadata for such an organization, even to a destination that already has `content`.

    - `enabled: boolean`

      Whether the destination receives traces. A destination whose `enabled` is false keeps its other settings.

    - `endpoint_url: string or null`

      The full URL that the API posts traces to, exactly as registered, or `null` if the destination doesn't have one.

      When it is `null`, the API posts traces to the destination's `endpoint_url` with `/v1/traces` appended.

    - `max_content_bytes: number or null`

      The most bytes of content that one exported span can contain, or `null` if only the API's maximum applies.

      Content means model prompts and responses, and tool inputs and outputs. The API shortens longer content to this size before it delivers the span. A destination whose `content_mode` is `metadata_only` keeps this value. It applies once `content_mode` is `content`.

      format: int32

  - `updated_at: string`

    Time of the last change to the destination's configuration or state. Changes to `delivery_health` don't change it.

    An update that sets a header value always changes it, even when the value is the same as before. Adding or removing a single workspace on the destination's list doesn't change it. An update that changes the list does.

    format: date-time

  - `workspaces: BetaTelemetryDestinationWorkspaces`

    Which of the organization's workspaces the destination covers.

    - `BetaTelemetryDestinationWorkspacesAll object`

      The destination covers every workspace of the organization, including the default workspace, archived workspaces, and workspaces created later. It doesn't have a list.

      - `type: "all"`

    - `BetaTelemetryDestinationWorkspacesInclude object`

      The destination covers the workspaces on its list, and no others.

      - `type: "include"`

    - `BetaTelemetryDestinationWorkspacesExclude object`

      The destination covers every workspace of the organization except the workspaces on its list. A workspace created later is covered until it is added to the list.

      - `type: "exclude"`

## Example

```bash
curl https://api.anthropic.com/v1/organizations/telemetry_destinations/$DESTINATION_ID \
    -H 'Content-Type: application/json' \
    -H 'anthropic-version: 2026-10-21' \
    -H "Authorization: Bearer $ANTHROPIC_API_KEY" \
    -d '{}'
```

### Response (200)

```json
{
  "id": "id",
  "created_at": "2019-12-27T18:11:19.117Z",
  "delivery_health": {
    "traces": {
      "last_error": "last_error",
      "last_error_at": "2019-12-27T18:11:19.117Z",
      "last_success_at": "2019-12-27T18:11:19.117Z"
    }
  },
  "display_name": "display_name",
  "endpoint_url": "endpoint_url",
  "header_names": [
    "string"
  ],
  "state": {
    "type": "enabled"
  },
  "traces": {
    "content_mode": "metadata_only",
    "enabled": true,
    "endpoint_url": "endpoint_url",
    "max_content_bytes": 0
  },
  "type": "telemetry_destination",
  "updated_at": "2019-12-27T18:11:19.117Z",
  "workspaces": {
    "type": "all"
  }
}
```

## Example (Claude Platform on AWS)

```bash
curl https://aws-external-anthropic.$AWS_REGION.api.aws/v1/organizations/telemetry_destinations/$DESTINATION_ID \
    -H 'Content-Type: application/json' \
    -H 'anthropic-version: 2026-10-21' \
    --aws-sigv4 "aws:amz:$AWS_REGION:aws-external-anthropic" \
    --user "$AWS_ACCESS_KEY_ID:$AWS_SECRET_ACCESS_KEY" \
    -H "x-amz-security-token: $AWS_SESSION_TOKEN" \
    -H "anthropic-workspace-id: $ANTHROPIC_AWS_WORKSPACE_ID" \
    -d '{}'
```

## Example (Google Cloud, Anthropic managed)

```bash
curl https://claude.googleapis.com/v1/projects/$ANTHROPIC_GOOGLE_CLOUD_PROJECT/locations/global/claudeOrganization/invoke/v1/organizations/telemetry_destinations/$DESTINATION_ID \
    -H 'Content-Type: application/json' \
    -H 'anthropic-version: 2026-10-21' \
    -H "Authorization: Bearer $(gcloud auth application-default print-access-token)" \
    -d '{}'
```