---
title: Update a Vault
url: https://platform.claude.com/docs/en/api/beta/vaults/update
---

# Update a Vault

**POST** `/v1/vaults/{vault_id}`

Update a Vault

## Path parameters

- `vault_id: string`

  Unique identifier of the vault to update.

## Headers

- `"anthropic-version": optional string`

  The version of the Claude API you want to use.

  Read more about versioning and our version history [here](https://platform.claude.com/docs/en/api/versioning?sdk=http).

- `"anthropic-beta": optional array of AnthropicBeta`

  This endpoint is in beta: requests must send `managed-agents-2026-04-01` in this header.

  - `string`

  - `"computer-use-2024-10-22"`

  - `"computer-use-2025-01-24"`

  - `"output-128k-2025-02-19"`

  - `"mcp-client-2025-04-04"`

  - `"mcp-client-2025-11-20"`

  - `"dev-full-thinking-2025-05-14"`

  - `"interleaved-thinking-2025-05-14"`

  - `"code-execution-2025-05-22"`

  - `"context-1m-2025-08-07"`

  - `"context-management-2025-06-27"`

  - `"model-context-window-exceeded-2025-08-26"`

  - `"fast-mode-2026-02-01"`

  - `"output-300k-2026-03-24"`

  - `"user-profiles-2026-03-24"`

  - `"user-profiles-2026-08-18"`

  - `"user-profiles-2026-09-04"`

  - `"advisor-tool-2026-03-01"`

  - `"managed-agents-2026-04-01"`

  - `"dreaming-2026-04-21"`

  - `"thinking-token-count-2026-05-13"`

  - `"server-side-fallback-2026-06-01"`

  - `"server-side-fallback-2026-07-01"`

  - `"fallback-credit-2026-06-01"`

  - `"fallback-credit-2026-07-01"`

  - `"agent-memory-2026-07-22"`

  - `"mid-conversation-tool-changes-2026-07-01"`

  - `"compact-2026-01-12"`

  - `"computer-use-2025-11-24"`

  - `"mcp-tunnels-2026-06-22"`

  - `"structured-outputs-2025-11-13"`

  - `"task-budgets-2026-03-13"`

  - `"thinking-display-updates-2026-08-18"`

  - `"mid-conversation-output-config-2026-07-01"`

  - `"thinking-binding-controls-2026-08-01"`

  - `"mid-conversation-system-clear-at-2026-08-21"`

  - `"compact-2026-09-04"`

  - `"inline-tools-2026-09-15"`

  - `"mcp-client-2026-09-15"`

  - `"ce-plugins-2026-09-01"`

  - `"spend-limit-reads-2026-09-26"`

  - `"telemetry-destinations-2026-08-11"`

  - `"webhooks-2026-10-07"`

  - `"admin-user-sign-out-2026-10-08"`

  - `"message-threads-2026-08-12"`

  - `"analytics-usage-cost-2026-08-24"`

  - `"experimental-claude-tag-2026-10-21"`

  - `"admin-ip-allowlist-2026-10-22"`

  - `"ce-claude-code-managed-settings-2026-10-06"`

  - `"ce-connectors-2026-09-16"`

  - `"ce-project-tags-2026-10-09"`

  - `"efs-2026-10-01"`

  - `"google-managed-data-controls-2026-09-01"`

  - `"mcp-client-2026-11-21"`

  - `"platform-efs-attestation-2026-11-05"`

  - `"resumption-2026-10-08"`

  - `"thinking-display-titles-2026-12-01"`

  - `"user-profiles-billing-2026-10-01"`

- `"anthropic-workspace-id": optional string`

  Optional header to select the Workspace for this request. The value is a Workspace ID (for example, `wrkspc_011CZkZaBF1tNoB5wlCeusgy`).

  Only needed for credentials that can act on more than one Workspace. A credential that belongs to a specific Workspace may omit it; if sent, it must match that Workspace.

## Body parameters

- `display_name: optional string or null`

  Updated human-readable name for the vault. 1-255 characters.

  minLength: 1, maxLength: 255

- `metadata: optional map[string] or null`

  Metadata patch. Set a key to a string to upsert it, or to null to delete it. Omitted keys are preserved.

## Returns

- `BetaManagedAgentsVault object`

  A vault that stores credentials for use by agents during sessions.

  - `type: "vault"`

  - `id: string`

    The unique ID of the vault (`vlt_...`).

  - `archived_at: string or null`

    When the vault was archived. Null if not archived.

    format: date-time

  - `created_at: string`

    A timestamp in RFC 3339 format

    format: date-time

  - `display_name: string`

    Human-readable name for the vault.

  - `metadata: map[string]`

    Arbitrary key-value metadata attached to the vault.

  - `updated_at: string`

    A timestamp in RFC 3339 format

    format: date-time

## Example

```bash
curl https://api.anthropic.com/v1/vaults/$VAULT_ID \
    -H 'Content-Type: application/json' \
    -H 'anthropic-version: 2026-10-21' \
    -H 'anthropic-beta: managed-agents-2026-04-01' \
    -H "Authorization: Bearer $ANTHROPIC_API_KEY" \
    -d '{
          "display_name": "Example vault",
          "metadata": {
            "environment": "production"
          }
        }'
```

### Response (200)

```json
{
  "id": "vlt_011CZkZDLs7fYzm1hXNPeRjv",
  "archived_at": null,
  "created_at": "2026-03-15T10:00:00Z",
  "display_name": "Example vault",
  "metadata": {
    "environment": "production"
  },
  "type": "vault",
  "updated_at": "2026-03-15T10:00:00Z"
}
```

## Example (Claude Platform on AWS)

```bash
curl https://aws-external-anthropic.$AWS_REGION.api.aws/v1/vaults/$VAULT_ID \
    -H 'Content-Type: application/json' \
    -H 'anthropic-version: 2026-10-21' \
    -H 'anthropic-beta: managed-agents-2026-04-01' \
    --aws-sigv4 "aws:amz:$AWS_REGION:aws-external-anthropic" \
    --user "$AWS_ACCESS_KEY_ID:$AWS_SECRET_ACCESS_KEY" \
    -H "x-amz-security-token: $AWS_SESSION_TOKEN" \
    -H "anthropic-workspace-id: $ANTHROPIC_AWS_WORKSPACE_ID" \
    -d '{
          "display_name": "Example vault",
          "metadata": {
            "environment": "production"
          }
        }'
```

## Example (Google Cloud, Anthropic managed)

```bash
curl https://claude.googleapis.com/v1/projects/$ANTHROPIC_GOOGLE_CLOUD_PROJECT/locations/global/workspaces/$ANTHROPIC_GOOGLE_CLOUD_WORKSPACE_ID/invoke/v1/vaults/$VAULT_ID \
    -H 'Content-Type: application/json' \
    -H 'anthropic-version: 2026-10-21' \
    -H 'anthropic-beta: managed-agents-2026-04-01' \
    -H "Authorization: Bearer $(gcloud auth application-default print-access-token)" \
    -d '{
          "display_name": "Example vault",
          "metadata": {
            "environment": "production"
          }
        }'
```