---
title: Update Agent (Amazon Bedrock)
url: https://platform.claude.com/docs/en/api/beta/bedrock/agents/update
---

# Update Agent (Amazon Bedrock)

**POST** `/anthropic/v1/agents/{agent_id}`

Update Agent

## Path parameters

- `agent_id: string`

  Unique identifier of the agent to update.

## Headers

- `"anthropic-version": optional string`

  The version of the Claude API you want to use.

  Read more about versioning and our version history [here](https://platform.claude.com/docs/en/api/versioning?sdk=http).

- `"anthropic-beta": optional array of AnthropicBeta`

  This endpoint is in beta: requests must send `managed-agents-2026-04-01` in this header.

  - `string`

  - `"computer-use-2024-10-22"`

  - `"computer-use-2025-01-24"`

  - `"output-128k-2025-02-19"`

  - `"mcp-client-2025-04-04"`

  - `"mcp-client-2025-11-20"`

  - `"dev-full-thinking-2025-05-14"`

  - `"interleaved-thinking-2025-05-14"`

  - `"code-execution-2025-05-22"`

  - `"context-1m-2025-08-07"`

  - `"context-management-2025-06-27"`

  - `"model-context-window-exceeded-2025-08-26"`

  - `"fast-mode-2026-02-01"`

  - `"output-300k-2026-03-24"`

  - `"user-profiles-2026-03-24"`

  - `"user-profiles-2026-08-18"`

  - `"user-profiles-2026-09-04"`

  - `"advisor-tool-2026-03-01"`

  - `"managed-agents-2026-04-01"`

  - `"dreaming-2026-04-21"`

  - `"thinking-token-count-2026-05-13"`

  - `"server-side-fallback-2026-06-01"`

  - `"server-side-fallback-2026-07-01"`

  - `"fallback-credit-2026-06-01"`

  - `"fallback-credit-2026-07-01"`

  - `"agent-memory-2026-07-22"`

  - `"mid-conversation-tool-changes-2026-07-01"`

  - `"compact-2026-01-12"`

  - `"computer-use-2025-11-24"`

  - `"mcp-tunnels-2026-06-22"`

  - `"structured-outputs-2025-11-13"`

  - `"task-budgets-2026-03-13"`

  - `"thinking-display-updates-2026-08-18"`

  - `"mid-conversation-output-config-2026-07-01"`

  - `"thinking-binding-controls-2026-08-01"`

  - `"mid-conversation-system-clear-at-2026-08-21"`

  - `"compact-2026-09-04"`

  - `"inline-tools-2026-09-15"`

  - `"mcp-client-2026-09-15"`

  - `"ce-plugins-2026-09-01"`

  - `"spend-limit-reads-2026-09-26"`

  - `"telemetry-destinations-2026-08-11"`

  - `"webhooks-2026-10-07"`

  - `"admin-user-sign-out-2026-10-08"`

  - `"message-threads-2026-08-12"`

  - `"analytics-usage-cost-2026-08-24"`

  - `"experimental-claude-tag-2026-10-21"`

  - `"admin-ip-allowlist-2026-10-22"`

  - `"ce-claude-code-managed-settings-2026-10-06"`

  - `"ce-connectors-2026-09-16"`

  - `"ce-project-tags-2026-10-09"`

  - `"efs-2026-10-01"`

  - `"google-managed-data-controls-2026-09-01"`

  - `"mcp-client-2026-11-21"`

  - `"platform-efs-attestation-2026-11-05"`

  - `"resumption-2026-10-08"`

  - `"thinking-display-titles-2026-12-01"`

  - `"user-profiles-billing-2026-10-01"`

## Body parameters

- `description: optional string or null`

  Description. Omit to preserve; send null to clear.

  maxLength: 2048

- `mcp_servers: optional array of BetaManagedAgentsGatewayMCPServerParams or null`

  MCP servers. Full replacement. Omit to preserve; send empty array or `null` to clear. Names must be unique. Maximum 20. Every server must be referenced by an `mcp_toolset` in the agent's resulting `tools`; unreferenced servers are rejected.

  - `BetaManagedAgentsAWSAgentCoreGatewayMCPServerParams object`

    MCP server connection through an Amazon Bedrock AgentCore gateway.

    - `type: "aws_agentcore_gateway"`

    - `gateway_arn: string`

      ARN of the gateway. Each server of an agent names a different gateway.

      minLength: 1, maxLength: 2048, pattern: ^arn:aws:bedrock-agentcore:[a-z]{2}(-[a-z]+)+-[0-9]:[0-9]{12}:gateway/([0-9a-z]-?){1,48}-[0-9a-z]{10}$

    - `name: string`

      Unique name for this server, referenced by mcp_toolset configurations. 1-255 characters.

      minLength: 1, maxLength: 255

- `metadata: optional map[string] or null`

  Changes to the metadata. Set a key to a string to add or replace it, or to null to delete it. Omit this field to keep the metadata as it is. Do not set the whole field to null. It does not clear the metadata: the service either ignores the null or fails the request with a 400 error and saves nothing. To clear the metadata, set each key to null. The stored metadata is limited to 16 keys (up to 64 characters each) with values up to 512 characters.

- `model: optional string or BetaManagedAgentsBedrockModelConfigParams`

  Model identifier. Amazon Bedrock takes an inference profile ID, such as `us.anthropic.claude-sonnet-5-5`. The prefix of the ID, such as `us.`, `eu.` or `global.`, decides where the model runs. Amazon Bedrock refuses these with a 400 error: a Claude model name (`claude-sonnet-5-5`), an ID with no geography prefix (`anthropic.claude-sonnet-5-5`) and an inference profile ARN. Send the inference profile ID as a string, or as `id` in an object. Full replacement. Omit to preserve. Cannot be cleared.

  - `string`

  - `BetaManagedAgentsBedrockModelConfigParams object`

    An object that defines additional configuration control over model use

    - `id: string`

      The inference profile ID of the model, such as `us.anthropic.claude-sonnet-5-5`.

      minLength: 1, maxLength: 256

    - `effort: optional "low" or "medium" or "high" or 2 more or BetaManagedAgentsEffortLow or BetaManagedAgentsEffortMedium or 3 more or null`

      How hard Claude works on each inference call. Accepts a bare level string (`"high"`) or `{"type": "high"}`. When omitted, the model's default level applies, if the model has one. An agent update that omits it and sends the stored model ID keeps the stored level, if the model still accepts that level.

      - `"low"`

        Low effort. Favors latency over reasoning depth.

      - `"medium"`

        Medium effort. Balances latency and reasoning depth.

      - `"high"`

        High effort. Favors reasoning depth.

      - `"xhigh"`

        Extra-high effort. Not all models accept this level.

      - `"max"`

        Maximum effort. Favors reasoning depth over latency.

      - `BetaManagedAgentsEffortLow object`

        Low effort. Favors latency over reasoning depth.

        - `type: "low"`

      - `BetaManagedAgentsEffortMedium object`

        Medium effort. Balances latency and reasoning depth.

        - `type: "medium"`

      - `BetaManagedAgentsEffortHigh object`

        High effort. Favors reasoning depth.

        - `type: "high"`

      - `BetaManagedAgentsEffortXHigh object`

        Extra-high effort. Not all models accept this level.

        - `type: "xhigh"`

      - `BetaManagedAgentsEffortMax object`

        Maximum effort. Favors reasoning depth over latency.

        - `type: "max"`

- `multiagent: optional BetaManagedAgentsBedrockMultiagentParams or null`

  Multiagent orchestration configuration. Amazon Bedrock supports only the `coordinator` type: a request with any other type fails with a 400 error. Full replacement. Omit to preserve; send null to clear.

  - `BetaManagedAgentsBedrockMultiagentCoordinatorParams object`

    A coordinator topology: the session's primary thread orchestrates work by spawning session threads, each running an agent drawn from the `agents` roster.

    - `type: "coordinator"`

    - `agents: array of BetaManagedAgentsBedrockMultiagentRosterEntryParams`

      Agents the coordinator may spawn as session threads. 1–20 entries. Each entry is an agent ID string, a versioned `{"type":"agent","id","version"}` reference, or `{"type":"self"}` to allow recursive self-invocation. Entries must reference distinct agents (after resolving `self` and string forms); at most one `self`. No two entries can name agents with the same name, in any letter case. Referenced agents must exist, must not be archived, and must not themselves have `multiagent` set (depth limit 1).

      - `string`

      - `BetaManagedAgentsAgentParams object`

        Specification for an Agent. Provide a specific `version` or use the short-form `agent="agent_id"` for the most recent version

        - `type: "agent"`

        - `id: string`

          The `agent` ID.

          minLength: 1, maxLength: 128

        - `version: optional number`

          The specific `agent` version to use. Omit to use the latest version. Must be at least 1 if specified.

          format: int32

      - `BetaManagedAgentsMultiagentSelfParams object`

        Sentinel roster entry meaning "the agent that owns this configuration". Resolved server-side to a concrete agent reference.

        - `type: "self"`

- `name: optional string`

  Human-readable name. Must be non-empty. Omit to preserve. Cannot be cleared.

  minLength: 1, maxLength: 256

- `skills: optional array of BetaManagedAgentsSandboxSkillParams or null`

  Folders of skills. Full replacement. Omit to preserve; send empty array or null to clear. Maximum 20.

  - `BetaManagedAgentsSandboxPathSkillParams object`

    A folder in the session's sandbox that contains skills. The session's agent must have the `read` tool enabled.

    - `type: "sandbox_path"`

    - `path: string`

      Absolute path of the folder. Up to 1024 printable ASCII characters, with no ".." segment and no template variable. Not `/mnt/memory` or anything under it, because sessions write there.

      minLength: 1, maxLength: 1024, pattern: ^/[\x20-\x7E]*$

  - `BetaManagedAgentsS3MountSkillParams object`

    An S3 folder that contains skills. It is mounted read-only at `mount_path` each time the session's sandbox starts. If S3 folders and files are not turned on for your account, any request that names this entry fails with a 400 error: ask your AWS contact. The session's `environment_id` must name an AgentCore Runtime on platform version V2, or an endpoint of one, and that runtime's image must be able to mount S3 folders (the Claude Managed Agents for Amazon Bedrock guide shows how to build one). Otherwise the create-session request fails with a 400 error, or every start of the sandbox fails with `s3_mount_error`. The session's agent must have the `read` tool enabled. The sandbox's execution role must be able to list and read the folder. That role is not the one in `execution_identity`.

    - `type: "s3_mount"`

    - `mount_path: string`

      Where the folder is mounted in the sandbox: a path under `/mnt/` of letters, digits, `.`, `_`, `-` and `/`, with no empty, "." or ".." segment and no trailing `/`. Up to 1024 characters, and up to 255 characters in each segment. A segment is the text between two `/`, or the text after the last `/`. Not `/mnt/workspace`, `/mnt/memory`, or anything under either.

      maxLength: 1024, pattern: ^/mnt(/[A-Za-z0-9._-]+)+$

    - `region: string`

      AWS Region of the bucket, such as `us-east-1`.

      minLength: 1, maxLength: 32, pattern: ^[a-z]{2}(-[a-z]+)+-[0-9]+$

    - `s3_uri: string`

      The S3 folder, as `s3://bucket/folder/` with one or more folder names. Up to 1024 characters, with any `{session_id}` filled in. The bucket must be a general purpose bucket. Use the bucket's name, not an access point alias. A folder name can be the template variable `{session_id}`. Send those characters as written: the service replaces them with each session's own ID when that session is created.

      maxLength: 1024, pattern: ^s3://[a-z0-9][a-z0-9.-]{1,61}[a-z0-9](/(\{session_id\}|[A-Za-z0-9][A-Za-z0-9._-]{0,254}))+/?$

- `system: optional string or null`

  System prompt. Omit to preserve; send null to clear.

  maxLength: 100000

- `tools: optional array of BetaManagedAgentsBedrockAgentToolParams or null`

  Tool configurations available to the agent. Full replacement. Omit to preserve; send empty array or null to clear. Maximum 256. `web_fetch` and `web_search` are not supported on Amazon Bedrock: a `configs` entry that names either fails with a 400 error.

  - `BetaManagedAgentsAgentToolset20260401Params object`

    Configuration for built-in agent tools. Use this to enable or disable groups of tools available to the agent.

    - `type: "agent_toolset_20260401"`

    - `configs: optional array of BetaManagedAgentsAgentToolConfigParams`

      Per-tool configuration overrides.

      - `BetaManagedAgentsBashToolConfigParams object`

        Configuration override for the bash tool.

        - `type: optional "bash"`

        - `name: "bash"`

          Must be "bash".

        - `enabled: optional boolean or null`

          Whether this tool is enabled and available to Claude. Overrides the default_config setting.

        - `permission_policy: optional BetaManagedAgentsAlwaysAllowPolicy or BetaManagedAgentsAlwaysAskPolicy or BetaManagedAgentsAutoPolicy or null`

          Permission policy for this tool. Controls whether tool calls are auto-approved or require confirmation.

          - `BetaManagedAgentsAlwaysAllowPolicy object`

            Tool calls are automatically approved without user confirmation.

            - `type: "always_allow"`

          - `BetaManagedAgentsAlwaysAskPolicy object`

            Tool calls require user confirmation before execution.

            - `type: "always_ask"`

          - `BetaManagedAgentsAutoPolicy object`

            The server decides each tool call individually: it judges, from the tool, its input, and the session content so far, whether the call is safe to execute or high-risk, and evaluates it to allow when judged safe and to deny when judged high-risk. A call the server cannot reach a judgement on evaluates to ask, or for some causes to deny, for example when the organization is out of credits or has reached a spend limit.

            - `type: "auto"`

      - `BetaManagedAgentsEditToolConfigParams object`

        Configuration override for the edit tool.

        - `type: optional "edit"`

        - `name: "edit"`

          Must be "edit".

        - `enabled: optional boolean or null`

          Whether this tool is enabled and available to Claude. Overrides the default_config setting.

        - `permission_policy: optional BetaManagedAgentsAlwaysAllowPolicy or BetaManagedAgentsAlwaysAskPolicy or BetaManagedAgentsAutoPolicy or null`

          Permission policy for this tool. Controls whether tool calls are auto-approved or require confirmation.

          - `BetaManagedAgentsAlwaysAllowPolicy object`

            Tool calls are automatically approved without user confirmation.

          - `BetaManagedAgentsAlwaysAskPolicy object`

            Tool calls require user confirmation before execution.

          - `BetaManagedAgentsAutoPolicy object`

            The server decides each tool call individually: it judges, from the tool, its input, and the session content so far, whether the call is safe to execute or high-risk, and evaluates it to allow when judged safe and to deny when judged high-risk. A call the server cannot reach a judgement on evaluates to ask, or for some causes to deny, for example when the organization is out of credits or has reached a spend limit.

      - `BetaManagedAgentsReadToolConfigParams object`

        Configuration override for the read tool.

        - `type: optional "read"`

        - `name: "read"`

          Must be "read".

        - `enabled: optional boolean or null`

          Whether this tool is enabled and available to Claude. Overrides the default_config setting.

        - `permission_policy: optional BetaManagedAgentsAlwaysAllowPolicy or BetaManagedAgentsAlwaysAskPolicy or BetaManagedAgentsAutoPolicy or null`

          Permission policy for this tool. Controls whether tool calls are auto-approved or require confirmation.

          - `BetaManagedAgentsAlwaysAllowPolicy object`

            Tool calls are automatically approved without user confirmation.

          - `BetaManagedAgentsAlwaysAskPolicy object`

            Tool calls require user confirmation before execution.

          - `BetaManagedAgentsAutoPolicy object`

            The server decides each tool call individually: it judges, from the tool, its input, and the session content so far, whether the call is safe to execute or high-risk, and evaluates it to allow when judged safe and to deny when judged high-risk. A call the server cannot reach a judgement on evaluates to ask, or for some causes to deny, for example when the organization is out of credits or has reached a spend limit.

      - `BetaManagedAgentsWriteToolConfigParams object`

        Configuration override for the write tool.

        - `type: optional "write"`

        - `name: "write"`

          Must be "write".

        - `enabled: optional boolean or null`

          Whether this tool is enabled and available to Claude. Overrides the default_config setting.

        - `permission_policy: optional BetaManagedAgentsAlwaysAllowPolicy or BetaManagedAgentsAlwaysAskPolicy or BetaManagedAgentsAutoPolicy or null`

          Permission policy for this tool. Controls whether tool calls are auto-approved or require confirmation.

          - `BetaManagedAgentsAlwaysAllowPolicy object`

            Tool calls are automatically approved without user confirmation.

          - `BetaManagedAgentsAlwaysAskPolicy object`

            Tool calls require user confirmation before execution.

          - `BetaManagedAgentsAutoPolicy object`

            The server decides each tool call individually: it judges, from the tool, its input, and the session content so far, whether the call is safe to execute or high-risk, and evaluates it to allow when judged safe and to deny when judged high-risk. A call the server cannot reach a judgement on evaluates to ask, or for some causes to deny, for example when the organization is out of credits or has reached a spend limit.

      - `BetaManagedAgentsGlobToolConfigParams object`

        Configuration override for the glob tool.

        - `type: optional "glob"`

        - `name: "glob"`

          Must be "glob".

        - `enabled: optional boolean or null`

          Whether this tool is enabled and available to Claude. Overrides the default_config setting.

        - `permission_policy: optional BetaManagedAgentsAlwaysAllowPolicy or BetaManagedAgentsAlwaysAskPolicy or BetaManagedAgentsAutoPolicy or null`

          Permission policy for this tool. Controls whether tool calls are auto-approved or require confirmation.

          - `BetaManagedAgentsAlwaysAllowPolicy object`

            Tool calls are automatically approved without user confirmation.

          - `BetaManagedAgentsAlwaysAskPolicy object`

            Tool calls require user confirmation before execution.

          - `BetaManagedAgentsAutoPolicy object`

            The server decides each tool call individually: it judges, from the tool, its input, and the session content so far, whether the call is safe to execute or high-risk, and evaluates it to allow when judged safe and to deny when judged high-risk. A call the server cannot reach a judgement on evaluates to ask, or for some causes to deny, for example when the organization is out of credits or has reached a spend limit.

      - `BetaManagedAgentsGrepToolConfigParams object`

        Configuration override for the grep tool.

        - `type: optional "grep"`

        - `name: "grep"`

          Must be "grep".

        - `enabled: optional boolean or null`

          Whether this tool is enabled and available to Claude. Overrides the default_config setting.

        - `permission_policy: optional BetaManagedAgentsAlwaysAllowPolicy or BetaManagedAgentsAlwaysAskPolicy or BetaManagedAgentsAutoPolicy or null`

          Permission policy for this tool. Controls whether tool calls are auto-approved or require confirmation.

          - `BetaManagedAgentsAlwaysAllowPolicy object`

            Tool calls are automatically approved without user confirmation.

          - `BetaManagedAgentsAlwaysAskPolicy object`

            Tool calls require user confirmation before execution.

          - `BetaManagedAgentsAutoPolicy object`

            The server decides each tool call individually: it judges, from the tool, its input, and the session content so far, whether the call is safe to execute or high-risk, and evaluates it to allow when judged safe and to deny when judged high-risk. A call the server cannot reach a judgement on evaluates to ask, or for some causes to deny, for example when the organization is out of credits or has reached a spend limit.

      - `BetaManagedAgentsWebFetchToolConfigParams object`

        Configuration override for the web_fetch tool.

        - `type: optional "web_fetch"`

        - `name: "web_fetch"`

          Must be "web_fetch".

        - `allowed_domains: optional array of string`

          Only fetch URLs whose host is one of these domains or a subdomain of one. Each entry is a plain hostname like "docs.example.com" (no scheme, port, or path). At most 64 entries; an empty list is rejected (omit the field instead). Cannot be combined with blocked_domains.

        - `blocked_domains: optional array of string`

          Never fetch URLs whose host is one of these domains or a subdomain of one. Each entry is a plain hostname like "ads.example.com" (no scheme, port, or path). At most 64 entries; an empty list is rejected (omit the field instead). Cannot be combined with allowed_domains.

        - `enabled: optional boolean or null`

          Whether this tool is enabled and available to Claude. Overrides the default_config setting.

        - `max_content_tokens: optional number or null`

          Maximum number of tokens of fetched text content to include in context per call. Does not apply to binary content such as PDFs.

          format: int32

        - `permission_policy: optional BetaManagedAgentsAlwaysAllowPolicy or BetaManagedAgentsAlwaysAskPolicy or BetaManagedAgentsAutoPolicy or null`

          Permission policy for this tool. Controls whether tool calls are auto-approved or require confirmation.

          - `BetaManagedAgentsAlwaysAllowPolicy object`

            Tool calls are automatically approved without user confirmation.

          - `BetaManagedAgentsAlwaysAskPolicy object`

            Tool calls require user confirmation before execution.

          - `BetaManagedAgentsAutoPolicy object`

            The server decides each tool call individually: it judges, from the tool, its input, and the session content so far, whether the call is safe to execute or high-risk, and evaluates it to allow when judged safe and to deny when judged high-risk. A call the server cannot reach a judgement on evaluates to ask, or for some causes to deny, for example when the organization is out of credits or has reached a spend limit.

        - `url_sources: optional BetaManagedAgentsWebFetchURLSourcesParams or null`

          Which sources contribute URLs the tool may fetch. Omit to allow every source.

          - `client_tool_results: optional BetaManagedAgentsWebFetchURLSourceToolFilterParams or null`

            Which custom tools' results contribute URLs that may be fetched: "all" (the default), "none", or an only or except list. Each name in a list must be a custom tool in the same tools array.

            - `BetaManagedAgentsWebFetchURLSourceShorthand = "all" or "none"`

              String form of a url_sources value that has no field other than its type: "all" means {"type": "all"} and "none" means {"type": "none"}.

              - `"all"`

              - `"none"`

            - `BetaManagedAgentsWebFetchURLSourceToolFilter = BetaManagedAgentsWebFetchURLSourceAll or BetaManagedAgentsWebFetchURLSourceNone or BetaManagedAgentsWebFetchURLSourceOnly or BetaManagedAgentsWebFetchURLSourceExcept`

              Which tools' results contribute URLs that may be fetched.

              - `BetaManagedAgentsWebFetchURLSourceAll object`

                Every URL from this source may be fetched. This is the default.

                - `type: "all"`

              - `BetaManagedAgentsWebFetchURLSourceNone object`

                This source contributes no URLs that may be fetched.

                - `type: "none"`

              - `BetaManagedAgentsWebFetchURLSourceOnly object`

                Only the named tools' results contribute URLs that may be fetched.

                - `type: "only"`

                - `tools: array of BetaManagedAgentsWebFetchURLSourceToolReference`

                  The tools whose results contribute. Between 1 and 128 entries, each with a different name. An empty list is rejected; use "none" to allow no tool's results.

                  - `type: "tool_reference"`

                    Must be "tool_reference".

                  - `name: string`

                    Name of the tool. Compared exactly, so upper and lower case letters are different.

                    minLength: 1, maxLength: 128

              - `BetaManagedAgentsWebFetchURLSourceExcept object`

                Every tool's results contribute URLs that may be fetched, except the named tools' results.

                - `type: "except"`

                - `tools: array of BetaManagedAgentsWebFetchURLSourceToolReference`

                  The tools whose results do not contribute. Between 1 and 128 entries, each with a different name. An empty list is rejected; use "all" to leave out no tool's results.

                  - `type: "tool_reference"`

                    Must be "tool_reference".

                  - `name: string`

                    Name of the tool. Compared exactly, so upper and lower case letters are different.

                    minLength: 1, maxLength: 128

          - `server_tool_results: optional BetaManagedAgentsWebFetchURLSourceToolFilterParams or null`

            Which of the web_search and web_fetch tools' results contribute URLs that may be fetched: "all" (the default), "none", or an only or except list. Each name in a list must be "web_search" or "web_fetch".

          - `user_input: optional BetaManagedAgentsWebFetchURLSourceUserInputParams or null`

            Whether URLs in the text of user messages may be fetched: "all" (the default) or "none".

            - `BetaManagedAgentsWebFetchURLSourceShorthand = "all" or "none"`

              String form of a url_sources value that has no field other than its type: "all" means {"type": "all"} and "none" means {"type": "none"}.

            - `BetaManagedAgentsWebFetchURLSourceUserInput = BetaManagedAgentsWebFetchURLSourceAll or BetaManagedAgentsWebFetchURLSourceNone`

              Whether URLs in the text of user messages may be fetched.

              - `BetaManagedAgentsWebFetchURLSourceAll object`

                Every URL from this source may be fetched. This is the default.

              - `BetaManagedAgentsWebFetchURLSourceNone object`

                This source contributes no URLs that may be fetched.

      - `BetaManagedAgentsWebSearchToolConfigParams object`

        Configuration override for the web_search tool.

        - `type: optional "web_search"`

        - `name: "web_search"`

          Must be "web_search".

        - `allowed_domains: optional array of string`

          Only return search results whose host is one of these domains or a subdomain of one. Each entry is a plain hostname like "docs.example.com" (no scheme or port; an optional path suffix is accepted). At most 64 entries; an empty list is rejected (omit the field instead). Cannot be combined with blocked_domains.

        - `blocked_domains: optional array of string`

          Never return search results whose host is one of these domains or a subdomain of one. Each entry is a plain hostname like "ads.example.com" (no scheme or port; an optional path suffix is accepted). At most 64 entries; an empty list is rejected (omit the field instead). Cannot be combined with allowed_domains.

        - `enabled: optional boolean or null`

          Whether this tool is enabled and available to Claude. Overrides the default_config setting.

        - `permission_policy: optional BetaManagedAgentsAlwaysAllowPolicy or BetaManagedAgentsAlwaysAskPolicy or BetaManagedAgentsAutoPolicy or null`

          Permission policy for this tool. Controls whether tool calls are auto-approved or require confirmation.

          - `BetaManagedAgentsAlwaysAllowPolicy object`

            Tool calls are automatically approved without user confirmation.

          - `BetaManagedAgentsAlwaysAskPolicy object`

            Tool calls require user confirmation before execution.

          - `BetaManagedAgentsAutoPolicy object`

            The server decides each tool call individually: it judges, from the tool, its input, and the session content so far, whether the call is safe to execute or high-risk, and evaluates it to allow when judged safe and to deny when judged high-risk. A call the server cannot reach a judgement on evaluates to ask, or for some causes to deny, for example when the organization is out of credits or has reached a spend limit.

        - `user_location: optional BetaManagedAgentsUserLocation or null`

          Approximate user location for search result localization.

          - `type: "approximate"`

            Location precision. Only "approximate" is supported.

          - `city: optional string or null`

            City name.

            minLength: 1, maxLength: 255

          - `country: optional string or null`

            Two-letter ISO 3166-1 country code, uppercase.

            pattern: ^[A-Z]{2}$

          - `region: optional string or null`

            Region or state name.

            minLength: 1, maxLength: 255

          - `timezone: optional string or null`

            IANA timezone identifier, e.g. "America/Los_Angeles".

            minLength: 1, maxLength: 255

    - `default_config: optional BetaManagedAgentsAgentToolsetDefaultConfigParams or null`

      Default configuration applied to all tools in this set.

      - `enabled: optional boolean or null`

        Whether tools are enabled and available to Claude by default. Defaults to true if not specified.

      - `permission_policy: optional BetaManagedAgentsAlwaysAllowPolicy or BetaManagedAgentsAlwaysAskPolicy or BetaManagedAgentsAutoPolicy or null`

        Default permission policy for tools. Controls whether tool calls are auto-approved or require confirmation.

        - `BetaManagedAgentsAlwaysAllowPolicy object`

          Tool calls are automatically approved without user confirmation.

        - `BetaManagedAgentsAlwaysAskPolicy object`

          Tool calls require user confirmation before execution.

        - `BetaManagedAgentsAutoPolicy object`

          The server decides each tool call individually: it judges, from the tool, its input, and the session content so far, whether the call is safe to execute or high-risk, and evaluates it to allow when judged safe and to deny when judged high-risk. A call the server cannot reach a judgement on evaluates to ask, or for some causes to deny, for example when the organization is out of credits or has reached a spend limit.

  - `BetaManagedAgentsMCPToolsetParams object`

    Configuration for tools from an MCP server defined in `mcp_servers`.

    - `type: "mcp_toolset"`

    - `mcp_server_name: string`

      Name of the MCP server. Must match a server name from the mcp_servers array. 1-255 characters.

      minLength: 1, maxLength: 255

    - `configs: optional array of BetaManagedAgentsMCPToolConfigParams`

      Per-tool configuration overrides.

      - `name: string`

        Name of the MCP tool to configure. 1-128 characters.

        minLength: 1, maxLength: 128

      - `enabled: optional boolean or null`

        Whether this tool is enabled. Overrides the `default_config` setting.

      - `permission_policy: optional BetaManagedAgentsAlwaysAllowPolicy or BetaManagedAgentsAlwaysAskPolicy or BetaManagedAgentsAutoPolicy or null`

        Permission policy for this tool. Overrides the `default_config` setting.

        - `BetaManagedAgentsAlwaysAllowPolicy object`

          Tool calls are automatically approved without user confirmation.

        - `BetaManagedAgentsAlwaysAskPolicy object`

          Tool calls require user confirmation before execution.

        - `BetaManagedAgentsAutoPolicy object`

          The server decides each tool call individually: it judges, from the tool, its input, and the session content so far, whether the call is safe to execute or high-risk, and evaluates it to allow when judged safe and to deny when judged high-risk. A call the server cannot reach a judgement on evaluates to ask, or for some causes to deny, for example when the organization is out of credits or has reached a spend limit.

    - `default_config: optional BetaManagedAgentsMCPToolsetDefaultConfigParams or null`

      Default configuration for all tools from this server.

      - `enabled: optional boolean or null`

        Whether tools are enabled by default. Defaults to true if not specified.

      - `permission_policy: optional BetaManagedAgentsAlwaysAllowPolicy or BetaManagedAgentsAlwaysAskPolicy or BetaManagedAgentsAutoPolicy or null`

        Default permission policy for tools from this server.

        - `BetaManagedAgentsAlwaysAllowPolicy object`

          Tool calls are automatically approved without user confirmation.

        - `BetaManagedAgentsAlwaysAskPolicy object`

          Tool calls require user confirmation before execution.

        - `BetaManagedAgentsAutoPolicy object`

          The server decides each tool call individually: it judges, from the tool, its input, and the session content so far, whether the call is safe to execute or high-risk, and evaluates it to allow when judged safe and to deny when judged high-risk. A call the server cannot reach a judgement on evaluates to ask, or for some causes to deny, for example when the organization is out of credits or has reached a spend limit.

  - `BetaManagedAgentsCustomToolParams object`

    A custom tool that the API client runs rather than the agent. Calls reach the client as `agent.custom_tool_use` events, and each event says what the client does next. The tool's `permission_policy` sets how the server decides each call: it allows the call (`always_allow`), asks for a `user.tool_confirmation` first (`always_ask`), or judges each call and can allow it, ask or refuse it (`auto`).

    - `type: "custom"`

    - `description: string`

      Description of what the tool does, shown to the agent to help it decide when to use the tool.

      minLength: 1

    - `input_schema: BetaManagedAgentsCustomToolInputSchema`

      JSON Schema defining the expected input parameters for the tool.

      - `type: "object"`

      - `properties: optional map[unknown] or null`

      - `required: optional array of string or null`

    - `name: string`

      Unique name for the tool. 1-128 characters; letters, digits, underscores, and hyphens.

      minLength: 1, maxLength: 128, pattern: ^[a-zA-Z0-9_-]{1,128}$

    - `permission_policy: optional BetaManagedAgentsAlwaysAllowPolicy or BetaManagedAgentsAlwaysAskPolicy or BetaManagedAgentsAutoPolicy or null`

      Permission policy for this tool, evaluated by the server for each call. The decision is in `evaluated_permission` on the call's `agent.custom_tool_use` event. On allow the client runs the tool and sends `user.custom_tool_result`. On ask the client first answers with `user.tool_confirmation` naming the event id and, if it allowed the call, runs the tool and sends `user.custom_tool_result` for the same id. On deny the client does not run the tool: the server closes the call with an error result itself, any result the client sends for that id has no effect, and the agent continues. Defaults to always_allow.

      - `BetaManagedAgentsAlwaysAllowPolicy object`

        Tool calls are automatically approved without user confirmation.

      - `BetaManagedAgentsAlwaysAskPolicy object`

        Tool calls require user confirmation before execution.

      - `BetaManagedAgentsAutoPolicy object`

        The server decides each tool call individually: it judges, from the tool, its input, and the session content so far, whether the call is safe to execute or high-risk, and evaluates it to allow when judged safe and to deny when judged high-risk. A call the server cannot reach a judgement on evaluates to ask, or for some causes to deny, for example when the organization is out of credits or has reached a spend limit.

  - `BetaManagedAgentsMemoryToolset20261030Params object`

    Gives an agent the memory tools, through which it reads and writes the memory stores attached to its session. An entry with `type` alone enables every memory tool with `always_allow`.

    A thread is offered a memory tool only if its own agent's entry enables it and the session has a `memory_store` resource. A writing tool also needs a store attached `read_write`.

    - `type: "memory_toolset_20261030"`

    - `configs: optional array of BetaManagedAgentsMemoryToolConfigParams or null`

      Per-tool configuration overrides. Null is treated as an empty array.

      - `type: optional BetaManagedAgentsMemoryToolName`

        Optional. Must equal `name`.

        - `"memory_list"`

        - `"memory_read"`

        - `"memory_search"`

        - `"memory_write"`

        - `"memory_str_replace"`

        - `"memory_append"`

        - `"memory_delete"`

      - `name: BetaManagedAgentsMemoryToolName`

        The memory tool this entry configures. At most one entry per tool.

      - `enabled: optional boolean or null`

        Whether this tool is enabled and available to Claude. Overrides the default_config setting.

      - `permission_policy: optional BetaManagedAgentsAlwaysAllowPolicy or BetaManagedAgentsAlwaysAskPolicy or BetaManagedAgentsAutoPolicy or null`

        Permission policy for this tool. Overrides the default_config setting.

        - `BetaManagedAgentsAlwaysAllowPolicy object`

          Tool calls are automatically approved without user confirmation.

        - `BetaManagedAgentsAlwaysAskPolicy object`

          Tool calls require user confirmation before execution.

        - `BetaManagedAgentsAutoPolicy object`

          The server decides each tool call individually: it judges, from the tool, its input, and the session content so far, whether the call is safe to execute or high-risk, and evaluates it to allow when judged safe and to deny when judged high-risk. A call the server cannot reach a judgement on evaluates to ask, or for some causes to deny, for example when the organization is out of credits or has reached a spend limit.

    - `default_config: optional BetaManagedAgentsAgentToolsetDefaultConfigParams or null`

      Default configuration applied to all tools in this set. Defaults: `enabled` true, `permission_policy` `always_allow`.

- `version: optional number or null`

  The agent's current version, used to prevent concurrent overwrites. Obtain this value from a create or retrieve response. Must be at least 1 if specified. When supplied, the request fails if it does not match the server's current version; omit, or send null, to apply the update unconditionally.

  format: int32

## Returns

- `BetaManagedAgentsBedrockAgent object`

  A Managed Agents `agent` on Amazon Bedrock.

  - `type: "agent"`

  - `id: string`

    Unique identifier of the agent.

    pattern: ^agent_(local_)?01[1-9A-HJ-NP-Za-km-z]{22}$

  - `archived_at: string or null`

    When the agent was archived. Null if not archived.

    format: date-time

  - `created_at: string`

    When version 1 was created. The same on every version.

    format: date-time

  - `created_by: BetaManagedAgentsCallerIdentity or null`

    The caller that created the agent. The same on every version. Null when no creator was recorded.

    - `BetaManagedAgentsPersonActor object`

      A person who signed in through an identity provider.

      - `type: "person_actor"`

      - `issuer: string`

        The person's identity provider.

        maxLength: 512

      - `subject: string`

        The person's subject at that identity provider.

        maxLength: 1024

    - `BetaManagedAgentsRoleActor object`

      An IAM role.

      - `type: "role_actor"`

      - `arn: string`

        The IAM role's ARN.

        maxLength: 768

      - `role_id: string`

        The IAM role's unique ID.

        maxLength: 128

    - `BetaManagedAgentsIAMUserActor object`

      An IAM user.

      - `type: "iam_user_actor"`

      - `arn: string`

        The IAM user's ARN at the time of the request. Renaming the user changes its ARN and not its ID.

        maxLength: 768

      - `iam_user_id: string`

        The IAM user's unique ID.

        maxLength: 128

    - `BetaManagedAgentsRootUserActor object`

      The root user of an AWS account.

      - `type: "root_user_actor"`

      - `arn: string`

        The root user's ARN.

        maxLength: 768

  - `description: string or null`

    Description of what the agent does. Null until set.

  - `mcp_servers: array of BetaManagedAgentsGatewayMCPServer`

    MCP servers the agent connects to.

    - `BetaManagedAgentsAWSAgentCoreGatewayMCPServer object`

      MCP server connection through an Amazon Bedrock AgentCore gateway as returned in API responses.

      - `type: "aws_agentcore_gateway"`

      - `gateway_arn: string`

        ARN of the gateway.

      - `name: string`

        Unique name of this server, referenced by mcp_toolset configurations.

  - `metadata: map[string]`

    Arbitrary key-value metadata.

  - `model: BetaManagedAgentsModelConfig`

    Model the agent uses.

    - `id: BetaManagedAgentsModel`

      The model that will power your agent.

      See [models](https://docs.anthropic.com/en/docs/models-overview) for additional details and options.

      - `"claude-opus-5-6"`

        Powerful intelligence for coding, knowledge work, and long-running agents

      - `"claude-sonnet-5-6"`

        Efficient model for coding and agents

      - `"claude-fable-5-2"`

        Built for the most ambitious work in coding, enterprise workflows, and the sciences

      - `"claude-haiku-5-5"`

        Fastest model for high-volume, real-time tasks

      - `"claude-sonnet-5-5"`

        Efficient model for coding and agents

      - `"claude-opus-5-5"`

        Powerful intelligence for coding, knowledge work, and long-running agents

      - `"claude-fable-5-1"`

        Frontier intelligence for ambitious tasks across coding, scientific discovery, and enterprise workflows

      - `"claude-sonnet-5"`

        Efficient model for coding and agents

      - `"claude-fable-5"`

        Next generation of intelligence for the hardest knowledge work and coding problems

      - `"claude-opus-5"`

        Powerful intelligence for long-running agents and coding

      - `"claude-opus-4-8"`

        Powerful intelligence for long-running agents and coding

      - `"claude-opus-4-7"`

        Powerful intelligence for long-running agents and coding

      - `"claude-opus-4-6"`

        Powerful intelligence for long-running agents and coding

      - `"claude-sonnet-4-6"`

        Best combination of speed and intelligence

      - `"claude-haiku-4-5"`

      - `"claude-haiku-4-5-20251001"`

      - `"claude-opus-4-5"`

        **Deprecated**: Will reach end-of-life on January 22, 2027. Please migrate to claude-opus-5-5. Visit https://docs.anthropic.com/en/docs/resources/model-deprecations for more information.

        Powerful intelligence for long-running agents and coding

      - `"claude-opus-4-5-20251101"`

        **Deprecated**: Will reach end-of-life on January 22, 2027. Please migrate to claude-opus-5-5. Visit https://docs.anthropic.com/en/docs/resources/model-deprecations for more information.

        Powerful intelligence for long-running agents and coding

      - `string`

    - `effort: optional BetaManagedAgentsEffortLow or BetaManagedAgentsEffortMedium or BetaManagedAgentsEffortHigh or 2 more`

      How hard Claude works on each inference call. One of `low`, `medium`, `high`, `xhigh`, `max`. Always present; resolved to the per-model default at save time when not supplied.

      - `BetaManagedAgentsEffortLow object`

        Low effort. Favors latency over reasoning depth.

        - `type: "low"`

      - `BetaManagedAgentsEffortMedium object`

        Medium effort. Balances latency and reasoning depth.

        - `type: "medium"`

      - `BetaManagedAgentsEffortHigh object`

        High effort. Favors reasoning depth.

        - `type: "high"`

      - `BetaManagedAgentsEffortXHigh object`

        Extra-high effort. Not all models accept this level.

        - `type: "xhigh"`

      - `BetaManagedAgentsEffortMax object`

        Maximum effort. Favors reasoning depth over latency.

        - `type: "max"`

    - `inference_geo: optional string`

      Geographic region for model inference. When unset, requests fall through to the workspace's default_inference_geo.

    - `speed: optional "standard" or "fast"`

      Inference speed mode. `fast` provides significantly faster output token generation at premium pricing. Defaults to `standard`. Not all models support `fast`; invalid combinations are rejected at create time.

      - `"standard"`

      - `"fast"`

  - `multiagent: BetaManagedAgentsBedrockMultiagent or null`

    Multiagent orchestration configuration. Null when the agent is single-threaded.

    - `BetaManagedAgentsBedrockMultiagentCoordinator object`

      Resolved coordinator topology with a concrete agent roster.

      - `type: "coordinator"`

      - `agents: array of BetaManagedAgentsBedrockMultiagentRosterEntry`

        Agents the coordinator may spawn as session threads, each resolved to a specific version.

        - `BetaManagedAgentsAgentReference object`

          A resolved agent reference with a concrete version.

          - `type: "agent"`

          - `id: string`

          - `version: number`

            format: int32

  - `name: string`

    Human-readable name of the agent.

  - `resource_arn: string or null`

    ARN of the agent itself, not of an IAM role. It never changes. Null for an agent that was created without one.

    maxLength: 512

  - `skills: array of BetaManagedAgentsSandboxSkill`

    Folders of skills available to the agent.

    - `BetaManagedAgentsSandboxPathSkill object`

      A folder in the session's sandbox that contains skills, as returned in API responses.

      - `type: "sandbox_path"`

      - `path: string`

        Absolute path of the folder.

    - `BetaManagedAgentsS3MountSkill object`

      An S3 folder that contains skills, as returned in API responses.

      - `type: "s3_mount"`

      - `mount_path: string`

        Where the folder is mounted in the sandbox.

      - `region: string`

        AWS Region of the bucket.

      - `s3_uri: string`

        The S3 folder, with exactly one trailing `/`. `{session_id}` is returned as written.

  - `system: string or null`

    System prompt. Null until set.

  - `tools: array of BetaManagedAgentsBedrockAgentTool`

    Tool configurations available to the agent, with every default filled in.

    - `BetaManagedAgentsAgentToolset20260401 object`

      - `type: "agent_toolset_20260401"`

      - `configs: array of BetaManagedAgentsAgentToolConfig`

        - `BetaManagedAgentsBashToolConfig object`

          Configuration for the bash tool.

          - `type: "bash"`

          - `enabled: boolean`

          - `name: "bash"`

          - `permission_policy: BetaManagedAgentsAlwaysAllowPolicy or BetaManagedAgentsAlwaysAskPolicy or BetaManagedAgentsAutoPolicy`

            Permission policy for tool execution.

            - `BetaManagedAgentsAlwaysAllowPolicy object`

              Tool calls are automatically approved without user confirmation.

              - `type: "always_allow"`

            - `BetaManagedAgentsAlwaysAskPolicy object`

              Tool calls require user confirmation before execution.

              - `type: "always_ask"`

            - `BetaManagedAgentsAutoPolicy object`

              The server decides each tool call individually: it judges, from the tool, its input, and the session content so far, whether the call is safe to execute or high-risk, and evaluates it to allow when judged safe and to deny when judged high-risk. A call the server cannot reach a judgement on evaluates to ask, or for some causes to deny, for example when the organization is out of credits or has reached a spend limit.

              - `type: "auto"`

        - `BetaManagedAgentsEditToolConfig object`

          Configuration for the edit tool.

          - `type: "edit"`

          - `enabled: boolean`

          - `name: "edit"`

          - `permission_policy: BetaManagedAgentsAlwaysAllowPolicy or BetaManagedAgentsAlwaysAskPolicy or BetaManagedAgentsAutoPolicy`

            Permission policy for tool execution.

            - `BetaManagedAgentsAlwaysAllowPolicy object`

              Tool calls are automatically approved without user confirmation.

            - `BetaManagedAgentsAlwaysAskPolicy object`

              Tool calls require user confirmation before execution.

            - `BetaManagedAgentsAutoPolicy object`

              The server decides each tool call individually: it judges, from the tool, its input, and the session content so far, whether the call is safe to execute or high-risk, and evaluates it to allow when judged safe and to deny when judged high-risk. A call the server cannot reach a judgement on evaluates to ask, or for some causes to deny, for example when the organization is out of credits or has reached a spend limit.

        - `BetaManagedAgentsReadToolConfig object`

          Configuration for the read tool.

          - `type: "read"`

          - `enabled: boolean`

          - `name: "read"`

          - `permission_policy: BetaManagedAgentsAlwaysAllowPolicy or BetaManagedAgentsAlwaysAskPolicy or BetaManagedAgentsAutoPolicy`

            Permission policy for tool execution.

            - `BetaManagedAgentsAlwaysAllowPolicy object`

              Tool calls are automatically approved without user confirmation.

            - `BetaManagedAgentsAlwaysAskPolicy object`

              Tool calls require user confirmation before execution.

            - `BetaManagedAgentsAutoPolicy object`

              The server decides each tool call individually: it judges, from the tool, its input, and the session content so far, whether the call is safe to execute or high-risk, and evaluates it to allow when judged safe and to deny when judged high-risk. A call the server cannot reach a judgement on evaluates to ask, or for some causes to deny, for example when the organization is out of credits or has reached a spend limit.

        - `BetaManagedAgentsWriteToolConfig object`

          Configuration for the write tool.

          - `type: "write"`

          - `enabled: boolean`

          - `name: "write"`

          - `permission_policy: BetaManagedAgentsAlwaysAllowPolicy or BetaManagedAgentsAlwaysAskPolicy or BetaManagedAgentsAutoPolicy`

            Permission policy for tool execution.

            - `BetaManagedAgentsAlwaysAllowPolicy object`

              Tool calls are automatically approved without user confirmation.

            - `BetaManagedAgentsAlwaysAskPolicy object`

              Tool calls require user confirmation before execution.

            - `BetaManagedAgentsAutoPolicy object`

              The server decides each tool call individually: it judges, from the tool, its input, and the session content so far, whether the call is safe to execute or high-risk, and evaluates it to allow when judged safe and to deny when judged high-risk. A call the server cannot reach a judgement on evaluates to ask, or for some causes to deny, for example when the organization is out of credits or has reached a spend limit.

        - `BetaManagedAgentsGlobToolConfig object`

          Configuration for the glob tool.

          - `type: "glob"`

          - `enabled: boolean`

          - `name: "glob"`

          - `permission_policy: BetaManagedAgentsAlwaysAllowPolicy or BetaManagedAgentsAlwaysAskPolicy or BetaManagedAgentsAutoPolicy`

            Permission policy for tool execution.

            - `BetaManagedAgentsAlwaysAllowPolicy object`

              Tool calls are automatically approved without user confirmation.

            - `BetaManagedAgentsAlwaysAskPolicy object`

              Tool calls require user confirmation before execution.

            - `BetaManagedAgentsAutoPolicy object`

              The server decides each tool call individually: it judges, from the tool, its input, and the session content so far, whether the call is safe to execute or high-risk, and evaluates it to allow when judged safe and to deny when judged high-risk. A call the server cannot reach a judgement on evaluates to ask, or for some causes to deny, for example when the organization is out of credits or has reached a spend limit.

        - `BetaManagedAgentsGrepToolConfig object`

          Configuration for the grep tool.

          - `type: "grep"`

          - `enabled: boolean`

          - `name: "grep"`

          - `permission_policy: BetaManagedAgentsAlwaysAllowPolicy or BetaManagedAgentsAlwaysAskPolicy or BetaManagedAgentsAutoPolicy`

            Permission policy for tool execution.

            - `BetaManagedAgentsAlwaysAllowPolicy object`

              Tool calls are automatically approved without user confirmation.

            - `BetaManagedAgentsAlwaysAskPolicy object`

              Tool calls require user confirmation before execution.

            - `BetaManagedAgentsAutoPolicy object`

              The server decides each tool call individually: it judges, from the tool, its input, and the session content so far, whether the call is safe to execute or high-risk, and evaluates it to allow when judged safe and to deny when judged high-risk. A call the server cannot reach a judgement on evaluates to ask, or for some causes to deny, for example when the organization is out of credits or has reached a spend limit.

        - `BetaManagedAgentsWebFetchToolConfig object`

          Configuration for the web_fetch tool.

          - `type: "web_fetch"`

          - `enabled: boolean`

          - `name: "web_fetch"`

          - `permission_policy: BetaManagedAgentsAlwaysAllowPolicy or BetaManagedAgentsAlwaysAskPolicy or BetaManagedAgentsAutoPolicy`

            Permission policy for tool execution.

            - `BetaManagedAgentsAlwaysAllowPolicy object`

              Tool calls are automatically approved without user confirmation.

            - `BetaManagedAgentsAlwaysAskPolicy object`

              Tool calls require user confirmation before execution.

            - `BetaManagedAgentsAutoPolicy object`

              The server decides each tool call individually: it judges, from the tool, its input, and the session content so far, whether the call is safe to execute or high-risk, and evaluates it to allow when judged safe and to deny when judged high-risk. A call the server cannot reach a judgement on evaluates to ask, or for some causes to deny, for example when the organization is out of credits or has reached a spend limit.

          - `url_sources: BetaManagedAgentsWebFetchURLSources or null`

            Which sources contribute URLs the tool may fetch, always in the object form. Null when not set, which allows every source.

            - `client_tool_results: BetaManagedAgentsWebFetchURLSourceToolFilter or null`

              Which custom tools' results contribute URLs that may be fetched. Null when not set, which allows every custom tool's results.

              - `BetaManagedAgentsWebFetchURLSourceAll object`

                Every URL from this source may be fetched. This is the default.

                - `type: "all"`

              - `BetaManagedAgentsWebFetchURLSourceNone object`

                This source contributes no URLs that may be fetched.

                - `type: "none"`

              - `BetaManagedAgentsWebFetchURLSourceOnly object`

                Only the named tools' results contribute URLs that may be fetched.

                - `type: "only"`

                - `tools: array of BetaManagedAgentsWebFetchURLSourceToolReference`

                  The tools whose results contribute. Between 1 and 128 entries, each with a different name. An empty list is rejected; use "none" to allow no tool's results.

                  - `type: "tool_reference"`

                    Must be "tool_reference".

                  - `name: string`

                    Name of the tool. Compared exactly, so upper and lower case letters are different.

                    minLength: 1, maxLength: 128

              - `BetaManagedAgentsWebFetchURLSourceExcept object`

                Every tool's results contribute URLs that may be fetched, except the named tools' results.

                - `type: "except"`

                - `tools: array of BetaManagedAgentsWebFetchURLSourceToolReference`

                  The tools whose results do not contribute. Between 1 and 128 entries, each with a different name. An empty list is rejected; use "all" to leave out no tool's results.

                  - `type: "tool_reference"`

                    Must be "tool_reference".

                  - `name: string`

                    Name of the tool. Compared exactly, so upper and lower case letters are different.

                    minLength: 1, maxLength: 128

            - `server_tool_results: BetaManagedAgentsWebFetchURLSourceToolFilter or null`

              Which of the web_search and web_fetch tools' results contribute URLs that may be fetched. Null when not set, which allows both.

            - `user_input: BetaManagedAgentsWebFetchURLSourceUserInput or null`

              Whether URLs in the text of user messages may be fetched. Null when not set, which allows them.

              - `BetaManagedAgentsWebFetchURLSourceAll object`

                Every URL from this source may be fetched. This is the default.

              - `BetaManagedAgentsWebFetchURLSourceNone object`

                This source contributes no URLs that may be fetched.

          - `allowed_domains: optional array of string`

          - `blocked_domains: optional array of string`

          - `max_content_tokens: optional number or null`

            format: int32

        - `BetaManagedAgentsWebSearchToolConfig object`

          Configuration for the web_search tool.

          - `type: "web_search"`

          - `enabled: boolean`

          - `name: "web_search"`

          - `permission_policy: BetaManagedAgentsAlwaysAllowPolicy or BetaManagedAgentsAlwaysAskPolicy or BetaManagedAgentsAutoPolicy`

            Permission policy for tool execution.

            - `BetaManagedAgentsAlwaysAllowPolicy object`

              Tool calls are automatically approved without user confirmation.

            - `BetaManagedAgentsAlwaysAskPolicy object`

              Tool calls require user confirmation before execution.

            - `BetaManagedAgentsAutoPolicy object`

              The server decides each tool call individually: it judges, from the tool, its input, and the session content so far, whether the call is safe to execute or high-risk, and evaluates it to allow when judged safe and to deny when judged high-risk. A call the server cannot reach a judgement on evaluates to ask, or for some causes to deny, for example when the organization is out of credits or has reached a spend limit.

          - `allowed_domains: optional array of string`

          - `blocked_domains: optional array of string`

          - `user_location: optional BetaManagedAgentsUserLocation or null`

            Approximate user location for search result localization.

            - `type: "approximate"`

              Location precision. Only "approximate" is supported.

            - `city: optional string or null`

              City name.

              minLength: 1, maxLength: 255

            - `country: optional string or null`

              Two-letter ISO 3166-1 country code, uppercase.

              pattern: ^[A-Z]{2}$

            - `region: optional string or null`

              Region or state name.

              minLength: 1, maxLength: 255

            - `timezone: optional string or null`

              IANA timezone identifier, e.g. "America/Los_Angeles".

              minLength: 1, maxLength: 255

      - `default_config: BetaManagedAgentsAgentToolsetDefaultConfig`

        Resolved default configuration for agent tools.

        - `enabled: boolean`

        - `permission_policy: BetaManagedAgentsAlwaysAllowPolicy or BetaManagedAgentsAlwaysAskPolicy or BetaManagedAgentsAutoPolicy`

          Permission policy for tool execution.

          - `BetaManagedAgentsAlwaysAllowPolicy object`

            Tool calls are automatically approved without user confirmation.

          - `BetaManagedAgentsAlwaysAskPolicy object`

            Tool calls require user confirmation before execution.

          - `BetaManagedAgentsAutoPolicy object`

            The server decides each tool call individually: it judges, from the tool, its input, and the session content so far, whether the call is safe to execute or high-risk, and evaluates it to allow when judged safe and to deny when judged high-risk. A call the server cannot reach a judgement on evaluates to ask, or for some causes to deny, for example when the organization is out of credits or has reached a spend limit.

    - `BetaManagedAgentsMCPToolset object`

      - `type: "mcp_toolset"`

      - `configs: array of BetaManagedAgentsMCPToolConfig`

        - `enabled: boolean`

        - `name: string`

        - `permission_policy: BetaManagedAgentsAlwaysAllowPolicy or BetaManagedAgentsAlwaysAskPolicy or BetaManagedAgentsAutoPolicy`

          Permission policy for tool execution.

          - `BetaManagedAgentsAlwaysAllowPolicy object`

            Tool calls are automatically approved without user confirmation.

          - `BetaManagedAgentsAlwaysAskPolicy object`

            Tool calls require user confirmation before execution.

          - `BetaManagedAgentsAutoPolicy object`

            The server decides each tool call individually: it judges, from the tool, its input, and the session content so far, whether the call is safe to execute or high-risk, and evaluates it to allow when judged safe and to deny when judged high-risk. A call the server cannot reach a judgement on evaluates to ask, or for some causes to deny, for example when the organization is out of credits or has reached a spend limit.

      - `default_config: BetaManagedAgentsMCPToolsetDefaultConfig`

        Resolved default configuration for all tools from an MCP server.

        - `enabled: boolean`

        - `permission_policy: BetaManagedAgentsAlwaysAllowPolicy or BetaManagedAgentsAlwaysAskPolicy or BetaManagedAgentsAutoPolicy`

          Permission policy for tool execution.

          - `BetaManagedAgentsAlwaysAllowPolicy object`

            Tool calls are automatically approved without user confirmation.

          - `BetaManagedAgentsAlwaysAskPolicy object`

            Tool calls require user confirmation before execution.

          - `BetaManagedAgentsAutoPolicy object`

            The server decides each tool call individually: it judges, from the tool, its input, and the session content so far, whether the call is safe to execute or high-risk, and evaluates it to allow when judged safe and to deny when judged high-risk. A call the server cannot reach a judgement on evaluates to ask, or for some causes to deny, for example when the organization is out of credits or has reached a spend limit.

      - `mcp_server_name: string`

    - `BetaManagedAgentsCustomTool object`

      A custom tool as returned in API responses.

      - `type: "custom"`

      - `description: string`

      - `input_schema: BetaManagedAgentsCustomToolInputSchema`

        JSON Schema for custom tool input parameters.

        - `type: "object"`

        - `properties: optional map[unknown] or null`

        - `required: optional array of string or null`

      - `name: string`

      - `permission_policy: optional BetaManagedAgentsAlwaysAllowPolicy or BetaManagedAgentsAlwaysAskPolicy or BetaManagedAgentsAutoPolicy`

        Permission policy for this tool. Can be absent when none was set, which means always_allow.

        - `BetaManagedAgentsAlwaysAllowPolicy object`

          Tool calls are automatically approved without user confirmation.

        - `BetaManagedAgentsAlwaysAskPolicy object`

          Tool calls require user confirmation before execution.

        - `BetaManagedAgentsAutoPolicy object`

          The server decides each tool call individually: it judges, from the tool, its input, and the session content so far, whether the call is safe to execute or high-risk, and evaluates it to allow when judged safe and to deny when judged high-risk. A call the server cannot reach a judgement on evaluates to ask, or for some causes to deny, for example when the organization is out of credits or has reached a spend limit.

    - `BetaManagedAgentsMemoryToolset20261030 object`

      The memory toolset of an agent, with every default filled in.

      - `type: "memory_toolset_20261030"`

      - `configs: array of BetaManagedAgentsMemoryToolConfig`

        The entries the request sent, in its order. Empty if it sent none.

        - `type: BetaManagedAgentsMemoryToolName`

          The same value as `name`.

          - `"memory_list"`

          - `"memory_read"`

          - `"memory_search"`

          - `"memory_write"`

          - `"memory_str_replace"`

          - `"memory_append"`

          - `"memory_delete"`

        - `enabled: boolean`

        - `name: BetaManagedAgentsMemoryToolName`

          Memory tool identifier. `memory_list`, `memory_read` and `memory_search` read. `memory_write`, `memory_str_replace`, `memory_append` and `memory_delete` write.

        - `permission_policy: BetaManagedAgentsAlwaysAllowPolicy or BetaManagedAgentsAlwaysAskPolicy or BetaManagedAgentsAutoPolicy`

          Permission policy for tool execution.

          - `BetaManagedAgentsAlwaysAllowPolicy object`

            Tool calls are automatically approved without user confirmation.

          - `BetaManagedAgentsAlwaysAskPolicy object`

            Tool calls require user confirmation before execution.

          - `BetaManagedAgentsAutoPolicy object`

            The server decides each tool call individually: it judges, from the tool, its input, and the session content so far, whether the call is safe to execute or high-risk, and evaluates it to allow when judged safe and to deny when judged high-risk. A call the server cannot reach a judgement on evaluates to ask, or for some causes to deny, for example when the organization is out of credits or has reached a spend limit.

      - `default_config: BetaManagedAgentsAgentToolsetDefaultConfig`

        Resolved default configuration for agent tools.

  - `updated_at: string`

    When this version was written.

    format: date-time

  - `version: number`

    The agent's current version. Starts at 1 and increments when an update changes the agent.

    format: int32

  - `execution_identity: optional BetaManagedAgentsBedrockExecutionIdentity or null`

    The IAM role that a session of this agent can take when its create-session request names no role (see the text of `execution_identity` on create session), as an object: `{"type": "aws_role", "role_arn": "<role ARN>"}`. This field does not limit the roles of the agent's sessions: a create-session request can name another role. It is not the execution role of the session's sandbox. This field is null only for an agent that was stored with no role, which no request can create.

    - `BetaManagedAgentsAWSRoleExecutionIdentity object`

      An AWS IAM role principal as returned in API responses.

      - `type: "aws_role"`

      - `role_arn: string`

        The IAM role's ARN.

## Example

```bash
curl https://bedrock.$AWS_REGION.amazonaws.com/anthropic/v1/agents/$AGENT_ID \
    -H 'Content-Type: application/json' \
    -H 'anthropic-version: 2026-10-21' \
    -H 'anthropic-beta: managed-agents-2026-04-01' \
    --aws-sigv4 "aws:amz:$AWS_REGION:bedrock" \
    --user "$AWS_ACCESS_KEY_ID:$AWS_SECRET_ACCESS_KEY" \
    -H "x-amz-security-token: $AWS_SESSION_TOKEN" \
    -d '{
          "system": "You are a general-purpose agent that can research, write code, run commands, and use connected tools to complete the user'\''s task end to end.",
          "version": 1
        }'
```

### Response (200)

```json
{
  "id": "agent_011CZkYpogX7uDKUyvBTophP",
  "archived_at": null,
  "created_at": "2026-03-15T10:00:00Z",
  "created_by": {
    "arn": "arn:aws:iam::111122223333:role/ExampleRole",
    "role_id": "AROAEXAMPLEID",
    "type": "role_actor"
  },
  "description": "A general-purpose starter agent.",
  "mcp_servers": [
    {
      "gateway_arn": "arn:aws:bedrock-agentcore:us-east-1:111122223333:gateway/example-gateway-a1b2c3d4e5",
      "name": "example-mcp",
      "type": "aws_agentcore_gateway"
    }
  ],
  "metadata": {
    "foo": "bar"
  },
  "model": {
    "id": "us.anthropic.claude-sonnet-5-5",
    "effort": {
      "type": "low"
    },
    "inference_geo": "inference_geo",
    "speed": "standard"
  },
  "multiagent": null,
  "name": "My First Agent",
  "resource_arn": null,
  "skills": [
    {
      "path": "/workspace/skills",
      "type": "sandbox_path"
    }
  ],
  "system": "You are a general-purpose agent that can research, write code, run commands, and use connected tools to complete the user's task end to end.",
  "tools": [
    {
      "configs": [],
      "default_config": {
        "enabled": true,
        "permission_policy": {
          "type": "always_ask"
        }
      },
      "type": "agent_toolset_20260401"
    },
    {
      "configs": [],
      "default_config": {
        "enabled": true,
        "permission_policy": {
          "type": "always_ask"
        }
      },
      "mcp_server_name": "example-mcp",
      "type": "mcp_toolset"
    }
  ],
  "type": "agent",
  "updated_at": "2026-03-15T10:00:00Z",
  "version": 1,
  "execution_identity": {
    "role_arn": "arn:aws:iam::111122223333:role/ExampleAgentRole",
    "type": "aws_role"
  }
}
```