---
title: Update Agent
url: https://platform.claude.com/docs/en/api/beta/agents/update
---

# Update Agent

See the [Amazon Bedrock version](/docs/en/api/http/beta/bedrock/agents/update.md) of this page.

**POST** `/v1/agents/{agent_id}`

Update Agent

## Path parameters

- `agent_id: string`

  Unique identifier of the agent to update.

## Headers

- `"anthropic-version": optional string`

  The version of the Claude API you want to use.

  Read more about versioning and our version history [here](https://platform.claude.com/docs/en/api/versioning?sdk=http).

- `"anthropic-beta": optional array of AnthropicBeta`

  This endpoint is in beta: requests must send `managed-agents-2026-04-01` in this header.

  - `string`

  - `"computer-use-2024-10-22"`

  - `"computer-use-2025-01-24"`

  - `"output-128k-2025-02-19"`

  - `"mcp-client-2025-04-04"`

  - `"mcp-client-2025-11-20"`

  - `"dev-full-thinking-2025-05-14"`

  - `"interleaved-thinking-2025-05-14"`

  - `"code-execution-2025-05-22"`

  - `"context-1m-2025-08-07"`

  - `"context-management-2025-06-27"`

  - `"model-context-window-exceeded-2025-08-26"`

  - `"fast-mode-2026-02-01"`

  - `"output-300k-2026-03-24"`

  - `"user-profiles-2026-03-24"`

  - `"user-profiles-2026-08-18"`

  - `"user-profiles-2026-09-04"`

  - `"advisor-tool-2026-03-01"`

  - `"managed-agents-2026-04-01"`

  - `"dreaming-2026-04-21"`

  - `"thinking-token-count-2026-05-13"`

  - `"server-side-fallback-2026-06-01"`

  - `"server-side-fallback-2026-07-01"`

  - `"fallback-credit-2026-06-01"`

  - `"fallback-credit-2026-07-01"`

  - `"agent-memory-2026-07-22"`

  - `"mid-conversation-tool-changes-2026-07-01"`

  - `"compact-2026-01-12"`

  - `"computer-use-2025-11-24"`

  - `"mcp-tunnels-2026-06-22"`

  - `"structured-outputs-2025-11-13"`

  - `"task-budgets-2026-03-13"`

  - `"thinking-display-updates-2026-08-18"`

  - `"mid-conversation-output-config-2026-07-01"`

  - `"thinking-binding-controls-2026-08-01"`

  - `"mid-conversation-system-clear-at-2026-08-21"`

  - `"compact-2026-09-04"`

  - `"inline-tools-2026-09-15"`

  - `"mcp-client-2026-09-15"`

  - `"ce-plugins-2026-09-01"`

  - `"spend-limit-reads-2026-09-26"`

  - `"telemetry-destinations-2026-08-11"`

  - `"webhooks-2026-10-07"`

  - `"admin-user-sign-out-2026-10-08"`

  - `"message-threads-2026-08-12"`

  - `"analytics-usage-cost-2026-08-24"`

  - `"experimental-claude-tag-2026-10-21"`

  - `"admin-ip-allowlist-2026-10-22"`

  - `"ce-claude-code-managed-settings-2026-10-06"`

  - `"ce-connectors-2026-09-16"`

  - `"ce-project-tags-2026-10-09"`

  - `"efs-2026-10-01"`

  - `"google-managed-data-controls-2026-09-01"`

  - `"mcp-client-2026-11-21"`

  - `"platform-efs-attestation-2026-11-05"`

  - `"resumption-2026-10-08"`

  - `"thinking-display-titles-2026-12-01"`

  - `"user-profiles-billing-2026-10-01"`

- `"anthropic-workspace-id": optional string`

  Optional header to select the Workspace for this request. The value is a Workspace ID (for example, `wrkspc_011CZkZaBF1tNoB5wlCeusgy`).

  Only needed for credentials that can act on more than one Workspace. A credential that belongs to a specific Workspace may omit it; if sent, it must match that Workspace.

## Body parameters

- `description: optional string or null`

  Description. Omit to preserve; send empty string or null to clear.

  maxLength: 2048

- `execution_identity: optional BetaManagedAgentsExecutionIdentityParams or null`

  Execution principal for runs of this agent. Full replacement. Omit to preserve; send null or `{"type": "service_account"}` to restore the default.

  - `BetaManagedAgentsAWSRoleExecutionIdentityParams object`

    An AWS IAM role principal.

    - `type: "aws_role"`

    - `role_arn: string`

      The IAM role's ARN, e.g. "arn:aws:iam::123456789012:role/my-agent-runner". Maximum 2048 characters.

      maxLength: 2048, pattern: ^arn:aws(-[a-z]+)*:iam::[0-9]{12}:role/[\w+=,.@/-]+$

  - `BetaManagedAgentsServiceAccountExecutionIdentityParams object`

    The Anthropic-managed service account — the default execution principal. Carries no identifier.

    - `type: "service_account"`

- `mcp_servers: optional array of BetaManagedAgentsURLMCPServerParams or null`

  MCP servers. Full replacement. Omit to preserve; send empty array or `null` to clear. Names must be unique. Maximum 20. Every server must be referenced by an `mcp_toolset` in the agent's resulting `tools`; unreferenced servers are rejected. See the [MCP connector guide](https://platform.claude.com/docs/en/managed-agents/mcp-connector?sdk=http).

  - `type: "url"`

  - `name: string`

    Unique name for this server, referenced by mcp_toolset configurations. 1-255 characters.

    minLength: 1, maxLength: 255

  - `url: string`

    Endpoint URL for the MCP server.

    maxLength: 2048

- `metadata: optional map[string] or null`

  Metadata patch. Set a key to a string to upsert it, or to null to delete it. Omit the field to preserve. The stored bag is limited to 16 keys (up to 64 chars each) with values up to 512 chars.

- `model: optional BetaManagedAgentsModel or BetaManagedAgentsModelConfigParams`

  Model identifier. Accepts the [model string](https://platform.claude.com/docs/en/about-claude/models/overview?sdk=http#latest-models-comparison), e.g. `claude-opus-5-5`, or a `model_config` object for additional configuration control. Omit to preserve. Cannot be cleared.

  - `BetaManagedAgentsModel = "claude-opus-5-6" or "claude-sonnet-5-6" or "claude-fable-5-2" or 15 more or string`

    The model that will power your agent.

    See [models](https://docs.anthropic.com/en/docs/models-overview) for additional details and options.

    - `"claude-opus-5-6"`

      Powerful intelligence for coding, knowledge work, and long-running agents

    - `"claude-sonnet-5-6"`

      Efficient model for coding and agents

    - `"claude-fable-5-2"`

      Built for the most ambitious work in coding, enterprise workflows, and the sciences

    - `"claude-haiku-5-5"`

      Fastest model for high-volume, real-time tasks

    - `"claude-sonnet-5-5"`

      Efficient model for coding and agents

    - `"claude-opus-5-5"`

      Powerful intelligence for coding, knowledge work, and long-running agents

    - `"claude-fable-5-1"`

      Frontier intelligence for ambitious tasks across coding, scientific discovery, and enterprise workflows

    - `"claude-sonnet-5"`

      Efficient model for coding and agents

    - `"claude-fable-5"`

      Next generation of intelligence for the hardest knowledge work and coding problems

    - `"claude-opus-5"`

      Powerful intelligence for long-running agents and coding

    - `"claude-opus-4-8"`

      Powerful intelligence for long-running agents and coding

    - `"claude-opus-4-7"`

      Powerful intelligence for long-running agents and coding

    - `"claude-opus-4-6"`

      Powerful intelligence for long-running agents and coding

    - `"claude-sonnet-4-6"`

      Best combination of speed and intelligence

    - `"claude-haiku-4-5"`

    - `"claude-haiku-4-5-20251001"`

    - `"claude-opus-4-5"`

      **Deprecated**: Will reach end-of-life on January 22, 2027. Please migrate to claude-opus-5-5. Visit https://docs.anthropic.com/en/docs/resources/model-deprecations for more information.

      Powerful intelligence for long-running agents and coding

    - `"claude-opus-4-5-20251101"`

      **Deprecated**: Will reach end-of-life on January 22, 2027. Please migrate to claude-opus-5-5. Visit https://docs.anthropic.com/en/docs/resources/model-deprecations for more information.

      Powerful intelligence for long-running agents and coding

    - `string`

  - `BetaManagedAgentsModelConfigParams object`

    An object that defines additional configuration control over model use

    - `id: BetaManagedAgentsModel`

      The model that will power your agent.

      See [models](https://docs.anthropic.com/en/docs/models-overview) for additional details and options.

    - `effort: optional "low" or "medium" or "high" or 2 more or BetaManagedAgentsEffortLow or BetaManagedAgentsEffortMedium or 3 more or null`

      How hard Claude works on each inference call. Accepts a bare level string (`"high"`) or `{"type": "high"}`. On create, omitting it resolves the per-model default; on update, omitting it leaves the stored value unchanged.

      - `"low"`

        Low effort. Favors latency over reasoning depth.

      - `"medium"`

        Medium effort. Balances latency and reasoning depth.

      - `"high"`

        High effort. Favors reasoning depth.

      - `"xhigh"`

        Extra-high effort. Not all models accept this level.

      - `"max"`

        Maximum effort. Favors reasoning depth over latency.

      - `BetaManagedAgentsEffortLow object`

        Low effort. Favors latency over reasoning depth.

        - `type: "low"`

      - `BetaManagedAgentsEffortMedium object`

        Medium effort. Balances latency and reasoning depth.

        - `type: "medium"`

      - `BetaManagedAgentsEffortHigh object`

        High effort. Favors reasoning depth.

        - `type: "high"`

      - `BetaManagedAgentsEffortXHigh object`

        Extra-high effort. Not all models accept this level.

        - `type: "xhigh"`

      - `BetaManagedAgentsEffortMax object`

        Maximum effort. Favors reasoning depth over latency.

        - `type: "max"`

    - `inference_geo: optional string or null`

      Geographic region for model inference. When unset, requests fall through to the workspace's default_inference_geo. On update, `model` is whole-object replacement — omitting inference_geo clears it.

    - `speed: optional "standard" or "fast" or null`

      Inference speed mode. `fast` provides significantly faster output token generation at premium pricing. Defaults to `standard`. Not all models support `fast`; invalid combinations are rejected at create time.

      - `"standard"`

      - `"fast"`

- `multiagent: optional BetaManagedAgentsMultiagentParams or null`

  Multiagent orchestration configuration. Full replacement. Omit to preserve; send null to clear.

  - `BetaManagedAgentsMultiagentCoordinatorParams object`

    Recommendation: use `multiagent_20261001` instead of `coordinator`. A coordinator topology: the session's primary thread orchestrates work by spawning session threads, each running an agent drawn from the `agents` roster.

    - `type: "coordinator"`

    - `agents: array of BetaManagedAgentsMultiagentRosterEntryParams`

      Agents the coordinator may spawn as session threads. 1–20 entries. Each entry is an agent ID string, a versioned `{"type":"agent","id","version"}` reference, or `{"type":"self"}` to allow recursive self-invocation. Entries must reference distinct agents (after resolving `self` and string forms); at most one `self`. Referenced agents must exist, must not be archived, and must not themselves have `multiagent` set (depth limit 1).

      - `string`

      - `BetaManagedAgentsAgentParams object`

        Specification for an Agent. Provide a specific `version` or use the short-form `agent="agent_id"` for the most recent version

        - `type: "agent"`

        - `id: string`

          The `agent` ID.

          minLength: 1, maxLength: 128

        - `version: optional number`

          The specific `agent` version to use. Omit to use the latest version. Must be at least 1 if specified.

          format: int32

      - `BetaManagedAgentsMultiagentSelfParams object`

        Sentinel roster entry meaning "the agent that owns this configuration". Resolved server-side to a concrete agent reference.

        - `type: "self"`

      - `BetaManagedAgentsAdvisorParams object`

        Platform advisor roster entry: a model the session's primary thread may consult mid-turn. At most one per roster; the entry occupies the roster name `anthropic.advisor`.

        - `type: "advisor"`

        - `model: string`

          A Claude model id. The model must be permitted as an advisor for this agent's model.

          minLength: 1, maxLength: 256

  - `BetaManagedAgentsMultiagent20261001Params object`

    Multiagent configuration with three members, each enabled or disabled on its own. On an update, if the agent's stored `multiagent` also has type `multiagent_20261001`, this configuration is merged into the stored one, level by level, instead of replacing it. A key that the update omits keeps its stored value. A key sent as null takes its default, on create as well, so `"workflows": null` enables workflows. An object sent with a `type` other than the stored one replaces the stored object, and the keys that it omits take their defaults. A `predefined_agents` list that is sent replaces the stored list. Every object that is sent needs its `type`, and an enabled `advisor` needs its `model`. Other validation applies to the merged result.

    - `type: "multiagent_20261001"`

    - `advisor: optional BetaManagedAgentsMultiagentAdvisorParams or null`

      Whether the session's primary thread can consult an advisor model. Defaults to disabled.

      - `BetaManagedAgentsMultiagentAdvisorEnabledParams object`

        The session's primary thread can consult `model` mid-turn.

        - `type: "enabled"`

        - `model: string`

          A Claude model id. The model must be permitted as an advisor for this agent's model.

          minLength: 1, maxLength: 256

      - `BetaManagedAgentsMultiagentAdvisorDisabledParams object`

        The agent has no advisor.

        - `type: "disabled"`

    - `subagents: optional BetaManagedAgentsMultiagentSubagentsParams or null`

      Whether the agent can spawn session threads. Defaults to enabled.

      - `BetaManagedAgentsMultiagentSubagentsEnabledParams object`

        The agent can spawn session threads. Each thread runs a predefined agent, which is a saved agent in `predefined_agents`, or an inline agent, which the agent defines when it spawns the thread and which is not saved. If `inline_agents` is disabled, `predefined_agents` must name at least one agent.

        - `type: "enabled"`

        - `inline_agents: optional BetaManagedAgentsMultiagentInlineAgentsParams or null`

          Whether the agent can define inline agents when it spawns session threads. Defaults to enabled.

          - `BetaManagedAgentsMultiagentInlineAgentsEnabledParams object`

            The agent can define inline agents.

            - `type: "enabled"`

          - `BetaManagedAgentsMultiagentInlineAgentsDisabledParams object`

            The agent cannot define inline agents.

            - `type: "disabled"`

        - `predefined_agents: optional array of BetaManagedAgentsMultiagentPredefinedAgentParams or null`

          Predefined agents that this agent can spawn as session threads. At most 20. Defaults to null. Null and an empty list both mean no predefined agents. This list is separate from `workflows.predefined_agents`, and an agent in one list is not added to the other.

          - `string`

          - `BetaManagedAgentsAgentParams object`

            Specification for an Agent. Provide a specific `version` or use the short-form `agent="agent_id"` for the most recent version

          - `BetaManagedAgentsMultiagentSelfParams object`

            Sentinel roster entry meaning "the agent that owns this configuration". Resolved server-side to a concrete agent reference.

      - `BetaManagedAgentsMultiagentSubagentsDisabledParams object`

        The agent cannot spawn session threads.

        - `type: "disabled"`

    - `workflows: optional BetaManagedAgentsMultiagentWorkflowsParams or null`

      Whether the agent can start workflow runs. Defaults to enabled.

      - `BetaManagedAgentsMultiagentWorkflowsEnabledParams object`

        The agent can start workflow runs. Each run follows a plan, a program that the agent writes. A plan can use predefined agents, which are the saved agents in `predefined_agents`, and inline agents, which it defines itself and which are not saved. If `inline_agents` is disabled, `predefined_agents` must name at least one agent.

        - `type: "enabled"`

        - `inline_agents: optional BetaManagedAgentsMultiagentInlineAgentsParams or null`

          Whether a run's plan can define inline agents. Defaults to enabled.

        - `predefined_agents: optional array of BetaManagedAgentsMultiagentPredefinedAgentParams or null`

          Predefined agents that a run's plan can use. At most 20. Defaults to null. Null and an empty list both mean no predefined agents. This list is separate from `subagents.predefined_agents`, and an agent in one list is not added to the other.

          - `string`

          - `BetaManagedAgentsAgentParams object`

            Specification for an Agent. Provide a specific `version` or use the short-form `agent="agent_id"` for the most recent version

          - `BetaManagedAgentsMultiagentSelfParams object`

            Sentinel roster entry meaning "the agent that owns this configuration". Resolved server-side to a concrete agent reference.

      - `BetaManagedAgentsMultiagentWorkflowsDisabledParams object`

        The agent cannot start workflow runs.

        - `type: "disabled"`

- `name: optional string`

  Human-readable name. Must be non-empty. Omit to preserve. Cannot be cleared.

  maxLength: 256

- `skills: optional array of BetaManagedAgentsSkillParams or null`

  Skills. Full replacement. Omit to preserve; send empty array or null to clear.

  - `BetaManagedAgentsAnthropicSkillParams object`

    An Anthropic-managed skill.

    - `type: "anthropic"`

    - `skill_id: string`

      Identifier of the Anthropic skill (e.g., "xlsx").

      minLength: 1, maxLength: 64

    - `version: optional string or null`

      Version to pin. Defaults to latest if omitted.

      minLength: 1, maxLength: 64

  - `BetaManagedAgentsCustomSkillParams object`

    A user-created custom skill.

    - `type: "custom"`

    - `skill_id: string`

      Tagged ID of the custom skill (e.g., "skill_01XJ5...").

      minLength: 1, maxLength: 64

    - `version: optional string or null`

      Version to pin. Defaults to latest if omitted.

      minLength: 1, maxLength: 64

- `system: optional string or null`

  System prompt. Up to 400,000 bytes of UTF-8 text. Omit to preserve; send empty string or null to clear.

- `tools: optional array of BetaManagedAgentsAgentToolset20260401Params or BetaManagedAgentsMCPToolsetParams or BetaManagedAgentsCustomToolParams or null`

  Tool configurations available to the agent. Full replacement. Omit to preserve; send empty array or null to clear. Maximum of 256 tools across all toolsets allowed.

  - `BetaManagedAgentsAgentToolset20260401Params object`

    Configuration for built-in agent tools. Use this to enable or disable groups of tools available to the agent.

    - `type: "agent_toolset_20260401"`

    - `configs: optional array of BetaManagedAgentsAgentToolConfigParams`

      Per-tool configuration overrides.

      - `BetaManagedAgentsBashToolConfigParams object`

        Configuration override for the bash tool.

        - `type: optional "bash"`

        - `name: "bash"`

          Must be "bash".

        - `enabled: optional boolean or null`

          Whether this tool is enabled and available to Claude. Overrides the default_config setting.

        - `permission_policy: optional BetaManagedAgentsAlwaysAllowPolicy or BetaManagedAgentsAlwaysAskPolicy or BetaManagedAgentsAutoPolicy or null`

          Permission policy for this tool. Controls whether tool calls are auto-approved or require confirmation.

          - `BetaManagedAgentsAlwaysAllowPolicy object`

            Tool calls are automatically approved without user confirmation.

            - `type: "always_allow"`

          - `BetaManagedAgentsAlwaysAskPolicy object`

            Tool calls require user confirmation before execution.

            - `type: "always_ask"`

          - `BetaManagedAgentsAutoPolicy object`

            The server decides each tool call individually: it judges, from the tool, its input, and the session content so far, whether the call is safe to execute or high-risk, and evaluates it to allow when judged safe and to deny when judged high-risk. A call the server cannot reach a judgement on evaluates to ask, or for some causes to deny, for example when the organization is out of credits or has reached a spend limit.

            - `type: "auto"`

      - `BetaManagedAgentsEditToolConfigParams object`

        Configuration override for the edit tool.

        - `type: optional "edit"`

        - `name: "edit"`

          Must be "edit".

        - `enabled: optional boolean or null`

          Whether this tool is enabled and available to Claude. Overrides the default_config setting.

        - `permission_policy: optional BetaManagedAgentsAlwaysAllowPolicy or BetaManagedAgentsAlwaysAskPolicy or BetaManagedAgentsAutoPolicy or null`

          Permission policy for this tool. Controls whether tool calls are auto-approved or require confirmation.

          - `BetaManagedAgentsAlwaysAllowPolicy object`

            Tool calls are automatically approved without user confirmation.

          - `BetaManagedAgentsAlwaysAskPolicy object`

            Tool calls require user confirmation before execution.

          - `BetaManagedAgentsAutoPolicy object`

            The server decides each tool call individually: it judges, from the tool, its input, and the session content so far, whether the call is safe to execute or high-risk, and evaluates it to allow when judged safe and to deny when judged high-risk. A call the server cannot reach a judgement on evaluates to ask, or for some causes to deny, for example when the organization is out of credits or has reached a spend limit.

      - `BetaManagedAgentsReadToolConfigParams object`

        Configuration override for the read tool.

        - `type: optional "read"`

        - `name: "read"`

          Must be "read".

        - `enabled: optional boolean or null`

          Whether this tool is enabled and available to Claude. Overrides the default_config setting.

        - `permission_policy: optional BetaManagedAgentsAlwaysAllowPolicy or BetaManagedAgentsAlwaysAskPolicy or BetaManagedAgentsAutoPolicy or null`

          Permission policy for this tool. Controls whether tool calls are auto-approved or require confirmation.

          - `BetaManagedAgentsAlwaysAllowPolicy object`

            Tool calls are automatically approved without user confirmation.

          - `BetaManagedAgentsAlwaysAskPolicy object`

            Tool calls require user confirmation before execution.

          - `BetaManagedAgentsAutoPolicy object`

            The server decides each tool call individually: it judges, from the tool, its input, and the session content so far, whether the call is safe to execute or high-risk, and evaluates it to allow when judged safe and to deny when judged high-risk. A call the server cannot reach a judgement on evaluates to ask, or for some causes to deny, for example when the organization is out of credits or has reached a spend limit.

      - `BetaManagedAgentsWriteToolConfigParams object`

        Configuration override for the write tool.

        - `type: optional "write"`

        - `name: "write"`

          Must be "write".

        - `enabled: optional boolean or null`

          Whether this tool is enabled and available to Claude. Overrides the default_config setting.

        - `permission_policy: optional BetaManagedAgentsAlwaysAllowPolicy or BetaManagedAgentsAlwaysAskPolicy or BetaManagedAgentsAutoPolicy or null`

          Permission policy for this tool. Controls whether tool calls are auto-approved or require confirmation.

          - `BetaManagedAgentsAlwaysAllowPolicy object`

            Tool calls are automatically approved without user confirmation.

          - `BetaManagedAgentsAlwaysAskPolicy object`

            Tool calls require user confirmation before execution.

          - `BetaManagedAgentsAutoPolicy object`

            The server decides each tool call individually: it judges, from the tool, its input, and the session content so far, whether the call is safe to execute or high-risk, and evaluates it to allow when judged safe and to deny when judged high-risk. A call the server cannot reach a judgement on evaluates to ask, or for some causes to deny, for example when the organization is out of credits or has reached a spend limit.

      - `BetaManagedAgentsGlobToolConfigParams object`

        Configuration override for the glob tool.

        - `type: optional "glob"`

        - `name: "glob"`

          Must be "glob".

        - `enabled: optional boolean or null`

          Whether this tool is enabled and available to Claude. Overrides the default_config setting.

        - `permission_policy: optional BetaManagedAgentsAlwaysAllowPolicy or BetaManagedAgentsAlwaysAskPolicy or BetaManagedAgentsAutoPolicy or null`

          Permission policy for this tool. Controls whether tool calls are auto-approved or require confirmation.

          - `BetaManagedAgentsAlwaysAllowPolicy object`

            Tool calls are automatically approved without user confirmation.

          - `BetaManagedAgentsAlwaysAskPolicy object`

            Tool calls require user confirmation before execution.

          - `BetaManagedAgentsAutoPolicy object`

            The server decides each tool call individually: it judges, from the tool, its input, and the session content so far, whether the call is safe to execute or high-risk, and evaluates it to allow when judged safe and to deny when judged high-risk. A call the server cannot reach a judgement on evaluates to ask, or for some causes to deny, for example when the organization is out of credits or has reached a spend limit.

      - `BetaManagedAgentsGrepToolConfigParams object`

        Configuration override for the grep tool.

        - `type: optional "grep"`

        - `name: "grep"`

          Must be "grep".

        - `enabled: optional boolean or null`

          Whether this tool is enabled and available to Claude. Overrides the default_config setting.

        - `permission_policy: optional BetaManagedAgentsAlwaysAllowPolicy or BetaManagedAgentsAlwaysAskPolicy or BetaManagedAgentsAutoPolicy or null`

          Permission policy for this tool. Controls whether tool calls are auto-approved or require confirmation.

          - `BetaManagedAgentsAlwaysAllowPolicy object`

            Tool calls are automatically approved without user confirmation.

          - `BetaManagedAgentsAlwaysAskPolicy object`

            Tool calls require user confirmation before execution.

          - `BetaManagedAgentsAutoPolicy object`

            The server decides each tool call individually: it judges, from the tool, its input, and the session content so far, whether the call is safe to execute or high-risk, and evaluates it to allow when judged safe and to deny when judged high-risk. A call the server cannot reach a judgement on evaluates to ask, or for some causes to deny, for example when the organization is out of credits or has reached a spend limit.

      - `BetaManagedAgentsWebFetchToolConfigParams object`

        Configuration override for the web_fetch tool.

        - `type: optional "web_fetch"`

        - `name: "web_fetch"`

          Must be "web_fetch".

        - `allowed_domains: optional array of string`

          Only fetch URLs whose host is one of these domains or a subdomain of one. Each entry is a plain hostname like "docs.example.com" (no scheme, port, or path). At most 64 entries; an empty list is rejected (omit the field instead). Cannot be combined with blocked_domains.

        - `blocked_domains: optional array of string`

          Never fetch URLs whose host is one of these domains or a subdomain of one. Each entry is a plain hostname like "ads.example.com" (no scheme, port, or path). At most 64 entries; an empty list is rejected (omit the field instead). Cannot be combined with allowed_domains.

        - `enabled: optional boolean or null`

          Whether this tool is enabled and available to Claude. Overrides the default_config setting.

        - `max_content_tokens: optional number or null`

          Maximum number of tokens of fetched text content to include in context per call. Does not apply to binary content such as PDFs.

          format: int32

        - `permission_policy: optional BetaManagedAgentsAlwaysAllowPolicy or BetaManagedAgentsAlwaysAskPolicy or BetaManagedAgentsAutoPolicy or null`

          Permission policy for this tool. Controls whether tool calls are auto-approved or require confirmation.

          - `BetaManagedAgentsAlwaysAllowPolicy object`

            Tool calls are automatically approved without user confirmation.

          - `BetaManagedAgentsAlwaysAskPolicy object`

            Tool calls require user confirmation before execution.

          - `BetaManagedAgentsAutoPolicy object`

            The server decides each tool call individually: it judges, from the tool, its input, and the session content so far, whether the call is safe to execute or high-risk, and evaluates it to allow when judged safe and to deny when judged high-risk. A call the server cannot reach a judgement on evaluates to ask, or for some causes to deny, for example when the organization is out of credits or has reached a spend limit.

        - `url_sources: optional BetaManagedAgentsWebFetchURLSourcesParams or null`

          Which sources contribute URLs the tool may fetch. Omit to allow every source.

          - `client_tool_results: optional BetaManagedAgentsWebFetchURLSourceToolFilterParams or null`

            Which custom tools' results contribute URLs that may be fetched: "all" (the default), "none", or an only or except list. Each name in a list must be a custom tool in the same tools array.

            - `BetaManagedAgentsWebFetchURLSourceShorthand = "all" or "none"`

              String form of a url_sources value that has no field other than its type: "all" means {"type": "all"} and "none" means {"type": "none"}.

              - `"all"`

              - `"none"`

            - `BetaManagedAgentsWebFetchURLSourceToolFilter = BetaManagedAgentsWebFetchURLSourceAll or BetaManagedAgentsWebFetchURLSourceNone or BetaManagedAgentsWebFetchURLSourceOnly or BetaManagedAgentsWebFetchURLSourceExcept`

              Which tools' results contribute URLs that may be fetched.

              - `BetaManagedAgentsWebFetchURLSourceAll object`

                Every URL from this source may be fetched. This is the default.

                - `type: "all"`

              - `BetaManagedAgentsWebFetchURLSourceNone object`

                This source contributes no URLs that may be fetched.

                - `type: "none"`

              - `BetaManagedAgentsWebFetchURLSourceOnly object`

                Only the named tools' results contribute URLs that may be fetched.

                - `type: "only"`

                - `tools: array of BetaManagedAgentsWebFetchURLSourceToolReference`

                  The tools whose results contribute. Between 1 and 128 entries, each with a different name. An empty list is rejected; use "none" to allow no tool's results.

                  - `type: "tool_reference"`

                    Must be "tool_reference".

                  - `name: string`

                    Name of the tool. Compared exactly, so upper and lower case letters are different.

                    minLength: 1, maxLength: 128

              - `BetaManagedAgentsWebFetchURLSourceExcept object`

                Every tool's results contribute URLs that may be fetched, except the named tools' results.

                - `type: "except"`

                - `tools: array of BetaManagedAgentsWebFetchURLSourceToolReference`

                  The tools whose results do not contribute. Between 1 and 128 entries, each with a different name. An empty list is rejected; use "all" to leave out no tool's results.

                  - `type: "tool_reference"`

                    Must be "tool_reference".

                  - `name: string`

                    Name of the tool. Compared exactly, so upper and lower case letters are different.

                    minLength: 1, maxLength: 128

          - `server_tool_results: optional BetaManagedAgentsWebFetchURLSourceToolFilterParams or null`

            Which of the web_search and web_fetch tools' results contribute URLs that may be fetched: "all" (the default), "none", or an only or except list. Each name in a list must be "web_search" or "web_fetch".

          - `user_input: optional BetaManagedAgentsWebFetchURLSourceUserInputParams or null`

            Whether URLs in the text of user messages may be fetched: "all" (the default) or "none".

            - `BetaManagedAgentsWebFetchURLSourceShorthand = "all" or "none"`

              String form of a url_sources value that has no field other than its type: "all" means {"type": "all"} and "none" means {"type": "none"}.

            - `BetaManagedAgentsWebFetchURLSourceUserInput = BetaManagedAgentsWebFetchURLSourceAll or BetaManagedAgentsWebFetchURLSourceNone`

              Whether URLs in the text of user messages may be fetched.

              - `BetaManagedAgentsWebFetchURLSourceAll object`

                Every URL from this source may be fetched. This is the default.

              - `BetaManagedAgentsWebFetchURLSourceNone object`

                This source contributes no URLs that may be fetched.

      - `BetaManagedAgentsWebSearchToolConfigParams object`

        Configuration override for the web_search tool.

        - `type: optional "web_search"`

        - `name: "web_search"`

          Must be "web_search".

        - `allowed_domains: optional array of string`

          Only return search results whose host is one of these domains or a subdomain of one. Each entry is a plain hostname like "docs.example.com" (no scheme or port; an optional path suffix is accepted). At most 64 entries; an empty list is rejected (omit the field instead). Cannot be combined with blocked_domains.

        - `blocked_domains: optional array of string`

          Never return search results whose host is one of these domains or a subdomain of one. Each entry is a plain hostname like "ads.example.com" (no scheme or port; an optional path suffix is accepted). At most 64 entries; an empty list is rejected (omit the field instead). Cannot be combined with allowed_domains.

        - `enabled: optional boolean or null`

          Whether this tool is enabled and available to Claude. Overrides the default_config setting.

        - `permission_policy: optional BetaManagedAgentsAlwaysAllowPolicy or BetaManagedAgentsAlwaysAskPolicy or BetaManagedAgentsAutoPolicy or null`

          Permission policy for this tool. Controls whether tool calls are auto-approved or require confirmation.

          - `BetaManagedAgentsAlwaysAllowPolicy object`

            Tool calls are automatically approved without user confirmation.

          - `BetaManagedAgentsAlwaysAskPolicy object`

            Tool calls require user confirmation before execution.

          - `BetaManagedAgentsAutoPolicy object`

            The server decides each tool call individually: it judges, from the tool, its input, and the session content so far, whether the call is safe to execute or high-risk, and evaluates it to allow when judged safe and to deny when judged high-risk. A call the server cannot reach a judgement on evaluates to ask, or for some causes to deny, for example when the organization is out of credits or has reached a spend limit.

        - `user_location: optional BetaManagedAgentsUserLocation or null`

          Approximate user location for search result localization.

          - `type: "approximate"`

            Location precision. Only "approximate" is supported.

          - `city: optional string or null`

            City name.

            minLength: 1, maxLength: 255

          - `country: optional string or null`

            Two-letter ISO 3166-1 country code, uppercase.

            pattern: ^[A-Z]{2}$

          - `region: optional string or null`

            Region or state name.

            minLength: 1, maxLength: 255

          - `timezone: optional string or null`

            IANA timezone identifier, e.g. "America/Los_Angeles".

            minLength: 1, maxLength: 255

    - `default_config: optional BetaManagedAgentsAgentToolsetDefaultConfigParams or null`

      Default configuration applied to all tools in this set.

      - `enabled: optional boolean or null`

        Whether tools are enabled and available to Claude by default. Defaults to true if not specified.

      - `permission_policy: optional BetaManagedAgentsAlwaysAllowPolicy or BetaManagedAgentsAlwaysAskPolicy or BetaManagedAgentsAutoPolicy or null`

        Default permission policy for tools. Controls whether tool calls are auto-approved or require confirmation.

        - `BetaManagedAgentsAlwaysAllowPolicy object`

          Tool calls are automatically approved without user confirmation.

        - `BetaManagedAgentsAlwaysAskPolicy object`

          Tool calls require user confirmation before execution.

        - `BetaManagedAgentsAutoPolicy object`

          The server decides each tool call individually: it judges, from the tool, its input, and the session content so far, whether the call is safe to execute or high-risk, and evaluates it to allow when judged safe and to deny when judged high-risk. A call the server cannot reach a judgement on evaluates to ask, or for some causes to deny, for example when the organization is out of credits or has reached a spend limit.

  - `BetaManagedAgentsMCPToolsetParams object`

    Configuration for tools from an MCP server defined in `mcp_servers`.

    - `type: "mcp_toolset"`

    - `mcp_server_name: string`

      Name of the MCP server. Must match a server name from the mcp_servers array. 1-255 characters.

      minLength: 1, maxLength: 255

    - `configs: optional array of BetaManagedAgentsMCPToolConfigParams`

      Per-tool configuration overrides.

      - `name: string`

        Name of the MCP tool to configure. 1-128 characters.

        minLength: 1, maxLength: 128

      - `enabled: optional boolean or null`

        Whether this tool is enabled. Overrides the `default_config` setting.

      - `permission_policy: optional BetaManagedAgentsAlwaysAllowPolicy or BetaManagedAgentsAlwaysAskPolicy or BetaManagedAgentsAutoPolicy or null`

        Permission policy for this tool. Overrides the `default_config` setting.

        - `BetaManagedAgentsAlwaysAllowPolicy object`

          Tool calls are automatically approved without user confirmation.

        - `BetaManagedAgentsAlwaysAskPolicy object`

          Tool calls require user confirmation before execution.

        - `BetaManagedAgentsAutoPolicy object`

          The server decides each tool call individually: it judges, from the tool, its input, and the session content so far, whether the call is safe to execute or high-risk, and evaluates it to allow when judged safe and to deny when judged high-risk. A call the server cannot reach a judgement on evaluates to ask, or for some causes to deny, for example when the organization is out of credits or has reached a spend limit.

    - `default_config: optional BetaManagedAgentsMCPToolsetDefaultConfigParams or null`

      Default configuration for all tools from this server.

      - `enabled: optional boolean or null`

        Whether tools are enabled by default. Defaults to true if not specified.

      - `permission_policy: optional BetaManagedAgentsAlwaysAllowPolicy or BetaManagedAgentsAlwaysAskPolicy or BetaManagedAgentsAutoPolicy or null`

        Default permission policy for tools from this server.

        - `BetaManagedAgentsAlwaysAllowPolicy object`

          Tool calls are automatically approved without user confirmation.

        - `BetaManagedAgentsAlwaysAskPolicy object`

          Tool calls require user confirmation before execution.

        - `BetaManagedAgentsAutoPolicy object`

          The server decides each tool call individually: it judges, from the tool, its input, and the session content so far, whether the call is safe to execute or high-risk, and evaluates it to allow when judged safe and to deny when judged high-risk. A call the server cannot reach a judgement on evaluates to ask, or for some causes to deny, for example when the organization is out of credits or has reached a spend limit.

  - `BetaManagedAgentsCustomToolParams object`

    A custom tool that the API client runs rather than the agent. Calls reach the client as `agent.custom_tool_use` events, and each event says what the client does next. The tool's `permission_policy` sets how the server decides each call: it allows the call (`always_allow`), asks for a `user.tool_confirmation` first (`always_ask`), or judges each call and can allow it, ask or refuse it (`auto`).

    - `type: "custom"`

    - `description: string`

      Description of what the tool does, shown to the agent to help it decide when to use the tool.

      minLength: 1

    - `input_schema: BetaManagedAgentsCustomToolInputSchema`

      JSON Schema defining the expected input parameters for the tool.

      - `type: "object"`

      - `properties: optional map[unknown] or null`

      - `required: optional array of string or null`

    - `name: string`

      Unique name for the tool. 1-128 characters; letters, digits, underscores, and hyphens.

      minLength: 1, maxLength: 128, pattern: ^[a-zA-Z0-9_-]{1,128}$

    - `permission_policy: optional BetaManagedAgentsAlwaysAllowPolicy or BetaManagedAgentsAlwaysAskPolicy or BetaManagedAgentsAutoPolicy or null`

      Permission policy for this tool, evaluated by the server for each call. The decision is in `evaluated_permission` on the call's `agent.custom_tool_use` event. On allow the client runs the tool and sends `user.custom_tool_result`. On ask the client first answers with `user.tool_confirmation` naming the event id and, if it allowed the call, runs the tool and sends `user.custom_tool_result` for the same id. On deny the client does not run the tool: the server closes the call with an error result itself, any result the client sends for that id has no effect, and the agent continues. Defaults to always_allow.

      - `BetaManagedAgentsAlwaysAllowPolicy object`

        Tool calls are automatically approved without user confirmation.

      - `BetaManagedAgentsAlwaysAskPolicy object`

        Tool calls require user confirmation before execution.

      - `BetaManagedAgentsAutoPolicy object`

        The server decides each tool call individually: it judges, from the tool, its input, and the session content so far, whether the call is safe to execute or high-risk, and evaluates it to allow when judged safe and to deny when judged high-risk. A call the server cannot reach a judgement on evaluates to ask, or for some causes to deny, for example when the organization is out of credits or has reached a spend limit.

- `version: optional number`

  The agent's current version, used to prevent concurrent overwrites. Obtain this value from a create or retrieve response. Must be at least 1 if specified. When supplied, the request fails if it does not match the server's current version; omit to apply the update unconditionally.

  format: int32

## Returns

- `BetaManagedAgentsAgent object`

  A Managed Agents `agent`.

  - `type: "agent"`

  - `id: string`

  - `archived_at: string or null`

    When the agent was archived. Null if not archived.

    format: date-time

  - `created_at: string`

    A timestamp in RFC 3339 format

    format: date-time

  - `description: string or null`

  - `execution_identity: BetaManagedAgentsExecutionIdentity`

    Execution principal for runs of this agent. Always present; `{"type": "service_account"}` when runs carry no customer-named principal.

    - `BetaManagedAgentsAWSRoleExecutionIdentity object`

      An AWS IAM role principal as returned in API responses.

      - `type: "aws_role"`

      - `role_arn: string`

        The IAM role's ARN.

    - `BetaManagedAgentsServiceAccountExecutionIdentity object`

      The Anthropic-managed service account as returned in API responses.

      - `type: "service_account"`

  - `mcp_servers: array of BetaManagedAgentsMCPServerURLDefinition`

    - `type: "url"`

    - `name: string`

    - `url: string`

  - `metadata: map[string]`

  - `model: BetaManagedAgentsModelConfig`

    Model identifier and configuration.

    - `id: BetaManagedAgentsModel`

      The model that will power your agent.

      See [models](https://docs.anthropic.com/en/docs/models-overview) for additional details and options.

      - `"claude-opus-5-6"`

        Powerful intelligence for coding, knowledge work, and long-running agents

      - `"claude-sonnet-5-6"`

        Efficient model for coding and agents

      - `"claude-fable-5-2"`

        Built for the most ambitious work in coding, enterprise workflows, and the sciences

      - `"claude-haiku-5-5"`

        Fastest model for high-volume, real-time tasks

      - `"claude-sonnet-5-5"`

        Efficient model for coding and agents

      - `"claude-opus-5-5"`

        Powerful intelligence for coding, knowledge work, and long-running agents

      - `"claude-fable-5-1"`

        Frontier intelligence for ambitious tasks across coding, scientific discovery, and enterprise workflows

      - `"claude-sonnet-5"`

        Efficient model for coding and agents

      - `"claude-fable-5"`

        Next generation of intelligence for the hardest knowledge work and coding problems

      - `"claude-opus-5"`

        Powerful intelligence for long-running agents and coding

      - `"claude-opus-4-8"`

        Powerful intelligence for long-running agents and coding

      - `"claude-opus-4-7"`

        Powerful intelligence for long-running agents and coding

      - `"claude-opus-4-6"`

        Powerful intelligence for long-running agents and coding

      - `"claude-sonnet-4-6"`

        Best combination of speed and intelligence

      - `"claude-haiku-4-5"`

      - `"claude-haiku-4-5-20251001"`

      - `"claude-opus-4-5"`

        **Deprecated**: Will reach end-of-life on January 22, 2027. Please migrate to claude-opus-5-5. Visit https://docs.anthropic.com/en/docs/resources/model-deprecations for more information.

        Powerful intelligence for long-running agents and coding

      - `"claude-opus-4-5-20251101"`

        **Deprecated**: Will reach end-of-life on January 22, 2027. Please migrate to claude-opus-5-5. Visit https://docs.anthropic.com/en/docs/resources/model-deprecations for more information.

        Powerful intelligence for long-running agents and coding

      - `string`

    - `effort: optional BetaManagedAgentsEffortLow or BetaManagedAgentsEffortMedium or BetaManagedAgentsEffortHigh or 2 more`

      How hard Claude works on each inference call. One of `low`, `medium`, `high`, `xhigh`, `max`. Always present; resolved to the per-model default at save time when not supplied.

      - `BetaManagedAgentsEffortLow object`

        Low effort. Favors latency over reasoning depth.

        - `type: "low"`

      - `BetaManagedAgentsEffortMedium object`

        Medium effort. Balances latency and reasoning depth.

        - `type: "medium"`

      - `BetaManagedAgentsEffortHigh object`

        High effort. Favors reasoning depth.

        - `type: "high"`

      - `BetaManagedAgentsEffortXHigh object`

        Extra-high effort. Not all models accept this level.

        - `type: "xhigh"`

      - `BetaManagedAgentsEffortMax object`

        Maximum effort. Favors reasoning depth over latency.

        - `type: "max"`

    - `inference_geo: optional string`

      Geographic region for model inference. When unset, requests fall through to the workspace's default_inference_geo.

    - `speed: optional "standard" or "fast"`

      Inference speed mode. `fast` provides significantly faster output token generation at premium pricing. Defaults to `standard`. Not all models support `fast`; invalid combinations are rejected at create time.

      - `"standard"`

      - `"fast"`

  - `multiagent: BetaManagedAgentsMultiagent or null`

    Multiagent orchestration configuration. Null when the agent is single-threaded.

    - `BetaManagedAgentsMultiagentCoordinator object`

      Resolved coordinator topology with a concrete agent roster.

      - `type: "coordinator"`

      - `agents: array of BetaManagedAgentsAgentReference or BetaManagedAgentsAdvisor`

        Agents the coordinator may spawn as session threads, each resolved to a specific version.

        - `BetaManagedAgentsAgentReference object`

          A resolved agent reference with a concrete version.

          - `type: "agent"`

          - `id: string`

          - `version: number`

            format: int32

        - `BetaManagedAgentsAdvisor object`

          Platform advisor roster entry: a model the session's primary thread may consult mid-turn.

          - `type: "advisor"`

          - `model: string`

            The advisor model id.

    - `BetaManagedAgentsMultiagent20261001 object`

      Resolved multiagent configuration with three members, each enabled or disabled on its own.

      - `type: "multiagent_20261001"`

      - `advisor: BetaManagedAgentsMultiagentAdvisor`

        Whether the session's primary thread can consult an advisor model.

        - `BetaManagedAgentsMultiagentAdvisorEnabled object`

          The session's primary thread can consult `model` mid-turn.

          - `type: "enabled"`

          - `model: string`

            The advisor model id.

        - `BetaManagedAgentsMultiagentAdvisorDisabled object`

          The agent has no advisor.

          - `type: "disabled"`

      - `subagents: BetaManagedAgentsMultiagentSubagents`

        Whether the agent can spawn session threads.

        - `BetaManagedAgentsMultiagentSubagentsEnabled object`

          The agent can spawn session threads.

          - `type: "enabled"`

          - `inline_agents: BetaManagedAgentsMultiagentInlineAgents`

            Whether the agent can define inline agents, which are not saved, when it spawns session threads.

            - `BetaManagedAgentsMultiagentInlineAgentsEnabled object`

              The agent can define inline agents.

              - `type: "enabled"`

            - `BetaManagedAgentsMultiagentInlineAgentsDisabled object`

              The agent cannot define inline agents.

              - `type: "disabled"`

          - `predefined_agents: array of BetaManagedAgentsAgentReference`

            Predefined agents, which are saved agents that this agent can spawn as session threads, each resolved to a specific version.

            - `type: "agent"`

            - `id: string`

            - `version: number`

              format: int32

        - `BetaManagedAgentsMultiagentSubagentsDisabled object`

          The agent cannot spawn session threads.

          - `type: "disabled"`

      - `workflows: BetaManagedAgentsMultiagentWorkflows`

        Whether the agent can start workflow runs.

        - `BetaManagedAgentsMultiagentWorkflowsEnabled object`

          The agent can start workflow runs.

          - `type: "enabled"`

          - `inline_agents: BetaManagedAgentsMultiagentInlineAgents`

            Whether a run's plan can define inline agents, which are not saved.

          - `predefined_agents: array of BetaManagedAgentsAgentReference`

            Predefined agents, which are saved agents that a run's plan can use, each resolved to a specific version.

            - `type: "agent"`

            - `id: string`

            - `version: number`

              format: int32

        - `BetaManagedAgentsMultiagentWorkflowsDisabled object`

          The agent cannot start workflow runs.

          - `type: "disabled"`

  - `name: string`

  - `skills: array of BetaManagedAgentsAnthropicSkill or BetaManagedAgentsCustomSkill`

    - `BetaManagedAgentsAnthropicSkill object`

      A resolved Anthropic-managed skill.

      - `type: "anthropic"`

      - `skill_id: string`

      - `version: string`

    - `BetaManagedAgentsCustomSkill object`

      A resolved user-created custom skill.

      - `type: "custom"`

      - `skill_id: string`

      - `version: string`

  - `system: string or null`

  - `tools: array of BetaManagedAgentsAgentToolset20260401 or BetaManagedAgentsMCPToolset or BetaManagedAgentsCustomTool`

    - `BetaManagedAgentsAgentToolset20260401 object`

      - `type: "agent_toolset_20260401"`

      - `configs: array of BetaManagedAgentsAgentToolConfig`

        - `BetaManagedAgentsBashToolConfig object`

          Configuration for the bash tool.

          - `type: "bash"`

          - `enabled: boolean`

          - `name: "bash"`

          - `permission_policy: BetaManagedAgentsAlwaysAllowPolicy or BetaManagedAgentsAlwaysAskPolicy or BetaManagedAgentsAutoPolicy`

            Permission policy for tool execution.

            - `BetaManagedAgentsAlwaysAllowPolicy object`

              Tool calls are automatically approved without user confirmation.

              - `type: "always_allow"`

            - `BetaManagedAgentsAlwaysAskPolicy object`

              Tool calls require user confirmation before execution.

              - `type: "always_ask"`

            - `BetaManagedAgentsAutoPolicy object`

              The server decides each tool call individually: it judges, from the tool, its input, and the session content so far, whether the call is safe to execute or high-risk, and evaluates it to allow when judged safe and to deny when judged high-risk. A call the server cannot reach a judgement on evaluates to ask, or for some causes to deny, for example when the organization is out of credits or has reached a spend limit.

              - `type: "auto"`

        - `BetaManagedAgentsEditToolConfig object`

          Configuration for the edit tool.

          - `type: "edit"`

          - `enabled: boolean`

          - `name: "edit"`

          - `permission_policy: BetaManagedAgentsAlwaysAllowPolicy or BetaManagedAgentsAlwaysAskPolicy or BetaManagedAgentsAutoPolicy`

            Permission policy for tool execution.

            - `BetaManagedAgentsAlwaysAllowPolicy object`

              Tool calls are automatically approved without user confirmation.

            - `BetaManagedAgentsAlwaysAskPolicy object`

              Tool calls require user confirmation before execution.

            - `BetaManagedAgentsAutoPolicy object`

              The server decides each tool call individually: it judges, from the tool, its input, and the session content so far, whether the call is safe to execute or high-risk, and evaluates it to allow when judged safe and to deny when judged high-risk. A call the server cannot reach a judgement on evaluates to ask, or for some causes to deny, for example when the organization is out of credits or has reached a spend limit.

        - `BetaManagedAgentsReadToolConfig object`

          Configuration for the read tool.

          - `type: "read"`

          - `enabled: boolean`

          - `name: "read"`

          - `permission_policy: BetaManagedAgentsAlwaysAllowPolicy or BetaManagedAgentsAlwaysAskPolicy or BetaManagedAgentsAutoPolicy`

            Permission policy for tool execution.

            - `BetaManagedAgentsAlwaysAllowPolicy object`

              Tool calls are automatically approved without user confirmation.

            - `BetaManagedAgentsAlwaysAskPolicy object`

              Tool calls require user confirmation before execution.

            - `BetaManagedAgentsAutoPolicy object`

              The server decides each tool call individually: it judges, from the tool, its input, and the session content so far, whether the call is safe to execute or high-risk, and evaluates it to allow when judged safe and to deny when judged high-risk. A call the server cannot reach a judgement on evaluates to ask, or for some causes to deny, for example when the organization is out of credits or has reached a spend limit.

        - `BetaManagedAgentsWriteToolConfig object`

          Configuration for the write tool.

          - `type: "write"`

          - `enabled: boolean`

          - `name: "write"`

          - `permission_policy: BetaManagedAgentsAlwaysAllowPolicy or BetaManagedAgentsAlwaysAskPolicy or BetaManagedAgentsAutoPolicy`

            Permission policy for tool execution.

            - `BetaManagedAgentsAlwaysAllowPolicy object`

              Tool calls are automatically approved without user confirmation.

            - `BetaManagedAgentsAlwaysAskPolicy object`

              Tool calls require user confirmation before execution.

            - `BetaManagedAgentsAutoPolicy object`

              The server decides each tool call individually: it judges, from the tool, its input, and the session content so far, whether the call is safe to execute or high-risk, and evaluates it to allow when judged safe and to deny when judged high-risk. A call the server cannot reach a judgement on evaluates to ask, or for some causes to deny, for example when the organization is out of credits or has reached a spend limit.

        - `BetaManagedAgentsGlobToolConfig object`

          Configuration for the glob tool.

          - `type: "glob"`

          - `enabled: boolean`

          - `name: "glob"`

          - `permission_policy: BetaManagedAgentsAlwaysAllowPolicy or BetaManagedAgentsAlwaysAskPolicy or BetaManagedAgentsAutoPolicy`

            Permission policy for tool execution.

            - `BetaManagedAgentsAlwaysAllowPolicy object`

              Tool calls are automatically approved without user confirmation.

            - `BetaManagedAgentsAlwaysAskPolicy object`

              Tool calls require user confirmation before execution.

            - `BetaManagedAgentsAutoPolicy object`

              The server decides each tool call individually: it judges, from the tool, its input, and the session content so far, whether the call is safe to execute or high-risk, and evaluates it to allow when judged safe and to deny when judged high-risk. A call the server cannot reach a judgement on evaluates to ask, or for some causes to deny, for example when the organization is out of credits or has reached a spend limit.

        - `BetaManagedAgentsGrepToolConfig object`

          Configuration for the grep tool.

          - `type: "grep"`

          - `enabled: boolean`

          - `name: "grep"`

          - `permission_policy: BetaManagedAgentsAlwaysAllowPolicy or BetaManagedAgentsAlwaysAskPolicy or BetaManagedAgentsAutoPolicy`

            Permission policy for tool execution.

            - `BetaManagedAgentsAlwaysAllowPolicy object`

              Tool calls are automatically approved without user confirmation.

            - `BetaManagedAgentsAlwaysAskPolicy object`

              Tool calls require user confirmation before execution.

            - `BetaManagedAgentsAutoPolicy object`

              The server decides each tool call individually: it judges, from the tool, its input, and the session content so far, whether the call is safe to execute or high-risk, and evaluates it to allow when judged safe and to deny when judged high-risk. A call the server cannot reach a judgement on evaluates to ask, or for some causes to deny, for example when the organization is out of credits or has reached a spend limit.

        - `BetaManagedAgentsWebFetchToolConfig object`

          Configuration for the web_fetch tool.

          - `type: "web_fetch"`

          - `enabled: boolean`

          - `name: "web_fetch"`

          - `permission_policy: BetaManagedAgentsAlwaysAllowPolicy or BetaManagedAgentsAlwaysAskPolicy or BetaManagedAgentsAutoPolicy`

            Permission policy for tool execution.

            - `BetaManagedAgentsAlwaysAllowPolicy object`

              Tool calls are automatically approved without user confirmation.

            - `BetaManagedAgentsAlwaysAskPolicy object`

              Tool calls require user confirmation before execution.

            - `BetaManagedAgentsAutoPolicy object`

              The server decides each tool call individually: it judges, from the tool, its input, and the session content so far, whether the call is safe to execute or high-risk, and evaluates it to allow when judged safe and to deny when judged high-risk. A call the server cannot reach a judgement on evaluates to ask, or for some causes to deny, for example when the organization is out of credits or has reached a spend limit.

          - `url_sources: BetaManagedAgentsWebFetchURLSources or null`

            Which sources contribute URLs the tool may fetch, always in the object form. Null when not set, which allows every source.

            - `client_tool_results: BetaManagedAgentsWebFetchURLSourceToolFilter or null`

              Which custom tools' results contribute URLs that may be fetched. Null when not set, which allows every custom tool's results.

              - `BetaManagedAgentsWebFetchURLSourceAll object`

                Every URL from this source may be fetched. This is the default.

                - `type: "all"`

              - `BetaManagedAgentsWebFetchURLSourceNone object`

                This source contributes no URLs that may be fetched.

                - `type: "none"`

              - `BetaManagedAgentsWebFetchURLSourceOnly object`

                Only the named tools' results contribute URLs that may be fetched.

                - `type: "only"`

                - `tools: array of BetaManagedAgentsWebFetchURLSourceToolReference`

                  The tools whose results contribute. Between 1 and 128 entries, each with a different name. An empty list is rejected; use "none" to allow no tool's results.

                  - `type: "tool_reference"`

                    Must be "tool_reference".

                  - `name: string`

                    Name of the tool. Compared exactly, so upper and lower case letters are different.

                    minLength: 1, maxLength: 128

              - `BetaManagedAgentsWebFetchURLSourceExcept object`

                Every tool's results contribute URLs that may be fetched, except the named tools' results.

                - `type: "except"`

                - `tools: array of BetaManagedAgentsWebFetchURLSourceToolReference`

                  The tools whose results do not contribute. Between 1 and 128 entries, each with a different name. An empty list is rejected; use "all" to leave out no tool's results.

                  - `type: "tool_reference"`

                    Must be "tool_reference".

                  - `name: string`

                    Name of the tool. Compared exactly, so upper and lower case letters are different.

                    minLength: 1, maxLength: 128

            - `server_tool_results: BetaManagedAgentsWebFetchURLSourceToolFilter or null`

              Which of the web_search and web_fetch tools' results contribute URLs that may be fetched. Null when not set, which allows both.

            - `user_input: BetaManagedAgentsWebFetchURLSourceUserInput or null`

              Whether URLs in the text of user messages may be fetched. Null when not set, which allows them.

              - `BetaManagedAgentsWebFetchURLSourceAll object`

                Every URL from this source may be fetched. This is the default.

              - `BetaManagedAgentsWebFetchURLSourceNone object`

                This source contributes no URLs that may be fetched.

          - `allowed_domains: optional array of string`

          - `blocked_domains: optional array of string`

          - `max_content_tokens: optional number or null`

            format: int32

        - `BetaManagedAgentsWebSearchToolConfig object`

          Configuration for the web_search tool.

          - `type: "web_search"`

          - `enabled: boolean`

          - `name: "web_search"`

          - `permission_policy: BetaManagedAgentsAlwaysAllowPolicy or BetaManagedAgentsAlwaysAskPolicy or BetaManagedAgentsAutoPolicy`

            Permission policy for tool execution.

            - `BetaManagedAgentsAlwaysAllowPolicy object`

              Tool calls are automatically approved without user confirmation.

            - `BetaManagedAgentsAlwaysAskPolicy object`

              Tool calls require user confirmation before execution.

            - `BetaManagedAgentsAutoPolicy object`

              The server decides each tool call individually: it judges, from the tool, its input, and the session content so far, whether the call is safe to execute or high-risk, and evaluates it to allow when judged safe and to deny when judged high-risk. A call the server cannot reach a judgement on evaluates to ask, or for some causes to deny, for example when the organization is out of credits or has reached a spend limit.

          - `allowed_domains: optional array of string`

          - `blocked_domains: optional array of string`

          - `user_location: optional BetaManagedAgentsUserLocation or null`

            Approximate user location for search result localization.

            - `type: "approximate"`

              Location precision. Only "approximate" is supported.

            - `city: optional string or null`

              City name.

              minLength: 1, maxLength: 255

            - `country: optional string or null`

              Two-letter ISO 3166-1 country code, uppercase.

              pattern: ^[A-Z]{2}$

            - `region: optional string or null`

              Region or state name.

              minLength: 1, maxLength: 255

            - `timezone: optional string or null`

              IANA timezone identifier, e.g. "America/Los_Angeles".

              minLength: 1, maxLength: 255

      - `default_config: BetaManagedAgentsAgentToolsetDefaultConfig`

        Resolved default configuration for agent tools.

        - `enabled: boolean`

        - `permission_policy: BetaManagedAgentsAlwaysAllowPolicy or BetaManagedAgentsAlwaysAskPolicy or BetaManagedAgentsAutoPolicy`

          Permission policy for tool execution.

          - `BetaManagedAgentsAlwaysAllowPolicy object`

            Tool calls are automatically approved without user confirmation.

          - `BetaManagedAgentsAlwaysAskPolicy object`

            Tool calls require user confirmation before execution.

          - `BetaManagedAgentsAutoPolicy object`

            The server decides each tool call individually: it judges, from the tool, its input, and the session content so far, whether the call is safe to execute or high-risk, and evaluates it to allow when judged safe and to deny when judged high-risk. A call the server cannot reach a judgement on evaluates to ask, or for some causes to deny, for example when the organization is out of credits or has reached a spend limit.

    - `BetaManagedAgentsMCPToolset object`

      - `type: "mcp_toolset"`

      - `configs: array of BetaManagedAgentsMCPToolConfig`

        - `enabled: boolean`

        - `name: string`

        - `permission_policy: BetaManagedAgentsAlwaysAllowPolicy or BetaManagedAgentsAlwaysAskPolicy or BetaManagedAgentsAutoPolicy`

          Permission policy for tool execution.

          - `BetaManagedAgentsAlwaysAllowPolicy object`

            Tool calls are automatically approved without user confirmation.

          - `BetaManagedAgentsAlwaysAskPolicy object`

            Tool calls require user confirmation before execution.

          - `BetaManagedAgentsAutoPolicy object`

            The server decides each tool call individually: it judges, from the tool, its input, and the session content so far, whether the call is safe to execute or high-risk, and evaluates it to allow when judged safe and to deny when judged high-risk. A call the server cannot reach a judgement on evaluates to ask, or for some causes to deny, for example when the organization is out of credits or has reached a spend limit.

      - `default_config: BetaManagedAgentsMCPToolsetDefaultConfig`

        Resolved default configuration for all tools from an MCP server.

        - `enabled: boolean`

        - `permission_policy: BetaManagedAgentsAlwaysAllowPolicy or BetaManagedAgentsAlwaysAskPolicy or BetaManagedAgentsAutoPolicy`

          Permission policy for tool execution.

          - `BetaManagedAgentsAlwaysAllowPolicy object`

            Tool calls are automatically approved without user confirmation.

          - `BetaManagedAgentsAlwaysAskPolicy object`

            Tool calls require user confirmation before execution.

          - `BetaManagedAgentsAutoPolicy object`

            The server decides each tool call individually: it judges, from the tool, its input, and the session content so far, whether the call is safe to execute or high-risk, and evaluates it to allow when judged safe and to deny when judged high-risk. A call the server cannot reach a judgement on evaluates to ask, or for some causes to deny, for example when the organization is out of credits or has reached a spend limit.

      - `mcp_server_name: string`

    - `BetaManagedAgentsCustomTool object`

      A custom tool as returned in API responses.

      - `type: "custom"`

      - `description: string`

      - `input_schema: BetaManagedAgentsCustomToolInputSchema`

        JSON Schema for custom tool input parameters.

        - `type: "object"`

        - `properties: optional map[unknown] or null`

        - `required: optional array of string or null`

      - `name: string`

      - `permission_policy: optional BetaManagedAgentsAlwaysAllowPolicy or BetaManagedAgentsAlwaysAskPolicy or BetaManagedAgentsAutoPolicy`

        Permission policy for this tool. Can be absent when none was set, which means always_allow.

        - `BetaManagedAgentsAlwaysAllowPolicy object`

          Tool calls are automatically approved without user confirmation.

        - `BetaManagedAgentsAlwaysAskPolicy object`

          Tool calls require user confirmation before execution.

        - `BetaManagedAgentsAutoPolicy object`

          The server decides each tool call individually: it judges, from the tool, its input, and the session content so far, whether the call is safe to execute or high-risk, and evaluates it to allow when judged safe and to deny when judged high-risk. A call the server cannot reach a judgement on evaluates to ask, or for some causes to deny, for example when the organization is out of credits or has reached a spend limit.

  - `updated_at: string`

    A timestamp in RFC 3339 format

    format: date-time

  - `version: number`

    The agent's current version. Starts at 1 and increments when the agent is modified.

    format: int32

## Example

```bash
curl https://api.anthropic.com/v1/agents/$AGENT_ID \
    -H 'Content-Type: application/json' \
    -H 'anthropic-version: 2026-10-21' \
    -H 'anthropic-beta: managed-agents-2026-04-01' \
    -H "Authorization: Bearer $ANTHROPIC_API_KEY" \
    -d '{
          "description": "updated",
          "system": "You are a general-purpose agent that can research, write code, run commands, and use connected tools to complete the user'\''s task end to end.",
          "version": 1
        }'
```

### Response (200)

```json
{
  "id": "agent_011CZkYpogX7uDKUyvBTophP",
  "archived_at": null,
  "created_at": "2026-03-15T10:00:00Z",
  "description": "A general-purpose starter agent.",
  "execution_identity": {
    "type": "service_account"
  },
  "mcp_servers": [
    {
      "name": "example-mcp",
      "type": "url",
      "url": "https://example-server.modelcontextprotocol.io/sse"
    }
  ],
  "metadata": {
    "foo": "bar"
  },
  "model": {
    "id": "claude-opus-5-5",
    "effort": {
      "type": "low"
    },
    "inference_geo": "inference_geo",
    "speed": "standard"
  },
  "multiagent": null,
  "name": "My First Agent",
  "skills": [
    {
      "skill_id": "xlsx",
      "type": "anthropic",
      "version": "1"
    },
    {
      "skill_id": "skill_011CZkZFNu9hAbo3jZPRgTmx",
      "type": "custom",
      "version": "2"
    }
  ],
  "system": "You are a general-purpose agent that can research, write code, run commands, and use connected tools to complete the user's task end to end.",
  "tools": [
    {
      "configs": [],
      "default_config": {
        "enabled": true,
        "permission_policy": {
          "type": "always_ask"
        }
      },
      "type": "agent_toolset_20260401"
    }
  ],
  "type": "agent",
  "updated_at": "2026-03-15T10:00:00Z",
  "version": 1
}
```

## Example (Claude Platform on AWS)

```bash
curl https://aws-external-anthropic.$AWS_REGION.api.aws/v1/agents/$AGENT_ID \
    -H 'Content-Type: application/json' \
    -H 'anthropic-version: 2026-10-21' \
    -H 'anthropic-beta: managed-agents-2026-04-01' \
    --aws-sigv4 "aws:amz:$AWS_REGION:aws-external-anthropic" \
    --user "$AWS_ACCESS_KEY_ID:$AWS_SECRET_ACCESS_KEY" \
    -H "x-amz-security-token: $AWS_SESSION_TOKEN" \
    -H "anthropic-workspace-id: $ANTHROPIC_AWS_WORKSPACE_ID" \
    -d '{
          "description": "updated",
          "system": "You are a general-purpose agent that can research, write code, run commands, and use connected tools to complete the user'\''s task end to end.",
          "version": 1
        }'
```

## Example (Google Cloud, Anthropic managed)

```bash
curl https://claude.googleapis.com/v1/projects/$ANTHROPIC_GOOGLE_CLOUD_PROJECT/locations/global/workspaces/$ANTHROPIC_GOOGLE_CLOUD_WORKSPACE_ID/invoke/v1/agents/$AGENT_ID \
    -H 'Content-Type: application/json' \
    -H 'anthropic-version: 2026-10-21' \
    -H 'anthropic-beta: managed-agents-2026-04-01' \
    -H "Authorization: Bearer $(gcloud auth application-default print-access-token)" \
    -d '{
          "description": "updated",
          "system": "You are a general-purpose agent that can research, write code, run commands, and use connected tools to complete the user'\''s task end to end.",
          "version": 1
        }'
```