---
title: Update API Key
url: https://platform.claude.com/docs/en/api/beta/organization/api_keys/update
---

# Update API Key

**POST** `/v1/organizations/api_keys/{api_key_id}`

Update API Key

## Path parameters

- `api_key_id: string`

  ID of the API key.

## Headers

- `"anthropic-version": optional string`

  The version of the Claude API you want to use.

  Read more about versioning and our version history [here](https://platform.claude.com/docs/en/api/versioning?sdk=http).

## Body parameters

- `name: optional string or null`

  Name of the API key.

  minLength: 1, maxLength: 500

- `status: optional "active" or "archived" or "inactive" or null`

  Status of the API key.

  - `"active"`

  - `"archived"`

  - `"inactive"`

## Returns

- `BetaAPIKey object`

  - `type: "api_key"`

    Object type.

    For API Keys, this is always `"api_key"`.

    default: api_key

  - `id: string`

    ID of the API key.

  - `created_at: string`

    RFC 3339 datetime string indicating when the API Key was created.

    format: date-time

  - `created_by: BetaAPIKeyCreatedBy or null`

    The ID and type of the actor that created the API key, or `null` when the
    creator is not recorded (legacy, workload-identity-federated, or
    system-created keys).

    - `type: "service_account" or "user"`

      Type of the actor that created the object.

      - `"service_account"`

      - `"user"`

    - `id: string`

      ID of the actor that created the object.

  - `expires_at: string or null`

    RFC 3339 datetime string indicating when the API Key expires, or `null` if it never expires.

    format: date-time

  - `key_type: BetaAPIKeyType`

    Type of the API key.

    - `"user"` or `"service_account"`: acts as the user or service account in `principal`.
    - `"legacy_workspace"`: has a Workspace and no `principal`.
    - `"legacy_admin"`: an Admin API key, which has no Workspace and no `principal`.

    No type will ever need more data, because `principal` and `scope` hold it.

    - `"legacy_admin"`

    - `"legacy_workspace"`

    - `"service_account"`

    - `"user"`

  - `name: string`

    Name of the API key.

  - `partial_key_hint: string or null`

    Partially redacted hint for the API key.

  - `principal: BetaAPIKeyUserActor or BetaAPIKeyServiceAccountActor or null`

    The principal the API key acts as (a User or a Service Account), or `null` if the API key is not bound to a principal.

    - `BetaAPIKeyUserActor object`

      - `type: "user_actor"`

        Principal type. Always `"user_actor"` for a User.

        default: user_actor

      - `user_id: string`

        ID of the User the API key acts as.

    - `BetaAPIKeyServiceAccountActor object`

      - `type: "service_account_actor"`

        Principal type. Always `"service_account_actor"` for a Service Account.

        default: service_account_actor

      - `service_account_id: string`

        ID of the Service Account the API key acts as.

  - `scope: BetaAPIKeyOrganizationScope or BetaAPIKeyWorkspaceScope`

    Where the API key belongs: its Workspace (`{"type": "workspace", "workspace_id": "wrkspc_..."}`, with the Workspace's real ID even when it is the organization's default Workspace), or the organization (`{"type": "organization"}`) for an Admin API key or a principal-bound API key that has no Workspace.

    - `BetaAPIKeyOrganizationScope object`

      - `type: "organization"`

        Scope type. Always `"organization"`: the API key has no Workspace. Only a principal-bound API key or an Admin API key can have this scope.

        default: organization

    - `BetaAPIKeyWorkspaceScope object`

      - `type: "workspace"`

        Scope type. Always `"workspace"`: the API key belongs to one Workspace.

        default: workspace

      - `workspace_id: string`

        ID of the Workspace the API key belongs to, including when it is the organization's default Workspace.

  - `status: "active" or "archived" or "expired" or "inactive"`

    Status of the API key.

    - `"active"`

    - `"archived"`

    - `"expired"`

    - `"inactive"`

## Errors

Any method can also return the general [HTTP errors](https://platform.claude.com/docs/en/api/errors?sdk=http).

Each code below is the value of `error.details.error_code` in the response body.

- `org_api_key_limit_exceeded` (HTTP status 400)

  The organization has reached its limit of active API keys.

- `workspace_api_key_limit_exceeded` (HTTP status 400)

  The workspace has reached its limit of active API keys.

- `api_key_requester_unconfirmed` (HTTP status 403)

  The API could not confirm that this request came from your organization, so it refused a change to an API key. If you were updating an API key, the key did not change. If you were archiving a service account, it is archived, but some of its API keys are not. If you were removing a user, they are still a member, but they may be signed out and some of their API keys may be turned off. It is safe to send the same request again. If the error continues, contact Anthropic support and give them the `request_id` from this response.

- `sandbox_egress_restricted` (HTTP status 403)

  The request came from a Claude sandbox with restricted network access, which is not allowed to make this request. Send it from outside the sandbox, or from a sandbox with unrestricted network access.

## Example

```bash
curl https://api.anthropic.com/v1/organizations/api_keys/$API_KEY_ID \
    -H 'Content-Type: application/json' \
    -H 'anthropic-version: 2026-10-21' \
    -H "Authorization: Bearer $ANTHROPIC_API_KEY" \
    -d '{}'
```

### Response (200)

```json
{
  "id": "apikey_01BcDeFgHjKmNpQrStUvWxYz",
  "created_at": "2024-10-30T23:58:27.427722Z",
  "created_by": {
    "id": "user_01WxYzAbCdEfGhJkMnPqRsTu",
    "type": "user"
  },
  "expires_at": "2024-10-30T23:58:27.427722Z",
  "key_type": "user",
  "name": "Developer Key",
  "partial_key_hint": "sk-ant-api03-R2D...igAA",
  "principal": {
    "type": "user_actor",
    "user_id": "user_01WxYzAbCdEfGhJkMnPqRsTu"
  },
  "scope": {
    "type": "workspace",
    "workspace_id": "wrkspc_01AbCdEfGhJkLmNpQrStUvWx"
  },
  "status": "active",
  "type": "api_key"
}
```