---
title: Update Bundle
url: https://platform.claude.com/docs/en/api/beta/organization/claude_tag/bundles/update
---

# Update Bundle

**POST** `/v1/organizations/claude_tag/bundles/{bundle_id}`

Change a Bundle's name, description, or instructions. The update is partial: a field left out is unchanged. To clear `description` or `instructions`, send null or an empty string. The later of two updates wins. Sessions that start after the change use the new instructions; sessions already running keep the ones they started with. Some Bundles are managed in claude.ai, and an update of one returns 400.

## Path parameters

- `bundle_id: string`

  The Bundle's identifier, starting with `capp_`.

## Headers

- `"anthropic-version": optional string`

  The version of the Claude API you want to use.

  Read more about versioning and our version history [here](https://platform.claude.com/docs/en/api/versioning?sdk=http).

- `"anthropic-beta": optional array of AnthropicBeta`

  This endpoint is in beta: requests must send `experimental-claude-tag-2026-10-21` in this header.

  - `string`

  - `"computer-use-2024-10-22"`

  - `"computer-use-2025-01-24"`

  - `"output-128k-2025-02-19"`

  - `"mcp-client-2025-04-04"`

  - `"mcp-client-2025-11-20"`

  - `"dev-full-thinking-2025-05-14"`

  - `"interleaved-thinking-2025-05-14"`

  - `"code-execution-2025-05-22"`

  - `"context-1m-2025-08-07"`

  - `"context-management-2025-06-27"`

  - `"model-context-window-exceeded-2025-08-26"`

  - `"fast-mode-2026-02-01"`

  - `"output-300k-2026-03-24"`

  - `"user-profiles-2026-03-24"`

  - `"user-profiles-2026-08-18"`

  - `"user-profiles-2026-09-04"`

  - `"advisor-tool-2026-03-01"`

  - `"managed-agents-2026-04-01"`

  - `"dreaming-2026-04-21"`

  - `"thinking-token-count-2026-05-13"`

  - `"server-side-fallback-2026-06-01"`

  - `"server-side-fallback-2026-07-01"`

  - `"fallback-credit-2026-06-01"`

  - `"fallback-credit-2026-07-01"`

  - `"agent-memory-2026-07-22"`

  - `"mid-conversation-tool-changes-2026-07-01"`

  - `"compact-2026-01-12"`

  - `"computer-use-2025-11-24"`

  - `"mcp-tunnels-2026-06-22"`

  - `"structured-outputs-2025-11-13"`

  - `"task-budgets-2026-03-13"`

  - `"thinking-display-updates-2026-08-18"`

  - `"mid-conversation-output-config-2026-07-01"`

  - `"thinking-binding-controls-2026-08-01"`

  - `"mid-conversation-system-clear-at-2026-08-21"`

  - `"compact-2026-09-04"`

  - `"inline-tools-2026-09-15"`

  - `"mcp-client-2026-09-15"`

  - `"ce-plugins-2026-09-01"`

  - `"spend-limit-reads-2026-09-26"`

  - `"telemetry-destinations-2026-08-11"`

  - `"webhooks-2026-10-07"`

  - `"admin-user-sign-out-2026-10-08"`

  - `"message-threads-2026-08-12"`

  - `"analytics-usage-cost-2026-08-24"`

  - `"experimental-claude-tag-2026-10-21"`

  - `"admin-ip-allowlist-2026-10-22"`

  - `"ce-claude-code-managed-settings-2026-10-06"`

  - `"ce-connectors-2026-09-16"`

  - `"ce-project-tags-2026-10-09"`

  - `"efs-2026-10-01"`

  - `"google-managed-data-controls-2026-09-01"`

  - `"mcp-client-2026-11-21"`

  - `"platform-efs-attestation-2026-11-05"`

  - `"resumption-2026-10-08"`

  - `"thinking-display-titles-2026-12-01"`

  - `"user-profiles-billing-2026-10-01"`

## Body parameters

- `description: optional string or null`

  What the Bundle is for, up to 2,000 bytes (UTF-8). Leading and trailing white space is removed. Null or blank clears it.

- `display_name: optional string`

  The Bundle's name: a single line of up to 200 bytes (UTF-8) that is not blank. Another Bundle can have the same name.

- `instructions: optional string or null`

  Instructions for Claude, up to 10,000 bytes (UTF-8), added to the instructions of every session that can use the Bundle. Null or an empty string clears them.

## Returns

- `BetaClaudeTagBundle object`

  A named set of access that Claude can use in a Slack channel or a Slack workspace: connectors, Plugins, repositories, credentials, and domains. You can create and edit a Bundle in claude.ai or through this API. You can change its connectors or delete the Bundle only in claude.ai.

  - `type: "bundle"`

  - `id: string`

    The Bundle's identifier. Starts with `capp_`.

  - `created_at: string`

    Time the Bundle was created.

    format: date-time

  - `description: string or null`

    What the Bundle is for. Null when it has none.

  - `display_name: string`

    The Bundle's name. Always set.

  - `instructions: string or null`

    Instructions for Claude, added to the instructions of every session that can use the Bundle. Null when it has none.

  - `updated_at: string`

    Time of the last change to the Bundle.

    format: date-time

## Errors

Any method can also return the general [HTTP errors](https://platform.claude.com/docs/en/api/errors?sdk=http).

Each code below is the value of `error.details.error_code` in the response body.

- `bundle_attachment_not_supported` (HTTP status 400)

  The Bundle has an attachment this API does not support editing, so the Bundle can be changed only in claude.ai.

- `bundle_on_call` (HTTP status 400)

  This Bundle is managed in claude.ai and can't be changed through the API.

- `cmek_not_ruled_out` (HTTP status 400)

  The request is not supported for an organization that may use customer-managed encryption keys.

- `cmek_operation_unsupported` (HTTP status 400)

  The request is not supported for an organization that uses customer-managed encryption keys.

- `api_key_scope_missing` (HTTP status 403)

  The API key lacks the scope the request needs: `read:claude_tag` for a read, `write:claude_tag` for a change.

- `claude_tag_writes_not_enabled` (HTTP status 403)

  Changes through the Claude Tag API are not enabled for the organization.

- `compliance_configuration_restricted` (HTTP status 403)

  The organization's compliance configuration does not let Claude Tag store anything new.

- `organization_level_scoped_api_key_required` (HTTP status 403)

  The credential is not a scoped API key that is bound at the organization level.

- `remote_sessions_not_enabled` (HTTP status 403)

  Remote sessions are not enabled for the organization.

- `slack_channel_set_up_settings_conflict` (HTTP status 409)

  The request set the channel up, and something else then changed the channel or removed it. Nothing of `settings` was stored.

## Example

```bash
curl https://api.anthropic.com/v1/organizations/claude_tag/bundles/$BUNDLE_ID \
    -H 'Content-Type: application/json' \
    -H 'anthropic-version: 2026-10-21' \
    -H 'anthropic-beta: experimental-claude-tag-2026-10-21' \
    -H "Authorization: Bearer $ANTHROPIC_API_KEY" \
    -d '{}'
```

### Response (200)

```json
{
  "id": "id",
  "created_at": "2019-12-27T18:11:19.117Z",
  "description": "description",
  "display_name": "display_name",
  "instructions": "instructions",
  "type": "bundle",
  "updated_at": "2019-12-27T18:11:19.117Z"
}
```