---
title: Update Bundle Credential
url: https://platform.claude.com/docs/en/api/beta/organization/claude_tag/bundles/credentials/update
---

# Update Bundle Credential

**POST** `/v1/organizations/claude_tag/bundles/{bundle_id}/credentials/{credential_id}`

Change a credential of a Bundle. It keeps its identifier. If any field is refused, no field is stored. A field left out is unchanged. You must include the secret if the update lets the credential match requests that it did not match before or changes a setting in `auth`. A credential whose `read_only` is true is changed in claude.ai.

## Path parameters

- `bundle_id: string`

  The Bundle's identifier, starting with `capp_`.

- `credential_id: string`

  The credential's identifier, starting with `apc_`.

## Headers

- `"anthropic-version": optional string`

  The version of the Claude API you want to use.

  Read more about versioning and our version history [here](https://platform.claude.com/docs/en/api/versioning?sdk=http).

- `"anthropic-beta": optional array of AnthropicBeta`

  This endpoint is in beta: requests must send `experimental-claude-tag-2026-10-21` in this header.

  - `string`

  - `"computer-use-2024-10-22"`

  - `"computer-use-2025-01-24"`

  - `"output-128k-2025-02-19"`

  - `"mcp-client-2025-04-04"`

  - `"mcp-client-2025-11-20"`

  - `"dev-full-thinking-2025-05-14"`

  - `"interleaved-thinking-2025-05-14"`

  - `"code-execution-2025-05-22"`

  - `"context-1m-2025-08-07"`

  - `"context-management-2025-06-27"`

  - `"model-context-window-exceeded-2025-08-26"`

  - `"fast-mode-2026-02-01"`

  - `"output-300k-2026-03-24"`

  - `"user-profiles-2026-03-24"`

  - `"user-profiles-2026-08-18"`

  - `"user-profiles-2026-09-04"`

  - `"advisor-tool-2026-03-01"`

  - `"managed-agents-2026-04-01"`

  - `"dreaming-2026-04-21"`

  - `"thinking-token-count-2026-05-13"`

  - `"server-side-fallback-2026-06-01"`

  - `"server-side-fallback-2026-07-01"`

  - `"fallback-credit-2026-06-01"`

  - `"fallback-credit-2026-07-01"`

  - `"agent-memory-2026-07-22"`

  - `"mid-conversation-tool-changes-2026-07-01"`

  - `"compact-2026-01-12"`

  - `"computer-use-2025-11-24"`

  - `"mcp-tunnels-2026-06-22"`

  - `"structured-outputs-2025-11-13"`

  - `"task-budgets-2026-03-13"`

  - `"thinking-display-updates-2026-08-18"`

  - `"mid-conversation-output-config-2026-07-01"`

  - `"thinking-binding-controls-2026-08-01"`

  - `"mid-conversation-system-clear-at-2026-08-21"`

  - `"compact-2026-09-04"`

  - `"inline-tools-2026-09-15"`

  - `"mcp-client-2026-09-15"`

  - `"ce-plugins-2026-09-01"`

  - `"spend-limit-reads-2026-09-26"`

  - `"telemetry-destinations-2026-08-11"`

  - `"webhooks-2026-10-07"`

  - `"admin-user-sign-out-2026-10-08"`

  - `"message-threads-2026-08-12"`

  - `"analytics-usage-cost-2026-08-24"`

  - `"experimental-claude-tag-2026-10-21"`

  - `"admin-ip-allowlist-2026-10-22"`

  - `"ce-claude-code-managed-settings-2026-10-06"`

  - `"ce-connectors-2026-09-16"`

  - `"ce-project-tags-2026-10-09"`

  - `"efs-2026-10-01"`

  - `"google-managed-data-controls-2026-09-01"`

  - `"mcp-client-2026-11-21"`

  - `"platform-efs-attestation-2026-11-05"`

  - `"resumption-2026-10-08"`

  - `"thinking-display-titles-2026-12-01"`

  - `"user-profiles-billing-2026-10-01"`

## Body parameters

- `allowed_hosts: optional array of string`

  The hosts to send the credential to, as the whole list. 1 to 100 entries. An entry is a hostname, or `*.` followed by a domain.

- `auth: optional BetaClaudeTagBundleCredentialAuthUpdate`

  How the credential authenticates. Its `type` must match the credential's. For `bearer` and `basic`, it replaces the whole object. For `gcp_service_account_key` and `oauth2_jwt_bearer`, a field left out is unchanged.

  - `BetaClaudeTagBundleCredentialBearerAuthParam object`

    Send fixed headers. Each replaces a header of the same name that the session sent.

    - `type: "bearer"`

    - `headers: array of BetaClaudeTagBundleCredentialHeaderParam`

      The headers to send, 1 to 16.

      - `name: string`

        An HTTP header name, up to 128 bytes.

      - `value: string`

        The header's whole value, with any scheme, as in `Bearer sk_...`. Up to 8,192 bytes. Never returned.

  - `BetaClaudeTagBundleCredentialBasicAuthParam object`

    Send a username and password by HTTP Basic authentication.

    - `type: "basic"`

    - `password: string`

      The password, up to 8,192 bytes. It can be empty. Never returned.

    - `username: string`

      The username, 1 to 512 bytes. Never returned.

  - `BetaClaudeTagBundleCredentialGCPServiceAccountKeyAuthUpdate object`

    Send an access token that Claude Tag gets with a Google Cloud service-account key. A field left out is unchanged.

    - `type: "gcp_service_account_key"`

    - `key: optional string`

      The JSON key file of a Google Cloud service account. Required when the update changes another field of `auth` or lets the credential match requests that it did not match before. Never returned.

    - `scope: optional string`

      One or more OAuth scopes, separated by spaces.

    - `subject: optional string or null`

      The email address of the Google Workspace user to act as. Null acts as the service account.

  - `BetaClaudeTagBundleCredentialOAuth2JWTBearerAuthUpdate object`

    Send an access token that Claude Tag gets with a signed JWT (RFC 7523). A field left out is unchanged.

    - `type: "oauth2_jwt_bearer"`

    - `audience: optional string`

      The JWT's `aud` claim.

    - `issuer: optional string`

      The JWT's `iss` claim.

    - `jwt_lifetime_seconds: optional number or null`

      How many seconds each JWT is valid, 1 to 3,600. Null resets it to 300.

      format: int32

    - `private_key: optional string`

      An unencrypted RSA private key in PEM format. Required when the update changes another field of `auth` or lets the credential match requests that it did not match before. A new key sent alone keeps the current `token_endpoint`, so check that URL first. Never returned.

    - `scope: optional string or null`

      The JWT's `scope` claim. Null sends none.

    - `subject: optional string or null`

      The JWT's `sub` claim. Null sends none.

    - `token_endpoint: optional string`

      The HTTPS URL that exchanges the JWT for an access token.

- `display_name: optional string`

  A single-line name, up to 255 characters.

- `path_prefixes: optional array of string or null`

  The starts of the paths to send the credential to, as the whole list. Up to 8 entries of up to 128 bytes, each starting with `/`. Null or an empty list allows every path.

## Returns

- `BetaClaudeTagBundleCredential object`

  A secret a Bundle holds for an outside service. Claude Tag adds it to the requests that a session sends to that service, and does not give it to the session.

  - `type: "bundle_credential"`

  - `id: string`

    The credential's identifier. Starts with `apc_`.

  - `allowed_hosts: array of string`

    The hosts the credential is sent to. An entry is a hostname, or `*.` followed by a domain, which covers the hosts under that domain and not the domain itself. Never empty.

  - `auth: BetaClaudeTagBundleCredentialAuth`

    How the credential authenticates.

    - `BetaClaudeTagBundleCredentialBearerAuth object`

      The credential sends fixed headers.

      - `type: "bearer"`

      - `headers: array of BetaClaudeTagBundleCredentialHeader`

        The headers it sends. Their values are never returned.

        - `name: string`

          The header's name.

    - `BetaClaudeTagBundleCredentialBasicAuth object`

      The credential sends a username and password by HTTP Basic authentication. Neither is returned.

      - `type: "basic"`

    - `BetaClaudeTagBundleCredentialAnthropicOIDCAuth object`

      A credential of the type `anthropic_oidc`, which is managed in claude.ai.

      - `type: "anthropic_oidc"`

    - `BetaClaudeTagBundleCredentialAWSSigV4Auth object`

      A credential of the type `aws_sigv4`, which is managed in claude.ai.

      - `type: "aws_sigv4"`

    - `BetaClaudeTagBundleCredentialBodyParamAuth object`

      A credential of the type `body_param`, which is managed in claude.ai.

      - `type: "body_param"`

    - `BetaClaudeTagBundleCredentialGCPServiceAccountKeyAuth object`

      An access token that Claude Tag gets with a Google Cloud service-account key.

      - `type: "gcp_service_account_key"`

      - `scope: string`

        The scope of its access tokens.

      - `subject: string or null`

        The email address of the Google Workspace user it acts as. Null when it acts as the service account.

    - `BetaClaudeTagBundleCredentialMCPOAuthAuth object`

      A credential of the type `mcp_oauth`, which is managed in claude.ai.

      - `type: "mcp_oauth"`

    - `BetaClaudeTagBundleCredentialOAuth2AuthorizationCodeAuth object`

      A credential of the type `oauth2_authorization_code`, which is managed in claude.ai.

      - `type: "oauth2_authorization_code"`

    - `BetaClaudeTagBundleCredentialOAuth2ClientCredentialsAuth object`

      A credential of the type `oauth2_client_credentials`, which is managed in claude.ai.

      - `type: "oauth2_client_credentials"`

    - `BetaClaudeTagBundleCredentialOAuth2JWTBearerAuth object`

      An access token that Claude Tag gets with a signed JWT (RFC 7523).

      - `type: "oauth2_jwt_bearer"`

      - `audience: string`

        The JWT's `aud` claim.

      - `issuer: string`

        The JWT's `iss` claim.

      - `jwt_lifetime_seconds: number`

        How many seconds each JWT is valid.

        format: int32

      - `scope: string or null`

        The JWT's `scope` claim. Null when it has none.

      - `subject: string or null`

        The JWT's `sub` claim. Null when it has none.

      - `token_endpoint: string`

        The URL that exchanges the JWT for an access token.

    - `BetaClaudeTagBundleCredentialGCPIAPAuth object`

      A credential of the type `gcp_iap`, which is managed in claude.ai.

      - `type: "gcp_iap"`

  - `bundle_id: string`

    The Bundle's identifier. Starts with `capp_`.

  - `created_at: string`

    Time the credential was created.

    format: date-time

  - `display_name: string`

    The credential's name. Always set.

  - `last_used_at: string or null`

    Time the credential was last sent. Null when it never was. It can trail the last use.

    format: date-time

  - `path_prefixes: array of string or null`

    The starts of the paths the credential is sent to. Empty when every path is allowed. Null when `read_only` is true.

  - `read_only: boolean`

    True when this API cannot update or delete the credential. A person changes it in claude.ai.

  - `updated_at: string`

    Time of the last change to the credential.

    format: date-time

## Errors

Any method can also return the general [HTTP errors](https://platform.claude.com/docs/en/api/errors?sdk=http).

Each code below is the value of `error.details.error_code` in the response body.

- `bundle_attachment_not_supported` (HTTP status 400)

  The Bundle has an attachment this API does not support editing, so the Bundle can be changed only in claude.ai.

- `bundle_on_call` (HTTP status 400)

  This Bundle is managed in claude.ai and can't be changed through the API.

- `cmek_not_ruled_out` (HTTP status 400)

  The request is not supported for an organization that may use customer-managed encryption keys.

- `cmek_operation_unsupported` (HTTP status 400)

  The request is not supported for an organization that uses customer-managed encryption keys.

- `credential_auth_required` (HTTP status 400)

  The update lets the credential match a request that it did not match before, or changes a setting in `auth`, and leaves the secret out.

- `credential_host_not_allowed` (HTTP status 400)

  The request includes a host that no credential may reach.

- `credential_host_restricted` (HTTP status 400)

  The organization has a network rule that blocks requests to a host in the request or requires approval for them.

- `credential_limit_exceeded` (HTTP status 400)

  The Bundle holds as many credentials as it can. Only a create returns this.

- `credential_read_only` (HTTP status 400)

  The credential is read-only: it is changed in claude.ai.

- `api_key_scope_missing` (HTTP status 403)

  The API key lacks the scope the request needs: `read:claude_tag` for a read, `write:claude_tag` for a change.

- `claude_tag_writes_not_enabled` (HTTP status 403)

  Changes through the Claude Tag API are not enabled for the organization.

- `compliance_configuration_restricted` (HTTP status 403)

  The organization's compliance configuration does not let Claude Tag store anything new.

- `organization_level_scoped_api_key_required` (HTTP status 403)

  The credential is not a scoped API key that is bound at the organization level.

- `remote_sessions_not_enabled` (HTTP status 403)

  Remote sessions are not enabled for the organization.

- `credential_already_exists` (HTTP status 409)

  Another credential of the Bundle has the same `allowed_hosts` and `path_prefixes`.

- `credential_host_in_use` (HTTP status 409)

  `allowed_hosts` covers a host that a read-only credential of the Bundle also covers.

- `slack_channel_set_up_settings_conflict` (HTTP status 409)

  The request set the channel up, and something else then changed the channel or removed it. Nothing of `settings` was stored.

## Example

```bash
curl https://api.anthropic.com/v1/organizations/claude_tag/bundles/$BUNDLE_ID/credentials/$CREDENTIAL_ID \
    -H 'Content-Type: application/json' \
    -H 'anthropic-version: 2026-10-21' \
    -H 'anthropic-beta: experimental-claude-tag-2026-10-21' \
    -H "Authorization: Bearer $ANTHROPIC_API_KEY" \
    -d '{
          "display_name": "Internal billing API"
        }'
```

### Response (200)

```json
{
  "id": "apc_01SvpyRQK3nN6eH9uhRA7n1q",
  "allowed_hosts": [
    "api.example.com"
  ],
  "auth": {
    "headers": [
      {
        "name": "Authorization"
      }
    ],
    "type": "bearer"
  },
  "bundle_id": "capp_011CZkZjLP1cWxj5EtMmdgbq",
  "created_at": "2026-12-09T18:00:00Z",
  "display_name": "Internal billing API",
  "last_used_at": null,
  "path_prefixes": [
    "/api/v1/"
  ],
  "read_only": false,
  "type": "bundle_credential",
  "updated_at": "2026-12-09T18:00:00Z"
}
```