---
title: Update Bundle Domain
url: https://platform.claude.com/docs/en/api/beta/organization/claude_tag/bundles/domains/update
---

# Update Bundle Domain

**POST** `/v1/organizations/claude_tag/bundles/{bundle_id}/domains/{domain_id}`

Change a Bundle Domain. It keeps its identifier. A field left out is unchanged, also inside `match`. A change of `action` must also send `ports`, `methods`, and `path_patterns`.

## Path parameters

- `bundle_id: string`

  The Bundle's identifier, starting with `capp_`.

- `domain_id: string`

  The Bundle Domain's identifier, starting with `apr_`.

## Headers

- `"anthropic-version": optional string`

  The version of the Claude API you want to use.

  Read more about versioning and our version history [here](https://platform.claude.com/docs/en/api/versioning?sdk=http).

- `"anthropic-beta": optional array of AnthropicBeta`

  This endpoint is in beta: requests must send `experimental-claude-tag-2026-10-21` in this header.

  - `string`

  - `"computer-use-2024-10-22"`

  - `"computer-use-2025-01-24"`

  - `"output-128k-2025-02-19"`

  - `"mcp-client-2025-04-04"`

  - `"mcp-client-2025-11-20"`

  - `"dev-full-thinking-2025-05-14"`

  - `"interleaved-thinking-2025-05-14"`

  - `"code-execution-2025-05-22"`

  - `"context-1m-2025-08-07"`

  - `"context-management-2025-06-27"`

  - `"model-context-window-exceeded-2025-08-26"`

  - `"fast-mode-2026-02-01"`

  - `"output-300k-2026-03-24"`

  - `"user-profiles-2026-03-24"`

  - `"user-profiles-2026-08-18"`

  - `"user-profiles-2026-09-04"`

  - `"advisor-tool-2026-03-01"`

  - `"managed-agents-2026-04-01"`

  - `"dreaming-2026-04-21"`

  - `"thinking-token-count-2026-05-13"`

  - `"server-side-fallback-2026-06-01"`

  - `"server-side-fallback-2026-07-01"`

  - `"fallback-credit-2026-06-01"`

  - `"fallback-credit-2026-07-01"`

  - `"agent-memory-2026-07-22"`

  - `"mid-conversation-tool-changes-2026-07-01"`

  - `"compact-2026-01-12"`

  - `"computer-use-2025-11-24"`

  - `"mcp-tunnels-2026-06-22"`

  - `"structured-outputs-2025-11-13"`

  - `"task-budgets-2026-03-13"`

  - `"thinking-display-updates-2026-08-18"`

  - `"mid-conversation-output-config-2026-07-01"`

  - `"thinking-binding-controls-2026-08-01"`

  - `"mid-conversation-system-clear-at-2026-08-21"`

  - `"compact-2026-09-04"`

  - `"inline-tools-2026-09-15"`

  - `"mcp-client-2026-09-15"`

  - `"ce-plugins-2026-09-01"`

  - `"spend-limit-reads-2026-09-26"`

  - `"telemetry-destinations-2026-08-11"`

  - `"webhooks-2026-10-07"`

  - `"admin-user-sign-out-2026-10-08"`

  - `"message-threads-2026-08-12"`

  - `"analytics-usage-cost-2026-08-24"`

  - `"experimental-claude-tag-2026-10-21"`

  - `"admin-ip-allowlist-2026-10-22"`

  - `"ce-claude-code-managed-settings-2026-10-06"`

  - `"ce-connectors-2026-09-16"`

  - `"ce-project-tags-2026-10-09"`

  - `"efs-2026-10-01"`

  - `"google-managed-data-controls-2026-09-01"`

  - `"mcp-client-2026-11-21"`

  - `"platform-efs-attestation-2026-11-05"`

  - `"resumption-2026-10-08"`

  - `"thinking-display-titles-2026-12-01"`

  - `"user-profiles-billing-2026-10-01"`

## Body parameters

- `action: optional BetaClaudeTagBundleDomainAction`

  What happens to those requests.

  - `BetaClaudeTagBundleDomainAllow object`

    Let the requests through.

    - `type: "allow"`

  - `BetaClaudeTagBundleDomainBlock object`

    Refuse the requests.

    - `type: "block"`

- `match: optional BetaClaudeTagBundleDomainMatchUpdate`

  The requests to cover.

  - `hosts: optional array of string`

    The hosts, as the whole list. An entry is a hostname, or `*.` followed by a domain. `*.example.com` does not cover `example.com` itself. To allow every host, send `["*"]`. You cannot use `*` in a block or with other hosts.

  - `methods: optional array of BetaClaudeTagBundleDomainMethod or null`

    The HTTP methods, as the whole list. Null covers every method, including `POST` and `DELETE`.

    - `"GET"`

    - `"HEAD"`

    - `"POST"`

    - `"PUT"`

    - `"PATCH"`

    - `"DELETE"`

    - `"OPTIONS"`

  - `path_patterns: optional array of string or null`

    RE2 regular expressions for the paths, as the whole list. A pattern can match anywhere in the path. Null covers every path.

  - `ports: optional array of number or null`

    The port numbers, as the whole list. Null covers every port. It cannot be null for an allow.

## Returns

- `BetaClaudeTagBundleDomain object`

  A network rule of a Bundle. It allows or blocks requests in the sessions that can use the Bundle.

  - `type: "bundle_domain"`

  - `id: string`

    The Bundle Domain's identifier. Starts with `apr_`.

  - `action: BetaClaudeTagBundleDomainAction`

    What happens to those requests.

    - `BetaClaudeTagBundleDomainAllow object`

      Let the requests through.

      - `type: "allow"`

    - `BetaClaudeTagBundleDomainBlock object`

      Refuse the requests.

      - `type: "block"`

  - `bundle_id: string`

    The Bundle's identifier. Starts with `capp_`.

  - `created_at: string`

    Time the Bundle Domain was created.

    format: date-time

  - `match: BetaClaudeTagBundleDomainMatch`

    The requests it covers.

    - `condition: string or null`

      A CEL expression that the requests also fit. Null when there is none. This API cannot set it.

    - `hosts: array of string`

      The hosts. An entry is a hostname, or `*.` followed by a domain, which covers the hosts under that domain and not the domain itself. `["*"]` covers every host. Never empty.

    - `methods: array of BetaClaudeTagBundleDomainMethod or null`

      The HTTP methods. Null for every method.

      - `"GET"`

      - `"HEAD"`

      - `"POST"`

      - `"PUT"`

      - `"PATCH"`

      - `"DELETE"`

      - `"OPTIONS"`

    - `path_patterns: array of string or null`

      RE2 regular expressions for the paths. Null for every path.

    - `ports: array of number or null`

      The ports. Null for every port.

  - `read_only: boolean`

    True when this API cannot update or delete the Bundle Domain.

  - `updated_at: string`

    Time of the last change to the Bundle Domain.

    format: date-time

## Errors

Any method can also return the general [HTTP errors](https://platform.claude.com/docs/en/api/errors?sdk=http).

Each code below is the value of `error.details.error_code` in the response body.

- `bundle_attachment_not_supported` (HTTP status 400)

  The Bundle has an attachment this API does not support editing, so the Bundle can be changed only in claude.ai.

- `bundle_on_call` (HTTP status 400)

  This Bundle is managed in claude.ai and can't be changed through the API.

- `cmek_not_ruled_out` (HTTP status 400)

  The request is not supported for an organization that may use customer-managed encryption keys.

- `cmek_operation_unsupported` (HTTP status 400)

  The request is not supported for an organization that uses customer-managed encryption keys.

- `credential_host_restricted` (HTTP status 400)

  The organization has a network rule that blocks requests to a host in the request or requires approval for them.

- `domain_limit_exceeded` (HTTP status 400)

  The Bundle holds as many Bundle Domains as it can. Only a create returns this.

- `domain_read_only` (HTTP status 400)

  The Bundle Domain is read-only.

- `api_key_scope_missing` (HTTP status 403)

  The API key lacks the scope the request needs: `read:claude_tag` for a read, `write:claude_tag` for a change.

- `claude_tag_writes_not_enabled` (HTTP status 403)

  Changes through the Claude Tag API are not enabled for the organization.

- `compliance_configuration_restricted` (HTTP status 403)

  The organization's compliance configuration does not let Claude Tag store anything new.

- `organization_level_scoped_api_key_required` (HTTP status 403)

  The credential is not a scoped API key that is bound at the organization level.

- `remote_sessions_not_enabled` (HTTP status 403)

  Remote sessions are not enabled for the organization.

- `domain_already_exists` (HTTP status 409)

  Another Bundle Domain of the Bundle has the same `match` and `action`.

- `slack_channel_set_up_settings_conflict` (HTTP status 409)

  The request set the channel up, and something else then changed the channel or removed it. Nothing of `settings` was stored.

## Example

```bash
curl https://api.anthropic.com/v1/organizations/claude_tag/bundles/$BUNDLE_ID/domains/$DOMAIN_ID \
    -H 'Content-Type: application/json' \
    -H 'anthropic-version: 2026-10-21' \
    -H 'anthropic-beta: experimental-claude-tag-2026-10-21' \
    -H "Authorization: Bearer $ANTHROPIC_API_KEY" \
    -d '{
          "match": {
            "hosts": [
              "example.com",
              "*.example.com"
            ]
          }
        }'
```

### Response (200)

```json
{
  "id": "apr_01SvpyRQK3nN6eH9uhRA7n1q",
  "action": {
    "type": "allow"
  },
  "bundle_id": "capp_011CZkZjLP1cWxj5EtMmdgbq",
  "created_at": "2026-12-01T17:00:00Z",
  "match": {
    "condition": null,
    "hosts": [
      "example.com"
    ],
    "methods": [
      "GET",
      "HEAD",
      "OPTIONS"
    ],
    "path_patterns": [
      "^/docs(/|$)"
    ],
    "ports": [
      443
    ]
  },
  "read_only": false,
  "type": "bundle_domain",
  "updated_at": "2026-12-01T17:00:00Z"
}
```