---
title: Update Bundle Plugins
url: https://platform.claude.com/docs/en/api/beta/organization/claude_tag/bundles/plugins/update
---

# Update Bundle Plugins

**POST** `/v1/organizations/claude_tag/bundles/{bundle_id}/plugins`

Replace the Plugins a Bundle holds. `plugin_ids` replaces the whole list, null or an empty list clears it, and leaving it out changes nothing. Each Plugin the update adds must be available to the organization; one the Bundle already holds can always be kept. The later of two updates wins. Some Bundles are managed in claude.ai, and an update of one returns 400.

## Path parameters

- `bundle_id: string`

  The Bundle's identifier, starting with `capp_`.

## Headers

- `"anthropic-version": optional string`

  The version of the Claude API you want to use.

  Read more about versioning and our version history [here](https://platform.claude.com/docs/en/api/versioning?sdk=http).

- `"anthropic-beta": optional array of AnthropicBeta`

  This endpoint is in beta: requests must send `experimental-claude-tag-2026-10-21` in this header.

  - `string`

  - `"computer-use-2024-10-22"`

  - `"computer-use-2025-01-24"`

  - `"output-128k-2025-02-19"`

  - `"mcp-client-2025-04-04"`

  - `"mcp-client-2025-11-20"`

  - `"dev-full-thinking-2025-05-14"`

  - `"interleaved-thinking-2025-05-14"`

  - `"code-execution-2025-05-22"`

  - `"context-1m-2025-08-07"`

  - `"context-management-2025-06-27"`

  - `"model-context-window-exceeded-2025-08-26"`

  - `"fast-mode-2026-02-01"`

  - `"output-300k-2026-03-24"`

  - `"user-profiles-2026-03-24"`

  - `"user-profiles-2026-08-18"`

  - `"user-profiles-2026-09-04"`

  - `"advisor-tool-2026-03-01"`

  - `"managed-agents-2026-04-01"`

  - `"dreaming-2026-04-21"`

  - `"thinking-token-count-2026-05-13"`

  - `"server-side-fallback-2026-06-01"`

  - `"server-side-fallback-2026-07-01"`

  - `"fallback-credit-2026-06-01"`

  - `"fallback-credit-2026-07-01"`

  - `"agent-memory-2026-07-22"`

  - `"mid-conversation-tool-changes-2026-07-01"`

  - `"compact-2026-01-12"`

  - `"computer-use-2025-11-24"`

  - `"mcp-tunnels-2026-06-22"`

  - `"structured-outputs-2025-11-13"`

  - `"task-budgets-2026-03-13"`

  - `"thinking-display-updates-2026-08-18"`

  - `"mid-conversation-output-config-2026-07-01"`

  - `"thinking-binding-controls-2026-08-01"`

  - `"mid-conversation-system-clear-at-2026-08-21"`

  - `"compact-2026-09-04"`

  - `"inline-tools-2026-09-15"`

  - `"mcp-client-2026-09-15"`

  - `"ce-plugins-2026-09-01"`

  - `"spend-limit-reads-2026-09-26"`

  - `"telemetry-destinations-2026-08-11"`

  - `"webhooks-2026-10-07"`

  - `"admin-user-sign-out-2026-10-08"`

  - `"message-threads-2026-08-12"`

  - `"analytics-usage-cost-2026-08-24"`

  - `"experimental-claude-tag-2026-10-21"`

  - `"admin-ip-allowlist-2026-10-22"`

  - `"ce-claude-code-managed-settings-2026-10-06"`

  - `"ce-connectors-2026-09-16"`

  - `"ce-project-tags-2026-10-09"`

  - `"efs-2026-10-01"`

  - `"google-managed-data-controls-2026-09-01"`

  - `"mcp-client-2026-11-21"`

  - `"platform-efs-attestation-2026-11-05"`

  - `"resumption-2026-10-08"`

  - `"thinking-display-titles-2026-12-01"`

  - `"user-profiles-billing-2026-10-01"`

## Body parameters

- `plugin_ids: optional array of string or null`

  The Plugins the Bundle is to hold, which replace the whole list. Each one the update adds is an identifier starting with `plugin_`, and entries the Bundle already holds can be sent back as they are. At most 200 distinct entries when the update adds one. Null or an empty list clears it.

## Returns

- `BetaClaudeTagBundlePlugins object`

  The Plugins a Bundle holds, which load in the sessions that can use the Bundle.

  - `type: "bundle_plugins"`

  - `bundle_id: string`

    The Bundle's identifier. Starts with `capp_`.

  - `plugin_ids: array of string`

    The Plugins' identifiers, in the order the Bundle holds them. Each starts with `plugin_`, except that an entry added in claude.ai can have another form. Empty when it holds none.

## Errors

Any method can also return the general [HTTP errors](https://platform.claude.com/docs/en/api/errors?sdk=http).

Each code below is the value of `error.details.error_code` in the response body.

- `bundle_attachment_not_supported` (HTTP status 400)

  The Bundle has an attachment this API does not support editing, so the Bundle can be changed only in claude.ai.

- `bundle_on_call` (HTTP status 400)

  This Bundle is managed in claude.ai and can't be changed through the API.

- `cmek_not_ruled_out` (HTTP status 400)

  The request is not supported for an organization that may use customer-managed encryption keys.

- `cmek_operation_unsupported` (HTTP status 400)

  The request is not supported for an organization that uses customer-managed encryption keys.

- `plugin_limit_exceeded` (HTTP status 400)

  The update adds an entry, and the list would hold more distinct entries than the limit.

- `plugin_not_available` (HTTP status 400)

  The update adds a Plugin that is not available to the organization.

- `api_key_scope_missing` (HTTP status 403)

  The API key lacks the scope the request needs: `read:claude_tag` for a read, `write:claude_tag` for a change.

- `claude_tag_writes_not_enabled` (HTTP status 403)

  Changes through the Claude Tag API are not enabled for the organization.

- `compliance_configuration_restricted` (HTTP status 403)

  The organization's compliance configuration does not let Claude Tag store anything new.

- `organization_level_scoped_api_key_required` (HTTP status 403)

  The credential is not a scoped API key that is bound at the organization level.

- `remote_sessions_not_enabled` (HTTP status 403)

  Remote sessions are not enabled for the organization.

- `slack_channel_set_up_settings_conflict` (HTTP status 409)

  The request set the channel up, and something else then changed the channel or removed it. Nothing of `settings` was stored.

## Example

```bash
curl https://api.anthropic.com/v1/organizations/claude_tag/bundles/$BUNDLE_ID/plugins \
    -H 'Content-Type: application/json' \
    -H 'anthropic-version: 2026-10-21' \
    -H 'anthropic-beta: experimental-claude-tag-2026-10-21' \
    -H "Authorization: Bearer $ANTHROPIC_API_KEY" \
    -d '{
          "plugin_ids": [
            "plugin_01JyHfbRkZvD1gW7oTqXc3Ne"
          ]
        }'
```

### Response (200)

```json
{
  "bundle_id": "capp_011CZkZjLP1cWxj5EtMmdgbq",
  "plugin_ids": [
    "plugin_01JyHfbRkZvD1gW7oTqXc3Ne"
  ],
  "type": "bundle_plugins"
}
```