---
title: Update Bundle Repositories
url: https://platform.claude.com/docs/en/api/beta/organization/claude_tag/bundles/repositories/update
---

# Update Bundle Repositories

**POST** `/v1/organizations/claude_tag/bundles/{bundle_id}/repositories`

Replace the GitHub repositories a Bundle grants Claude write access or read-only access to. A list left out is unchanged, and null or an empty list clears it. To move a repository from one list to the other, send both lists. An entry the list does not hold must be available to the organization. Access that a read does not return is left as it is, except that adding `owner/*` removes access to a repository that Claude's GitHub App no longer reaches in that GitHub organization. The later of two updates wins. Some Bundles are managed in claude.ai, and an update of one returns 400.

## Path parameters

- `bundle_id: string`

  The Bundle's identifier, starting with `capp_`.

## Headers

- `"anthropic-version": optional string`

  The version of the Claude API you want to use.

  Read more about versioning and our version history [here](https://platform.claude.com/docs/en/api/versioning?sdk=http).

- `"anthropic-beta": optional array of AnthropicBeta`

  This endpoint is in beta: requests must send `experimental-claude-tag-2026-10-21` in this header.

  - `string`

  - `"computer-use-2024-10-22"`

  - `"computer-use-2025-01-24"`

  - `"output-128k-2025-02-19"`

  - `"mcp-client-2025-04-04"`

  - `"mcp-client-2025-11-20"`

  - `"dev-full-thinking-2025-05-14"`

  - `"interleaved-thinking-2025-05-14"`

  - `"code-execution-2025-05-22"`

  - `"context-1m-2025-08-07"`

  - `"context-management-2025-06-27"`

  - `"model-context-window-exceeded-2025-08-26"`

  - `"fast-mode-2026-02-01"`

  - `"output-300k-2026-03-24"`

  - `"user-profiles-2026-03-24"`

  - `"user-profiles-2026-08-18"`

  - `"user-profiles-2026-09-04"`

  - `"advisor-tool-2026-03-01"`

  - `"managed-agents-2026-04-01"`

  - `"dreaming-2026-04-21"`

  - `"thinking-token-count-2026-05-13"`

  - `"server-side-fallback-2026-06-01"`

  - `"server-side-fallback-2026-07-01"`

  - `"fallback-credit-2026-06-01"`

  - `"fallback-credit-2026-07-01"`

  - `"agent-memory-2026-07-22"`

  - `"mid-conversation-tool-changes-2026-07-01"`

  - `"compact-2026-01-12"`

  - `"computer-use-2025-11-24"`

  - `"mcp-tunnels-2026-06-22"`

  - `"structured-outputs-2025-11-13"`

  - `"task-budgets-2026-03-13"`

  - `"thinking-display-updates-2026-08-18"`

  - `"mid-conversation-output-config-2026-07-01"`

  - `"thinking-binding-controls-2026-08-01"`

  - `"mid-conversation-system-clear-at-2026-08-21"`

  - `"compact-2026-09-04"`

  - `"inline-tools-2026-09-15"`

  - `"mcp-client-2026-09-15"`

  - `"ce-plugins-2026-09-01"`

  - `"spend-limit-reads-2026-09-26"`

  - `"telemetry-destinations-2026-08-11"`

  - `"webhooks-2026-10-07"`

  - `"admin-user-sign-out-2026-10-08"`

  - `"message-threads-2026-08-12"`

  - `"analytics-usage-cost-2026-08-24"`

  - `"experimental-claude-tag-2026-10-21"`

  - `"admin-ip-allowlist-2026-10-22"`

  - `"ce-claude-code-managed-settings-2026-10-06"`

  - `"ce-connectors-2026-09-16"`

  - `"ce-project-tags-2026-10-09"`

  - `"efs-2026-10-01"`

  - `"google-managed-data-controls-2026-09-01"`

  - `"mcp-client-2026-11-21"`

  - `"platform-efs-attestation-2026-11-05"`

  - `"resumption-2026-10-08"`

  - `"thinking-display-titles-2026-12-01"`

  - `"user-profiles-billing-2026-10-01"`

## Body parameters

- `read_only_repositories: optional array of string or null`

  The whole list of repositories with read-only access. Each entry the update adds has the form `owner/repo`. Order and letter case are ignored. At most 1,000 distinct entries when the update adds one. Null or an empty list clears it.

- `repositories: optional array of string or null`

  The whole list, in the forms a read returns. Order and letter case are ignored. At most 1,000 distinct entries when the update adds one. Null or an empty list clears it.

## Returns

- `BetaClaudeTagBundleRepositories object`

  The GitHub repositories a Bundle grants Claude write access or read-only access to.

  - `type: "bundle_repositories"`

  - `bundle_id: string`

    The Bundle's identifier, starting with `capp_`.

  - `read_only_repositories: array of string`

    The repositories with read-only access, spelled and sorted like `repositories`. A repository with write access is only in `repositories`.

  - `repositories: array of string`

    The repositories with write access. Entries of the form `owner/repo`, or `owner/*` for every repository Claude's GitHub App reaches in that GitHub organization, with `host/` in front on a GitHub Enterprise host. Each is spelled as GitHub spells it now, and the list is sorted by code point after lowercasing.

## Errors

Any method can also return the general [HTTP errors](https://platform.claude.com/docs/en/api/errors?sdk=http).

Each code below is the value of `error.details.error_code` in the response body.

- `bundle_attachment_not_supported` (HTTP status 400)

  The Bundle has an attachment this API does not support editing, so the Bundle can be changed only in claude.ai.

- `bundle_on_call` (HTTP status 400)

  This Bundle is managed in claude.ai and can't be changed through the API.

- `cmek_not_ruled_out` (HTTP status 400)

  The request is not supported for an organization that may use customer-managed encryption keys.

- `cmek_operation_unsupported` (HTTP status 400)

  The request is not supported for an organization that uses customer-managed encryption keys.

- `repository_limit_exceeded` (HTTP status 400)

  The update adds an entry, and the request or the Bundle would hold more than the limit.

- `repository_not_available` (HTTP status 400)

  An added entry names nothing available to the organization.

- `repository_read_only` (HTTP status 400)

  An added entry of `repositories` would raise read-only access that the Bundle grants, and the request leaves `read_only_repositories` out.

- `repository_renamed` (HTTP status 400)

  An added entry is a former name of a repository that is available to the organization.

- `repository_writable` (HTTP status 400)

  An added entry of `read_only_repositories` names a repository that the Bundle grants write access to, and the request leaves `repositories` out.

- `api_key_scope_missing` (HTTP status 403)

  The API key lacks the scope the request needs: `read:claude_tag` for a read, `write:claude_tag` for a change.

- `claude_tag_writes_not_enabled` (HTTP status 403)

  Changes through the Claude Tag API are not enabled for the organization.

- `compliance_configuration_restricted` (HTTP status 403)

  The organization's compliance configuration does not let Claude Tag store anything new.

- `organization_level_scoped_api_key_required` (HTTP status 403)

  The credential is not a scoped API key that is bound at the organization level.

- `remote_sessions_not_enabled` (HTTP status 403)

  Remote sessions are not enabled for the organization.

- `slack_channel_set_up_settings_conflict` (HTTP status 409)

  The request set the channel up, and something else then changed the channel or removed it. Nothing of `settings` was stored.

## Example

```bash
curl https://api.anthropic.com/v1/organizations/claude_tag/bundles/$BUNDLE_ID/repositories \
    -H 'Content-Type: application/json' \
    -H 'anthropic-version: 2026-10-21' \
    -H 'anthropic-beta: experimental-claude-tag-2026-10-21' \
    -H "Authorization: Bearer $ANTHROPIC_API_KEY" \
    -d '{
          "read_only_repositories": [
            "acme/docs"
          ],
          "repositories": [
            "acme/api",
            "acme-labs/*"
          ]
        }'
```

### Response (200)

```json
{
  "bundle_id": "capp_011CZkZjLP1cWxj5EtMmdgbq",
  "read_only_repositories": [
    "acme/docs"
  ],
  "repositories": [
    "acme/api",
    "acme-labs/*"
  ],
  "type": "bundle_repositories"
}
```