---
title: Update Claude Code Managed Settings Configuration
url: https://platform.claude.com/docs/en/api/beta/organization/claude_code/managed_settings/configuration/update
---

# Update Claude Code Managed Settings Configuration

**POST** `/v1/organizations/claude_code/managed_settings/configuration`

Change the organization's Claude Code managed settings mode, the RBAC Group order, or both, in one atomic write.

To change the order, send `rbac_group_order` with the `rbac_group_order_version` from the read the change is based on. If the order has changed since that read, the request returns `409`: read it again and retry. To switch modes only if the order has not changed, send the current `rbac_group_order` and `rbac_group_order_version` with the new `mode`.

A switch to `rbac_groups` mode with no RBAC Group settings and no default settings copies the organization settings into a new default, in the same write, so members keep the settings they had. The copy does not follow later changes to the organization settings. If the organization settings cannot be copied, the request returns `400` and changes nothing. If they cannot be read, are over 1 MiB or are not valid, setting the default settings first avoids the copy.

After a switch to `rbac_groups` mode, a member in no listed RBAC Group receives the default settings, or no settings if no default is set, not the organization settings.

**Accepted credentials:** an organization-level Admin API key with the `write:claude_code_managed_settings` scope.

Every request must include the beta header `anthropic-beta: ce-claude-code-managed-settings-2026-10-06`. A request without it, or from an organization not enabled for this beta, returns `404`. The Claude Code Managed Settings API is in beta and is available to Claude Enterprise organizations only.

A write that returns `503` may have applied. Retrying it is safe.

## Headers

- `"anthropic-version": optional string`

  The version of the Claude API you want to use.

  Read more about versioning and our version history [here](https://platform.claude.com/docs/en/api/versioning?sdk=http).

- `"anthropic-beta": array of AnthropicBeta`

  This endpoint is in beta: requests must send `ce-claude-code-managed-settings-2026-10-06` in this header.

  - `string`

  - `"computer-use-2024-10-22"`

  - `"computer-use-2025-01-24"`

  - `"output-128k-2025-02-19"`

  - `"mcp-client-2025-04-04"`

  - `"mcp-client-2025-11-20"`

  - `"dev-full-thinking-2025-05-14"`

  - `"interleaved-thinking-2025-05-14"`

  - `"code-execution-2025-05-22"`

  - `"context-1m-2025-08-07"`

  - `"context-management-2025-06-27"`

  - `"model-context-window-exceeded-2025-08-26"`

  - `"fast-mode-2026-02-01"`

  - `"output-300k-2026-03-24"`

  - `"user-profiles-2026-03-24"`

  - `"user-profiles-2026-08-18"`

  - `"user-profiles-2026-09-04"`

  - `"advisor-tool-2026-03-01"`

  - `"managed-agents-2026-04-01"`

  - `"dreaming-2026-04-21"`

  - `"thinking-token-count-2026-05-13"`

  - `"server-side-fallback-2026-06-01"`

  - `"server-side-fallback-2026-07-01"`

  - `"fallback-credit-2026-06-01"`

  - `"fallback-credit-2026-07-01"`

  - `"agent-memory-2026-07-22"`

  - `"mid-conversation-tool-changes-2026-07-01"`

  - `"compact-2026-01-12"`

  - `"computer-use-2025-11-24"`

  - `"mcp-tunnels-2026-06-22"`

  - `"structured-outputs-2025-11-13"`

  - `"task-budgets-2026-03-13"`

  - `"thinking-display-updates-2026-08-18"`

  - `"mid-conversation-output-config-2026-07-01"`

  - `"thinking-binding-controls-2026-08-01"`

  - `"mid-conversation-system-clear-at-2026-08-21"`

  - `"compact-2026-09-04"`

  - `"inline-tools-2026-09-15"`

  - `"mcp-client-2026-09-15"`

  - `"ce-plugins-2026-09-01"`

  - `"spend-limit-reads-2026-09-26"`

  - `"telemetry-destinations-2026-08-11"`

  - `"webhooks-2026-10-07"`

  - `"admin-user-sign-out-2026-10-08"`

  - `"message-threads-2026-08-12"`

  - `"analytics-usage-cost-2026-08-24"`

  - `"experimental-claude-tag-2026-10-21"`

  - `"admin-ip-allowlist-2026-10-22"`

  - `"ce-claude-code-managed-settings-2026-10-06"`

  - `"ce-connectors-2026-09-16"`

  - `"ce-project-tags-2026-10-09"`

  - `"efs-2026-10-01"`

  - `"google-managed-data-controls-2026-09-01"`

  - `"mcp-client-2026-11-21"`

  - `"platform-efs-attestation-2026-11-05"`

  - `"resumption-2026-10-08"`

  - `"thinking-display-titles-2026-12-01"`

  - `"user-profiles-billing-2026-10-01"`

## Body parameters

- `mode: optional BetaClaudeCodeManagedSettingsModeParam`

  The new mode, as an object such as `{"type": "rbac_groups"}`.

  - `BetaClaudeCodeManagedSettingsOrganizationModeParam object`

    - `type: "organization"`

  - `BetaClaudeCodeManagedSettingsRBACGroupsModeParam object`

    - `type: "rbac_groups"`

- `rbac_group_order: optional array of string`

  Every RBAC Group that has settings, each listed once, in the new order, highest precedence first. Requires `rbac_group_order_version`.

- `rbac_group_order_version: optional string`

  The `rbac_group_order_version` from the read this change is based on. Requires `rbac_group_order`.

## Returns

- `BetaClaudeCodeManagedSettingsConfiguration object`

  - `type: "claude_code_managed_settings_configuration"`

    Always `claude_code_managed_settings_configuration`.

    default: claude_code_managed_settings_configuration

  - `mode: BetaClaudeCodeManagedSettingsMode`

    How the organization serves managed settings. In `organization` mode every member receives the organization settings, which are set in claude.ai. In `rbac_groups` mode each member receives the settings of the first RBAC Group in `rbac_group_order` that they belong to. A member in none of them receives the default settings, or no settings if no default is set.

    - `BetaClaudeCodeManagedSettingsOrganizationMode object`

      - `type: "organization"`

        Always `organization`.

        default: organization

    - `BetaClaudeCodeManagedSettingsRBACGroupsMode object`

      - `type: "rbac_groups"`

        Always `rbac_groups`.

        default: rbac_groups

  - `mode_updated_at: string or null`

    When the mode last changed, in RFC 3339 format, or `null` if it never has.

    format: date-time

  - `rbac_group_order: array of string`

    The ID of every RBAC Group with settings, deleted groups included, highest precedence first.

  - `rbac_group_order_version: string`

    An opaque version of `rbac_group_order`, which changes whenever the order does. Send it back with a new order.

## Errors

Any method can also return the general [HTTP errors](https://platform.claude.com/docs/en/api/errors?sdk=http).

Each code below is the value of `error.details.error_code` in the response body.

- `cmek_key_disabled` (HTTP status 400)

  The workspace's customer-managed encryption key is disabled or revoked. Re-enable the key, then retry.

- `request_body_timeout` (HTTP status 400)

  The request body did not finish arriving in time, so nothing was done. Send a smaller body, or send it over a faster connection.

- `settings_document_limit_exceeded` (HTTP status 400)

  The organization has reached its limit of settings documents, counting unused ones. An owner can remove unused documents in claude.ai. Deleting a group's settings or clearing the default settings also frees a document, if nothing else uses it. None of these works once the organization has also reached its settings history limit.

- `settings_history_limit_exceeded` (HTTP status 400)

  The organization has reached its settings history limit, a cap on stored versions of its settings documents. Nothing in the API or claude.ai lowers the count, so contact support. Creating or deleting group settings, creating or clearing the default settings, and reordering are refused. Changing the mode still works, unless it would copy the organization settings into a new default.

- `sandbox_egress_restricted` (HTTP status 403)

  The request came from a Claude sandbox with restricted network access, which is not allowed to make this request. Send it from outside the sandbox, or from a sandbox with unrestricted network access.

## Example

```bash
curl https://api.anthropic.com/v1/organizations/claude_code/managed_settings/configuration \
    -H 'Content-Type: application/json' \
    -H 'anthropic-version: 2026-10-21' \
    -H 'anthropic-beta: ce-claude-code-managed-settings-2026-10-06' \
    -H "Authorization: Bearer $ANTHROPIC_API_KEY" \
    -d '{}'
```

### Response (200)

```json
{
  "mode": {
    "type": "organization"
  },
  "mode_updated_at": "2019-12-27T18:11:19.117Z",
  "rbac_group_order": [
    "rbac_group_012rppKaSVsmTo6NqRDXQXNF"
  ],
  "rbac_group_order_version": "rbac_group_order_version",
  "type": "claude_code_managed_settings_configuration"
}
```