---
title: Update Compliance Settings
url: https://platform.claude.com/docs/en/api/beta/organization/compliance_settings/update
---

# Update Compliance Settings

**POST** `/v1/organizations/compliance_settings`

Update your organization's Compliance Settings.

Setting `state` to `enabled` turns on the Compliance API and begins
capturing organization activity events. Setting it to `disabled` turns
both off. Access Transparency events are an exception: they are still
captured while the Compliance API is disabled, and the Compliance API
activity feed returns them once it is enabled again. `state` reflects
whether the Compliance API is enabled.

A request that sets `state` to its current value succeeds and leaves the
resource unchanged. Automated provisioning never disables compliance
settings.

A `disabled` request that would turn the Compliance API off can be refused
with a 400 error (`error_code` `compliance_api_in_use`) if the organization
has a feature that requires it. The error message says which feature.

## Headers

- `"anthropic-version": optional string`

  The version of the Claude API you want to use.

  Read more about versioning and our version history [here](https://platform.claude.com/docs/en/api/versioning?sdk=http).

- `"anthropic-beta": optional array of AnthropicBeta`

  Optional. Send `efs-2026-10-01` in this header to use this endpoint's beta features: additional parameters, accepted values and response fields.

  - `string`

  - `"computer-use-2024-10-22"`

  - `"computer-use-2025-01-24"`

  - `"output-128k-2025-02-19"`

  - `"mcp-client-2025-04-04"`

  - `"mcp-client-2025-11-20"`

  - `"dev-full-thinking-2025-05-14"`

  - `"interleaved-thinking-2025-05-14"`

  - `"code-execution-2025-05-22"`

  - `"context-1m-2025-08-07"`

  - `"context-management-2025-06-27"`

  - `"model-context-window-exceeded-2025-08-26"`

  - `"fast-mode-2026-02-01"`

  - `"output-300k-2026-03-24"`

  - `"user-profiles-2026-03-24"`

  - `"user-profiles-2026-08-18"`

  - `"user-profiles-2026-09-04"`

  - `"advisor-tool-2026-03-01"`

  - `"managed-agents-2026-04-01"`

  - `"dreaming-2026-04-21"`

  - `"thinking-token-count-2026-05-13"`

  - `"server-side-fallback-2026-06-01"`

  - `"server-side-fallback-2026-07-01"`

  - `"fallback-credit-2026-06-01"`

  - `"fallback-credit-2026-07-01"`

  - `"agent-memory-2026-07-22"`

  - `"mid-conversation-tool-changes-2026-07-01"`

  - `"compact-2026-01-12"`

  - `"computer-use-2025-11-24"`

  - `"mcp-tunnels-2026-06-22"`

  - `"structured-outputs-2025-11-13"`

  - `"task-budgets-2026-03-13"`

  - `"thinking-display-updates-2026-08-18"`

  - `"mid-conversation-output-config-2026-07-01"`

  - `"thinking-binding-controls-2026-08-01"`

  - `"mid-conversation-system-clear-at-2026-08-21"`

  - `"compact-2026-09-04"`

  - `"inline-tools-2026-09-15"`

  - `"mcp-client-2026-09-15"`

  - `"ce-plugins-2026-09-01"`

  - `"spend-limit-reads-2026-09-26"`

  - `"telemetry-destinations-2026-08-11"`

  - `"webhooks-2026-10-07"`

  - `"admin-user-sign-out-2026-10-08"`

  - `"message-threads-2026-08-12"`

  - `"analytics-usage-cost-2026-08-24"`

  - `"experimental-claude-tag-2026-10-21"`

  - `"admin-ip-allowlist-2026-10-22"`

  - `"ce-claude-code-managed-settings-2026-10-06"`

  - `"ce-connectors-2026-09-16"`

  - `"ce-project-tags-2026-10-09"`

  - `"efs-2026-10-01"`

  - `"google-managed-data-controls-2026-09-01"`

  - `"mcp-client-2026-11-21"`

  - `"platform-efs-attestation-2026-11-05"`

  - `"resumption-2026-10-08"`

  - `"thinking-display-titles-2026-12-01"`

  - `"user-profiles-billing-2026-10-01"`

## Body parameters

- `state: BetaComplianceSettingsStateParam`

  Desired state. Accepts the string shorthand "enabled" or "disabled" in place of the object form; the response always returns the canonical object form.

  - `BetaComplianceSettingsStateEnabledParam object`

    - `type: "enabled"`

  - `BetaComplianceSettingsStateDisabledParam object`

    - `type: "disabled"`

## Returns

- `BetaComplianceSettings object`

  - `type: "compliance_settings"`

    default: compliance_settings

  - `state: BetaComplianceSettingsState`

    Whether the Compliance API is enabled for this organization.

    - `BetaComplianceSettingsStateEnabled object`

      - `type: "enabled"`

        default: enabled

    - `BetaComplianceSettingsStateDisabled object`

      - `type: "disabled"`

        default: disabled

  - `access_transparency: optional BetaAccessTransparency`

    Read-only. Whether Access Transparency is on for the organization. Returned only when the request sends the `anthropic-beta: efs-2026-10-01` header and Access Transparency is available to the organization; otherwise omitted. If the status can't be read, getting Compliance Settings returns an error; an update still saves, but then reports `disabled` whatever the real status, so get the settings again to check it.

    - `type: "disabled" or "enabled"`

      - `"disabled"`

      - `"enabled"`

## Errors

Any method can also return the general [HTTP errors](https://platform.claude.com/docs/en/api/errors?sdk=http).

Each code below is the value of `error.details.error_code` in the response body.

- `compliance_api_in_use` (HTTP status 400)

  The Compliance API can't be disabled because the organization has a feature that requires it. The error message says which feature. For help, contact Anthropic support.

- `sandbox_egress_restricted` (HTTP status 403)

  The request came from a Claude sandbox with restricted network access, which is not allowed to make this request. Send it from outside the sandbox, or from a sandbox with unrestricted network access.

## Example

```bash
curl https://api.anthropic.com/v1/organizations/compliance_settings \
    -H 'Content-Type: application/json' \
    -H 'anthropic-version: 2026-10-21' \
    -H "Authorization: Bearer $ANTHROPIC_API_KEY" \
    -d '{
          "state": {
            "type": "enabled"
          }
        }'
```

### Response (200)

```json
{
  "state": {
    "type": "enabled"
  },
  "type": "compliance_settings",
  "access_transparency": {
    "type": "disabled"
  }
}
```

## Example (Claude Platform on AWS)

```bash
curl https://aws-external-anthropic.$AWS_REGION.api.aws/v1/organizations/compliance_settings \
    -H 'Content-Type: application/json' \
    -H 'anthropic-version: 2026-10-21' \
    --aws-sigv4 "aws:amz:$AWS_REGION:aws-external-anthropic" \
    --user "$AWS_ACCESS_KEY_ID:$AWS_SECRET_ACCESS_KEY" \
    -H "x-amz-security-token: $AWS_SESSION_TOKEN" \
    -H "anthropic-workspace-id: $ANTHROPIC_AWS_WORKSPACE_ID" \
    -d '{
          "state": {
            "type": "enabled"
          }
        }'
```