---
title: Update Deployment
url: https://platform.claude.com/docs/en/api/beta/deployments/update
---

# Update Deployment

**POST** `/v1/deployments/{deployment_id}`

Update Deployment

## Path parameters

- `deployment_id: string`

  Unique identifier of the deployment to update.

## Headers

- `"anthropic-version": optional string`

  The version of the Claude API you want to use.

  Read more about versioning and our version history [here](https://platform.claude.com/docs/en/api/versioning?sdk=http).

- `"anthropic-beta": optional array of AnthropicBeta`

  This endpoint is in beta: requests must send `managed-agents-2026-04-01` in this header.

  - `string`

  - `"computer-use-2024-10-22"`

  - `"computer-use-2025-01-24"`

  - `"output-128k-2025-02-19"`

  - `"mcp-client-2025-04-04"`

  - `"mcp-client-2025-11-20"`

  - `"dev-full-thinking-2025-05-14"`

  - `"interleaved-thinking-2025-05-14"`

  - `"code-execution-2025-05-22"`

  - `"context-1m-2025-08-07"`

  - `"context-management-2025-06-27"`

  - `"model-context-window-exceeded-2025-08-26"`

  - `"fast-mode-2026-02-01"`

  - `"output-300k-2026-03-24"`

  - `"user-profiles-2026-03-24"`

  - `"user-profiles-2026-08-18"`

  - `"user-profiles-2026-09-04"`

  - `"advisor-tool-2026-03-01"`

  - `"managed-agents-2026-04-01"`

  - `"dreaming-2026-04-21"`

  - `"thinking-token-count-2026-05-13"`

  - `"server-side-fallback-2026-06-01"`

  - `"server-side-fallback-2026-07-01"`

  - `"fallback-credit-2026-06-01"`

  - `"fallback-credit-2026-07-01"`

  - `"agent-memory-2026-07-22"`

  - `"mid-conversation-tool-changes-2026-07-01"`

  - `"compact-2026-01-12"`

  - `"computer-use-2025-11-24"`

  - `"mcp-tunnels-2026-06-22"`

  - `"structured-outputs-2025-11-13"`

  - `"task-budgets-2026-03-13"`

  - `"thinking-display-updates-2026-08-18"`

  - `"mid-conversation-output-config-2026-07-01"`

  - `"thinking-binding-controls-2026-08-01"`

  - `"mid-conversation-system-clear-at-2026-08-21"`

  - `"compact-2026-09-04"`

  - `"inline-tools-2026-09-15"`

  - `"mcp-client-2026-09-15"`

  - `"ce-plugins-2026-09-01"`

  - `"spend-limit-reads-2026-09-26"`

  - `"telemetry-destinations-2026-08-11"`

  - `"webhooks-2026-10-07"`

  - `"admin-user-sign-out-2026-10-08"`

  - `"message-threads-2026-08-12"`

  - `"analytics-usage-cost-2026-08-24"`

  - `"experimental-claude-tag-2026-10-21"`

  - `"admin-ip-allowlist-2026-10-22"`

  - `"ce-claude-code-managed-settings-2026-10-06"`

  - `"ce-connectors-2026-09-16"`

  - `"ce-project-tags-2026-10-09"`

  - `"efs-2026-10-01"`

  - `"google-managed-data-controls-2026-09-01"`

  - `"mcp-client-2026-11-21"`

  - `"platform-efs-attestation-2026-11-05"`

  - `"resumption-2026-10-08"`

  - `"thinking-display-titles-2026-12-01"`

  - `"user-profiles-billing-2026-10-01"`

- `"anthropic-workspace-id": optional string`

  Optional header to select the Workspace for this request. The value is a Workspace ID (for example, `wrkspc_011CZkZaBF1tNoB5wlCeusgy`).

  Only needed for credentials that can act on more than one Workspace. A credential that belongs to a specific Workspace may omit it; if sent, it must match that Workspace.

## Body parameters

- `agent: optional string or BetaManagedAgentsAgentParams`

  Agent to deploy. Accepts the `agent` ID string, which re-pins to the latest version, or an `agent` object with both id and version specified. Omit to preserve. Cannot be cleared.

  - `string`

  - `BetaManagedAgentsAgentParams object`

    Specification for an Agent. Provide a specific `version` or use the short-form `agent="agent_id"` for the most recent version

    - `type: "agent"`

    - `id: string`

      The `agent` ID.

      minLength: 1, maxLength: 128

    - `version: optional number`

      The specific `agent` version to use. Omit to use the latest version. Must be at least 1 if specified.

      format: int32

- `async_tools: optional BetaManagedAgentsSessionAsyncToolsParams`

  Whether the agent in future sessions can keep working and respond to messages while its tool calls run. With `enabled`, the request gets a 400 if a model that the agent can use does not support async tools. Omit to preserve; cannot be null. Applies from the next run.

  - `BetaManagedAgentsSessionAsyncToolsEnabledParams object`

    The agent can keep working while its tool calls run.

    - `type: "enabled"`

  - `BetaManagedAgentsSessionAsyncToolsDisabledParams object`

    The agent waits for the results of its tool calls before resuming work.

    - `type: "disabled"`

- `budget: optional BetaManagedAgentsBudgetLimit or null`

  Spend ceiling for future sessions. Full replacement. Omit to preserve; send null to clear (sessions created afterwards are uncapped). The deployment agent's model must have a public list price, or the request is rejected; a multiagent roster is re-validated in full when each fire copies the cap, which fails closed the same way.

  - `type: "limit"`

  - `max_list_cost: BetaMonetaryAmount`

    Maximum list cost the session may accrue. List price is used regardless of any negotiated discount, so the cap fires at or before the actual charge.

    - `amount: string`

      Amount in minor units of the currency, as an integer decimal string with no leading zeros: "2500" is $25.00 and "50" is fifty cents. A string rather than a number so no float rounding is ever applied.

      maxLength: 19, pattern: ^(0|[1-9]\d*)$

    - `currency: BetaCurrency`

      Uppercase ISO-4217 currency code. `USD` is the only currency currently supported; the accepted set is closed and grows only when a new currency is priced.

- `description: optional string or null`

  Description. Omit to preserve; send empty string or null to clear.

  maxLength: 2048

- `environment_id: optional string`

  ID of the `environment` where sessions run. Omit to preserve. Cannot be cleared.

  maxLength: 128

- `initial_events: optional array of BetaManagedAgentsDeploymentInitialEventParams`

  Initial events. Full replacement. Omit to preserve. Cannot be cleared. At least 1, maximum 50.

  - `BetaManagedAgentsUserMessageEventParams object`

    Parameters for sending a user message to the session.

    - `type: "user.message"`

    - `content: array of BetaManagedAgentsTextBlock or BetaManagedAgentsImageBlock or BetaManagedAgentsDocumentBlock or BetaManagedAgentsRedactedBlock`

      Array of content blocks for the user message.

      - `BetaManagedAgentsTextBlock object`

        Regular text content.

        - `type: "text"`

        - `text: string`

          The text content.

          minLength: 1

      - `BetaManagedAgentsImageBlock object`

        Image content specified directly as base64 data or as a reference via a URL.

        - `type: "image"`

        - `source: BetaManagedAgentsBase64ImageSource or BetaManagedAgentsURLImageSource or BetaManagedAgentsFileImageSource`

          The source of the image data.

          - `BetaManagedAgentsBase64ImageSource object`

            Base64-encoded image data.

            - `type: "base64"`

            - `data: string`

              Base64-encoded image data.

              minLength: 1

            - `media_type: string`

              MIME type of the image (e.g., "image/png", "image/jpeg", "image/gif", "image/webp").

              minLength: 1

          - `BetaManagedAgentsURLImageSource object`

            Image referenced by URL.

            - `type: "url"`

            - `url: string`

              URL of the image to fetch.

              minLength: 1

          - `BetaManagedAgentsFileImageSource object`

            Image referenced by file ID.

            - `type: "file"`

            - `file_id: string`

              ID of a previously uploaded file.

              minLength: 1

      - `BetaManagedAgentsDocumentBlock object`

        Document content, either specified directly as base64 data, as text, or as a reference via a URL.

        - `type: "document"`

        - `source: BetaManagedAgentsBase64DocumentSource or BetaManagedAgentsPlainTextDocumentSource or BetaManagedAgentsURLDocumentSource or BetaManagedAgentsFileDocumentSource`

          The source of the document data.

          - `BetaManagedAgentsBase64DocumentSource object`

            Base64-encoded document data.

            - `type: "base64"`

            - `data: string`

              Base64-encoded document data.

              minLength: 1

            - `media_type: string`

              MIME type of the document (e.g., "application/pdf").

              minLength: 1

          - `BetaManagedAgentsPlainTextDocumentSource object`

            Plain text document content.

            - `type: "text"`

            - `data: string`

              The plain text content.

              minLength: 1

            - `media_type: "text/plain"`

              MIME type of the text content. Must be "text/plain".

          - `BetaManagedAgentsURLDocumentSource object`

            Document referenced by URL.

            - `type: "url"`

            - `url: string`

              URL of the document to fetch.

              minLength: 1

          - `BetaManagedAgentsFileDocumentSource object`

            Document referenced by file ID.

            - `type: "file"`

            - `file_id: string`

              ID of a previously uploaded file.

              minLength: 1

        - `context: optional string or null`

          Additional context about the document for the model.

        - `title: optional string or null`

          The title of the document.

      - `BetaManagedAgentsRedactedBlock object`

        Placeholder for content withheld by Anthropic model policy.

        - `type: "redacted"`

  - `BetaManagedAgentsUserDefineOutcomeEventParams object`

    Parameters for defining an outcome the agent should work toward. The agent begins work on receipt.

    - `type: "user.define_outcome"`

    - `description: string`

      What the agent should produce. This is the task specification.

    - `rubric: BetaManagedAgentsFileRubricParams or BetaManagedAgentsTextRubricParams`

      How to grade the outcome. Text or file reference.

      - `BetaManagedAgentsFileRubricParams object`

        Rubric referenced by a file uploaded via the Files API.

        - `type: "file"`

        - `file_id: string`

          ID of the rubric file.

      - `BetaManagedAgentsTextRubricParams object`

        Rubric content provided inline as text.

        - `type: "text"`

        - `content: string`

          Rubric content. Plain text or markdown — the grader treats it as freeform text. Maximum 262144 characters.

          maxLength: 262144

    - `max_iterations: optional number or null`

      Eval→revision cycles before giving up. Default 3, max 20.

      format: int32

  - `BetaManagedAgentsSystemMessageEventParams object`

    Privileged context for the accompanying turn and all subsequent turns, appended to the session's system context as a `role: "system"` turn rather than replacing the top-level system prompt. At most one per request: it must be the final event and immediately follow the `user.message`, `user.tool_result`, or `user.custom_tool_result` it accompanies. Only supported on models that accept mid-conversation system messages.

    - `type: "system.message"`

    - `content: array of BetaManagedAgentsSystemContentBlock`

      System content blocks to append. Text-only.

      - `type: "text"`

      - `text: string`

        The text content.

        minLength: 1

- `metadata: optional map[string] or null`

  Metadata patch. Set a key to a string to upsert it, or to null to delete it. Omit the field to preserve. The stored bag is limited to 16 keys (up to 64 chars each) with values up to 512 chars.

- `name: optional string`

  Human-readable name. Must be non-empty. Omit to preserve. Cannot be cleared.

  maxLength: 256

- `resources: optional array of BetaManagedAgentsGitHubRepositoryResourceParams or BetaManagedAgentsFileResourceParams or BetaManagedAgentsMemoryStoreResourceParam or null`

  Session resources. Full replacement. Omit to preserve; send empty array or null to clear. Maximum 500.

  - `BetaManagedAgentsGitHubRepositoryResourceParams object`

    Mount a GitHub repository into the session's container.

    - `type: "github_repository"`

    - `url: string`

      Github URL of the repository

      minLength: 1, maxLength: 2048

    - `authorization_token: optional string`

      GitHub authorization token used to clone the repository. Required for private repositories; optional for public ones.

      minLength: 1, maxLength: 4096

    - `checkout: optional BetaManagedAgentsBranchCheckout or BetaManagedAgentsCommitCheckout or null`

      Branch or commit to check out. Defaults to the repository's default branch.

      - `BetaManagedAgentsBranchCheckout object`

        - `type: "branch"`

        - `name: string`

          Branch name to check out.

          minLength: 1, maxLength: 255

      - `BetaManagedAgentsCommitCheckout object`

        - `type: "commit"`

        - `sha: string`

          Full commit SHA to check out.

          minLength: 7, maxLength: 64, pattern: ^[0-9a-fA-F]+$

    - `mount_path: optional string or null`

      Mount path in the container. Defaults to `/workspace/<repo-name>`.

      minLength: 1, maxLength: 4096

  - `BetaManagedAgentsFileResourceParams object`

    Mount a file uploaded via the Files API into the session.

    - `type: "file"`

    - `file_id: string`

      ID of a previously uploaded file.

      minLength: 1, maxLength: 128

    - `mount_path: optional string or null`

      Mount path in the container. Defaults to `/mnt/session/uploads/<file_id>`.

      minLength: 1, maxLength: 4096

  - `BetaManagedAgentsMemoryStoreResourceParam object`

    Parameters for attaching a memory store to an agent session.

    - `type: "memory_store"`

    - `memory_store_id: string`

      The memory store ID (memstore_...). Must belong to the caller's organization and workspace.

      pattern: ^memstore_[a-zA-Z0-9_]+$

    - `access: optional "read_write" or "read_only" or null`

      Access mode for the mounted store. Defaults to read_write. read_only mounts the store as a read-only filesystem.

      - `"read_write"`

      - `"read_only"`

    - `instructions: optional string or null`

      Per-attachment guidance for the agent on how to use this store. Rendered into the memory section of the system prompt. Max 4096 chars.

      maxLength: 4096

- `schedule: optional BetaManagedAgentsScheduleParams or null`

  Cron schedule. Full replacement. Omit to preserve; send null to clear (revert to manual-only).

  - `type: "cron"`

  - `expression: string`

    5-field POSIX cron expression: minute hour day-of-month month day-of-week (e.g., "0 9 * * 1-5" for weekdays at 9am). Day-of-week is 0-7 where 0 and 7 both mean Sunday. Extended cron syntax - seconds or year fields, and the special characters L, W, #, and ? - is not supported, nor are predefined shortcuts (@daily).

    minLength: 1, maxLength: 256

  - `timezone: string`

    Required. IANA timezone identifier (e.g., "America/Los_Angeles", "UTC"). Validated against the IANA timezone database.

    minLength: 1

- `vault_ids: optional array of string or null`

  Vault IDs. Full replacement. Omit to preserve; send empty array or null to clear. Maximum 50.

## Returns

- `BetaManagedAgentsDeployment object`

  A deployment is a configured instance of an agent — it binds the agent to everything needed to run it autonomously: an environment, credentials, initial events, and an optional schedule.

  - `type: "deployment"`

  - `id: string`

    Unique identifier for this deployment.

  - `agent: BetaManagedAgentsAgentReference`

    Reference to the agent this deployment runs, resolved to a concrete version.

    - `type: "agent"`

    - `id: string`

    - `version: number`

      format: int32

  - `archived_at: string or null`

    Time the deployment was archived. Null if not archived.

    format: date-time

  - `async_tools: BetaManagedAgentsSessionAsyncTools`

    Whether the agent can keep working and respond to messages while its tool calls run. Applies to each session created from this deployment.

    - `BetaManagedAgentsSessionAsyncToolsEnabled object`

      The agent can keep working while its tool calls run.

      - `type: "enabled"`

    - `BetaManagedAgentsSessionAsyncToolsDisabled object`

      The agent waits for the results of its tool calls before resuming work.

      - `type: "disabled"`

  - `created_at: string`

    Time the deployment was created.

    format: date-time

  - `description: string or null`

    Description of what the deployment does.

  - `environment_id: string`

    ID of the `environment` where sessions run.

  - `initial_events: array of BetaManagedAgentsDeploymentInitialEvent`

    Events sent to each session immediately after creation.

    - `BetaManagedAgentsDeploymentUserMessageEvent object`

      A user message sent to the session.

      - `type: "user.message"`

      - `content: array of BetaManagedAgentsTextBlock or BetaManagedAgentsImageBlock or BetaManagedAgentsDocumentBlock or BetaManagedAgentsRedactedBlock`

        Array of content blocks for the user message.

        - `BetaManagedAgentsTextBlock object`

          Regular text content.

          - `type: "text"`

          - `text: string`

            The text content.

            minLength: 1

        - `BetaManagedAgentsImageBlock object`

          Image content specified directly as base64 data or as a reference via a URL.

          - `type: "image"`

          - `source: BetaManagedAgentsBase64ImageSource or BetaManagedAgentsURLImageSource or BetaManagedAgentsFileImageSource`

            The source of the image data.

            - `BetaManagedAgentsBase64ImageSource object`

              Base64-encoded image data.

              - `type: "base64"`

              - `data: string`

                Base64-encoded image data.

                minLength: 1

              - `media_type: string`

                MIME type of the image (e.g., "image/png", "image/jpeg", "image/gif", "image/webp").

                minLength: 1

            - `BetaManagedAgentsURLImageSource object`

              Image referenced by URL.

              - `type: "url"`

              - `url: string`

                URL of the image to fetch.

                minLength: 1

            - `BetaManagedAgentsFileImageSource object`

              Image referenced by file ID.

              - `type: "file"`

              - `file_id: string`

                ID of a previously uploaded file.

                minLength: 1

        - `BetaManagedAgentsDocumentBlock object`

          Document content, either specified directly as base64 data, as text, or as a reference via a URL.

          - `type: "document"`

          - `source: BetaManagedAgentsBase64DocumentSource or BetaManagedAgentsPlainTextDocumentSource or BetaManagedAgentsURLDocumentSource or BetaManagedAgentsFileDocumentSource`

            The source of the document data.

            - `BetaManagedAgentsBase64DocumentSource object`

              Base64-encoded document data.

              - `type: "base64"`

              - `data: string`

                Base64-encoded document data.

                minLength: 1

              - `media_type: string`

                MIME type of the document (e.g., "application/pdf").

                minLength: 1

            - `BetaManagedAgentsPlainTextDocumentSource object`

              Plain text document content.

              - `type: "text"`

              - `data: string`

                The plain text content.

                minLength: 1

              - `media_type: "text/plain"`

                MIME type of the text content. Must be "text/plain".

            - `BetaManagedAgentsURLDocumentSource object`

              Document referenced by URL.

              - `type: "url"`

              - `url: string`

                URL of the document to fetch.

                minLength: 1

            - `BetaManagedAgentsFileDocumentSource object`

              Document referenced by file ID.

              - `type: "file"`

              - `file_id: string`

                ID of a previously uploaded file.

                minLength: 1

          - `context: optional string or null`

            Additional context about the document for the model.

          - `title: optional string or null`

            The title of the document.

        - `BetaManagedAgentsRedactedBlock object`

          Placeholder for content withheld by Anthropic model policy.

          - `type: "redacted"`

    - `BetaManagedAgentsDeploymentUserDefineOutcomeEvent object`

      An outcome the agent should work toward. The agent begins work on receipt.

      - `type: "user.define_outcome"`

      - `description: string`

        What the agent should produce. This is the task specification.

      - `rubric: BetaManagedAgentsFileRubric or BetaManagedAgentsTextRubric`

        How to grade the outcome. Text or file reference.

        - `BetaManagedAgentsFileRubric object`

          Rubric referenced by a file uploaded via the Files API.

          - `type: "file"`

          - `file_id: string`

            ID of the rubric file.

        - `BetaManagedAgentsTextRubric object`

          Rubric content provided inline as text.

          - `type: "text"`

          - `content: string`

            Rubric content. Plain text or markdown — the grader treats it as freeform text.

      - `max_iterations: optional number or null`

        Eval→revision cycles before giving up. Default 3, max 20.

        format: int32

    - `BetaManagedAgentsDeploymentSystemMessageEvent object`

      Privileged context for the accompanying turn and all subsequent turns, appended to the session's system context as a `role: "system"` turn rather than replacing the top-level system prompt.

      - `type: "system.message"`

      - `content: array of BetaManagedAgentsSystemContentBlock`

        System content blocks to append. Text-only.

        - `type: "text"`

        - `text: string`

          The text content.

          minLength: 1

  - `metadata: map[string]`

    Arbitrary key-value metadata. Maximum 16 pairs.

  - `name: string`

    Human-readable name.

  - `paused_reason: BetaManagedAgentsDeploymentPausedReason or null`

    Why the deployment is `paused`. Non-null exactly when `status` is `paused`; null otherwise.

    - `BetaManagedAgentsManualDeploymentPausedReason object`

      The caller invoked the pause endpoint on the deployment.

      - `type: "manual"`

    - `BetaManagedAgentsErrorDeploymentPausedReason object`

      A scheduled fire recorded a failed run whose error auto-pauses the deployment.

      - `type: "error"`

      - `error: BetaManagedAgentsDeploymentPausedReasonErrorObject`

        The failed run's error.

        - `BetaManagedAgentsEnvironmentArchivedDeploymentPausedReasonErrorObject object`

          The deployment's environment was archived.

          - `type: "environment_archived_error"`

        - `BetaManagedAgentsAgentArchivedDeploymentPausedReasonErrorObject object`

          The deployment's agent was archived.

          - `type: "agent_archived_error"`

        - `BetaManagedAgentsEnvironmentNotFoundDeploymentPausedReasonErrorObject object`

          The deployment's environment no longer exists.

          - `type: "environment_not_found_error"`

        - `BetaManagedAgentsVaultNotFoundDeploymentPausedReasonErrorObject object`

          A vault referenced by the deployment no longer exists.

          - `type: "vault_not_found_error"`

        - `BetaManagedAgentsFileNotFoundDeploymentPausedReasonErrorObject object`

          A file resource referenced by the deployment no longer exists.

          - `type: "file_not_found_error"`

        - `BetaManagedAgentsSessionResourceNotFoundDeploymentPausedReasonErrorObject object`

          A referenced resource no longer exists and its kind was not reported.

          - `type: "session_resource_not_found_error"`

        - `BetaManagedAgentsWorkspaceArchivedDeploymentPausedReasonErrorObject object`

          The deployment's workspace was archived.

          - `type: "workspace_archived_error"`

        - `BetaManagedAgentsOrganizationDisabledDeploymentPausedReasonErrorObject object`

          The deployment's organization is disabled.

          - `type: "organization_disabled_error"`

        - `BetaManagedAgentsMemoryStoreArchivedDeploymentPausedReasonErrorObject object`

          A memory store referenced by the deployment is archived.

          - `type: "memory_store_archived_error"`

        - `BetaManagedAgentsSkillNotFoundDeploymentPausedReasonErrorObject object`

          A skill referenced by the deployment's agent no longer exists.

          - `type: "skill_not_found_error"`

        - `BetaManagedAgentsVaultArchivedDeploymentPausedReasonErrorObject object`

          A vault referenced by the deployment is archived.

          - `type: "vault_archived_error"`

        - `BetaManagedAgentsUnknownDeploymentPausedReasonErrorObject object`

          An unrecognized error auto-paused the deployment. A fallback variant; matches a run whose `error.type` is `unknown_error`.

          - `type: "unknown_error"`

        - `BetaManagedAgentsSelfHostedResourcesUnsupportedDeploymentPausedReasonErrorObject object`

          The deployment configures resources, but its environment is self-hosted and cannot mount them.

          - `type: "self_hosted_resources_unsupported_error"`

        - `BetaManagedAgentsMCPEgressBlockedDeploymentPausedReasonErrorObject object`

          An MCP server host used by the deployment's agent is blocked by the environment's network policy.

          - `type: "mcp_egress_blocked_error"`

  - `resources: array of BetaManagedAgentsSessionResourceConfig`

    Resources attached to sessions created from this deployment. Echoes the input minus write-only credentials.

    - `BetaManagedAgentsGitHubRepositoryResourceConfig object`

      A GitHub repository mounted into each session's container. The authorization token is write-only and never returned.

      - `type: "github_repository"`

      - `url: string`

        Github URL of the repository

      - `checkout: optional BetaManagedAgentsBranchCheckout or BetaManagedAgentsCommitCheckout or null`

        Branch or commit to check out. Defaults to the repository's default branch.

        - `BetaManagedAgentsBranchCheckout object`

          - `type: "branch"`

          - `name: string`

            Branch name to check out.

            minLength: 1, maxLength: 255

        - `BetaManagedAgentsCommitCheckout object`

          - `type: "commit"`

          - `sha: string`

            Full commit SHA to check out.

            minLength: 7, maxLength: 64, pattern: ^[0-9a-fA-F]+$

      - `mount_path: optional string or null`

        Mount path in the container. Defaults to `/workspace/<repo-name>`.

    - `BetaManagedAgentsFileResourceConfig object`

      A file mounted into each session's container.

      - `type: "file"`

      - `file_id: string`

        ID of a previously uploaded file.

      - `mount_path: optional string or null`

        Mount path in the container. Defaults to `/mnt/session/uploads/<file_id>`.

    - `BetaManagedAgentsMemoryStoreResourceConfig object`

      A memory store attached to each session created from this deployment.

      - `type: "memory_store"`

      - `memory_store_id: string`

        The memory store ID (memstore_...). Must belong to the caller's organization and workspace.

      - `access: optional "read_write" or "read_only" or null`

        Access mode for the mounted store. Defaults to `read_write`. `read_only` mounts the store as a read-only filesystem.

        - `"read_write"`

        - `"read_only"`

      - `instructions: optional string or null`

        Per-attachment guidance for the agent on how to use this store. Rendered into the memory section of the system prompt. Max 4096 chars.

  - `schedule: BetaManagedAgentsSchedule or null`

    Recurring cron schedule. Presence enables scheduled execution; null means manual-only. Includes computed timestamps (next fire times, last run) on the cron variant.

    - `type: "cron"`

    - `expression: string`

      5-field POSIX cron expression: minute hour day-of-month month day-of-week (e.g., "0 9 * * 1-5" for weekdays at 9am). Day-of-week is 0-7 where 0 and 7 both mean Sunday. Extended cron syntax - seconds or year fields, and the special characters L, W, #, and ? - is not supported, nor are predefined shortcuts (@daily).

      minLength: 1, maxLength: 256

    - `timezone: string`

      IANA timezone identifier (e.g., "America/Los_Angeles", "UTC").

      minLength: 1

    - `last_run_at: optional string or null`

      Time the most recent scheduled run actually started. Null until one completes; preserved after the deployment is archived. Manual runs do not update this.

      format: date-time

    - `upcoming_runs_at: optional array of string`

      Up to 5 timestamps of upcoming cron occurrences. Non-empty for active and paused deployments (reflects what the schedule would do if unpaused); empty once the deployment is archived (`archived_at` set). Each fire is offset by a small per-schedule jitter, so a run will actually start at or shortly after its listed time.

  - `status: BetaManagedAgentsDeploymentStatus`

    Computed status of the deployment: `active` or `paused`. Archived deployments report `active` with `archived_at` set.

    - `"active"`

      The deployment is active and can run sessions. Archived deployments also report this status; check `archived_at` to distinguish them.

    - `"paused"`

      The deployment is paused. Autonomous triggers are suppressed; manual runs are still permitted.

  - `updated_at: string`

    Time the deployment was last updated.

    format: date-time

  - `vault_ids: array of string`

    Vault IDs supplying stored credentials for sessions created from this deployment.

  - `budget: optional BetaManagedAgentsBudgetLimit or null`

    Spend ceiling stamped onto each session created from this deployment. Absent when no budget is set.

    - `type: "limit"`

    - `max_list_cost: BetaMonetaryAmount`

      Maximum list cost the session may accrue. List price is used regardless of any negotiated discount, so the cap fires at or before the actual charge.

      - `amount: string`

        Amount in minor units of the currency, as an integer decimal string with no leading zeros: "2500" is $25.00 and "50" is fifty cents. A string rather than a number so no float rounding is ever applied.

        maxLength: 19, pattern: ^(0|[1-9]\d*)$

      - `currency: BetaCurrency`

        Uppercase ISO-4217 currency code. `USD` is the only currency currently supported; the accepted set is closed and grows only when a new currency is priced.

## Example

```bash
curl https://api.anthropic.com/v1/deployments/$DEPLOYMENT_ID \
    -H 'Content-Type: application/json' \
    -H 'anthropic-version: 2026-10-21' \
    -H 'anthropic-beta: managed-agents-2026-04-01' \
    -H "Authorization: Bearer $ANTHROPIC_API_KEY" \
    -d '{
          "schedule": {
            "expression": "0 9 * * 1-5",
            "timezone": "America/Los_Angeles",
            "type": "cron"
          }
        }'
```

### Response (200)

```json
{
  "id": "depl_011CZkZcDH3vPqd7xnEfwTai",
  "agent": {
    "id": "agent_011CZkYpogX7uDKUyvBTophP",
    "type": "agent",
    "version": 1
  },
  "archived_at": null,
  "async_tools": {
    "type": "disabled"
  },
  "created_at": "2026-03-15T10:00:00Z",
  "description": "Compiles yesterday's orders into a report every weekday morning.",
  "environment_id": "env_011CZkZ9X2dpNyB7HsEFoRfW",
  "initial_events": [
    {
      "content": [
        {
          "text": "Compile yesterday's orders into report.md.",
          "type": "text"
        }
      ],
      "type": "user.message"
    }
  ],
  "metadata": {},
  "name": "Daily order report",
  "paused_reason": null,
  "resources": [],
  "schedule": {
    "expression": "0 9 * * 1-5",
    "timezone": "America/Los_Angeles",
    "type": "cron",
    "last_run_at": "2026-03-16T16:00:09Z",
    "upcoming_runs_at": [
      "2026-03-17T16:00:00Z",
      "2026-03-18T16:00:00Z"
    ]
  },
  "status": "active",
  "type": "deployment",
  "updated_at": "2026-03-15T10:00:00Z",
  "vault_ids": [
    "vlt_011CZkZDLs7fYzm1hXNPeRjv"
  ],
  "budget": {
    "max_list_cost": {
      "amount": "2500",
      "currency": "USD"
    },
    "type": "limit"
  }
}
```

## Example (Claude Platform on AWS)

```bash
curl https://aws-external-anthropic.$AWS_REGION.api.aws/v1/deployments/$DEPLOYMENT_ID \
    -H 'Content-Type: application/json' \
    -H 'anthropic-version: 2026-10-21' \
    -H 'anthropic-beta: managed-agents-2026-04-01' \
    --aws-sigv4 "aws:amz:$AWS_REGION:aws-external-anthropic" \
    --user "$AWS_ACCESS_KEY_ID:$AWS_SECRET_ACCESS_KEY" \
    -H "x-amz-security-token: $AWS_SESSION_TOKEN" \
    -H "anthropic-workspace-id: $ANTHROPIC_AWS_WORKSPACE_ID" \
    -d '{
          "schedule": {
            "expression": "0 9 * * 1-5",
            "timezone": "America/Los_Angeles",
            "type": "cron"
          }
        }'
```

## Example (Google Cloud, Anthropic managed)

```bash
curl https://claude.googleapis.com/v1/projects/$ANTHROPIC_GOOGLE_CLOUD_PROJECT/locations/global/workspaces/$ANTHROPIC_GOOGLE_CLOUD_WORKSPACE_ID/invoke/v1/deployments/$DEPLOYMENT_ID \
    -H 'Content-Type: application/json' \
    -H 'anthropic-version: 2026-10-21' \
    -H 'anthropic-beta: managed-agents-2026-04-01' \
    -H "Authorization: Bearer $(gcloud auth application-default print-access-token)" \
    -d '{
          "schedule": {
            "expression": "0 9 * * 1-5",
            "timezone": "America/Los_Angeles",
            "type": "cron"
          }
        }'
```