---
title: Update Environment
url: https://platform.claude.com/docs/en/api/beta/environments/update
---

# Update Environment

**POST** `/v1/environments/{environment_id}`

Update an existing environment's configuration.

## Path parameters

- `environment_id: string`

## Headers

- `"anthropic-version": optional string`

  The version of the Claude API you want to use.

  Read more about versioning and our version history [here](https://platform.claude.com/docs/en/api/versioning?sdk=http).

- `"anthropic-beta": optional array of AnthropicBeta`

  Optional header to specify the beta version(s) you want to use.

  - `string`

  - `"computer-use-2024-10-22"`

  - `"computer-use-2025-01-24"`

  - `"output-128k-2025-02-19"`

  - `"mcp-client-2025-04-04"`

  - `"mcp-client-2025-11-20"`

  - `"dev-full-thinking-2025-05-14"`

  - `"interleaved-thinking-2025-05-14"`

  - `"code-execution-2025-05-22"`

  - `"context-1m-2025-08-07"`

  - `"context-management-2025-06-27"`

  - `"model-context-window-exceeded-2025-08-26"`

  - `"fast-mode-2026-02-01"`

  - `"output-300k-2026-03-24"`

  - `"user-profiles-2026-03-24"`

  - `"user-profiles-2026-08-18"`

  - `"user-profiles-2026-09-04"`

  - `"advisor-tool-2026-03-01"`

  - `"managed-agents-2026-04-01"`

  - `"dreaming-2026-04-21"`

  - `"thinking-token-count-2026-05-13"`

  - `"server-side-fallback-2026-06-01"`

  - `"server-side-fallback-2026-07-01"`

  - `"fallback-credit-2026-06-01"`

  - `"fallback-credit-2026-07-01"`

  - `"agent-memory-2026-07-22"`

  - `"mid-conversation-tool-changes-2026-07-01"`

  - `"compact-2026-01-12"`

  - `"computer-use-2025-11-24"`

  - `"mcp-tunnels-2026-06-22"`

  - `"structured-outputs-2025-11-13"`

  - `"task-budgets-2026-03-13"`

  - `"thinking-display-updates-2026-08-18"`

  - `"mid-conversation-output-config-2026-07-01"`

  - `"thinking-binding-controls-2026-08-01"`

  - `"mid-conversation-system-clear-at-2026-08-21"`

  - `"compact-2026-09-04"`

  - `"inline-tools-2026-09-15"`

  - `"mcp-client-2026-09-15"`

  - `"ce-plugins-2026-09-01"`

  - `"spend-limit-reads-2026-09-26"`

  - `"telemetry-destinations-2026-08-11"`

  - `"webhooks-2026-10-07"`

  - `"admin-user-sign-out-2026-10-08"`

  - `"message-threads-2026-08-12"`

  - `"analytics-usage-cost-2026-08-24"`

  - `"experimental-claude-tag-2026-10-21"`

  - `"admin-ip-allowlist-2026-10-22"`

  - `"ce-claude-code-managed-settings-2026-10-06"`

  - `"ce-connectors-2026-09-16"`

  - `"ce-project-tags-2026-10-09"`

  - `"efs-2026-10-01"`

  - `"google-managed-data-controls-2026-09-01"`

  - `"mcp-client-2026-11-21"`

  - `"platform-efs-attestation-2026-11-05"`

  - `"resumption-2026-10-08"`

  - `"thinking-display-titles-2026-12-01"`

  - `"user-profiles-billing-2026-10-01"`

- `"anthropic-workspace-id": optional string`

  Optional header to select the Workspace for this request. The value is a Workspace ID (for example, `wrkspc_011CZkZaBF1tNoB5wlCeusgy`).

  Only needed for credentials that can act on more than one Workspace. A credential that belongs to a specific Workspace may omit it; if sent, it must match that Workspace.

## Body parameters

- `config: optional BetaCloudConfigParams or BetaSelfHostedConfigParams or null`

  Updated environment configuration

  - `BetaCloudConfigParams object`

    Request params for `cloud` environment configuration.

    Fields default to null; on update, omitted fields preserve the
    existing value.

    - `type: "cloud"`

      Environment type

    - `networking: optional BetaUnrestrictedNetwork or BetaLimitedNetworkParams or null`

      Network configuration policy. Omit on update to preserve the existing value.

      - `BetaUnrestrictedNetwork object`

        Unrestricted network access.

        - `type: "unrestricted"`

          Network policy type

      - `BetaLimitedNetworkParams object`

        Limited network request params.

        Fields default to null; on update, omitted fields preserve the
        existing value.

        - `type: "limited"`

          Network policy type

        - `allow_mcp_servers: optional boolean or null`

          Permits outbound access to MCP server endpoints configured on the agent, beyond those listed in the `allowed_hosts` array. Defaults to `false`.

        - `allow_package_managers: optional boolean or null`

          Permits outbound access to public package registries (PyPI, npm, etc.) beyond those listed in the `allowed_hosts` array. Defaults to `false` on creation. Must be `true` when `packages` are specified.

        - `allowed_hosts: optional array of string or null`

          Specifies domains the container can reach.

    - `packages: optional BetaPackagesParams or null`

      Package manager configuration. Under `limited` networking, requires `networking.allow_package_managers` to be `true`. Omit on update to preserve the existing value.

      - `type: optional "packages"`

        Package configuration type

        default: packages

      - `apt: optional array of string or null`

        Ubuntu/Debian packages to install

      - `cargo: optional array of string or null`

        Rust packages to install

      - `gem: optional array of string or null`

        Ruby packages to install

      - `go: optional array of string or null`

        Go packages to install

      - `npm: optional array of string or null`

        Node.js packages to install

      - `pip: optional array of string or null`

        Python packages to install

  - `BetaSelfHostedConfigParams object`

    Request params for `self_hosted` environment configuration.

    - `type: "self_hosted"`

      Environment type

- `description: optional string or null`

  Updated description of the environment. Omit to preserve; null clears to null; an empty string is stored as an empty string.

  maxLength: 1024

- `metadata: optional map[string]`

  User-provided metadata key-value pairs. Set a value to null or empty string to delete the key.

- `name: optional string or null`

  Updated name for the environment

  minLength: 1, maxLength: 256

- `scope: optional "organization" or "account" or null`

  The visibility scope for this environment. 'organization' makes the environment visible to all accounts. 'account' restricts visibility to the owning account only.

  - `"organization"`

  - `"account"`

## Returns

- `BetaEnvironment object`

  Unified Environment resource for both cloud and self-hosted environments.

  - `type: "environment"`

    The type of object (always 'environment')

    default: environment

  - `id: string`

    Environment identifier (e.g., 'env_...')

  - `archived_at: string or null`

    RFC 3339 timestamp when environment was archived, or null if not archived

  - `config: BetaCloudConfig or BetaSelfHostedConfig`

    Environment configuration (either Anthropic Cloud or self-hosted)

    - `BetaCloudConfig object`

      `cloud` environment configuration.

      - `type: "cloud"`

        Environment type

      - `networking: BetaUnrestrictedNetwork or BetaLimitedNetwork`

        Network configuration policy.

        - `BetaUnrestrictedNetwork object`

          Unrestricted network access.

          - `type: "unrestricted"`

            Network policy type

        - `BetaLimitedNetwork object`

          Limited network access.

          - `type: "limited"`

            Network policy type

          - `allow_mcp_servers: boolean`

            Permits outbound access to MCP server endpoints configured on the agent, beyond those listed in the `allowed_hosts` array.

          - `allow_package_managers: boolean`

            Permits outbound access to public package registries (PyPI, npm, etc.) beyond those listed in the `allowed_hosts` array.

          - `allowed_hosts: array of string`

            Specifies domains the container can reach.

      - `packages: BetaPackages`

        Package manager configuration.

        - `type: optional "packages"`

          Package configuration type

          default: packages

        - `apt: array of string`

          Ubuntu/Debian packages to install

        - `cargo: array of string`

          Rust packages to install

        - `gem: array of string`

          Ruby packages to install

        - `go: array of string`

          Go packages to install

        - `npm: array of string`

          Node.js packages to install

        - `pip: array of string`

          Python packages to install

    - `BetaSelfHostedConfig object`

      Configuration for self-hosted environments.

      - `type: "self_hosted"`

        Environment type

  - `created_at: string`

    RFC 3339 timestamp when environment was created

  - `description: string or null`

    User-provided description for the environment; null when unset

  - `metadata: map[string]`

    User-provided metadata key-value pairs

  - `name: string`

    Human-readable name for the environment

  - `updated_at: string`

    RFC 3339 timestamp when environment was last updated

  - `scope: optional "organization" or "account"`

    The visibility scope for this environment. 'organization' means visible to all accounts. 'account' means visible only to the owning account.

    - `"organization"`

    - `"account"`

## Errors

Any method can also return the general [HTTP errors](https://platform.claude.com/docs/en/api/errors?sdk=http).

Each code below is the value of `error.details.error_code` in the response body.

- `claude_code_key_creator_not_member` (HTTP status 400)

  The API key belongs to the Claude Code workspace, and the user who created it is no longer a member of the organization or of that workspace.

- `environment_archived` (HTTP status 400)

  The environment is archived, so it cannot be updated.

- `invalid_config_type_change` (HTTP status 400)

  `config.type` differs from the environment's stored type, which cannot change after creation.

- `organization_on_hold` (HTTP status 400)

  Anthropic has disabled the organization for trust and safety reasons. An organization disabled for any other reason, such as billing, does not get this code. `appeal_url`, when present, is where the organization can appeal.

- `environment_update_disabled` (HTTP status 403)

  Anthropic has turned off updating environments for this organization. Existing environments still work as they are.

## Example

```bash
curl https://api.anthropic.com/v1/environments/$ENVIRONMENT_ID \
    -H 'Content-Type: application/json' \
    -H 'anthropic-version: 2026-10-21' \
    -H 'anthropic-beta: managed-agents-2026-04-01' \
    -H "Authorization: Bearer $ANTHROPIC_API_KEY" \
    -d '{
          "description": "Python environment with data-analysis packages."
        }'
```

### Response (200)

```json
{
  "id": "env_011CZkZ9X2dpNyB7HsEFoRfW",
  "archived_at": null,
  "config": {
    "networking": {
      "allow_mcp_servers": false,
      "allow_package_managers": true,
      "allowed_hosts": [
        "api.example.com"
      ],
      "type": "limited"
    },
    "packages": {
      "apt": [],
      "cargo": [],
      "gem": [],
      "go": [],
      "npm": [],
      "pip": [
        "pandas",
        "numpy"
      ],
      "type": "packages"
    },
    "type": "cloud"
  },
  "created_at": "2026-03-15T10:00:00Z",
  "description": "Python environment with data-analysis packages.",
  "metadata": {},
  "name": "python-data-analysis",
  "type": "environment",
  "updated_at": "2026-03-15T10:00:00Z",
  "scope": "organization"
}
```

## Example (Claude Platform on AWS)

```bash
curl https://aws-external-anthropic.$AWS_REGION.api.aws/v1/environments/$ENVIRONMENT_ID \
    -H 'Content-Type: application/json' \
    -H 'anthropic-version: 2026-10-21' \
    -H 'anthropic-beta: managed-agents-2026-04-01' \
    --aws-sigv4 "aws:amz:$AWS_REGION:aws-external-anthropic" \
    --user "$AWS_ACCESS_KEY_ID:$AWS_SECRET_ACCESS_KEY" \
    -H "x-amz-security-token: $AWS_SESSION_TOKEN" \
    -H "anthropic-workspace-id: $ANTHROPIC_AWS_WORKSPACE_ID" \
    -d '{
          "description": "Python environment with data-analysis packages."
        }'
```

## Example (Google Cloud, Anthropic managed)

```bash
curl https://claude.googleapis.com/v1/projects/$ANTHROPIC_GOOGLE_CLOUD_PROJECT/locations/global/workspaces/$ANTHROPIC_GOOGLE_CLOUD_WORKSPACE_ID/invoke/v1/environments/$ENVIRONMENT_ID \
    -H 'Content-Type: application/json' \
    -H 'anthropic-version: 2026-10-21' \
    -H 'anthropic-beta: managed-agents-2026-04-01' \
    -H "Authorization: Bearer $(gcloud auth application-default print-access-token)" \
    -d '{
          "description": "Python environment with data-analysis packages."
        }'
```