---
title: Update External Key
url: https://platform.claude.com/docs/en/api/beta/organization/external_keys/update
---

# Update External Key

**POST** `/v1/organizations/external_keys/{external_key_id}`

Partially update an external key config. Omitted fields are left unchanged.

`display_name` is always editable. `geo` and `provider_config` cannot
be changed once any workspace references this config, and a Google Cloud
key's provider and `key_name` cannot be changed at all.

## Path parameters

- `external_key_id: string`

  ID of the External Key.

  maxLength: 2048

## Headers

- `"anthropic-version": optional string`

  The version of the Claude API you want to use.

  Read more about versioning and our version history [here](https://platform.claude.com/docs/en/api/versioning?sdk=http).

## Body parameters

- `display_name: optional string or null`

  Human-friendly display name.

  minLength: 1, maxLength: 255

- `geo: optional "us" or null`

  Data residency geo. Only `us` is supported.

- `provider_config: optional BetaAWSExternalKeyConfig or BetaGCPExternalKeyConfig or BetaAzureExternalKeyConfigParam or null`

  KMS provider identity and auth coordinates.

  - `BetaAWSExternalKeyConfig object`

    - `type: "aws"`

    - `kms_arn: string`

      Full ARN of the AWS KMS key. On Claude Platform on AWS, alias ARNs are rejected, and your organization's own key must be a single-Region key.

      maxLength: 2048

    - `region: optional string or null`

      AWS region. Derived from `kms_arn` if omitted.

    - `role_arn: optional string or null`

      **Deprecated**: Leave this field out.

      IAM role ARN. This field is ignored.

  - `BetaGCPExternalKeyConfig object`

    - `type: "gcp"`

    - `key_name: string`

      Full resource name of the Cloud KMS key.

  - `BetaAzureExternalKeyConfigParam object`

    Azure Key Vault provider configuration.

    - `type: "azure"`

    - `key_name: string`

      Name of the key within the vault.

    - `tenant_id: string`

      Azure AD tenant ID.

    - `vault_uri: string`

      Key Vault data-plane URI — `https://{vault-name}.vault.azure.net` or `https://{hsm-name}.managedhsm.azure.net`.

    - `client_id: optional string or null`

      Azure AD application (client) ID. Omit to use Anthropic's multitenant app. Provide only if using a single-tenant app registration in the customer's directory.

## Returns

- `BetaExternalKey object`

  CMEK external key config belonging to the caller's organization.

  Configs are organization-scoped. Workspaces attach to a config; once any
  workspace references it, the provider fields become effectively immutable
  (existing encrypted data needs the config for decrypt).

  - `type: "external_key"`

    default: external_key

  - `id: string`

    Identifier of the external key config: a tagged ID prefixed `ekey_`, or, on Claude Platform on AWS, an AWS KMS key's ARN.

  - `attachment: BetaExternalKeyAttachedAttachment or BetaExternalKeyUnattachedAttachment`

    Whether any workspace uses this config to encrypt its data — counting live and archived workspaces (an archived workspace's data remains encrypted under the config), excluding deleted ones. Only an attached config is used by the encryption path; an `unattached` config is inert and can be deleted.

    - `BetaExternalKeyAttachedAttachment object`

      - `type: "attached"`

        default: attached

    - `BetaExternalKeyUnattachedAttachment object`

      - `type: "unattached"`

        default: unattached

  - `created_at: string`

    format: date-time

  - `display_name: string or null`

    Human-friendly display name. Null if none was set.

  - `geo: string`

    Data residency geo. Selects the region this key is used in.

  - `provider_config: BetaAWSExternalKeyConfig or BetaGCPExternalKeyConfig or BetaAzureExternalKeyConfig`

    KMS provider identity and auth coordinates.

    - `BetaAWSExternalKeyConfig object`

      - `type: "aws"`

      - `kms_arn: string`

        Full ARN of the AWS KMS key. On Claude Platform on AWS, alias ARNs are rejected, and your organization's own key must be a single-Region key.

        maxLength: 2048

      - `region: optional string or null`

        AWS region. Derived from `kms_arn` if omitted.

      - `role_arn: optional string or null`

        **Deprecated**: Leave this field out.

        IAM role ARN. This field is ignored.

    - `BetaGCPExternalKeyConfig object`

      - `type: "gcp"`

      - `key_name: string`

        Full resource name of the Cloud KMS key.

    - `BetaAzureExternalKeyConfig object`

      - `type: "azure"`

      - `key_name: string`

        Name of the key within the vault.

      - `tenant_id: string`

        Azure AD tenant ID.

      - `vault_uri: string`

        Key Vault data-plane URI — `https://{vault-name}.vault.azure.net` or `https://{hsm-name}.managedhsm.azure.net`.

      - `client_id: optional string or null`

        Azure AD application (client) ID. Omit to use Anthropic's multitenant app. Provide only if using a single-tenant app registration in the customer's directory.

  - `updated_at: string`

    format: date-time

  - `user_profile_id: string or null`

    ID of the user profile the key is bound to, or null if the key is not bound to one. A key bound to a user profile can only be attached to a Workspace that has the same user profile. A key that isn't bound can only be attached to a Workspace that has no user profile.

## Errors

Any method can also return the general [HTTP errors](https://platform.claude.com/docs/en/api/errors?sdk=http).

Each code below is the value of `error.details.error_code` in the response body.

- `external_key_in_workspace_policy` (HTTP status 400)

  The External Key can't be deleted or reconfigured while the organization's Workspace Policy lists it as an allowed key.

- `sandbox_egress_restricted` (HTTP status 403)

  The request came from a Claude sandbox with restricted network access, which is not allowed to make this request. Send it from outside the sandbox, or from a sandbox with unrestricted network access.

## Example

```bash
curl https://api.anthropic.com/v1/organizations/external_keys/$EXTERNAL_KEY_ID \
    -H 'Content-Type: application/json' \
    -H 'anthropic-version: 2026-10-21' \
    -H "Authorization: Bearer $ANTHROPIC_API_KEY" \
    -d '{}'
```

### Response (200)

```json
{
  "id": "ekey_01SDCCSbTxrXDpWc1phhtcfK",
  "attachment": {
    "type": "attached"
  },
  "created_at": "2024-10-30T23:58:27.427722Z",
  "display_name": "prod-us-key",
  "geo": "us",
  "provider_config": {
    "kms_arn": "arn:aws:kms:us-east-1:111122223333:key/abcd1234-5678-90ab-cdef-000011112222",
    "type": "aws",
    "region": "us-east-1",
    "role_arn": "arn:aws:iam::111122223333:role/anthropic-cmek"
  },
  "type": "external_key",
  "updated_at": "2024-10-30T23:58:27.427722Z",
  "user_profile_id": "uprof_01SDCCSbTxrXDpWc1phhtcfK"
}
```

## Example (Claude Platform on AWS)

```bash
curl https://aws-external-anthropic.$AWS_REGION.api.aws/v1/organizations/external_keys/$EXTERNAL_KEY_ID \
    -H 'Content-Type: application/json' \
    -H 'anthropic-version: 2026-10-21' \
    --aws-sigv4 "aws:amz:$AWS_REGION:aws-external-anthropic" \
    --user "$AWS_ACCESS_KEY_ID:$AWS_SECRET_ACCESS_KEY" \
    -H "x-amz-security-token: $AWS_SESSION_TOKEN" \
    -H "anthropic-workspace-id: $ANTHROPIC_AWS_WORKSPACE_ID" \
    -d '{}'
```

## Example (Google Cloud, Anthropic managed)

```bash
curl https://claude.googleapis.com/v1/projects/$ANTHROPIC_GOOGLE_CLOUD_PROJECT/locations/global/claudeOrganization/invoke/v1/organizations/external_keys/$EXTERNAL_KEY_ID \
    -H 'Content-Type: application/json' \
    -H 'anthropic-version: 2026-10-21' \
    -H "Authorization: Bearer $(gcloud auth application-default print-access-token)" \
    -d '{}'
```