---
title: Update External Storage
url: https://platform.claude.com/docs/en/api/beta/organization/external_storage/update
---

# Update External Storage

**POST** `/v1/organizations/external_storage/{external_storage_id}`

Rename External Storage or clear its name, in any status.

## Path parameters

- `external_storage_id: string`

  The External Storage ID, which starts with `estrg_`. Through Claude Platform on AWS, storage whose `provider_config.type` is `aws` has its bucket ARN as its ID instead: `arn:<partition>:s3:::<bucket_name>`, where `<partition>` is the partition of the bucket's region.

## Headers

- `"anthropic-version": optional string`

  The version of the Claude API you want to use.

  Read more about versioning and our version history [here](https://platform.claude.com/docs/en/api/versioning?sdk=http).

- `"anthropic-beta": array of AnthropicBeta`

  This endpoint is in beta: requests must send `efs-2026-10-01` in this header.

  - `string`

  - `"computer-use-2024-10-22"`

  - `"computer-use-2025-01-24"`

  - `"output-128k-2025-02-19"`

  - `"mcp-client-2025-04-04"`

  - `"mcp-client-2025-11-20"`

  - `"dev-full-thinking-2025-05-14"`

  - `"interleaved-thinking-2025-05-14"`

  - `"code-execution-2025-05-22"`

  - `"context-1m-2025-08-07"`

  - `"context-management-2025-06-27"`

  - `"model-context-window-exceeded-2025-08-26"`

  - `"fast-mode-2026-02-01"`

  - `"output-300k-2026-03-24"`

  - `"user-profiles-2026-03-24"`

  - `"user-profiles-2026-08-18"`

  - `"user-profiles-2026-09-04"`

  - `"advisor-tool-2026-03-01"`

  - `"managed-agents-2026-04-01"`

  - `"dreaming-2026-04-21"`

  - `"thinking-token-count-2026-05-13"`

  - `"server-side-fallback-2026-06-01"`

  - `"server-side-fallback-2026-07-01"`

  - `"fallback-credit-2026-06-01"`

  - `"fallback-credit-2026-07-01"`

  - `"agent-memory-2026-07-22"`

  - `"mid-conversation-tool-changes-2026-07-01"`

  - `"compact-2026-01-12"`

  - `"computer-use-2025-11-24"`

  - `"mcp-tunnels-2026-06-22"`

  - `"structured-outputs-2025-11-13"`

  - `"task-budgets-2026-03-13"`

  - `"thinking-display-updates-2026-08-18"`

  - `"mid-conversation-output-config-2026-07-01"`

  - `"thinking-binding-controls-2026-08-01"`

  - `"mid-conversation-system-clear-at-2026-08-21"`

  - `"compact-2026-09-04"`

  - `"inline-tools-2026-09-15"`

  - `"mcp-client-2026-09-15"`

  - `"ce-plugins-2026-09-01"`

  - `"spend-limit-reads-2026-09-26"`

  - `"telemetry-destinations-2026-08-11"`

  - `"webhooks-2026-10-07"`

  - `"admin-user-sign-out-2026-10-08"`

  - `"message-threads-2026-08-12"`

  - `"analytics-usage-cost-2026-08-24"`

  - `"experimental-claude-tag-2026-10-21"`

  - `"admin-ip-allowlist-2026-10-22"`

  - `"ce-claude-code-managed-settings-2026-10-06"`

  - `"ce-connectors-2026-09-16"`

  - `"ce-project-tags-2026-10-09"`

  - `"efs-2026-10-01"`

  - `"google-managed-data-controls-2026-09-01"`

  - `"mcp-client-2026-11-21"`

  - `"platform-efs-attestation-2026-11-05"`

  - `"resumption-2026-10-08"`

  - `"thinking-display-titles-2026-12-01"`

  - `"user-profiles-billing-2026-10-01"`

## Body parameters

- `display_name: string or null`

  Human-friendly display name; null clears it.

  minLength: 1, maxLength: 255

## Returns

- `BetaExternalStorage object`

  A storage bucket in the organization's own cloud account. Anthropic writes
  inference data to it from each Workspace it is attached to.

  - `type: "external_storage"`

    default: external_storage

  - `id: string`

    The External Storage ID, which starts with `estrg_`. Through Claude Platform on AWS, storage whose `provider_config.type` is `aws` has its bucket ARN as its ID instead: `arn:<partition>:s3:::<bucket_name>`, where `<partition>` is the partition of the bucket's region.

  - `created_at: string`

    format: date-time

  - `display_name: string or null`

    Human-friendly display name. Null if none was set.

  - `provider_config: BetaAWSExternalStorageConfig or BetaGCPExternalStorageConfig`

    - `BetaAWSExternalStorageConfig object`

      An Amazon S3 bucket.

      - `type: "aws"`

        default: aws

      - `account_id: string`

        12-digit ID of the AWS account that owns the bucket.

      - `bucket_name: string`

        The bucket's name, without `s3://`.

      - `region: string`

        The bucket's AWS region.

    - `BetaGCPExternalStorageConfig object`

      A Google Cloud Storage bucket.

      - `type: "gcp"`

        default: gcp

      - `bucket_name: string`

        The bucket's name, without `gs://`.

      - `project_number: string`

        Number of the Google Cloud project that holds the bucket.

      - `region: string`

        The bucket's Google Cloud region.

  - `setup_template_version: string or null`

    The version of Anthropic's setup template whose IAM role names this storage was found to use at activation. Null if no version was recorded, as for storage not yet activated or not on S3.

  - `status: BetaPendingConfigurationExternalStorageStatus or BetaAvailableExternalStorageStatus or BetaActiveExternalStorageStatus or BetaDrainingExternalStorageStatus`

    - `BetaPendingConfigurationExternalStorageStatus object`

      The storage isn't verified yet.

      - `type: "pending_configuration"`

        default: pending_configuration

    - `BetaAvailableExternalStorageStatus object`

      The storage is verified, no Workspace has it attached, and Anthropic doesn't use
      the bucket.

      - `type: "available"`

        default: available

      - `healthy: boolean`

        Whether the bucket passed its latest recorded check. It can stay `true` after the bucket stops working, so don't use it for monitoring.

      - `last_checked_at: string`

        When the bucket's latest recorded check ran, in RFC 3339.

        format: date-time

    - `BetaActiveExternalStorageStatus object`

      At least one Workspace has the storage attached.

      - `type: "active"`

        default: active

      - `healthy: boolean`

        Whether the bucket passed its latest recorded check. It can stay `true` after the bucket stops working, so don't use it for monitoring.

      - `last_checked_at: string`

        When the bucket's latest recorded check ran, in RFC 3339.

        format: date-time

    - `BetaDrainingExternalStorageStatus object`

      No Workspace has the storage attached. A Workspace can attach it again, unless
      `removal_started` is true.

      - `type: "draining"`

        default: draining

      - `healthy: boolean`

        Whether the bucket passed its latest recorded check. It can stay `true` after the bucket stops working, so don't use it for monitoring.

      - `last_checked_at: string`

        When the bucket's latest recorded check ran, in RFC 3339.

        format: date-time

      - `removal_started: boolean`

        True once a delete has started removing this storage, which can't be undone. It then can't be attached, and another delete finishes the removal.

        default: false

  - `updated_at: string`

    format: date-time

  - `user_profile_id: string or null`

    The user profile the storage is bound to, or null.

## Errors

Any method can also return the general [HTTP errors](https://platform.claude.com/docs/en/api/errors?sdk=http).

Each code below is the value of `error.details.error_code` in the response body.

- `invalid_storage_arn` (HTTP status 400)

  On Claude Platform on AWS, the External Storage ID in the request is neither a bucket ARN nor an `estrg_` ID, or is the `estrg_` ID of AWS storage. Name AWS storage by its bucket ARN, `arn:<partition>:s3:::<bucket_name>`, which responses return as its `id`.

- `sandbox_egress_restricted` (HTTP status 403)

  The request came from a Claude sandbox with restricted network access, which is not allowed to make this request. Send it from outside the sandbox, or from a sandbox with unrestricted network access.

## Example

```bash
curl https://api.anthropic.com/v1/organizations/external_storage/$EXTERNAL_STORAGE_ID \
    -H 'Content-Type: application/json' \
    -H 'anthropic-version: 2026-10-21' \
    -H 'anthropic-beta: efs-2026-10-01' \
    -H "Authorization: Bearer $ANTHROPIC_API_KEY" \
    -d '{
          "display_name": "x"
        }'
```

### Response (200)

```json
{
  "id": "estrg_01SDCCSbTxrXDpWc1phhtcfK",
  "created_at": "2024-10-30T23:58:27.427722Z",
  "display_name": "display_name",
  "provider_config": {
    "account_id": "111122223333",
    "bucket_name": "acme-safety-retention",
    "region": "us-east-1",
    "type": "aws"
  },
  "setup_template_version": "2",
  "status": {
    "type": "pending_configuration"
  },
  "type": "external_storage",
  "updated_at": "2024-10-30T23:58:27.427722Z",
  "user_profile_id": "uprof_01SDCCSbTxrXDpWc1phhtcfK"
}
```

## Example (Claude Platform on AWS)

```bash
curl https://aws-external-anthropic.$AWS_REGION.api.aws/v1/organizations/external_storage/$EXTERNAL_STORAGE_ID \
    -H 'Content-Type: application/json' \
    -H 'anthropic-version: 2026-10-21' \
    -H 'anthropic-beta: efs-2026-10-01' \
    --aws-sigv4 "aws:amz:$AWS_REGION:aws-external-anthropic" \
    --user "$AWS_ACCESS_KEY_ID:$AWS_SECRET_ACCESS_KEY" \
    -H "x-amz-security-token: $AWS_SESSION_TOKEN" \
    -H "anthropic-workspace-id: $ANTHROPIC_AWS_WORKSPACE_ID" \
    -d '{
          "display_name": "x"
        }'
```