---
title: Update Federation Issuer
url: https://platform.claude.com/docs/en/api/beta/organization/federation/issuers/update
---

# Update Federation Issuer

**POST** `/v1/organizations/federation_issuers/{federation_issuer_id}`

**Requires an OAuth access token with the `org:admin` scope**, from `ant auth login --scope org:admin` or a workload identity federation rule; Admin API keys are not accepted. See [Manage WIF with the Admin API](https://platform.claude.com/docs/en/manage-claude/wif-admin-api?sdk=http).

Partially update a federation issuer.

Setting `jwks` replaces the full JWKS shape at once. Archived issuers
cannot be updated; this returns 400. Create a new issuer instead.

To update an issuer that backs a rule with a scope other than
`workspace:developer` or `workspace:inference`, you may need a Console
session. See [Permissions and
constraints](https://platform.claude.com/docs/en/manage-claude/wif-admin-api?sdk=http#permissions-and-constraints).

## Path parameters

- `federation_issuer_id: string`

  ID of the federation issuer to update.

## Headers

- `"anthropic-version": optional string`

  The version of the Claude API you want to use.

  Read more about versioning and our version history [here](https://platform.claude.com/docs/en/api/versioning?sdk=http).

- `"anthropic-beta": optional array of AnthropicBeta`

  Optional header to specify the beta version(s) you want to use.

  - `string`

  - `"computer-use-2024-10-22"`

  - `"computer-use-2025-01-24"`

  - `"output-128k-2025-02-19"`

  - `"mcp-client-2025-04-04"`

  - `"mcp-client-2025-11-20"`

  - `"dev-full-thinking-2025-05-14"`

  - `"interleaved-thinking-2025-05-14"`

  - `"code-execution-2025-05-22"`

  - `"context-1m-2025-08-07"`

  - `"context-management-2025-06-27"`

  - `"model-context-window-exceeded-2025-08-26"`

  - `"fast-mode-2026-02-01"`

  - `"output-300k-2026-03-24"`

  - `"user-profiles-2026-03-24"`

  - `"user-profiles-2026-08-18"`

  - `"user-profiles-2026-09-04"`

  - `"advisor-tool-2026-03-01"`

  - `"managed-agents-2026-04-01"`

  - `"dreaming-2026-04-21"`

  - `"thinking-token-count-2026-05-13"`

  - `"server-side-fallback-2026-06-01"`

  - `"server-side-fallback-2026-07-01"`

  - `"fallback-credit-2026-06-01"`

  - `"fallback-credit-2026-07-01"`

  - `"agent-memory-2026-07-22"`

  - `"mid-conversation-tool-changes-2026-07-01"`

  - `"compact-2026-01-12"`

  - `"computer-use-2025-11-24"`

  - `"mcp-tunnels-2026-06-22"`

  - `"structured-outputs-2025-11-13"`

  - `"task-budgets-2026-03-13"`

  - `"thinking-display-updates-2026-08-18"`

  - `"mid-conversation-output-config-2026-07-01"`

  - `"thinking-binding-controls-2026-08-01"`

  - `"mid-conversation-system-clear-at-2026-08-21"`

  - `"compact-2026-09-04"`

  - `"inline-tools-2026-09-15"`

  - `"mcp-client-2026-09-15"`

  - `"ce-plugins-2026-09-01"`

  - `"spend-limit-reads-2026-09-26"`

  - `"telemetry-destinations-2026-08-11"`

  - `"webhooks-2026-10-07"`

  - `"admin-user-sign-out-2026-10-08"`

  - `"message-threads-2026-08-12"`

  - `"analytics-usage-cost-2026-08-24"`

  - `"experimental-claude-tag-2026-10-21"`

  - `"admin-ip-allowlist-2026-10-22"`

  - `"ce-claude-code-managed-settings-2026-10-06"`

  - `"ce-connectors-2026-09-16"`

  - `"ce-project-tags-2026-10-09"`

  - `"efs-2026-10-01"`

  - `"google-managed-data-controls-2026-09-01"`

  - `"mcp-client-2026-11-21"`

  - `"platform-efs-attestation-2026-11-05"`

  - `"resumption-2026-10-08"`

  - `"thinking-display-titles-2026-12-01"`

  - `"user-profiles-billing-2026-10-01"`

## Body parameters

- `check_jti: optional boolean or null`

  Whether the jwt-bearer exchange enforces JTI single-use (replay protection) for tokens from this issuer. Applies only to assertions carrying a `jti` claim; tokens without one are accepted without single-use enforcement.

- `issuer_url: optional string or null`

  Replaces the `iss` claim value to match against. For discovery-mode issuers without a `discovery_base`, this is also the URL Anthropic fetches the OIDC discovery document and signing keys from, so changing it repoints the JWKS source. Changing the issuer URL to a well-known shared platform is rejected while any live rule under this issuer would not constrain tenant identity.

  minLength: 1

- `jwks: optional BetaJWKSDiscovery or BetaJWKSExplicitURL or BetaJWKSInline or null`

  Replaces the entire JWKS configuration.

  - `BetaJWKSDiscovery object`

    JWKS via the issuer's OIDC discovery document.

    - `type: "discovery"`

    - `ca_cert_pem: optional string or null`

      Optional custom CA (PEM) for TLS verification of the JWKS fetch.

      maxLength: 8192

    - `discovery_base: optional string or null`

      Set when the discovery URL differs from `issuer_url`.

  - `BetaJWKSExplicitURL object`

    JWKS fetched from a fixed endpoint.

    - `type: "explicit_url"`

    - `url: string`

      JWKS endpoint.

      minLength: 1

    - `ca_cert_pem: optional string or null`

      Optional custom CA (PEM) for TLS verification of the JWKS fetch.

      maxLength: 8192

  - `BetaJWKSInline object`

    JWKS supplied directly; no network fetch.

    - `type: "inline"`

    - `keys: array of map[unknown]`

      Inline JWK objects.

      minItems: 1

- `jwks_polling_disabled: optional boolean or null`

  Only `false` is accepted, to re-enable polling after the system pauses it. Polling is paused automatically; sending `true` is rejected.

- `max_jwt_lifetime_seconds: optional number or null`

  Maximum allowed iat→exp spread for assertions from this issuer (1-176400 seconds, i.e. up to 49h). Assertions must carry both `iat` and `exp`; a missing `iat` is rejected.

  minimum: 1, maximum: 176400

- `name: optional string or null`

  Replaces the slug identifier (lowercase, digits, hyphens). Unique within the organization; a duplicate name returns 409.

  minLength: 1, maxLength: 255

## Returns

- `BetaFederationIssuer object`

  Registered external OIDC identity provider.

  Records an external IdP the organization trusts for the RFC 7523
  jwt-bearer grant. The `issuer_url` must match the JWT `iss` claim exactly.

  - `type: "federation_issuer"`

    default: federation_issuer

  - `id: string`

    Tagged ID of the federation issuer.

  - `archived_at: string or null`

    If set, all rules referencing this issuer reject token exchange.

    format: date-time

  - `archived_by_actor_id: string or null`

    Tagged ID (`user_`/`svac_`) of the actor that archived this issuer.

  - `check_jti: boolean`

    Whether the jwt-bearer exchange enforces JTI single-use (replay protection) for tokens from this issuer. Applies only to assertions carrying a `jti` claim; tokens without one are accepted without single-use enforcement.

  - `created_at: string`

    When this issuer was created.

    format: date-time

  - `created_by_actor_id: string or null`

    Tagged ID (`user_`/`svac_`) of the actor that created this issuer.

  - `issuer_url: string`

    The `iss` claim value. Incoming JWTs must match exactly.

  - `jwks: BetaJWKSDiscovery or BetaJWKSExplicitURL or BetaJWKSInline`

    How signing keys are obtained for signature verification.

    - `BetaJWKSDiscovery object`

      JWKS via the issuer's OIDC discovery document.

      - `type: "discovery"`

      - `ca_cert_pem: optional string or null`

        Optional custom CA (PEM) for TLS verification of the JWKS fetch.

        maxLength: 8192

      - `discovery_base: optional string or null`

        Set when the discovery URL differs from `issuer_url`.

    - `BetaJWKSExplicitURL object`

      JWKS fetched from a fixed endpoint.

      - `type: "explicit_url"`

      - `url: string`

        JWKS endpoint.

        minLength: 1

      - `ca_cert_pem: optional string or null`

        Optional custom CA (PEM) for TLS verification of the JWKS fetch.

        maxLength: 8192

    - `BetaJWKSInline object`

      JWKS supplied directly; no network fetch.

      - `type: "inline"`

      - `keys: array of map[unknown]`

        Inline JWK objects.

        minItems: 1

  - `jwks_polling_disabled_at: string or null`

    If set, Anthropic's JWKS poller has paused polling for this issuer after repeated fetch failures. Re-enable by sending `jwks_polling_disabled: false` via the issuer update endpoint (POST) once the upstream JWKS endpoint is fixed. You may need a Console session for this if the issuer backs a rule with any scope other than `workspace:developer` or `workspace:inference`. See [Permissions and constraints](https://platform.claude.com/docs/en/manage-claude/wif-admin-api?sdk=http#permissions-and-constraints).

    format: date-time

  - `max_jwt_lifetime_seconds: number`

    Maximum allowed iat→exp spread for assertions from this issuer (1-176400 seconds, i.e. up to 49h). Assertions must carry both `iat` and `exp`; a missing `iat` is rejected.

  - `name: string`

    Admin-chosen slug identifier.

  - `poll_status: BetaFederationIssuerPollStatus or null`

    Live state of Anthropic's JWKS polling for this issuer. Populated on both single-issuer retrieval and list responses, including archived issuers. Typically null for inline-key issuers (no polling), or when poll status is temporarily unavailable or polling has not started yet.

    - `consecutive_failures: number`

      Consecutive fetch failures since the last success.

    - `last_fetched_at: string or null`

      When the last successful fetch completed.

      format: date-time

    - `next_poll_at: string or null`

      When the next fetch is scheduled. Null if paused.

      format: date-time

  - `updated_at: string`

    When this issuer was last updated.

    format: date-time

  - `updated_by_actor_id: string or null`

    Tagged ID (`user_`/`svac_`) of the actor that last updated this issuer.

## Errors

Any method can also return the general [HTTP errors](https://platform.claude.com/docs/en/api/errors?sdk=http).

Each code below is the value of `error.details.error_code` in the response body.

- `sandbox_egress_restricted` (HTTP status 403)

  The request came from a Claude sandbox with restricted network access, which is not allowed to make this request. Send it from outside the sandbox, or from a sandbox with unrestricted network access.

## Example

```bash
curl https://api.anthropic.com/v1/organizations/federation_issuers/$FEDERATION_ISSUER_ID \
    -H 'Content-Type: application/json' \
    -H 'anthropic-version: 2026-10-21' \
    -H "Authorization: Bearer $ANTHROPIC_API_KEY" \
    -d '{}'
```

### Response (200)

```json
{
  "id": "fdis_01SDCCSbTxrXDpWc1phhtcfK",
  "archived_at": "2019-12-27T18:11:19.117Z",
  "archived_by_actor_id": "archived_by_actor_id",
  "check_jti": true,
  "created_at": "2024-10-30T23:58:27.427722Z",
  "created_by_actor_id": "created_by_actor_id",
  "issuer_url": "https://token.actions.githubusercontent.com",
  "jwks": {
    "type": "discovery",
    "ca_cert_pem": "ca_cert_pem",
    "discovery_base": "discovery_base"
  },
  "jwks_polling_disabled_at": "2019-12-27T18:11:19.117Z",
  "max_jwt_lifetime_seconds": 0,
  "name": "github-actions",
  "poll_status": {
    "consecutive_failures": 0,
    "last_fetched_at": "2019-12-27T18:11:19.117Z",
    "next_poll_at": "2019-12-27T18:11:19.117Z"
  },
  "type": "federation_issuer",
  "updated_at": "2024-10-30T23:58:27.427722Z",
  "updated_by_actor_id": "updated_by_actor_id"
}
```