---
title: Update Federation Rule
url: https://platform.claude.com/docs/en/api/beta/organization/federation/rules/update
---

# Update Federation Rule

**POST** `/v1/organizations/federation_rules/{federation_rule_id}`

**Requires an OAuth access token with the `org:admin` scope**, from `ant auth login --scope org:admin` or a workload identity federation rule; Admin API keys are not accepted. See [Manage WIF with the Admin API](https://platform.claude.com/docs/en/manage-claude/wif-admin-api?sdk=http).

Partially update a federation rule.

`issuer_id` is immutable. `match` and `target` are replaced as whole
objects when set. Referenced service accounts and workspaces must exist
in your organization; invalid references are rejected with a 400 error.
Archived rules cannot be updated; this returns 400. Create a new rule
instead. Rules on well-known shared issuers (GitHub Actions, GitLab,
Buildkite, Terraform Cloud, Google) must constrain tenant identity via
an identity-bearing claim, a tenant-pinning subject prefix (such as
`repo:YOUR_ORG/...`), or a CEL condition referencing one of those
identity claims (e.g. `claims.repository_owner`). On these issuers the
requirement is re-checked on every update; if an existing rule's stored
match does not yet constrain tenant identity, any update (even a rename
or description change) must also supply a conforming `match` in the same
request. With an OAuth token, you can
manage rules whose `oauth_scope` is `workspace:developer` or
`workspace:inference`. For other scopes, you may need a Console session. See
[Permissions and
constraints](https://platform.claude.com/docs/en/manage-claude/wif-admin-api?sdk=http#permissions-and-constraints).

## Path parameters

- `federation_rule_id: string`

  ID of the federation rule to update.

## Headers

- `"anthropic-version": optional string`

  The version of the Claude API you want to use.

  Read more about versioning and our version history [here](https://platform.claude.com/docs/en/api/versioning?sdk=http).

- `"anthropic-beta": optional array of AnthropicBeta`

  Optional header to specify the beta version(s) you want to use.

  - `string`

  - `"computer-use-2024-10-22"`

  - `"computer-use-2025-01-24"`

  - `"output-128k-2025-02-19"`

  - `"mcp-client-2025-04-04"`

  - `"mcp-client-2025-11-20"`

  - `"dev-full-thinking-2025-05-14"`

  - `"interleaved-thinking-2025-05-14"`

  - `"code-execution-2025-05-22"`

  - `"context-1m-2025-08-07"`

  - `"context-management-2025-06-27"`

  - `"model-context-window-exceeded-2025-08-26"`

  - `"fast-mode-2026-02-01"`

  - `"output-300k-2026-03-24"`

  - `"user-profiles-2026-03-24"`

  - `"user-profiles-2026-08-18"`

  - `"user-profiles-2026-09-04"`

  - `"advisor-tool-2026-03-01"`

  - `"managed-agents-2026-04-01"`

  - `"dreaming-2026-04-21"`

  - `"thinking-token-count-2026-05-13"`

  - `"server-side-fallback-2026-06-01"`

  - `"server-side-fallback-2026-07-01"`

  - `"fallback-credit-2026-06-01"`

  - `"fallback-credit-2026-07-01"`

  - `"agent-memory-2026-07-22"`

  - `"mid-conversation-tool-changes-2026-07-01"`

  - `"compact-2026-01-12"`

  - `"computer-use-2025-11-24"`

  - `"mcp-tunnels-2026-06-22"`

  - `"structured-outputs-2025-11-13"`

  - `"task-budgets-2026-03-13"`

  - `"thinking-display-updates-2026-08-18"`

  - `"mid-conversation-output-config-2026-07-01"`

  - `"thinking-binding-controls-2026-08-01"`

  - `"mid-conversation-system-clear-at-2026-08-21"`

  - `"compact-2026-09-04"`

  - `"inline-tools-2026-09-15"`

  - `"mcp-client-2026-09-15"`

  - `"ce-plugins-2026-09-01"`

  - `"spend-limit-reads-2026-09-26"`

  - `"telemetry-destinations-2026-08-11"`

  - `"webhooks-2026-10-07"`

  - `"admin-user-sign-out-2026-10-08"`

  - `"message-threads-2026-08-12"`

  - `"analytics-usage-cost-2026-08-24"`

  - `"experimental-claude-tag-2026-10-21"`

  - `"admin-ip-allowlist-2026-10-22"`

  - `"ce-claude-code-managed-settings-2026-10-06"`

  - `"ce-connectors-2026-09-16"`

  - `"ce-project-tags-2026-10-09"`

  - `"efs-2026-10-01"`

  - `"google-managed-data-controls-2026-09-01"`

  - `"mcp-client-2026-11-21"`

  - `"platform-efs-attestation-2026-11-05"`

  - `"resumption-2026-10-08"`

  - `"thinking-display-titles-2026-12-01"`

  - `"user-profiles-billing-2026-10-01"`

## Body parameters

- `applies_to_all_workspaces: optional boolean or null`

  When true, enables this rule for every workspace in the org (including workspaces created later). Setting `false` is rejected with 400 if no workspace would remain enabled; a rule with only a legacy `workspace_id` binding continues to mint.

- `attributes: optional map[string] or null`

  Replaces the CEL expressions `{name: expr}` extracting named values from claims. Send null to clear them. Not yet supported; any non-empty value is rejected with 400.

- `description: optional string or null`

  Replaces the description. Omit to leave unchanged; send `null` to clear (the field is stored as an empty string).

  maxLength: 2000

- `match: optional BetaFederationRuleMatch or null`

  Replaces the entire match object. All populated matcher fields must pass.

  - `audience: optional string or null`

    Exact match against the `aud` claim (any element if array). When omitted, the JWT's `aud` must still equal Anthropic's expected audience for the issuer; setting this field overrides that default.

    maxLength: 1024

  - `claims: optional map[string] or null`

    Exact-match `{claim: value}` pairs against top-level claims. Only string-valued claims can be matched; use `condition` for non-string claims.

  - `condition: optional string or null`

    CEL expression over claims for logic the structural fields can't express. Must evaluate to a boolean and may reference only the `claims` variable; a constant-true expression (such as `true`) is rejected with 400.

    maxLength: 4096

  - `subject_prefix: optional string or null`

    Match the verified JWT `sub` claim. Exact match unless the value ends with `*`, in which case it is a prefix match. Example: `repo:my-org/my-repo:ref:refs/heads/main`.

    maxLength: 1024

- `name: optional string or null`

  Replaces the slug identifier (lowercase, digits, hyphens). Unique within the organization; a duplicate name returns 409.

  minLength: 1, maxLength: 255

- `oauth_scope: optional string or null`

  Replaces the space-separated OAuth scopes granted on minted tokens. With an OAuth token, you can set `workspace:developer` or `workspace:inference`. To set other scopes, such as `org:admin`, you may need a Console session. See [Permissions and constraints](https://platform.claude.com/docs/en/manage-claude/wif-admin-api?sdk=http#permissions-and-constraints).

  minLength: 1

- `target: optional BetaServiceAccountTarget or null`

  Replaces the entire target object. Currently always a `service_account` target.

  - `type: "service_account"`

  - `service_account_id: string`

    Tagged ID of the service account to mint tokens for.

  - `service_account_name: optional string or null`

    Service account's display name at read time. Ignored on writes.

- `token_lifetime_seconds: optional number or null`

  Replaces the lifetime in seconds for access tokens minted via this rule (60-86400). Minted tokens are capped at `max(60, min(this value, 2 × remaining assertion validity))` seconds.

  minimum: 60, maximum: 86400

- `workspace_id: optional string or null`

  Replaces the existing single workspace enablement (the previous one is removed). Rejected with 400 if the rule is enabled for more than one workspace; use the `/federation_rules/{federation_rule_id}/workspaces` sub-resource instead.

## Returns

- `BetaFederationRule object`

  Authorization rule binding an external OIDC identity to Anthropic.

  Evaluates the match conditions and mints an OAuth access token for the
  resolved target, scoped to a single workspace where the rule is enabled
  (chosen by the caller at exchange time when the rule is enabled for more
  than one). For rules enabled via `workspace_ids` or
  `applies_to_all_workspaces`, the target service account must be a member
  of that workspace (it is implicitly a member of the default workspace);
  rules carrying only the legacy `workspace_id` binding do not enforce
  this.

  - `type: "federation_rule"`

    default: federation_rule

  - `id: string`

    Tagged ID of the federation rule.

  - `applies_to_all_workspaces: boolean`

    When true, this rule is enabled for every workspace in the org (including ones created after the rule). `workspace_ids` is ignored at exchange time.

  - `archived_at: string or null`

    If set, this rule is archived and rejects token exchange.

    format: date-time

  - `archived_by_actor_id: string or null`

    Tagged ID (`user_`/`svac_`) of the actor that archived this rule.

  - `attributes: map[string] or null`

    CEL expressions extracting named values from claims. Not yet supported; always null.

  - `created_at: string`

    When this rule was created.

    format: date-time

  - `created_by_actor_id: string or null`

    Tagged ID (`user_`/`svac_`) of the actor that created this rule.

  - `description: string or null`

    Optional free-text description.

  - `issuer_id: string`

    Tagged ID of the issuer whose tokens this rule accepts.

  - `issuer_name: string or null`

    Issuer's display name at read time.

  - `match: BetaFederationRuleMatch`

    Conditions the verified JWT must satisfy for this rule to apply. All populated matcher fields must pass.

    - `audience: optional string or null`

      Exact match against the `aud` claim (any element if array). When omitted, the JWT's `aud` must still equal Anthropic's expected audience for the issuer; setting this field overrides that default.

      maxLength: 1024

    - `claims: optional map[string] or null`

      Exact-match `{claim: value}` pairs against top-level claims. Only string-valued claims can be matched; use `condition` for non-string claims.

    - `condition: optional string or null`

      CEL expression over claims for logic the structural fields can't express. Must evaluate to a boolean and may reference only the `claims` variable; a constant-true expression (such as `true`) is rejected with 400.

      maxLength: 4096

    - `subject_prefix: optional string or null`

      Match the verified JWT `sub` claim. Exact match unless the value ends with `*`, in which case it is a prefix match. Example: `repo:my-org/my-repo:ref:refs/heads/main`.

      maxLength: 1024

  - `name: string`

    Admin-chosen slug identifier.

  - `oauth_scope: string`

    Space-separated OAuth scopes granted on the minted token.

  - `target: BetaServiceAccountTarget`

    What this rule targets. Check `type` before reading the other fields. Tokens minted via a rule whose target `type` is `service_account` act as that service account.

    - `type: "service_account"`

    - `service_account_id: string`

      Tagged ID of the service account to mint tokens for.

    - `service_account_name: optional string or null`

      Service account's display name at read time. Ignored on writes.

  - `token_lifetime_seconds: number`

    Lifetime in seconds of access tokens minted via this rule. Minted tokens are capped at `max(60, min(this value, 2 × remaining assertion validity))` seconds.

  - `updated_at: string`

    When this rule was last updated.

    format: date-time

  - `updated_by_actor_id: string or null`

    Tagged ID (`user_`/`svac_`) of the actor that last updated this rule.

  - `workspace_id: string or null`

    Legacy single-workspace binding. Prefer `workspace_ids` and the `/federation_rules/{federation_rule_id}/workspaces` sub-resource for managing workspace enablement.

  - `workspace_ids: array of string`

    Tagged IDs of the workspaces this rule is enabled for. May be empty for older rules that only carry the legacy `workspace_id` binding. Ignored at exchange time when `applies_to_all_workspaces` is true (the list may still be non-empty).

## Errors

Any method can also return the general [HTTP errors](https://platform.claude.com/docs/en/api/errors?sdk=http).

Each code below is the value of `error.details.error_code` in the response body.

- `sandbox_egress_restricted` (HTTP status 403)

  The request came from a Claude sandbox with restricted network access, which is not allowed to make this request. Send it from outside the sandbox, or from a sandbox with unrestricted network access.

## Example

```bash
curl https://api.anthropic.com/v1/organizations/federation_rules/$FEDERATION_RULE_ID \
    -H 'Content-Type: application/json' \
    -H 'anthropic-version: 2026-10-21' \
    -H "Authorization: Bearer $ANTHROPIC_API_KEY" \
    -d '{}'
```

### Response (200)

```json
{
  "id": "fdrl_01SDCCSbTxrXDpWc1phhtcfK",
  "applies_to_all_workspaces": true,
  "archived_at": "2019-12-27T18:11:19.117Z",
  "archived_by_actor_id": "archived_by_actor_id",
  "attributes": {
    "foo": "string"
  },
  "created_at": "2024-10-30T23:58:27.427722Z",
  "created_by_actor_id": "created_by_actor_id",
  "description": "description",
  "issuer_id": "issuer_id",
  "issuer_name": "issuer_name",
  "match": {
    "audience": "audience",
    "claims": {
      "foo": "string"
    },
    "condition": "condition",
    "subject_prefix": "subject_prefix"
  },
  "name": "prod-deploy-pipeline",
  "oauth_scope": "oauth_scope",
  "target": {
    "service_account_id": "svac_01SDCCSbTxrXDpWc1phhtcfK",
    "type": "service_account",
    "service_account_name": "service_account_name"
  },
  "token_lifetime_seconds": 0,
  "type": "federation_rule",
  "updated_at": "2024-10-30T23:58:27.427722Z",
  "updated_by_actor_id": "updated_by_actor_id",
  "workspace_id": "workspace_id",
  "workspace_ids": [
    "string"
  ]
}
```