---
title: Update Google-Managed Data Controls
url: https://platform.claude.com/docs/en/api/beta/user_profiles/providers/google/data_controls/update
---

# Update Google-Managed Data Controls

**POST** `/v1/user_profiles/{user_profile_id}/providers/google/data_controls`

Turn a control on or off, or change the key or bucket set for a region. Controls and regions that you leave out stay as they are.

## Path parameters

- `user_profile_id: string`

  The ID of the user profile whose Google-managed data controls to update (`uprof_...`).

## Headers

- `"anthropic-version": optional string`

  The version of the Claude API you want to use.

  Read more about versioning and our version history [here](https://platform.claude.com/docs/en/api/versioning?sdk=http).

- `"anthropic-beta": optional array of AnthropicBeta`

  This endpoint is in beta: requests must send `google-managed-data-controls-2026-09-01` in this header.

  - `string`

  - `"computer-use-2024-10-22"`

  - `"computer-use-2025-01-24"`

  - `"output-128k-2025-02-19"`

  - `"mcp-client-2025-04-04"`

  - `"mcp-client-2025-11-20"`

  - `"dev-full-thinking-2025-05-14"`

  - `"interleaved-thinking-2025-05-14"`

  - `"code-execution-2025-05-22"`

  - `"context-1m-2025-08-07"`

  - `"context-management-2025-06-27"`

  - `"model-context-window-exceeded-2025-08-26"`

  - `"fast-mode-2026-02-01"`

  - `"output-300k-2026-03-24"`

  - `"user-profiles-2026-03-24"`

  - `"user-profiles-2026-08-18"`

  - `"user-profiles-2026-09-04"`

  - `"advisor-tool-2026-03-01"`

  - `"managed-agents-2026-04-01"`

  - `"dreaming-2026-04-21"`

  - `"thinking-token-count-2026-05-13"`

  - `"server-side-fallback-2026-06-01"`

  - `"server-side-fallback-2026-07-01"`

  - `"fallback-credit-2026-06-01"`

  - `"fallback-credit-2026-07-01"`

  - `"agent-memory-2026-07-22"`

  - `"mid-conversation-tool-changes-2026-07-01"`

  - `"compact-2026-01-12"`

  - `"computer-use-2025-11-24"`

  - `"mcp-tunnels-2026-06-22"`

  - `"structured-outputs-2025-11-13"`

  - `"task-budgets-2026-03-13"`

  - `"thinking-display-updates-2026-08-18"`

  - `"mid-conversation-output-config-2026-07-01"`

  - `"thinking-binding-controls-2026-08-01"`

  - `"mid-conversation-system-clear-at-2026-08-21"`

  - `"compact-2026-09-04"`

  - `"inline-tools-2026-09-15"`

  - `"mcp-client-2026-09-15"`

  - `"ce-plugins-2026-09-01"`

  - `"spend-limit-reads-2026-09-26"`

  - `"telemetry-destinations-2026-08-11"`

  - `"webhooks-2026-10-07"`

  - `"admin-user-sign-out-2026-10-08"`

  - `"message-threads-2026-08-12"`

  - `"analytics-usage-cost-2026-08-24"`

  - `"experimental-claude-tag-2026-10-21"`

  - `"admin-ip-allowlist-2026-10-22"`

  - `"ce-claude-code-managed-settings-2026-10-06"`

  - `"ce-connectors-2026-09-16"`

  - `"ce-project-tags-2026-10-09"`

  - `"efs-2026-10-01"`

  - `"google-managed-data-controls-2026-09-01"`

  - `"mcp-client-2026-11-21"`

  - `"platform-efs-attestation-2026-11-05"`

  - `"resumption-2026-10-08"`

  - `"thinking-display-titles-2026-12-01"`

  - `"user-profiles-billing-2026-10-01"`

- `"anthropic-workspace-id": optional string`

  Optional header to select the Workspace for this request. The value is a Workspace ID (for example, `wrkspc_011CZkZaBF1tNoB5wlCeusgy`).

  Only needed for credentials that can act on more than one Workspace. A credential that belongs to a specific Workspace may omit it; if sent, it must match that Workspace.

## Body parameters

- `cmek: optional BetaGoogleManagedCMEKControlParams`

  The customer-managed encryption key control. Leave it out to keep the control as it is. Send `cmek`, `storage`, or both.

  - `BetaGoogleManagedCMEKDisabledParams object`

    Turns the control off and removes every region's key.

    - `type: "disabled"`

  - `BetaGoogleManagedCMEKEnabledParams object`

    Turns the control on, or changes its keys while it is on.

    - `type: "enabled"`

    - `external_key_ids: optional map[string] or null`

      The External Key to use in each region, keyed by region code, such as `us` or `eu`. An External Key ID (`ekey_...`) sets that region's key, `null` removes it, and a region you leave out keeps its key. While the control is on, at least one region must have a key.

- `storage: optional BetaGoogleManagedStorageControlParams`

  The customer-owned storage control. Leave it out to keep the control as it is. Send `cmek`, `storage`, or both.

  - `BetaGoogleManagedStorageDisabledParams object`

    Turns the control off and removes every region's bucket.

    - `type: "disabled"`

  - `BetaGoogleManagedStorageEnabledParams object`

    Turns the control on, or changes its buckets while it is on.

    - `type: "enabled"`

    - `buckets: optional map[BetaGoogleManagedBucketReference]`

      The bucket to use in each region, keyed by region code, such as `us` or `eu`. An object with `project_number` and `bucket_name` sets that region's bucket, `null` removes it, and a region you leave out keeps its bucket. A bucket can serve only one region. While the control is on, at least one region must have a bucket.

      - `bucket_name: string`

        The bucket's Cloud Storage name.

      - `project_number: string`

        The number of the Google Cloud project that holds the bucket, in decimal.

## Returns

- `BetaGoogleManagedDataControls object`

  A user profile's encryption key and storage bucket settings for Claude on Google Cloud's Agent Platform. Every user profile has one of these objects. You can read and update it, but not create or delete it. Keys and buckets are set for each region. A request's region depends on the Google endpoint it is sent to: `us` is the US multi-region endpoint and the regional endpoint of every location whose name starts with `us-`, `eu` is the EU multi-region endpoint and the regional endpoint of every location whose name starts with `europe-`, `sg` is the `asia-southeast1` regional endpoint, and `global` is the global endpoint, wherever Google serves the request. Anthropic may add regions.

  - `type: "google_managed_data_controls"`

    Object type. Always `google_managed_data_controls`.

  - `bucket_label_value: string`

    The label value that every bucket set up for this profile must have. It never changes.

  - `cmek: BetaGoogleManagedCMEKControl`

    The customer-managed encryption key control: the key in the end customer's Google Cloud KMS that is set for each region.

    - `BetaGoogleManagedCMEKDisabled object`

      The control is off and has no keys.

      - `type: "disabled"`

      - `retired_keys: array of BetaGoogleManagedRetiredKey`

        Keys that a region has retired, earliest `expires_at` first.

        - `expires_at: string`

          When this entry is removed, in RFC 3339 format.

          format: date-time

        - `external_key_id: string`

          The ID of the retired External Key (`ekey_...`).

        - `region: string`

          The code of the region that retired the key.

    - `BetaGoogleManagedCMEKEnabled object`

      The control is on and has a key for at least one region.

      - `type: "enabled"`

      - `external_key_ids: map[string]`

        The ID of the External Key configured for each region (`ekey_...`), keyed by region code. A region with no key is left out.

      - `retired_keys: array of BetaGoogleManagedRetiredKey`

        Keys that a region has retired, earliest `expires_at` first.

        - `expires_at: string`

          When this entry is removed, in RFC 3339 format.

          format: date-time

        - `external_key_id: string`

          The ID of the retired External Key (`ekey_...`).

        - `region: string`

          The code of the region that retired the key.

      - `status: map[BetaGoogleManagedCMEKRegionStatus]`

        Each region's status for the control, keyed by region code. A region that your organization is not offered may have no entry, and Anthropic may add regions.

        - `BetaGoogleManagedCMEKRegionNotConfigured object`

          No key is set for this region.

          - `type: "not_configured"`

          - `effective_external_key_id: string or null`

            The ID of the External Key that the region applies now (`ekey_...`). While a replacement key is `pending` or `failed`, this is the previous key. `null` when the region applies no key.

        - `BetaGoogleManagedCMEKRegionPending object`

          The region is validating the configured key, or the key has passed validation and the region has not started to apply it.

          - `type: "pending"`

          - `effective_external_key_id: string or null`

            The ID of the External Key that the region applies now (`ekey_...`). While a replacement key is `pending` or `failed`, this is the previous key. `null` when the region applies no key.

          - `error: string or null`

            Why the latest validation attempt failed. `null` when no attempt has failed.

        - `BetaGoogleManagedCMEKRegionActive object`

          The configured key passed validation, and the region applies it.

          - `type: "active"`

          - `effective_external_key_id: string or null`

            The ID of the External Key that the region applies now (`ekey_...`). While a replacement key is `pending` or `failed`, this is the previous key. `null` when the region applies no key.

          - `error: string or null`

            Why Google Cloud KMS refused the region's latest use of the key. `null` when the region has no refusal to report. A `null` does not mean that the key works.

          - `last_checked_at: string or null`

            When the region last got a successful answer from Google Cloud KMS for the key, in RFC 3339 format. `null` when it has none to report.

            format: date-time

          - `validated_at: string`

            When the status last became `active`, in RFC 3339 format.

            format: date-time

        - `BetaGoogleManagedCMEKRegionFailed object`

          The region stopped retrying validation before the configured key passed. To restart validation, send the region a key again. It can be the same key.

          - `type: "failed"`

          - `effective_external_key_id: string or null`

            The ID of the External Key that the region applies now (`ekey_...`). While a replacement key is `pending` or `failed`, this is the previous key. `null` when the region applies no key.

          - `error: string`

            Why the region cannot use the configured key.

        - `BetaGoogleManagedCMEKRegionSuspended object`

          Anthropic has withdrawn or paused its approval of customer-managed keys for this profile, so the region does not apply the control.

          - `type: "suspended"`

          - `effective_external_key_id: string or null`

            The ID of the External Key that the region applies now (`ekey_...`). While a replacement key is `pending` or `failed`, this is the previous key. `null` when the region applies no key.

  - `storage: BetaGoogleManagedStorageControl`

    The customer-owned storage control: the end customer's Cloud Storage bucket that is set for each region.

    - `BetaGoogleManagedStorageDisabled object`

      The control is off and has no buckets.

      - `type: "disabled"`

      - `retired_buckets: array of BetaGoogleManagedRetiredBucket`

        Buckets that a region has retired, earliest `expires_at` first.

        - `bucket_name: string`

          The bucket's Cloud Storage name.

        - `expires_at: string`

          When this entry is removed, in RFC 3339 format.

          format: date-time

        - `project_number: string`

          The number of the Google Cloud project that holds the bucket, in decimal.

        - `region: string`

          The code of the region that retired the bucket.

    - `BetaGoogleManagedStorageEnabled object`

      The control is on and has a bucket for at least one region.

      - `type: "enabled"`

      - `buckets: map[BetaGoogleManagedStorageBucket]`

        The bucket configured for each region, keyed by region code. A region with no bucket is left out.

        - `bucket_name: string`

          The bucket's Cloud Storage name.

        - `kms_key_name: string or null`

          The resource name of the Cloud KMS key that the bucket encrypts objects under by default. `null` until the region has confirmed the bucket, and when the bucket has no default key.

        - `location: string or null`

          The bucket's location, as Cloud Storage reports it. `null` until the region has confirmed the bucket.

        - `project_id: string or null`

          The ID of the project that holds the bucket. `null` until the region has confirmed the bucket.

        - `project_number: string`

          The number of the Google Cloud project that holds the bucket, in decimal.

      - `retired_buckets: array of BetaGoogleManagedRetiredBucket`

        Buckets that a region has retired, earliest `expires_at` first.

        - `bucket_name: string`

          The bucket's Cloud Storage name.

        - `expires_at: string`

          When this entry is removed, in RFC 3339 format.

          format: date-time

        - `project_number: string`

          The number of the Google Cloud project that holds the bucket, in decimal.

        - `region: string`

          The code of the region that retired the bucket.

      - `status: map[BetaGoogleManagedStorageRegionStatus]`

        Each region's status for the control, keyed by region code. A region that your organization is not offered may have no entry, and Anthropic may add regions.

        - `BetaGoogleManagedStorageRegionNotConfigured object`

          No bucket is set for this region.

          - `type: "not_configured"`

          - `effective_bucket: BetaGoogleManagedBucketReference or null`

            The bucket that the region applies now. While a replacement bucket is `pending` or `failed`, this is the previous bucket. `null` when the region applies no bucket.

            - `bucket_name: string`

              The bucket's Cloud Storage name.

            - `project_number: string`

              The number of the Google Cloud project that holds the bucket, in decimal.

        - `BetaGoogleManagedStorageRegionPending object`

          The region is verifying the configured bucket.

          - `type: "pending"`

          - `effective_bucket: BetaGoogleManagedBucketReference or null`

            The bucket that the region applies now. While a replacement bucket is `pending` or `failed`, this is the previous bucket. `null` when the region applies no bucket.

          - `failed_checks: array of BetaGoogleManagedStorageFailedCheck`

            The checks that the latest reported verification attempt failed. Empty when none has failed.

            - `check: "label_mismatch" or "location_mismatch" or "encryption" or 8 more`

              Which check failed, such as `label_mismatch` or `grant_mismatch`. Anthropic may add values.

              - `"label_mismatch"`

              - `"location_mismatch"`

              - `"encryption"`

              - `"versioning"`

              - `"bucket_settings"`

              - `"lifecycle_rules"`

              - `"deletion_policy"`

              - `"grant_mismatch"`

              - `"kms_key_refused"`

              - `"probe_failed"`

              - `"project_not_verified"`

            - `message: string`

              What failed and, where the end customer can fix it, what to change.

            - `role: "ingest" or "read" or "maintenance" or 2 more or null`

              On a check about one of the accounts that Anthropic uses to reach the bucket, that account's kind of access, such as `ingest`. `null` on any other check. Anthropic may add values.

              - `"ingest"`

              - `"read"`

              - `"maintenance"`

              - `"media_erasure"`

              - `"verify"`

        - `BetaGoogleManagedStorageRegionActive object`

          The configured bucket passed verification, and the region applies it.

          - `type: "active"`

          - `effective_bucket: BetaGoogleManagedBucketReference or null`

            The bucket that the region applies now. While a replacement bucket is `pending` or `failed`, this is the previous bucket. `null` when the region applies no bucket.

          - `failed_checks: array of BetaGoogleManagedStorageFailedCheck`

            The checks that the latest reported daily verification failed. Empty when it passed.

            - `check: "label_mismatch" or "location_mismatch" or "encryption" or 8 more`

              Which check failed, such as `label_mismatch` or `grant_mismatch`. Anthropic may add values.

            - `message: string`

              What failed and, where the end customer can fix it, what to change.

            - `role: "ingest" or "read" or "maintenance" or 2 more or null`

              On a check about one of the accounts that Anthropic uses to reach the bucket, that account's kind of access, such as `ingest`. `null` on any other check. Anthropic may add values.

          - `validated_at: string`

            When the status last became `active`, in RFC 3339 format.

            format: date-time

        - `BetaGoogleManagedStorageRegionFailed object`

          The region stopped retrying verification before the configured bucket passed. To restart verification, send the region a bucket again. It can be the same bucket.

          - `type: "failed"`

          - `effective_bucket: BetaGoogleManagedBucketReference or null`

            The bucket that the region applies now. While a replacement bucket is `pending` or `failed`, this is the previous bucket. `null` when the region applies no bucket.

          - `failed_checks: array of BetaGoogleManagedStorageFailedCheck`

            The checks that the last reported verification attempt failed.

            - `check: "label_mismatch" or "location_mismatch" or "encryption" or 8 more`

              Which check failed, such as `label_mismatch` or `grant_mismatch`. Anthropic may add values.

            - `message: string`

              What failed and, where the end customer can fix it, what to change.

            - `role: "ingest" or "read" or "maintenance" or 2 more or null`

              On a check about one of the accounts that Anthropic uses to reach the bucket, that account's kind of access, such as `ingest`. `null` on any other check. Anthropic may add values.

        - `BetaGoogleManagedStorageRegionSuspended object`

          Anthropic has withdrawn or paused its approval of customer-owned storage for this profile, so the region does not apply the control.

          - `type: "suspended"`

          - `effective_bucket: BetaGoogleManagedBucketReference or null`

            The bucket that the region applies now. While a replacement bucket is `pending` or `failed`, this is the previous bucket. `null` when the region applies no bucket.

  - `updated_at: string`

    When an update last changed a control, or a region's status last changed, in RFC 3339 format. A region that starts or stops reading `suspended`, a change to `last_checked_at` alone, and the removal of a retired entry do not count.

    format: date-time

  - `user_profile_id: string`

    The ID of the user profile that these controls belong to (`uprof_...`).

## Example

```bash
curl https://api.anthropic.com/v1/user_profiles/$USER_PROFILE_ID/providers/google/data_controls \
    -H 'Content-Type: application/json' \
    -H 'anthropic-version: 2026-10-21' \
    -H 'anthropic-beta: user-profiles-2026-09-04,google-managed-data-controls-2026-09-01' \
    -H "Authorization: Bearer $ANTHROPIC_API_KEY" \
    -d '{
          "cmek": {
            "type": "enabled",
            "external_key_ids": {
              "us": "ekey_01SDCCSbTxrXDpWc1phhtcfK"
            }
          }
        }'
```

### Response (200)

```json
{
  "bucket_label_value": "2f6d8c3a-91b4-4e57-8a0c-d5e1f7b3a924",
  "cmek": {
    "retired_keys": [
      {
        "expires_at": "2026-09-29T09:14:03Z",
        "external_key_id": "ekey_01SDCCSbTxrXDpWc1phhtcfK",
        "region": "us"
      }
    ],
    "type": "disabled"
  },
  "storage": {
    "retired_buckets": [],
    "type": "disabled"
  },
  "type": "google_managed_data_controls",
  "updated_at": "2026-08-30T09:14:03Z",
  "user_profile_id": "uprof_011CZkZCu8hGbp5mYRQgUmz9"
}
```