---
title: Update Google-Managed Project Data Controls
url: https://platform.claude.com/docs/en/api/beta/organization/providers/google/projects/data_controls/update
---

# Update Google-Managed Project Data Controls

**POST** `/v1/organizations/providers/google/projects/{project_number}/data_controls`

Turn a control on or off, or change the key or bucket set for a region. Controls and regions that you leave out stay as they are.

Your organization must have proved that it owns the project. Only one organization at a time can have controls turned on for a project.

**Requires a credential that identifies a user or a service account**: an OAuth access token with the `org:admin` scope, or an organization-scoped API key that belongs to a user or service account whose organization role can update these controls. The `admin`, `owner` and `primary_owner` roles can. An Admin API key gets a `403` error.

## Path parameters

- `project_number: string`

  The Google Cloud project's number, such as `123456789012`, not its project ID.

## Headers

- `"anthropic-version": optional string`

  The version of the Claude API you want to use.

  Read more about versioning and our version history [here](https://platform.claude.com/docs/en/api/versioning?sdk=http).

- `"anthropic-beta": array of AnthropicBeta`

  This endpoint is in beta: requests must send `google-managed-data-controls-2026-09-01` in this header.

  - `string`

  - `"computer-use-2024-10-22"`

  - `"computer-use-2025-01-24"`

  - `"output-128k-2025-02-19"`

  - `"mcp-client-2025-04-04"`

  - `"mcp-client-2025-11-20"`

  - `"dev-full-thinking-2025-05-14"`

  - `"interleaved-thinking-2025-05-14"`

  - `"code-execution-2025-05-22"`

  - `"context-1m-2025-08-07"`

  - `"context-management-2025-06-27"`

  - `"model-context-window-exceeded-2025-08-26"`

  - `"fast-mode-2026-02-01"`

  - `"output-300k-2026-03-24"`

  - `"user-profiles-2026-03-24"`

  - `"user-profiles-2026-08-18"`

  - `"user-profiles-2026-09-04"`

  - `"advisor-tool-2026-03-01"`

  - `"managed-agents-2026-04-01"`

  - `"dreaming-2026-04-21"`

  - `"thinking-token-count-2026-05-13"`

  - `"server-side-fallback-2026-06-01"`

  - `"server-side-fallback-2026-07-01"`

  - `"fallback-credit-2026-06-01"`

  - `"fallback-credit-2026-07-01"`

  - `"agent-memory-2026-07-22"`

  - `"mid-conversation-tool-changes-2026-07-01"`

  - `"compact-2026-01-12"`

  - `"computer-use-2025-11-24"`

  - `"mcp-tunnels-2026-06-22"`

  - `"structured-outputs-2025-11-13"`

  - `"task-budgets-2026-03-13"`

  - `"thinking-display-updates-2026-08-18"`

  - `"mid-conversation-output-config-2026-07-01"`

  - `"thinking-binding-controls-2026-08-01"`

  - `"mid-conversation-system-clear-at-2026-08-21"`

  - `"compact-2026-09-04"`

  - `"inline-tools-2026-09-15"`

  - `"mcp-client-2026-09-15"`

  - `"ce-plugins-2026-09-01"`

  - `"spend-limit-reads-2026-09-26"`

  - `"telemetry-destinations-2026-08-11"`

  - `"webhooks-2026-10-07"`

  - `"admin-user-sign-out-2026-10-08"`

  - `"message-threads-2026-08-12"`

  - `"analytics-usage-cost-2026-08-24"`

  - `"experimental-claude-tag-2026-10-21"`

  - `"admin-ip-allowlist-2026-10-22"`

  - `"ce-claude-code-managed-settings-2026-10-06"`

  - `"ce-connectors-2026-09-16"`

  - `"ce-project-tags-2026-10-09"`

  - `"efs-2026-10-01"`

  - `"google-managed-data-controls-2026-09-01"`

  - `"mcp-client-2026-11-21"`

  - `"platform-efs-attestation-2026-11-05"`

  - `"resumption-2026-10-08"`

  - `"thinking-display-titles-2026-12-01"`

  - `"user-profiles-billing-2026-10-01"`

## Body parameters

- `cmek: optional BetaGoogleManagedProjectCMEKControlParams`

  The customer-managed encryption key control. Leave it out to keep the control as it is. Send `cmek`, `storage`, or both.

  - `BetaGoogleManagedProjectCMEKDisabledParams object`

    Turns the control off and removes every region's key.

    - `type: "disabled"`

  - `BetaGoogleManagedProjectCMEKEnabledParams object`

    Turns the control on, or changes its keys while it is on.

    - `type: "enabled"`

    - `external_key_ids: optional map[string]`

      The External Key to use in each region, keyed by region code, such as `us` or `eu`. An External Key ID (`ekey_...`) sets that region's key, `null` removes it, and a region you leave out keeps its key. While the control is on, at least one region must have a key.

- `storage: optional BetaGoogleManagedProjectStorageControlParams`

  The customer-owned storage control. Leave it out to keep the control as it is. Send `cmek`, `storage`, or both.

  - `BetaGoogleManagedProjectStorageDisabledParams object`

    Turns the control off and removes every region's bucket.

    - `type: "disabled"`

  - `BetaGoogleManagedProjectStorageEnabledParams object`

    Turns the control on, or changes its buckets while it is on.

    - `type: "enabled"`

    - `buckets: optional map[BetaGoogleManagedProjectBucketReference]`

      The bucket to use in each region, keyed by region code, such as `us` or `eu`. An object with `project_number` and `bucket_name` sets that region's bucket, `null` removes it, and a region you leave out keeps its bucket. A bucket can serve only one region. While the control is on, at least one region must have a bucket.

      - `bucket_name: string`

        The bucket's Cloud Storage name.

      - `project_number: string`

        The number of the Google Cloud project that holds the bucket, in decimal.

## Returns

- `BetaGoogleManagedProjectDataControls object`

  A Google Cloud project's encryption key and storage bucket settings for Claude on Google Cloud's Agent Platform. Your organization has one of these objects for each Google Cloud project that it has proved it owns. You can read and update it, but not create or delete it. Keys and buckets are set for each region. A request's region depends on the Google endpoint it is sent to: `us` is the US multi-region endpoint and the regional endpoint of every location whose name starts with `us-`, `eu` is the EU multi-region endpoint and the regional endpoint of every location whose name starts with `europe-`, `sg` is the `asia-southeast1` regional endpoint, and `global` is the global endpoint, wherever Google serves the request. Anthropic may add regions.

  - `type: "google_managed_project_data_controls"`

    Object type. Always `google_managed_project_data_controls`.

    default: google_managed_project_data_controls

  - `cmek: BetaGoogleManagedProjectCMEKControl`

    The customer-managed encryption key control: the key in your Google Cloud KMS that is set for each region. It covers the project's requests that name no user profile, or a user profile that has no key of its own for the project.

    - `BetaGoogleManagedProjectCMEKDisabled object`

      The control is off and has no keys.

      - `type: "disabled"`

        default: disabled

      - `retired_keys: array of BetaGoogleManagedProjectRetiredKey`

        Keys that a region has retired, earliest `expires_at` first.

        - `expires_at: string`

          When this entry is removed, in RFC 3339 format.

          format: date-time

        - `external_key_id: string`

          The ID of the retired External Key (`ekey_...`).

        - `region: string`

          The code of the region that retired the key.

    - `BetaGoogleManagedProjectCMEKEnabled object`

      The control is on and has a key for at least one region.

      - `type: "enabled"`

        default: enabled

      - `external_key_ids: map[string]`

        The ID of the External Key configured for each region (`ekey_...`), keyed by region code. A region with no key is left out.

      - `retired_keys: array of BetaGoogleManagedProjectRetiredKey`

        Keys that a region has retired, earliest `expires_at` first.

        - `expires_at: string`

          When this entry is removed, in RFC 3339 format.

          format: date-time

        - `external_key_id: string`

          The ID of the retired External Key (`ekey_...`).

        - `region: string`

          The code of the region that retired the key.

      - `status: map[BetaGoogleManagedProjectCMEKRegionStatus]`

        Each region's status for the control, keyed by region code. A region that your organization is not offered may have no entry, and Anthropic may add regions.

        - `BetaGoogleManagedProjectCMEKRegionNotConfigured object`

          No key is set for this region.

          - `type: "not_configured"`

            default: not_configured

          - `effective_external_key_id: string or null`

            The ID of the External Key that the region applies now (`ekey_...`). While a replacement key is `pending` or `failed`, this is the previous key. `null` when the region applies no key.

        - `BetaGoogleManagedProjectCMEKRegionPending object`

          The region is validating the configured key, or the key has passed validation and the region has not started to apply it.

          - `type: "pending"`

            default: pending

          - `effective_external_key_id: string or null`

            The ID of the External Key that the region applies now (`ekey_...`). While a replacement key is `pending` or `failed`, this is the previous key. `null` when the region applies no key.

          - `error: string or null`

            Why the latest validation attempt failed. `null` when no attempt has failed.

        - `BetaGoogleManagedProjectCMEKRegionActive object`

          The configured key passed validation, and the region applies it.

          - `type: "active"`

            default: active

          - `effective_external_key_id: string or null`

            The ID of the External Key that the region applies now (`ekey_...`). While a replacement key is `pending` or `failed`, this is the previous key. `null` when the region applies no key.

          - `error: string or null`

            Why Google Cloud KMS refused the region's latest use of the key. `null` when the region has no refusal to report. A `null` does not mean that the key works.

          - `last_checked_at: string or null`

            When the region last got a successful answer from Google Cloud KMS for the key, in RFC 3339 format. `null` when it has none to report.

            format: date-time

          - `validated_at: string`

            When the status last became `active`, in RFC 3339 format.

            format: date-time

        - `BetaGoogleManagedProjectCMEKRegionFailed object`

          The region stopped retrying validation before the configured key passed. To restart validation, send the region a key again. It can be the same key.

          - `type: "failed"`

            default: failed

          - `effective_external_key_id: string or null`

            The ID of the External Key that the region applies now (`ekey_...`). While a replacement key is `pending` or `failed`, this is the previous key. `null` when the region applies no key.

          - `error: string`

            Why the region cannot use the configured key.

        - `BetaGoogleManagedProjectCMEKRegionSuspended object`

          Anthropic has withdrawn or paused its approval of customer-managed keys for this project, so the region does not apply the control.

          - `type: "suspended"`

            default: suspended

          - `effective_external_key_id: string or null`

            The ID of the External Key that the region applies now (`ekey_...`). While a replacement key is `pending` or `failed`, this is the previous key. `null` when the region applies no key.

  - `project_number: string`

    The number of the Google Cloud project that these controls belong to, in decimal.

  - `storage: BetaGoogleManagedProjectStorageControl`

    The customer-owned storage control: your Cloud Storage bucket that is set for each region. It covers the project's requests that name no user profile, or a user profile that has no bucket of its own for the project.

    - `BetaGoogleManagedProjectStorageDisabled object`

      The control is off and has no buckets.

      - `type: "disabled"`

        default: disabled

      - `retired_buckets: array of BetaGoogleManagedProjectRetiredBucket`

        Buckets that a region has retired, earliest `expires_at` first.

        - `bucket_name: string`

          The bucket's Cloud Storage name.

        - `expires_at: string`

          When this entry is removed, in RFC 3339 format.

          format: date-time

        - `project_number: string`

          The number of the Google Cloud project that holds the bucket, in decimal.

        - `region: string`

          The code of the region that retired the bucket.

    - `BetaGoogleManagedProjectStorageEnabled object`

      The control is on and has a bucket for at least one region.

      - `type: "enabled"`

        default: enabled

      - `buckets: map[BetaGoogleManagedProjectStorageBucket]`

        The bucket configured for each region, keyed by region code. A region with no bucket is left out.

        - `bucket_name: string`

          The bucket's Cloud Storage name.

        - `kms_key_name: string or null`

          The resource name of the Cloud KMS key that the bucket encrypts objects under by default. `null` until the region has confirmed the bucket, and when the bucket has no default key.

        - `location: string or null`

          The bucket's location, as Cloud Storage reports it. `null` until the region has confirmed the bucket.

        - `project_id: string or null`

          The ID of the project that holds the bucket. `null` until the region has confirmed the bucket.

        - `project_number: string`

          The number of the Google Cloud project that holds the bucket, in decimal.

      - `retired_buckets: array of BetaGoogleManagedProjectRetiredBucket`

        Buckets that a region has retired, earliest `expires_at` first.

        - `bucket_name: string`

          The bucket's Cloud Storage name.

        - `expires_at: string`

          When this entry is removed, in RFC 3339 format.

          format: date-time

        - `project_number: string`

          The number of the Google Cloud project that holds the bucket, in decimal.

        - `region: string`

          The code of the region that retired the bucket.

      - `status: map[BetaGoogleManagedProjectStorageRegionStatus]`

        Each region's status for the control, keyed by region code. A region that your organization is not offered may have no entry, and Anthropic may add regions.

        - `BetaGoogleManagedProjectStorageRegionNotConfigured object`

          No bucket is set for this region.

          - `type: "not_configured"`

            default: not_configured

          - `effective_bucket: BetaGoogleManagedProjectEffectiveBucket or null`

            The bucket that the region applies now. While a replacement bucket is `pending` or `failed`, this is the previous bucket. `null` when the region applies no bucket.

            - `bucket_name: string`

              The bucket's Cloud Storage name.

            - `project_number: string`

              The number of the Google Cloud project that holds the bucket, in decimal.

        - `BetaGoogleManagedProjectStorageRegionPending object`

          The region is verifying the configured bucket.

          - `type: "pending"`

            default: pending

          - `effective_bucket: BetaGoogleManagedProjectEffectiveBucket or null`

            The bucket that the region applies now. While a replacement bucket is `pending` or `failed`, this is the previous bucket. `null` when the region applies no bucket.

          - `failed_checks: array of BetaGoogleManagedProjectStorageFailedCheck`

            The checks that the latest reported verification attempt failed. Empty when none has failed.

            - `check: "bucket_settings" or "deletion_policy" or "encryption" or 8 more`

              Which check failed, such as `label_mismatch` or `grant_mismatch`. Anthropic may add values.

              - `"bucket_settings"`

              - `"deletion_policy"`

              - `"encryption"`

              - `"grant_mismatch"`

              - `"kms_key_refused"`

              - `"label_mismatch"`

              - `"lifecycle_rules"`

              - `"location_mismatch"`

              - `"probe_failed"`

              - `"project_not_verified"`

              - `"versioning"`

            - `message: string`

              What failed and, where you can fix it, what to change.

            - `role: "ingest" or "maintenance" or "media_erasure" or 2 more or null`

              On a check about one of the accounts that Anthropic uses to reach the bucket, that account's kind of access, such as `ingest`. `null` on any other check. Anthropic may add values.

              - `"ingest"`

              - `"maintenance"`

              - `"media_erasure"`

              - `"read"`

              - `"verify"`

        - `BetaGoogleManagedProjectStorageRegionActive object`

          The configured bucket passed verification, and the region applies it.

          - `type: "active"`

            default: active

          - `effective_bucket: BetaGoogleManagedProjectEffectiveBucket or null`

            The bucket that the region applies now. While a replacement bucket is `pending` or `failed`, this is the previous bucket. `null` when the region applies no bucket.

          - `failed_checks: array of BetaGoogleManagedProjectStorageFailedCheck`

            The checks that the latest reported daily verification failed. Empty when it passed.

            - `check: "bucket_settings" or "deletion_policy" or "encryption" or 8 more`

              Which check failed, such as `label_mismatch` or `grant_mismatch`. Anthropic may add values.

            - `message: string`

              What failed and, where you can fix it, what to change.

            - `role: "ingest" or "maintenance" or "media_erasure" or 2 more or null`

              On a check about one of the accounts that Anthropic uses to reach the bucket, that account's kind of access, such as `ingest`. `null` on any other check. Anthropic may add values.

          - `validated_at: string`

            When the status last became `active`, in RFC 3339 format.

            format: date-time

        - `BetaGoogleManagedProjectStorageRegionFailed object`

          The region stopped retrying verification before the configured bucket passed. To restart verification, send the region a bucket again. It can be the same bucket.

          - `type: "failed"`

            default: failed

          - `effective_bucket: BetaGoogleManagedProjectEffectiveBucket or null`

            The bucket that the region applies now. While a replacement bucket is `pending` or `failed`, this is the previous bucket. `null` when the region applies no bucket.

          - `failed_checks: array of BetaGoogleManagedProjectStorageFailedCheck`

            The checks that the last reported verification attempt failed.

            - `check: "bucket_settings" or "deletion_policy" or "encryption" or 8 more`

              Which check failed, such as `label_mismatch` or `grant_mismatch`. Anthropic may add values.

            - `message: string`

              What failed and, where you can fix it, what to change.

            - `role: "ingest" or "maintenance" or "media_erasure" or 2 more or null`

              On a check about one of the accounts that Anthropic uses to reach the bucket, that account's kind of access, such as `ingest`. `null` on any other check. Anthropic may add values.

        - `BetaGoogleManagedProjectStorageRegionSuspended object`

          Anthropic has withdrawn or paused its approval of customer-owned storage for this project, so the region does not apply the control.

          - `type: "suspended"`

            default: suspended

          - `effective_bucket: BetaGoogleManagedProjectEffectiveBucket or null`

            The bucket that the region applies now. While a replacement bucket is `pending` or `failed`, this is the previous bucket. `null` when the region applies no bucket.

  - `updated_at: string`

    When an update last changed a control, or a region's status last changed, in RFC 3339 format. A region that starts or stops reading `suspended`, a change to `last_checked_at` alone, and the removal of a retired entry do not count.

    format: date-time

## Errors

Any method can also return the general [HTTP errors](https://platform.claude.com/docs/en/api/errors?sdk=http).

Each code below is the value of `error.details.error_code` in the response body.

- `cmek_not_approved` (HTTP status 400)

  Anthropic has not approved customer-managed encryption keys for the organization, project or user profile this request applies to, or has paused or withdrawn its approval. If you did not expect this, contact Anthropic.

- `external_key_not_found` (HTTP status 400)

  The organization has no active External Key with this ID. The message names the field.

- `external_key_provider_mismatch` (HTTP status 400)

  The External Key is held by a key management service that this endpoint does not take. The message names the field and the service it takes.

- `gcp_project_not_verified` (HTTP status 400)

  The organization has not proved that it owns the Google Cloud project that holds the key or bucket. The message names the field.

- `key_profile_mismatch` (HTTP status 400)

  After this request, the External Key and the Workspace would not have the same user profile. A key and its Workspace must have the same user profile, or both have none.

- `organization_not_eligible` (HTTP status 400)

  The feature isn't offered to this organization. The error's `message` names the kind of organization or, when it names none, says to contact your Anthropic account team.

- `region_not_supported` (HTTP status 400)

  The request names a region code that the control does not take from this organization. The message names the field.

- `storage_not_approved` (HTTP status 400)

  Anthropic has not approved keeping data in a customer-owned storage bucket for the organization, project or user profile this request applies to, or has paused or withdrawn its approval. If you did not expect this, contact Anthropic.

- `sandbox_egress_restricted` (HTTP status 403)

  The request came from a Claude sandbox with restricted network access, which is not allowed to make this request. Send it from outside the sandbox, or from a sandbox with unrestricted network access.

- `gcp_project_controlled_by_another_organization` (HTTP status 409)

  Another organization has data controls turned on for this Google Cloud project, or turned them off recently. The message says how long to wait.

- `storage_in_use` (HTTP status 409)

  The bucket is already in use, or was in use recently. Name a different bucket.

- `authorization_check_unavailable` (HTTP status 503)

  One of the organization's approvals from Anthropic could not be read right now, so nothing was done. Retry, after the `Retry-After` delay if the response gives one.

## Example

```bash
curl https://api.anthropic.com/v1/organizations/providers/google/projects/$PROJECT_NUMBER/data_controls \
    -H 'Content-Type: application/json' \
    -H 'anthropic-version: 2026-10-21' \
    -H 'anthropic-beta: google-managed-data-controls-2026-09-01' \
    -H "Authorization: Bearer $ANTHROPIC_API_KEY" \
    -d '{}'
```

### Response (200)

```json
{
  "cmek": {
    "retired_keys": [
      {
        "expires_at": "2019-12-27T18:11:19.117Z",
        "external_key_id": "ekey_01SDCCSbTxrXDpWc1phhtcfK",
        "region": "us"
      }
    ],
    "type": "disabled"
  },
  "project_number": "123456789012",
  "storage": {
    "retired_buckets": [
      {
        "bucket_name": "bucket_name",
        "expires_at": "2019-12-27T18:11:19.117Z",
        "project_number": "project_number",
        "region": "us"
      }
    ],
    "type": "disabled"
  },
  "type": "google_managed_project_data_controls",
  "updated_at": "2019-12-27T18:11:19.117Z"
}
```