---
title: Update Organization Webhook Endpoint
url: https://platform.claude.com/docs/en/api/beta/organization/webhooks/update
---

# Update Organization Webhook Endpoint

**POST** `/v1/organizations/webhooks/{webhook_endpoint_id}`

Update an organization webhook endpoint. Only the fields you send are changed.

Every request must include the beta header `anthropic-beta: webhooks-2026-10-07`. A request without it returns `404`, exactly as if this API did not exist. Anthropic turns organization webhook endpoints on for each organization; until yours is on, requests also return `404`. Organization webhook endpoints are in beta and are not available to organizations with HIPAA readiness enabled.

## Path parameters

- `webhook_endpoint_id: string`

  ID of the webhook endpoint.

  maxLength: 2048

## Headers

- `"anthropic-version": optional string`

  The version of the Claude API you want to use.

  Read more about versioning and our version history [here](https://platform.claude.com/docs/en/api/versioning?sdk=http).

- `"anthropic-beta": array of AnthropicBeta`

  This endpoint is in beta: requests must send `webhooks-2026-10-07` in this header.

  - `string`

  - `"computer-use-2024-10-22"`

  - `"computer-use-2025-01-24"`

  - `"output-128k-2025-02-19"`

  - `"mcp-client-2025-04-04"`

  - `"mcp-client-2025-11-20"`

  - `"dev-full-thinking-2025-05-14"`

  - `"interleaved-thinking-2025-05-14"`

  - `"code-execution-2025-05-22"`

  - `"context-1m-2025-08-07"`

  - `"context-management-2025-06-27"`

  - `"model-context-window-exceeded-2025-08-26"`

  - `"fast-mode-2026-02-01"`

  - `"output-300k-2026-03-24"`

  - `"user-profiles-2026-03-24"`

  - `"user-profiles-2026-08-18"`

  - `"user-profiles-2026-09-04"`

  - `"advisor-tool-2026-03-01"`

  - `"managed-agents-2026-04-01"`

  - `"dreaming-2026-04-21"`

  - `"thinking-token-count-2026-05-13"`

  - `"server-side-fallback-2026-06-01"`

  - `"server-side-fallback-2026-07-01"`

  - `"fallback-credit-2026-06-01"`

  - `"fallback-credit-2026-07-01"`

  - `"agent-memory-2026-07-22"`

  - `"mid-conversation-tool-changes-2026-07-01"`

  - `"compact-2026-01-12"`

  - `"computer-use-2025-11-24"`

  - `"mcp-tunnels-2026-06-22"`

  - `"structured-outputs-2025-11-13"`

  - `"task-budgets-2026-03-13"`

  - `"thinking-display-updates-2026-08-18"`

  - `"mid-conversation-output-config-2026-07-01"`

  - `"thinking-binding-controls-2026-08-01"`

  - `"mid-conversation-system-clear-at-2026-08-21"`

  - `"compact-2026-09-04"`

  - `"inline-tools-2026-09-15"`

  - `"mcp-client-2026-09-15"`

  - `"ce-plugins-2026-09-01"`

  - `"spend-limit-reads-2026-09-26"`

  - `"telemetry-destinations-2026-08-11"`

  - `"webhooks-2026-10-07"`

  - `"admin-user-sign-out-2026-10-08"`

  - `"message-threads-2026-08-12"`

  - `"analytics-usage-cost-2026-08-24"`

  - `"experimental-claude-tag-2026-10-21"`

  - `"admin-ip-allowlist-2026-10-22"`

  - `"ce-claude-code-managed-settings-2026-10-06"`

  - `"ce-connectors-2026-09-16"`

  - `"ce-project-tags-2026-10-09"`

  - `"efs-2026-10-01"`

  - `"google-managed-data-controls-2026-09-01"`

  - `"mcp-client-2026-11-21"`

  - `"platform-efs-attestation-2026-11-05"`

  - `"resumption-2026-10-08"`

  - `"thinking-display-titles-2026-12-01"`

  - `"user-profiles-billing-2026-10-01"`

## Body parameters

- `description: optional string`

  Notes about the endpoint.

- `enabled_events: optional array of "external_key.failed" or "external_key.recovered" or "external_storage.failed" or 4 more`

  The event types to deliver to the endpoint. Replaces the whole set; an empty list leaves it unchanged.

  - `"external_key.failed"`

  - `"external_key.recovered"`

  - `"external_storage.failed"`

  - `"external_storage.recovered"`

  - `"user_profile.enforcement_action_opened"`

  - `"user_profile.enforcement_action_resolved"`

  - `"user_profile.program_status_updated"`

- `name: optional string`

  A short label for the endpoint.

- `state: optional "disabled" or "enabled"`

  `disabled` stops deliveries. `enabled` resumes them and clears `disabled_reason`. Events that happen while the endpoint is disabled are never delivered.

  - `"disabled"`

  - `"enabled"`

- `url: optional string`

  The HTTPS URL that deliveries are sent to.

  minLength: 1

## Returns

- `BetaOrganizationWebhookEndpoint object`

  A webhook endpoint that belongs to the organization rather than to one of
  its workspaces.

  - `id: string`

    ID of the webhook endpoint.

  - `created_at: string`

    When the endpoint was created, in RFC 3339 format.

    format: date-time

  - `description: string`

    Notes about the endpoint. An empty string when none were given.

  - `disabled_reason: string`

    Why Anthropic disabled the endpoint automatically. An empty string when the endpoint is enabled, or when you disabled it.

  - `enabled_events: array of "external_key.failed" or "external_key.recovered" or "external_storage.failed" or 4 more`

    The event types delivered to the endpoint.

    - `"external_key.failed"`

    - `"external_key.recovered"`

    - `"external_storage.failed"`

    - `"external_storage.recovered"`

    - `"user_profile.enforcement_action_opened"`

    - `"user_profile.enforcement_action_resolved"`

    - `"user_profile.program_status_updated"`

  - `name: string`

    A short label for the endpoint. An empty string when none was given.

  - `state: BetaOrganizationWebhookEndpointState`

    Whether deliveries are sent to the endpoint.

    - `"disabled"`

    - `"enabled"`

  - `updated_at: string`

    When the endpoint was last changed, in RFC 3339 format.

    format: date-time

  - `url: string`

    The HTTPS URL that deliveries are sent to.

## Example

```bash
curl https://api.anthropic.com/v1/organizations/webhooks/$WEBHOOK_ENDPOINT_ID \
    -H 'Content-Type: application/json' \
    -H 'anthropic-version: 2026-10-21' \
    -H 'anthropic-beta: webhooks-2026-10-07' \
    -H "Authorization: Bearer $ANTHROPIC_API_KEY" \
    -d '{}'
```

### Response (200)

```json
{
  "id": "id",
  "created_at": "2019-12-27T18:11:19.117Z",
  "description": "description",
  "disabled_reason": "disabled_reason",
  "enabled_events": [
    "external_key.failed"
  ],
  "name": "name",
  "state": "disabled",
  "updated_at": "2019-12-27T18:11:19.117Z",
  "url": "url"
}
```