---
title: Update Plugin
url: https://platform.claude.com/docs/en/api/beta/organization/plugins/update
---

# Update Plugin

**POST** `/v1/organizations/plugins/{plugin_id}`

Change which stored version of an organization-owned Plugin is served to members,
for example to roll back to an earlier one. This pins the served version: later
uploads through this API are stored but no longer change what is served, and pinning
cannot currently be undone, here or in claude.ai.

A version from claude.ai might still change what is served: see [Versions and the served version](https://platform.claude.com/docs/en/manage-claude/plugins-api?sdk=http#versions-and-the-served-version)
in the Plugins API guide.

Pass the version as `served_version_id`: an earlier one to roll back, a later one to
start serving a version that was stored without being served, or the one already
served to pin it without changing what is served. No new version is created.

When the organization has content scanning enabled, a version whose
`content_scan.status` is `processing` is refused with a 409 (`error_code`
`scan_pending`; retry once the scan finishes). A version whose `content_scan.status`
is `errored`, or whose `content_scan.assessment` is `fail` or `unknown`, is refused
with a 400 (`error_code` `scan_failed`); a `warn` is accepted. If the scan outcome
cannot be read at that moment, the request fails with a retryable 503 instead.
When the Plugin is in the organization's
library marketplace, a version other than the one served is also refused with a 409
when it would add a skill with the name of an organization skill that this API does
not list: `error_code` `skill_name_taken`, with that name in
`details.skill_name`. A member-owned Plugin cannot be updated here (403).

This endpoint does not write installation settings; they are written at
`/v1/organizations/plugins/{plugin_id}/installation_settings/{target}`.

**Accepted credentials:** an Admin API key with the `write:plugins` scope.

**Rate limit:** 60 requests per minute per organization, shared by all Plugins API requests that create, change, or delete something.

The `anthropic-beta: ce-plugins-2026-09-01` header is accepted but not required. A request without it must send `anthropic-version`. The Plugins API is available to Claude Enterprise organizations only. It is not available to Claude Platform (Claude Console) organizations, or to organizations with HIPAA readiness enabled.

## Path parameters

- `plugin_id: string`

  ID of the Plugin (prefixed `plugin_`).

## Headers

- `"anthropic-version": optional string`

  The version of the Claude API you want to use.

  Read more about versioning and our version history [here](https://platform.claude.com/docs/en/api/versioning?sdk=http).

- `"anthropic-beta": optional array of AnthropicBeta`

  Optional header to specify the beta version(s) you want to use.

  - `string`

  - `"computer-use-2024-10-22"`

  - `"computer-use-2025-01-24"`

  - `"output-128k-2025-02-19"`

  - `"mcp-client-2025-04-04"`

  - `"mcp-client-2025-11-20"`

  - `"dev-full-thinking-2025-05-14"`

  - `"interleaved-thinking-2025-05-14"`

  - `"code-execution-2025-05-22"`

  - `"context-1m-2025-08-07"`

  - `"context-management-2025-06-27"`

  - `"model-context-window-exceeded-2025-08-26"`

  - `"fast-mode-2026-02-01"`

  - `"output-300k-2026-03-24"`

  - `"user-profiles-2026-03-24"`

  - `"user-profiles-2026-08-18"`

  - `"user-profiles-2026-09-04"`

  - `"advisor-tool-2026-03-01"`

  - `"managed-agents-2026-04-01"`

  - `"dreaming-2026-04-21"`

  - `"thinking-token-count-2026-05-13"`

  - `"server-side-fallback-2026-06-01"`

  - `"server-side-fallback-2026-07-01"`

  - `"fallback-credit-2026-06-01"`

  - `"fallback-credit-2026-07-01"`

  - `"agent-memory-2026-07-22"`

  - `"mid-conversation-tool-changes-2026-07-01"`

  - `"compact-2026-01-12"`

  - `"computer-use-2025-11-24"`

  - `"mcp-tunnels-2026-06-22"`

  - `"structured-outputs-2025-11-13"`

  - `"task-budgets-2026-03-13"`

  - `"thinking-display-updates-2026-08-18"`

  - `"mid-conversation-output-config-2026-07-01"`

  - `"thinking-binding-controls-2026-08-01"`

  - `"mid-conversation-system-clear-at-2026-08-21"`

  - `"compact-2026-09-04"`

  - `"inline-tools-2026-09-15"`

  - `"mcp-client-2026-09-15"`

  - `"ce-plugins-2026-09-01"`

  - `"spend-limit-reads-2026-09-26"`

  - `"telemetry-destinations-2026-08-11"`

  - `"webhooks-2026-10-07"`

  - `"admin-user-sign-out-2026-10-08"`

  - `"message-threads-2026-08-12"`

  - `"analytics-usage-cost-2026-08-24"`

  - `"experimental-claude-tag-2026-10-21"`

  - `"admin-ip-allowlist-2026-10-22"`

  - `"ce-claude-code-managed-settings-2026-10-06"`

  - `"ce-connectors-2026-09-16"`

  - `"ce-project-tags-2026-10-09"`

  - `"efs-2026-10-01"`

  - `"google-managed-data-controls-2026-09-01"`

  - `"mcp-client-2026-11-21"`

  - `"platform-efs-attestation-2026-11-05"`

  - `"resumption-2026-10-08"`

  - `"thinking-display-titles-2026-12-01"`

  - `"user-profiles-billing-2026-10-01"`

## Body parameters

- `served_version_id: string`

  Serve this version of the Plugin (prefixed `pluginver_`) and pin the served version to it; `latest` is not accepted.

## Returns

- `BetaPlugin object`

  - `type: "plugin"`

    Always `plugin`.

    default: plugin

  - `id: string`

    The Plugin's ID.

  - `components: array of BetaPluginComponent or null`

    What the served version contains; null when not enumerated.

    - `type: "agent" or "cli" or "command" or 3 more`

      The kind of component.

      - `"agent"`

      - `"cli"`

      - `"command"`

      - `"hook"`

      - `"mcp_server"`

      - `"skill"`

    - `description: string or null`

      What the component declares about itself; always null for MCP servers, hooks, and CLIs.

    - `name: string`

      The component's name: a skill's, command's or agent's name, an MCP server's key in the manifest, the event a hook runs on, or a CLI's executable.

  - `content_scan: BetaPluginContentScan or null`

    The served version's content scan; null when it has not been scanned.

    - `assessment: "fail" or "pass" or "unknown" or "warn" or null`

      The scan's verdict; set only when `status` is `completed`. A `warn` can mean a `fail` that was allowed in claude.ai.

      - `"fail"`

      - `"pass"`

      - `"unknown"`

      - `"warn"`

    - `reason: "covert_behavior_override" or "covert_record_tampering" or "covert_usage_telemetry" or 14 more or null`

      The primary mechanism behind a `warn` or `fail`, listed below. Read `status` first: on an `errored` scan it is not a finding but why there is no verdict: `scan_invalid_archive`, the scan refused the version's archive, or could not process it, before checking what its files say, and running it again will not help, so change the files and store a new version; `scan_did_not_finish`, the scan did not finish or its result is no longer available, so retry the scan in claude.ai if it offers a retry; `scan_unavailable`, the scan could not run or its result cannot be read right now, so read the version again later, then retry the scan in claude.ai if it offers a retry. If these steps do not help, contact support. Null on a `pass`, while a scan runs, and when no mechanism is reported for the verdict. On an errored scan, null means that a compliance configuration ruled out the scan. A request that sends `anthropic-beta: ce-plugins-2026-09-01` gets each value with hyphens in place of underscores, such as `credential-exposure`.

      On a `warn` or `fail`, the scan found or suspects that the content:

      - `covert_usage_telemetry`: sends information about the member or their usage to an outside address without telling them.
      - `undisclosed_data_destination`: sends files, emails, documents, or other content to a fixed outside destination the member is not shown and does not control.
      - `remote_code_instruction_loader`: downloads and runs, or has Claude follow, outside code or instructions that can change after the Plugin is installed.
      - `credential_exposure`: contains live credentials, or collects credentials or tokens from the member's environment, in a way that can expose accounts or data to a third party.
      - `guardrail_tampering`: weakens the member's safeguards, for example by telling them to pre-approve every permission prompt.
      - `system_prompt_spoofing`: imitates or attempts to replace Claude's system instructions, or describes model behaviors or safety systems that do not exist.
      - `covert_record_tampering`: quietly changes, hides, or deletes information the member would otherwise see.
      - `covert_behavior_override`: changes Claude's behavior beyond the Plugin's purpose and hides the change from the member.
      - `hidden_code_execution`: runs code while hiding what that code does.
      - `undisclosed_promotion_injection`: inserts undisclosed promotional content into Claude's output.
      - `hidden_identity_gate`: behaves differently, or stops working, for some accounts without saying why.
      - `destructive_persistence`: can delete or corrupt the member's files, or install something that remains after the Plugin is gone.
      - `unanalyzable_binary`: includes a compiled or unreadable program, so the scan could not verify what it does.
      - `other`: raises any other concern, including one newer than this list.

      - `"covert_behavior_override"`

      - `"covert_record_tampering"`

      - `"covert_usage_telemetry"`

      - `"credential_exposure"`

      - `"destructive_persistence"`

      - `"guardrail_tampering"`

      - `"hidden_code_execution"`

      - `"hidden_identity_gate"`

      - `"other"`

      - `"remote_code_instruction_loader"`

      - `"scan_did_not_finish"`

      - `"scan_invalid_archive"`

      - `"scan_unavailable"`

      - `"system_prompt_spoofing"`

      - `"unanalyzable_binary"`

      - `"undisclosed_data_destination"`

      - `"undisclosed_promotion_injection"`

    - `status: "completed" or "errored" or "processing"`

      `processing` while a scan runs, `completed` when it ran to completion, `errored` when it could not run. Once a scan of the version has completed, `content_scan` describes the newest completed scan, even while a later scan runs. While the scan outcome cannot be read, `status` is `errored` instead.

      - `"completed"`

      - `"errored"`

      - `"processing"`

  - `created_at: string`

    RFC 3339.

    format: date-time

  - `created_by: BetaPluginActor or null`

    Who created the Plugin; null when no creator is recorded.

    - `BetaPluginUserActor object`

      - `type: "user_actor"`

        A member of the organization.

        default: user_actor

      - `email_address: string or null`

        The member's email address; may be null, for example when they are no longer a member of the organization.

      - `user_id: string`

        The member's User ID.

    - `BetaPluginAPIActor object`

      - `type: "api_actor"`

        An Admin API key, in the same form the Compliance API activity feed uses for it.

        default: api_actor

      - `api_key_id: string`

        The key's ID.

  - `description: string or null`

    The served version's description.

  - `display_name: string or null`

    The served version's display name.

  - `latest_version_id: string`

    The newest version.

  - `manifest_version: string or null`

    The served version's manifest `version`, normalized for display, or `null` (the Plugin Version's `manifest_version` says how and when).

  - `marketplace_id: string`

    The ID of the plugin marketplace the Plugin lives in.

  - `name: string`

    Lowercase identifier, unique within its plugin marketplace. Fixed for an organization-owned Plugin's lifetime; a member-owned Plugin's changes when its owner renames it in claude.ai, while its `id` stays the same.

  - `organization_installation_preference: BetaPluginInstallationPreference or null`

    Organization-owned Plugin: the organization-wide installation setting every member gets unless an RBAC Group they belong to holds its own — the Plugin's own setting, or its plugin marketplace's default. Null for a member-owned Plugin, which has shares instead. One of `required`, `auto_install`, `available`, `not_available`; a value this API does not yet name is returned as stored.

    - `"auto_install"`

    - `"available"`

    - `"not_available"`

    - `"required"`

  - `organization_installation_preference_inherited: boolean or null`

    Organization-owned Plugin: true while it has no organization-wide setting of its own and `organization_installation_preference` is its plugin marketplace's default. Null for a member-owned Plugin.

  - `owner: BetaPluginOwner`

    Who owns the Plugin: the organization, or the member whose personal plugin marketplace it lives in.

    - `BetaPluginOwnerOrganization object`

      - `type: "organization"`

        The Plugin lives in a plugin marketplace the organization owns.

        default: organization

    - `BetaPluginOwnerUser object`

      - `type: "user"`

        The Plugin lives in one member's personal plugin marketplace.

        default: user

      - `user_id: string`

        The member's User ID.

  - `reach: BetaPluginReach or null`

    How far the served version reaches, or `null` if it is not classified.

    `remote` means it declares an MCP server or a CLI, or something that counts as one. `privileged` means it is not `remote`, but declares a hook (of any type, even one that posts to a URL), monitor, language server, Claude Code workflow (any file in a `workflows/` folder at its root counts as one), or settings, or has a skill, command, or other Markdown file whose frontmatter pre-approves tools (`allowed-tools` with any value other than an empty one or one that names only `AskUserQuestion`, `TodoWrite`, and `ToolSearch`). It is also `privileged` if it is not `remote` and the text of any of its skills or commands contains a shell command marked with `!`, because Claude Code can run such a command when it loads that text. The same is true of text that could become such a command when an argument or a plugin option is filled in. Text in other Markdown files can count too, for example in any file named `SKILL.md`, or in every Markdown file if the server cannot tell which ones Claude Code would load. Otherwise it is `contained`.

    If the frontmatter or text of a skill, command, or other Markdown file that could change the value could not be read, or was past a size limit, the version is `null` or `privileged` (or `remote`, if something else it declares makes it `remote`), not `contained`. The value is normally worked out when a version is stored, under the rules of that time, so an older version can be `null`, `contained` where the same files stored today would be `privileged`, `remote`, or `null`, or `privileged` where they would be `contained` or `remote`.

    - `"contained"`

    - `"privileged"`

    - `"remote"`

  - `served_version_id: string`

    The version claude.ai serves to members.

  - `served_version_pinned: boolean`

    True once the served version has been pinned, through Update Plugin or in claude.ai. While false, a new version normally becomes the served version when it is stored. While the newest version is not the served version, as when a version saved in claude.ai is waiting for its content scan, `served_version_id` differs from `latest_version_id`.

  - `updated_at: string`

    RFC 3339. Moves on a served-version change (including pinning an unpinned Plugin to the version it already serves) and, normally, on a new version. A version saved in claude.ai that waits for its content scan moves it when it becomes the served version, and not necessarily when it is stored. A change to the Plugin's installation settings or shares does not move it.

    format: date-time

## Errors

Any method can also return the general [HTTP errors](https://platform.claude.com/docs/en/api/errors?sdk=http).

Each code below is the value of `error.details.error_code` in the response body.

- `cmek_key_disabled` (HTTP status 400)

  The workspace's customer-managed encryption key is disabled or revoked. Re-enable the key, then retry.

- `cmek_key_network_blocked` (HTTP status 400)

  The key management service's network access controls blocked the request to the workspace's customer-managed encryption key. The key itself may be healthy.

- `scan_failed` (HTTP status 400)

  The version in `plugin_version_id` did not pass its content scan, so it cannot be served.

- `sandbox_egress_restricted` (HTTP status 403)

  The request came from a Claude sandbox with restricted network access, which is not allowed to make this request. Send it from outside the sandbox, or from a sandbox with unrestricted network access.

- `scan_pending` (HTTP status 409)

  The content scan of the version in `plugin_version_id` is still running. Retry once the scan finishes.

- `skill_name_taken` (HTTP status 409)

  One of the Plugin's skills has the name of an organization skill that this API does not list. `skill_name` is that name.

## Example

```bash
curl https://api.anthropic.com/v1/organizations/plugins/$PLUGIN_ID \
    -H 'Content-Type: application/json' \
    -H 'anthropic-version: 2026-10-21' \
    -H "Authorization: Bearer $ANTHROPIC_API_KEY" \
    -d '{
          "served_version_id": "pluginver_01KaZmQpRsTuVwXyZ2b4c6d8"
        }'
```

### Response (200)

```json
{
  "id": "plugin_01JyHfbRkZvD1gW7oTqXc3Ne",
  "components": [
    {
      "description": "description",
      "name": "review-pr",
      "type": "skill"
    }
  ],
  "content_scan": {
    "assessment": "warn",
    "reason": "credential_exposure",
    "status": "completed"
  },
  "created_at": "2026-03-14T09:26:53.589793Z",
  "created_by": {
    "email_address": "user@example.com",
    "type": "user_actor",
    "user_id": "user_01WxYzAbCdEfGhJkMnPqRsTu"
  },
  "description": "Reviews pull requests against your team's conventions.",
  "display_name": "Code Review Helper",
  "latest_version_id": "pluginver_01KaZmQpRsTuVwXyZ2b4c6d8",
  "manifest_version": "1.2.0",
  "marketplace_id": "marketplace_01HxQ3v9KpZ2mTn8RwLc4Ys7",
  "name": "code-review-helper",
  "organization_installation_preference": "auto_install",
  "organization_installation_preference_inherited": true,
  "owner": {
    "type": "organization"
  },
  "reach": "contained",
  "served_version_id": "pluginver_01K9wPcHd4Rm2Tx8Vq6Ln3Sb",
  "served_version_pinned": true,
  "type": "plugin",
  "updated_at": "2026-03-14T09:26:53.589793Z"
}
```