---
title: Update Plugin Marketplace
url: https://platform.claude.com/docs/en/api/beta/organization/plugin_marketplaces/update
---

# Update Plugin Marketplace

**POST** `/v1/organizations/plugin_marketplaces/{marketplace_id}`

Set the default installation setting of one of the organization's own plugin
marketplaces. Every Plugin in it without a setting of its own gets this default as
its organization-wide setting, including Plugins added later.

Pass it as `default_installation_preference`. A member's personal marketplace
cannot be updated here (403).

**Accepted credentials:** an Admin API key with the `write:plugins` scope.

**Rate limit:** 60 requests per minute per organization, shared by all Plugins API requests that create, change, or delete something.

The `anthropic-beta: ce-plugins-2026-09-01` header is accepted but not required. A request without it must send `anthropic-version`. The Plugins API is available to Claude Enterprise organizations only. It is not available to Claude Platform (Claude Console) organizations, or to organizations with HIPAA readiness enabled.

## Path parameters

- `marketplace_id: string`

  ID of the plugin marketplace (prefixed `marketplace_`).

## Headers

- `"anthropic-version": optional string`

  The version of the Claude API you want to use.

  Read more about versioning and our version history [here](https://platform.claude.com/docs/en/api/versioning?sdk=http).

- `"anthropic-beta": optional array of AnthropicBeta`

  Optional header to specify the beta version(s) you want to use.

  - `string`

  - `"computer-use-2024-10-22"`

  - `"computer-use-2025-01-24"`

  - `"output-128k-2025-02-19"`

  - `"mcp-client-2025-04-04"`

  - `"mcp-client-2025-11-20"`

  - `"dev-full-thinking-2025-05-14"`

  - `"interleaved-thinking-2025-05-14"`

  - `"code-execution-2025-05-22"`

  - `"context-1m-2025-08-07"`

  - `"context-management-2025-06-27"`

  - `"model-context-window-exceeded-2025-08-26"`

  - `"fast-mode-2026-02-01"`

  - `"output-300k-2026-03-24"`

  - `"user-profiles-2026-03-24"`

  - `"user-profiles-2026-08-18"`

  - `"user-profiles-2026-09-04"`

  - `"advisor-tool-2026-03-01"`

  - `"managed-agents-2026-04-01"`

  - `"dreaming-2026-04-21"`

  - `"thinking-token-count-2026-05-13"`

  - `"server-side-fallback-2026-06-01"`

  - `"server-side-fallback-2026-07-01"`

  - `"fallback-credit-2026-06-01"`

  - `"fallback-credit-2026-07-01"`

  - `"agent-memory-2026-07-22"`

  - `"mid-conversation-tool-changes-2026-07-01"`

  - `"compact-2026-01-12"`

  - `"computer-use-2025-11-24"`

  - `"mcp-tunnels-2026-06-22"`

  - `"structured-outputs-2025-11-13"`

  - `"task-budgets-2026-03-13"`

  - `"thinking-display-updates-2026-08-18"`

  - `"mid-conversation-output-config-2026-07-01"`

  - `"thinking-binding-controls-2026-08-01"`

  - `"mid-conversation-system-clear-at-2026-08-21"`

  - `"compact-2026-09-04"`

  - `"inline-tools-2026-09-15"`

  - `"mcp-client-2026-09-15"`

  - `"ce-plugins-2026-09-01"`

  - `"spend-limit-reads-2026-09-26"`

  - `"telemetry-destinations-2026-08-11"`

  - `"webhooks-2026-10-07"`

  - `"admin-user-sign-out-2026-10-08"`

  - `"message-threads-2026-08-12"`

  - `"analytics-usage-cost-2026-08-24"`

  - `"experimental-claude-tag-2026-10-21"`

  - `"admin-ip-allowlist-2026-10-22"`

  - `"ce-claude-code-managed-settings-2026-10-06"`

  - `"ce-connectors-2026-09-16"`

  - `"ce-project-tags-2026-10-09"`

  - `"efs-2026-10-01"`

  - `"google-managed-data-controls-2026-09-01"`

  - `"mcp-client-2026-11-21"`

  - `"platform-efs-attestation-2026-11-05"`

  - `"resumption-2026-10-08"`

  - `"thinking-display-titles-2026-12-01"`

  - `"user-profiles-billing-2026-10-01"`

## Body parameters

- `default_installation_preference: BetaPluginInstallationPreference`

  The organization-wide installation setting every Plugin in the marketplace without one of its own gets: one of `required`, `auto_install`, `available`, `not_available`. Once set it can be changed but not removed.

  - `"auto_install"`

  - `"available"`

  - `"not_available"`

  - `"required"`

## Returns

- `BetaPluginMarketplace object`

  - `type: "plugin_marketplace"`

    Always `plugin_marketplace`.

    default: plugin_marketplace

  - `id: string`

    The plugin marketplace's ID, prefixed `marketplace_`.

  - `created_at: string`

    RFC 3339.

    format: date-time

  - `default_installation_preference: BetaPluginInstallationPreference or null`

    Organization plugin marketplace: the organization-wide setting every Plugin in it with no setting of its own gets. Null for a member's personal plugin marketplace. One of `required`, `auto_install`, `available`, `not_available`; a value this API does not yet name is returned as stored.

    - `"auto_install"`

    - `"available"`

    - `"not_available"`

    - `"required"`

  - `last_sync_ended_at: string or null`

    RFC 3339. When the most recent synchronization attempt to finish did so, whatever its outcome; for a repository plugin marketplace no synchronization has run on yet, when it was created. Null for a plugin marketplace that is not synchronized from a repository.

    format: date-time

  - `last_sync_read_sha: string or null`

    The commit the last synchronization attempt that reached the repository read, whether or not its content was then accepted (see `sync_status`); an attempt that ends `failed_auth` or `failed_transient` leaves it unchanged. Null until an attempt has first read the repository, and for a plugin marketplace that is not synchronized from a repository.

  - `name: string`

    Fixed for the plugin marketplace's lifetime.

  - `owner: BetaPluginOwner`

    The organization, or the member whose personal plugin marketplace it is.

    - `BetaPluginOwnerOrganization object`

      - `type: "organization"`

        The Plugin lives in a plugin marketplace the organization owns.

        default: organization

    - `BetaPluginOwnerUser object`

      - `type: "user"`

        The Plugin lives in one member's personal plugin marketplace.

        default: user

      - `user_id: string`

        The member's User ID.

  - `source: BetaPluginMarketplaceSource`

    Where the plugin marketplace's Plugins come from: `manual` when they are uploaded; `github`, `gitlab` or `public_git` when they are synchronized from the Git repository the owner connected, into which nothing can be uploaded; `directory` is Anthropic's own catalog, which this API does not list. A value this API does not yet name is returned as stored.

    - `"directory"`

    - `"github"`

    - `"gitlab"`

    - `"manual"`

    - `"public_git"`

  - `sync_status: "failed_auth" or "failed_content" or "failed_limits" or 3 more or null`

    Outcome of the plugin marketplace's most recent synchronization: one of `success`, `in_progress`, `failed_content`, `failed_transient`, `failed_auth`, `failed_limits`; a value this API does not yet name is returned as stored. Null until a synchronization is first attempted — so always for a `manual` plugin marketplace.

    - `"failed_auth"`

    - `"failed_content"`

    - `"failed_limits"`

    - `"failed_transient"`

    - `"in_progress"`

    - `"success"`

## Errors

Any method can also return the general [HTTP errors](https://platform.claude.com/docs/en/api/errors?sdk=http).

Each code below is the value of `error.details.error_code` in the response body.

- `sandbox_egress_restricted` (HTTP status 403)

  The request came from a Claude sandbox with restricted network access, which is not allowed to make this request. Send it from outside the sandbox, or from a sandbox with unrestricted network access.

## Example

```bash
curl https://api.anthropic.com/v1/organizations/plugin_marketplaces/$MARKETPLACE_ID \
    -H 'Content-Type: application/json' \
    -H 'anthropic-version: 2026-10-21' \
    -H "Authorization: Bearer $ANTHROPIC_API_KEY" \
    -d '{
          "default_installation_preference": "available"
        }'
```

### Response (200)

```json
{
  "id": "marketplace_01HxQ3v9KpZ2mTn8RwLc4Ys7",
  "created_at": "2026-03-14T09:26:53.589793Z",
  "default_installation_preference": "auto_install",
  "last_sync_ended_at": "2026-03-14T09:26:53.589793Z",
  "last_sync_read_sha": "9fceb02d0ae598e95dc970b74767f19372d61af8",
  "name": "engineering-tools",
  "owner": {
    "type": "organization"
  },
  "source": "directory",
  "sync_status": "success",
  "type": "plugin_marketplace"
}
```