---
title: Update Project Tags
url: https://platform.claude.com/docs/en/api/beta/organization/apps/projects/tags/update
---

# Update Project Tags

**POST** `/v1/organizations/apps/projects/{claude_project_id}/tags`

Set or remove a project's tags, merging the changes into the tags it has. Values for keys you don't name are kept.

Not every project can have tags. See [Which projects can have tags](https://platform.claude.com/docs/en/manage-claude/project-tags?sdk=http#which-projects-can-have-tags).

A tag set with an upgraded project's classic ID stays on the classic project and doesn't reach the upgraded project.

On the project that the request names, all of the changes apply, or none do. A project can have values for at most 16 tag keys, archived keys included. The limit applies to the result, so one request can remove a tag and add another.

**Accepted credentials:** an organization-level Admin API key with the `write:project_tags` scope.

Every request must include the beta header `anthropic-beta: ce-project-tags-2026-10-09`. The SDKs and the `ant` CLI send it for you. A request without it, or from an organization that doesn't have access to project tags, returns `404`. The Admin API for project tags is in beta for eligible Claude Enterprise organizations. See [Before you begin](https://platform.claude.com/docs/en/manage-claude/project-tags?sdk=http#before-you-begin).

A write that returns `503` may have applied. Retrying it is safe.

## Path parameters

- `claude_project_id: string`

  ID of the project. Treat it as an opaque string. These endpoints don't list projects. To get the ID, see [Find a project's ID](https://platform.claude.com/docs/en/manage-claude/project-tags?sdk=http#find-a-projects-id).

## Headers

- `"anthropic-version": optional string`

  The version of the Claude API you want to use.

  Read more about versioning and our version history [here](https://platform.claude.com/docs/en/api/versioning?sdk=http).

- `"anthropic-beta": array of AnthropicBeta`

  This endpoint is in beta: requests must send `ce-project-tags-2026-10-09` in this header.

  - `string`

  - `"computer-use-2024-10-22"`

  - `"computer-use-2025-01-24"`

  - `"output-128k-2025-02-19"`

  - `"mcp-client-2025-04-04"`

  - `"mcp-client-2025-11-20"`

  - `"dev-full-thinking-2025-05-14"`

  - `"interleaved-thinking-2025-05-14"`

  - `"code-execution-2025-05-22"`

  - `"context-1m-2025-08-07"`

  - `"context-management-2025-06-27"`

  - `"model-context-window-exceeded-2025-08-26"`

  - `"fast-mode-2026-02-01"`

  - `"output-300k-2026-03-24"`

  - `"user-profiles-2026-03-24"`

  - `"user-profiles-2026-08-18"`

  - `"user-profiles-2026-09-04"`

  - `"advisor-tool-2026-03-01"`

  - `"managed-agents-2026-04-01"`

  - `"dreaming-2026-04-21"`

  - `"thinking-token-count-2026-05-13"`

  - `"server-side-fallback-2026-06-01"`

  - `"server-side-fallback-2026-07-01"`

  - `"fallback-credit-2026-06-01"`

  - `"fallback-credit-2026-07-01"`

  - `"agent-memory-2026-07-22"`

  - `"mid-conversation-tool-changes-2026-07-01"`

  - `"compact-2026-01-12"`

  - `"computer-use-2025-11-24"`

  - `"mcp-tunnels-2026-06-22"`

  - `"structured-outputs-2025-11-13"`

  - `"task-budgets-2026-03-13"`

  - `"thinking-display-updates-2026-08-18"`

  - `"mid-conversation-output-config-2026-07-01"`

  - `"thinking-binding-controls-2026-08-01"`

  - `"mid-conversation-system-clear-at-2026-08-21"`

  - `"compact-2026-09-04"`

  - `"inline-tools-2026-09-15"`

  - `"mcp-client-2026-09-15"`

  - `"ce-plugins-2026-09-01"`

  - `"spend-limit-reads-2026-09-26"`

  - `"telemetry-destinations-2026-08-11"`

  - `"webhooks-2026-10-07"`

  - `"admin-user-sign-out-2026-10-08"`

  - `"message-threads-2026-08-12"`

  - `"analytics-usage-cost-2026-08-24"`

  - `"experimental-claude-tag-2026-10-21"`

  - `"admin-ip-allowlist-2026-10-22"`

  - `"ce-claude-code-managed-settings-2026-10-06"`

  - `"ce-connectors-2026-09-16"`

  - `"ce-project-tags-2026-10-09"`

  - `"efs-2026-10-01"`

  - `"google-managed-data-controls-2026-09-01"`

  - `"mcp-client-2026-11-21"`

  - `"platform-efs-attestation-2026-11-05"`

  - `"resumption-2026-10-08"`

  - `"thinking-display-titles-2026-12-01"`

  - `"user-profiles-billing-2026-10-01"`

## Body parameters

- `tags: map[string]`

  Changes to merge into the project's tags, at most 64 tag keys. Each name must match a tag key's `key` exactly, including letter case. A string of 1 to 256 characters sets or replaces the tag key's value, and `null` removes it. Tag keys that you don't name keep their values, and `{}` changes nothing.

## Returns

- `BetaProjectTags object`

  A project's tags.

  - `type: "project_tags"`

    Object type. Always `project_tags`.

    default: project_tags

  - `claude_project_id: string`

    The project's ID. Treat it as an opaque string.

  - `tags: map[string]`

    The project's tags. Each name is a tag key's `key`, and each value is the project's value for that key. Archived keys are included. A key with no value is absent, and the object is empty when the project has no tags.

## Errors

Any method can also return the general [HTTP errors](https://platform.claude.com/docs/en/api/errors?sdk=http).

Each code below is the value of `error.details.error_code` in the response body.

- `cmek_key_disabled` (HTTP status 400)

  The workspace's customer-managed encryption key is disabled or revoked. Re-enable the key, then retry.

- `invalid_tag_value` (HTTP status 400)

  A tag value is not a string of 1 to 256 characters with no leading or trailing whitespace, no `anthropic:` prefix in any letter case, and no control, line-break, invisible or blank-looking characters. A project's tags also take `null`, which removes a key's value.

- `tag_key_archived` (HTTP status 400)

  The tag key is archived. Values cannot be added to it, and a project's value for it can only be removed or sent back unchanged.

- `tag_value_archived` (HTTP status 400)

  The tag key accepts any value except the archived values on its list, and this is one of them, so only a project that already has it can keep it. Use another value.

- `tag_value_not_on_list` (HTTP status 400)

  The tag key accepts only its active listed values, or the value the project already has. Add the value to the list first; an archived value must be made active again in claude.ai's settings.

- `too_many_unlisted_tag_values` (HTTP status 400)

  The tag key accepts any value and has reached its limit of different values that are not on its list. Use a value it has had before, use another tag key, or have an owner switch it to a list in claude.ai's settings and add the value to the list.

- `unknown_tag_key` (HTTP status 400)

  A key in `tags` does not exactly match the name of one of the organization's tag keys (case-sensitive).

- `sandbox_egress_restricted` (HTTP status 403)

  The request came from a Claude sandbox with restricted network access, which is not allowed to make this request. Send it from outside the sandbox, or from a sandbox with unrestricted network access.

## Example

```bash
curl https://api.anthropic.com/v1/organizations/apps/projects/$CLAUDE_PROJECT_ID/tags \
    -H 'Content-Type: application/json' \
    -H 'anthropic-version: 2026-10-21' \
    -H 'anthropic-beta: ce-project-tags-2026-10-09' \
    -H "Authorization: Bearer $ANTHROPIC_API_KEY" \
    -d '{
          "tags": {
            "foo": "x"
          }
        }'
```

### Response (200)

```json
{
  "claude_project_id": "claude_project_id",
  "tags": {
    "foo": "string"
  },
  "type": "project_tags"
}
```