---
title: Update RBAC Group
url: https://platform.claude.com/docs/en/api/beta/organization/rbac_groups/update
---

# Update RBAC Group

**POST** `/v1/organizations/rbac_groups/{rbac_group_id}`

Update an RBAC Group's name. Groups provisioned by an identity provider (source type `"scim"`) cannot be modified via the API.

The RBAC Groups API is available to Claude Enterprise organizations only.

## Path parameters

- `rbac_group_id: string`

  ID of the RBAC Group.

## Headers

- `"anthropic-version": optional string`

  The version of the Claude API you want to use.

  Read more about versioning and our version history [here](https://platform.claude.com/docs/en/api/versioning?sdk=http).

## Body parameters

- `name: optional string or null`

  Name of the RBAC Group. Not uniqueness-enforced.

  minLength: 1, maxLength: 255

## Returns

- `BetaRBACGroup object`

  - `type: "rbac_group"`

    Object type.

    For RBAC Groups, this is always `"rbac_group"`.

    default: rbac_group

  - `id: string`

    ID of the RBAC Group.

  - `created_at: string`

    RFC 3339 timestamp of when the RBAC Group was created.

    format: date-time

  - `name: string`

    Name of the RBAC Group. Not uniqueness-enforced.

  - `role_ids: array of string or null`

    RBAC Role IDs attached to this RBAC Group. Role attachment is managed in the admin settings and is read-only on this API. `null` means role data was temporarily unavailable — retry to distinguish from an empty list.

  - `source_type: "direct" or "scim"`

    How the RBAC Group was created: `"direct"` for groups created directly (for example, in the organization's admin settings), `"scim"` for groups provisioned by the identity provider.

    - `"direct"`

    - `"scim"`

  - `updated_at: string`

    RFC 3339 timestamp of when the RBAC Group was last updated.

    format: date-time

## Errors

Any method can also return the general [HTTP errors](https://platform.claude.com/docs/en/api/errors?sdk=http).

Each code below is the value of `error.details.error_code` in the response body.

- `sandbox_egress_restricted` (HTTP status 403)

  The request came from a Claude sandbox with restricted network access, which is not allowed to make this request. Send it from outside the sandbox, or from a sandbox with unrestricted network access.

## Example

```bash
curl https://api.anthropic.com/v1/organizations/rbac_groups/$RBAC_GROUP_ID \
    -H 'Content-Type: application/json' \
    -H 'anthropic-version: 2026-10-21' \
    -H "Authorization: Bearer $ANTHROPIC_API_KEY" \
    -d '{
          "name": "Engineering"
        }'
```

### Response (200)

```json
{
  "id": "rbac_group_012rppKaSVsmTo6NqRDXQXNF",
  "created_at": "2024-10-30T23:58:27.427722Z",
  "name": "Engineering",
  "role_ids": [
    "rbac_role_016J8xVtKpDq3Wy9ZmN2hR4s"
  ],
  "source_type": "direct",
  "type": "rbac_group",
  "updated_at": "2024-10-30T23:58:27.427722Z"
}
```