---
title: Update RBAC Group Default Claude Code Managed Settings
url: https://platform.claude.com/docs/en/api/beta/organization/claude_code/managed_settings/rbac_group_default/update
---

# Update RBAC Group Default Claude Code Managed Settings

**POST** `/v1/organizations/claude_code/managed_settings/rbac_group_default`

Set or replace the default Claude Code managed settings, or clear them with `null`.

**Accepted credentials:** an organization-level Admin API key with the `write:claude_code_managed_settings` scope.

Every request must include the beta header `anthropic-beta: ce-claude-code-managed-settings-2026-10-06`. A request without it, or from an organization not enabled for this beta, returns `404`. The Claude Code Managed Settings API is in beta and is available to Claude Enterprise organizations only.

A write that returns `503` may have applied. Retrying it is safe.

## Headers

- `"anthropic-version": optional string`

  The version of the Claude API you want to use.

  Read more about versioning and our version history [here](https://platform.claude.com/docs/en/api/versioning?sdk=http).

- `"anthropic-beta": array of AnthropicBeta`

  This endpoint is in beta: requests must send `ce-claude-code-managed-settings-2026-10-06` in this header.

  - `string`

  - `"computer-use-2024-10-22"`

  - `"computer-use-2025-01-24"`

  - `"output-128k-2025-02-19"`

  - `"mcp-client-2025-04-04"`

  - `"mcp-client-2025-11-20"`

  - `"dev-full-thinking-2025-05-14"`

  - `"interleaved-thinking-2025-05-14"`

  - `"code-execution-2025-05-22"`

  - `"context-1m-2025-08-07"`

  - `"context-management-2025-06-27"`

  - `"model-context-window-exceeded-2025-08-26"`

  - `"fast-mode-2026-02-01"`

  - `"output-300k-2026-03-24"`

  - `"user-profiles-2026-03-24"`

  - `"user-profiles-2026-08-18"`

  - `"user-profiles-2026-09-04"`

  - `"advisor-tool-2026-03-01"`

  - `"managed-agents-2026-04-01"`

  - `"dreaming-2026-04-21"`

  - `"thinking-token-count-2026-05-13"`

  - `"server-side-fallback-2026-06-01"`

  - `"server-side-fallback-2026-07-01"`

  - `"fallback-credit-2026-06-01"`

  - `"fallback-credit-2026-07-01"`

  - `"agent-memory-2026-07-22"`

  - `"mid-conversation-tool-changes-2026-07-01"`

  - `"compact-2026-01-12"`

  - `"computer-use-2025-11-24"`

  - `"mcp-tunnels-2026-06-22"`

  - `"structured-outputs-2025-11-13"`

  - `"task-budgets-2026-03-13"`

  - `"thinking-display-updates-2026-08-18"`

  - `"mid-conversation-output-config-2026-07-01"`

  - `"thinking-binding-controls-2026-08-01"`

  - `"mid-conversation-system-clear-at-2026-08-21"`

  - `"compact-2026-09-04"`

  - `"inline-tools-2026-09-15"`

  - `"mcp-client-2026-09-15"`

  - `"ce-plugins-2026-09-01"`

  - `"spend-limit-reads-2026-09-26"`

  - `"telemetry-destinations-2026-08-11"`

  - `"webhooks-2026-10-07"`

  - `"admin-user-sign-out-2026-10-08"`

  - `"message-threads-2026-08-12"`

  - `"analytics-usage-cost-2026-08-24"`

  - `"experimental-claude-tag-2026-10-21"`

  - `"admin-ip-allowlist-2026-10-22"`

  - `"ce-claude-code-managed-settings-2026-10-06"`

  - `"ce-connectors-2026-09-16"`

  - `"ce-project-tags-2026-10-09"`

  - `"efs-2026-10-01"`

  - `"google-managed-data-controls-2026-09-01"`

  - `"mcp-client-2026-11-21"`

  - `"platform-efs-attestation-2026-11-05"`

  - `"resumption-2026-10-08"`

  - `"thinking-display-titles-2026-12-01"`

  - `"user-profiles-billing-2026-10-01"`

## Body parameters

- `settings: map[unknown] or null`

  The whole settings document, a JSON object of Claude Code managed settings. It replaces any stored document, or `null` clears the default settings. At most 1 MiB, measured as compact JSON with non-ASCII characters written as Unicode escapes.

## Returns

- `BetaClaudeCodeRBACGroupDefaultManagedSettings object`

  - `type: "claude_code_rbac_group_default_managed_settings"`

    Always `claude_code_rbac_group_default_managed_settings`.

    default: claude_code_rbac_group_default_managed_settings

  - `settings: map[unknown] or null`

    The default settings document, or `null` if none are set or the document can no longer be read. To tell these apart, `updated_at` is `null` only when none are set. An unreadable document stays `null` until it is replaced.

  - `updated_at: string or null`

    When the default settings last changed, in RFC 3339 format, or `null` if none are set.

    format: date-time

## Errors

Any method can also return the general [HTTP errors](https://platform.claude.com/docs/en/api/errors?sdk=http).

Each code below is the value of `error.details.error_code` in the response body.

- `cmek_feature_unsupported` (HTTP status 400)

  This stored settings document currently cannot be read or replaced. Contact support, or, if you no longer need these settings, delete the group's settings or clear the default.

- `cmek_key_disabled` (HTTP status 400)

  The workspace's customer-managed encryption key is disabled or revoked. Re-enable the key, then retry.

- `request_body_timeout` (HTTP status 400)

  The request body did not finish arriving in time, so nothing was done. Send a smaller body, or send it over a faster connection.

- `settings_document_limit_exceeded` (HTTP status 400)

  The organization has reached its limit of settings documents, counting unused ones. An owner can remove unused documents in claude.ai. Deleting a group's settings or clearing the default settings also frees a document, if nothing else uses it. None of these works once the organization has also reached its settings history limit.

- `settings_history_limit_exceeded` (HTTP status 400)

  The organization has reached its settings history limit, a cap on stored versions of its settings documents. Nothing in the API or claude.ai lowers the count, so contact support. Creating or deleting group settings, creating or clearing the default settings, and reordering are refused. Changing the mode still works, unless it would copy the organization settings into a new default.

- `sandbox_egress_restricted` (HTTP status 403)

  The request came from a Claude sandbox with restricted network access, which is not allowed to make this request. Send it from outside the sandbox, or from a sandbox with unrestricted network access.

## Example

```bash
curl https://api.anthropic.com/v1/organizations/claude_code/managed_settings/rbac_group_default \
    -H 'Content-Type: application/json' \
    -H 'anthropic-version: 2026-10-21' \
    -H 'anthropic-beta: ce-claude-code-managed-settings-2026-10-06' \
    -H "Authorization: Bearer $ANTHROPIC_API_KEY" \
    -d '{
          "settings": {
            "permissions": {
              "deny": [
                "Read(./.env)"
              ]
            }
          }
        }'
```

### Response (200)

```json
{
  "settings": {
    "foo": "bar"
  },
  "type": "claude_code_rbac_group_default_managed_settings",
  "updated_at": "2019-12-27T18:11:19.117Z"
}
```