---
title: Update Service Account
url: https://platform.claude.com/docs/en/api/beta/organization/service_accounts/update
---

# Update Service Account

**POST** `/v1/organizations/service_accounts/{service_account_id}`

**Requires an OAuth access token with the `org:admin` scope**, from `ant auth login --scope org:admin` or a workload identity federation rule; Admin API keys are not accepted. See [Manage WIF with the Admin API](https://platform.claude.com/docs/en/manage-claude/wif-admin-api?sdk=http).

Update a service account.

Only `description` and `organization_role` are mutable; `name` cannot be
changed. Archived service accounts cannot be updated; this returns 400.
To set `organization_role` to `admin` (even when unchanged), you may need an
interactive credential (a user OAuth token or a Console session). See
[Permissions and
constraints](https://platform.claude.com/docs/en/manage-claude/wif-admin-api?sdk=http#permissions-and-constraints).

## Path parameters

- `service_account_id: string`

  ID of the service account to update.

## Headers

- `"anthropic-version": optional string`

  The version of the Claude API you want to use.

  Read more about versioning and our version history [here](https://platform.claude.com/docs/en/api/versioning?sdk=http).

- `"anthropic-beta": optional array of AnthropicBeta`

  Optional header to specify the beta version(s) you want to use.

  - `string`

  - `"computer-use-2024-10-22"`

  - `"computer-use-2025-01-24"`

  - `"output-128k-2025-02-19"`

  - `"mcp-client-2025-04-04"`

  - `"mcp-client-2025-11-20"`

  - `"dev-full-thinking-2025-05-14"`

  - `"interleaved-thinking-2025-05-14"`

  - `"code-execution-2025-05-22"`

  - `"context-1m-2025-08-07"`

  - `"context-management-2025-06-27"`

  - `"model-context-window-exceeded-2025-08-26"`

  - `"fast-mode-2026-02-01"`

  - `"output-300k-2026-03-24"`

  - `"user-profiles-2026-03-24"`

  - `"user-profiles-2026-08-18"`

  - `"user-profiles-2026-09-04"`

  - `"advisor-tool-2026-03-01"`

  - `"managed-agents-2026-04-01"`

  - `"dreaming-2026-04-21"`

  - `"thinking-token-count-2026-05-13"`

  - `"server-side-fallback-2026-06-01"`

  - `"server-side-fallback-2026-07-01"`

  - `"fallback-credit-2026-06-01"`

  - `"fallback-credit-2026-07-01"`

  - `"agent-memory-2026-07-22"`

  - `"mid-conversation-tool-changes-2026-07-01"`

  - `"compact-2026-01-12"`

  - `"computer-use-2025-11-24"`

  - `"mcp-tunnels-2026-06-22"`

  - `"structured-outputs-2025-11-13"`

  - `"task-budgets-2026-03-13"`

  - `"thinking-display-updates-2026-08-18"`

  - `"mid-conversation-output-config-2026-07-01"`

  - `"thinking-binding-controls-2026-08-01"`

  - `"mid-conversation-system-clear-at-2026-08-21"`

  - `"compact-2026-09-04"`

  - `"inline-tools-2026-09-15"`

  - `"mcp-client-2026-09-15"`

  - `"ce-plugins-2026-09-01"`

  - `"spend-limit-reads-2026-09-26"`

  - `"telemetry-destinations-2026-08-11"`

  - `"webhooks-2026-10-07"`

  - `"admin-user-sign-out-2026-10-08"`

  - `"message-threads-2026-08-12"`

  - `"analytics-usage-cost-2026-08-24"`

  - `"experimental-claude-tag-2026-10-21"`

  - `"admin-ip-allowlist-2026-10-22"`

  - `"ce-claude-code-managed-settings-2026-10-06"`

  - `"ce-connectors-2026-09-16"`

  - `"ce-project-tags-2026-10-09"`

  - `"efs-2026-10-01"`

  - `"google-managed-data-controls-2026-09-01"`

  - `"mcp-client-2026-11-21"`

  - `"platform-efs-attestation-2026-11-05"`

  - `"resumption-2026-10-08"`

  - `"thinking-display-titles-2026-12-01"`

  - `"user-profiles-billing-2026-10-01"`

## Body parameters

- `description: optional string or null`

  Replaces the description. Omit to leave unchanged; send `null` to clear (the field is stored as an empty string).

  maxLength: 2000

- `organization_role: optional "admin" or "developer" or null`

  Replaces the org-level role. Omit or send `null` to leave unchanged.

  - `"admin"`

  - `"developer"`

## Returns

- `BetaServiceAccount object`

  Named non-human identity within the caller's organization.

  A service account is a pure identity: name + org. Authorization lives on
  whatever references it (federation rules).

  - `type: "service_account"`

    default: service_account

  - `id: string`

    Tagged ID of the service account.

  - `archived_at: string or null`

    If set, this service account is archived.

    format: date-time

  - `archived_by_actor_id: string or null`

    Tagged ID (`user_`/`svac_`) of the actor that archived this service account.

  - `created_at: string`

    When this service account was created.

    format: date-time

  - `created_by_actor_id: string or null`

    Tagged ID (`user_`/`svac_`) of the actor that created this service account.

  - `description: string or null`

    Optional free-text description.

  - `name: string`

    Admin-chosen slug identifier.

  - `organization_role: "admin" or "developer"`

    Org-level role. A token with `org:admin` scope can do only what the service account's roles allow. Rules granting `org:admin` are managed in the Console.

    - `"admin"`

    - `"developer"`

  - `updated_at: string`

    When this service account was last updated.

    format: date-time

  - `updated_by_actor_id: string or null`

    Tagged ID (`user_`/`svac_`) of the actor that last updated this service account.

## Errors

Any method can also return the general [HTTP errors](https://platform.claude.com/docs/en/api/errors?sdk=http).

Each code below is the value of `error.details.error_code` in the response body.

- `sandbox_egress_restricted` (HTTP status 403)

  The request came from a Claude sandbox with restricted network access, which is not allowed to make this request. Send it from outside the sandbox, or from a sandbox with unrestricted network access.

## Example

```bash
curl https://api.anthropic.com/v1/organizations/service_accounts/$SERVICE_ACCOUNT_ID \
    -H 'Content-Type: application/json' \
    -H 'anthropic-version: 2026-10-21' \
    -H "Authorization: Bearer $ANTHROPIC_API_KEY" \
    -d '{}'
```

### Response (200)

```json
{
  "id": "svac_01SDCCSbTxrXDpWc1phhtcfK",
  "archived_at": "2019-12-27T18:11:19.117Z",
  "archived_by_actor_id": "archived_by_actor_id",
  "created_at": "2024-10-30T23:58:27.427722Z",
  "created_by_actor_id": "created_by_actor_id",
  "description": "description",
  "name": "ci-deploy-bot",
  "organization_role": "admin",
  "type": "service_account",
  "updated_at": "2024-10-30T23:58:27.427722Z",
  "updated_by_actor_id": "updated_by_actor_id"
}
```