---
title: Update Service Account Workspace Member
url: https://platform.claude.com/docs/en/api/beta/organization/workspaces/service_accounts/update
---

# Update Service Account Workspace Member

**POST** `/v1/organizations/workspaces/{workspace_id}/service_accounts/{service_account_id}`

**Requires an OAuth access token with the `org:admin` scope**, from `ant auth login --scope org:admin` or a workload identity federation rule; Admin API keys are not accepted. See [Manage WIF with the Admin API](https://platform.claude.com/docs/en/manage-claude/wif-admin-api?sdk=http).

Change a service account's role in a workspace.

The new `workspace_role` replaces the current one. Only explicit
memberships can be updated; to set a role on the implicit
default-workspace membership, add the service account explicitly with
`POST /workspaces/{workspace_id}/service_accounts`. Archived workspaces
return 400. Archived service accounts cannot be updated and are
rejected.

## Path parameters

- `workspace_id: string`

  ID of the workspace.

- `service_account_id: string`

  ID of the service account.

## Headers

- `"anthropic-version": optional string`

  The version of the Claude API you want to use.

  Read more about versioning and our version history [here](https://platform.claude.com/docs/en/api/versioning?sdk=http).

- `"anthropic-beta": optional array of AnthropicBeta`

  Optional header to specify the beta version(s) you want to use.

  - `string`

  - `"computer-use-2024-10-22"`

  - `"computer-use-2025-01-24"`

  - `"output-128k-2025-02-19"`

  - `"mcp-client-2025-04-04"`

  - `"mcp-client-2025-11-20"`

  - `"dev-full-thinking-2025-05-14"`

  - `"interleaved-thinking-2025-05-14"`

  - `"code-execution-2025-05-22"`

  - `"context-1m-2025-08-07"`

  - `"context-management-2025-06-27"`

  - `"model-context-window-exceeded-2025-08-26"`

  - `"fast-mode-2026-02-01"`

  - `"output-300k-2026-03-24"`

  - `"user-profiles-2026-03-24"`

  - `"user-profiles-2026-08-18"`

  - `"user-profiles-2026-09-04"`

  - `"advisor-tool-2026-03-01"`

  - `"managed-agents-2026-04-01"`

  - `"dreaming-2026-04-21"`

  - `"thinking-token-count-2026-05-13"`

  - `"server-side-fallback-2026-06-01"`

  - `"server-side-fallback-2026-07-01"`

  - `"fallback-credit-2026-06-01"`

  - `"fallback-credit-2026-07-01"`

  - `"agent-memory-2026-07-22"`

  - `"mid-conversation-tool-changes-2026-07-01"`

  - `"compact-2026-01-12"`

  - `"computer-use-2025-11-24"`

  - `"mcp-tunnels-2026-06-22"`

  - `"structured-outputs-2025-11-13"`

  - `"task-budgets-2026-03-13"`

  - `"thinking-display-updates-2026-08-18"`

  - `"mid-conversation-output-config-2026-07-01"`

  - `"thinking-binding-controls-2026-08-01"`

  - `"mid-conversation-system-clear-at-2026-08-21"`

  - `"compact-2026-09-04"`

  - `"inline-tools-2026-09-15"`

  - `"mcp-client-2026-09-15"`

  - `"ce-plugins-2026-09-01"`

  - `"spend-limit-reads-2026-09-26"`

  - `"telemetry-destinations-2026-08-11"`

  - `"webhooks-2026-10-07"`

  - `"admin-user-sign-out-2026-10-08"`

  - `"message-threads-2026-08-12"`

  - `"analytics-usage-cost-2026-08-24"`

  - `"experimental-claude-tag-2026-10-21"`

  - `"admin-ip-allowlist-2026-10-22"`

  - `"ce-claude-code-managed-settings-2026-10-06"`

  - `"ce-connectors-2026-09-16"`

  - `"ce-project-tags-2026-10-09"`

  - `"efs-2026-10-01"`

  - `"google-managed-data-controls-2026-09-01"`

  - `"mcp-client-2026-11-21"`

  - `"platform-efs-attestation-2026-11-05"`

  - `"resumption-2026-10-08"`

  - `"thinking-display-titles-2026-12-01"`

  - `"user-profiles-billing-2026-10-01"`

## Body parameters

- `workspace_role: BetaNoBillingWorkspaceRole`

  New role for the service account in this workspace.

  - `"workspace_admin"`

  - `"workspace_developer"`

  - `"workspace_restricted_developer"`

  - `"workspace_user"`

## Returns

- `BetaServiceAccountWorkspaceMember object`

  - `type: "service_account_workspace_member"`

    default: service_account_workspace_member

  - `created_by_actor_id: string or null`

    Tagged ID (`user_...`/`svac_...`) of the actor who created this membership.

  - `implicit: boolean or null`

    True when this is the implicit default-workspace membership every service account has when no explicit membership exists. Implicit memberships have role `workspace_user` and cannot be removed.

  - `service_account_id: string`

    Tagged service account ID (`svac_...`).

  - `workspace_id: string`

    Tagged workspace ID (`wrkspc_...`).

  - `workspace_role: BetaWorkspaceRole`

    Role of the service account in this workspace. Service accounts cannot hold the `workspace_billing` role.

    - `"workspace_admin"`

    - `"workspace_billing"`

    - `"workspace_developer"`

    - `"workspace_restricted_developer"`

    - `"workspace_user"`

## Errors

Any method can also return the general [HTTP errors](https://platform.claude.com/docs/en/api/errors?sdk=http).

Each code below is the value of `error.details.error_code` in the response body.

- `sandbox_egress_restricted` (HTTP status 403)

  The request came from a Claude sandbox with restricted network access, which is not allowed to make this request. Send it from outside the sandbox, or from a sandbox with unrestricted network access.

## Example

```bash
curl https://api.anthropic.com/v1/organizations/workspaces/$WORKSPACE_ID/service_accounts/$SERVICE_ACCOUNT_ID \
    -H 'Content-Type: application/json' \
    -H 'anthropic-version: 2026-10-21' \
    -H "Authorization: Bearer $ANTHROPIC_API_KEY" \
    -d '{
          "workspace_role": "workspace_admin"
        }'
```

### Response (200)

```json
{
  "created_by_actor_id": "created_by_actor_id",
  "implicit": true,
  "service_account_id": "service_account_id",
  "type": "service_account_workspace_member",
  "workspace_id": "workspace_id",
  "workspace_role": "workspace_admin"
}
```