---
title: Update Session (Amazon Bedrock)
url: https://platform.claude.com/docs/en/api/beta/bedrock/sessions/update
---

# Update Session (Amazon Bedrock)

**POST** `/anthropic/v1/sessions/{session_id}`

Update Session

## Path parameters

- `session_id: string`

  Unique identifier of the session to update.

## Headers

- `"anthropic-version": optional string`

  The version of the Claude API you want to use.

  Read more about versioning and our version history [here](https://platform.claude.com/docs/en/api/versioning?sdk=http).

- `"anthropic-beta": optional array of AnthropicBeta`

  This endpoint is in beta: requests must send `managed-agents-2026-04-01` in this header.

  - `string`

  - `"computer-use-2024-10-22"`

  - `"computer-use-2025-01-24"`

  - `"output-128k-2025-02-19"`

  - `"mcp-client-2025-04-04"`

  - `"mcp-client-2025-11-20"`

  - `"dev-full-thinking-2025-05-14"`

  - `"interleaved-thinking-2025-05-14"`

  - `"code-execution-2025-05-22"`

  - `"context-1m-2025-08-07"`

  - `"context-management-2025-06-27"`

  - `"model-context-window-exceeded-2025-08-26"`

  - `"fast-mode-2026-02-01"`

  - `"output-300k-2026-03-24"`

  - `"user-profiles-2026-03-24"`

  - `"user-profiles-2026-08-18"`

  - `"user-profiles-2026-09-04"`

  - `"advisor-tool-2026-03-01"`

  - `"managed-agents-2026-04-01"`

  - `"dreaming-2026-04-21"`

  - `"thinking-token-count-2026-05-13"`

  - `"server-side-fallback-2026-06-01"`

  - `"server-side-fallback-2026-07-01"`

  - `"fallback-credit-2026-06-01"`

  - `"fallback-credit-2026-07-01"`

  - `"agent-memory-2026-07-22"`

  - `"mid-conversation-tool-changes-2026-07-01"`

  - `"compact-2026-01-12"`

  - `"computer-use-2025-11-24"`

  - `"mcp-tunnels-2026-06-22"`

  - `"structured-outputs-2025-11-13"`

  - `"task-budgets-2026-03-13"`

  - `"thinking-display-updates-2026-08-18"`

  - `"mid-conversation-output-config-2026-07-01"`

  - `"thinking-binding-controls-2026-08-01"`

  - `"mid-conversation-system-clear-at-2026-08-21"`

  - `"compact-2026-09-04"`

  - `"inline-tools-2026-09-15"`

  - `"mcp-client-2026-09-15"`

  - `"ce-plugins-2026-09-01"`

  - `"spend-limit-reads-2026-09-26"`

  - `"telemetry-destinations-2026-08-11"`

  - `"webhooks-2026-10-07"`

  - `"admin-user-sign-out-2026-10-08"`

  - `"message-threads-2026-08-12"`

  - `"analytics-usage-cost-2026-08-24"`

  - `"experimental-claude-tag-2026-10-21"`

  - `"admin-ip-allowlist-2026-10-22"`

  - `"ce-claude-code-managed-settings-2026-10-06"`

  - `"ce-connectors-2026-09-16"`

  - `"ce-project-tags-2026-10-09"`

  - `"efs-2026-10-01"`

  - `"google-managed-data-controls-2026-09-01"`

  - `"mcp-client-2026-11-21"`

  - `"platform-efs-attestation-2026-11-05"`

  - `"resumption-2026-10-08"`

  - `"thinking-display-titles-2026-12-01"`

  - `"user-profiles-billing-2026-10-01"`

## Body parameters

- `agent: optional BetaManagedAgentsBedrockSessionAgentUpdate or null`

  Agent configuration update. Only `tools` and `mcp_servers` are updatable mid-session. The session must not be running. Null is treated as absent.

  - `mcp_servers: optional array of BetaManagedAgentsGatewayMCPServerParams or null`

    Replacement MCP server list. Full replacement: the provided array becomes the new value. Send an empty array or null to clear; omit to preserve.

    - `BetaManagedAgentsAWSAgentCoreGatewayMCPServerParams object`

      MCP server connection through an Amazon Bedrock AgentCore gateway.

      - `type: "aws_agentcore_gateway"`

      - `gateway_arn: string`

        ARN of the gateway. Each server of an agent names a different gateway.

        minLength: 1, maxLength: 2048, pattern: ^arn:aws:bedrock-agentcore:[a-z]{2}(-[a-z]+)+-[0-9]:[0-9]{12}:gateway/([0-9a-z]-?){1,48}-[0-9a-z]{10}$

      - `name: string`

        Unique name for this server, referenced by mcp_toolset configurations. 1-255 characters.

        minLength: 1, maxLength: 255

  - `tools: optional array of BetaManagedAgentsBedrockAgentToolParams or null`

    Replacement tool list. Full replacement: the provided array becomes the new value. Send an empty array or null to clear; omit to preserve. `web_fetch` and `web_search` are not supported on Amazon Bedrock: a `configs` entry that names either fails with a 400 error.

    - `BetaManagedAgentsAgentToolset20260401Params object`

      Configuration for built-in agent tools. Use this to enable or disable groups of tools available to the agent.

      - `type: "agent_toolset_20260401"`

      - `configs: optional array of BetaManagedAgentsAgentToolConfigParams`

        Per-tool configuration overrides.

        - `BetaManagedAgentsBashToolConfigParams object`

          Configuration override for the bash tool.

          - `type: optional "bash"`

          - `name: "bash"`

            Must be "bash".

          - `enabled: optional boolean or null`

            Whether this tool is enabled and available to Claude. Overrides the default_config setting.

          - `permission_policy: optional BetaManagedAgentsAlwaysAllowPolicy or BetaManagedAgentsAlwaysAskPolicy or BetaManagedAgentsAutoPolicy or null`

            Permission policy for this tool. Controls whether tool calls are auto-approved or require confirmation.

            - `BetaManagedAgentsAlwaysAllowPolicy object`

              Tool calls are automatically approved without user confirmation.

              - `type: "always_allow"`

            - `BetaManagedAgentsAlwaysAskPolicy object`

              Tool calls require user confirmation before execution.

              - `type: "always_ask"`

            - `BetaManagedAgentsAutoPolicy object`

              The server decides each tool call individually: it judges, from the tool, its input, and the session content so far, whether the call is safe to execute or high-risk, and evaluates it to allow when judged safe and to deny when judged high-risk. A call the server cannot reach a judgement on evaluates to ask, or for some causes to deny, for example when the organization is out of credits or has reached a spend limit.

              - `type: "auto"`

        - `BetaManagedAgentsEditToolConfigParams object`

          Configuration override for the edit tool.

          - `type: optional "edit"`

          - `name: "edit"`

            Must be "edit".

          - `enabled: optional boolean or null`

            Whether this tool is enabled and available to Claude. Overrides the default_config setting.

          - `permission_policy: optional BetaManagedAgentsAlwaysAllowPolicy or BetaManagedAgentsAlwaysAskPolicy or BetaManagedAgentsAutoPolicy or null`

            Permission policy for this tool. Controls whether tool calls are auto-approved or require confirmation.

            - `BetaManagedAgentsAlwaysAllowPolicy object`

              Tool calls are automatically approved without user confirmation.

            - `BetaManagedAgentsAlwaysAskPolicy object`

              Tool calls require user confirmation before execution.

            - `BetaManagedAgentsAutoPolicy object`

              The server decides each tool call individually: it judges, from the tool, its input, and the session content so far, whether the call is safe to execute or high-risk, and evaluates it to allow when judged safe and to deny when judged high-risk. A call the server cannot reach a judgement on evaluates to ask, or for some causes to deny, for example when the organization is out of credits or has reached a spend limit.

        - `BetaManagedAgentsReadToolConfigParams object`

          Configuration override for the read tool.

          - `type: optional "read"`

          - `name: "read"`

            Must be "read".

          - `enabled: optional boolean or null`

            Whether this tool is enabled and available to Claude. Overrides the default_config setting.

          - `permission_policy: optional BetaManagedAgentsAlwaysAllowPolicy or BetaManagedAgentsAlwaysAskPolicy or BetaManagedAgentsAutoPolicy or null`

            Permission policy for this tool. Controls whether tool calls are auto-approved or require confirmation.

            - `BetaManagedAgentsAlwaysAllowPolicy object`

              Tool calls are automatically approved without user confirmation.

            - `BetaManagedAgentsAlwaysAskPolicy object`

              Tool calls require user confirmation before execution.

            - `BetaManagedAgentsAutoPolicy object`

              The server decides each tool call individually: it judges, from the tool, its input, and the session content so far, whether the call is safe to execute or high-risk, and evaluates it to allow when judged safe and to deny when judged high-risk. A call the server cannot reach a judgement on evaluates to ask, or for some causes to deny, for example when the organization is out of credits or has reached a spend limit.

        - `BetaManagedAgentsWriteToolConfigParams object`

          Configuration override for the write tool.

          - `type: optional "write"`

          - `name: "write"`

            Must be "write".

          - `enabled: optional boolean or null`

            Whether this tool is enabled and available to Claude. Overrides the default_config setting.

          - `permission_policy: optional BetaManagedAgentsAlwaysAllowPolicy or BetaManagedAgentsAlwaysAskPolicy or BetaManagedAgentsAutoPolicy or null`

            Permission policy for this tool. Controls whether tool calls are auto-approved or require confirmation.

            - `BetaManagedAgentsAlwaysAllowPolicy object`

              Tool calls are automatically approved without user confirmation.

            - `BetaManagedAgentsAlwaysAskPolicy object`

              Tool calls require user confirmation before execution.

            - `BetaManagedAgentsAutoPolicy object`

              The server decides each tool call individually: it judges, from the tool, its input, and the session content so far, whether the call is safe to execute or high-risk, and evaluates it to allow when judged safe and to deny when judged high-risk. A call the server cannot reach a judgement on evaluates to ask, or for some causes to deny, for example when the organization is out of credits or has reached a spend limit.

        - `BetaManagedAgentsGlobToolConfigParams object`

          Configuration override for the glob tool.

          - `type: optional "glob"`

          - `name: "glob"`

            Must be "glob".

          - `enabled: optional boolean or null`

            Whether this tool is enabled and available to Claude. Overrides the default_config setting.

          - `permission_policy: optional BetaManagedAgentsAlwaysAllowPolicy or BetaManagedAgentsAlwaysAskPolicy or BetaManagedAgentsAutoPolicy or null`

            Permission policy for this tool. Controls whether tool calls are auto-approved or require confirmation.

            - `BetaManagedAgentsAlwaysAllowPolicy object`

              Tool calls are automatically approved without user confirmation.

            - `BetaManagedAgentsAlwaysAskPolicy object`

              Tool calls require user confirmation before execution.

            - `BetaManagedAgentsAutoPolicy object`

              The server decides each tool call individually: it judges, from the tool, its input, and the session content so far, whether the call is safe to execute or high-risk, and evaluates it to allow when judged safe and to deny when judged high-risk. A call the server cannot reach a judgement on evaluates to ask, or for some causes to deny, for example when the organization is out of credits or has reached a spend limit.

        - `BetaManagedAgentsGrepToolConfigParams object`

          Configuration override for the grep tool.

          - `type: optional "grep"`

          - `name: "grep"`

            Must be "grep".

          - `enabled: optional boolean or null`

            Whether this tool is enabled and available to Claude. Overrides the default_config setting.

          - `permission_policy: optional BetaManagedAgentsAlwaysAllowPolicy or BetaManagedAgentsAlwaysAskPolicy or BetaManagedAgentsAutoPolicy or null`

            Permission policy for this tool. Controls whether tool calls are auto-approved or require confirmation.

            - `BetaManagedAgentsAlwaysAllowPolicy object`

              Tool calls are automatically approved without user confirmation.

            - `BetaManagedAgentsAlwaysAskPolicy object`

              Tool calls require user confirmation before execution.

            - `BetaManagedAgentsAutoPolicy object`

              The server decides each tool call individually: it judges, from the tool, its input, and the session content so far, whether the call is safe to execute or high-risk, and evaluates it to allow when judged safe and to deny when judged high-risk. A call the server cannot reach a judgement on evaluates to ask, or for some causes to deny, for example when the organization is out of credits or has reached a spend limit.

        - `BetaManagedAgentsWebFetchToolConfigParams object`

          Configuration override for the web_fetch tool.

          - `type: optional "web_fetch"`

          - `name: "web_fetch"`

            Must be "web_fetch".

          - `allowed_domains: optional array of string`

            Only fetch URLs whose host is one of these domains or a subdomain of one. Each entry is a plain hostname like "docs.example.com" (no scheme, port, or path). At most 64 entries; an empty list is rejected (omit the field instead). Cannot be combined with blocked_domains.

          - `blocked_domains: optional array of string`

            Never fetch URLs whose host is one of these domains or a subdomain of one. Each entry is a plain hostname like "ads.example.com" (no scheme, port, or path). At most 64 entries; an empty list is rejected (omit the field instead). Cannot be combined with allowed_domains.

          - `enabled: optional boolean or null`

            Whether this tool is enabled and available to Claude. Overrides the default_config setting.

          - `max_content_tokens: optional number or null`

            Maximum number of tokens of fetched text content to include in context per call. Does not apply to binary content such as PDFs.

            format: int32

          - `permission_policy: optional BetaManagedAgentsAlwaysAllowPolicy or BetaManagedAgentsAlwaysAskPolicy or BetaManagedAgentsAutoPolicy or null`

            Permission policy for this tool. Controls whether tool calls are auto-approved or require confirmation.

            - `BetaManagedAgentsAlwaysAllowPolicy object`

              Tool calls are automatically approved without user confirmation.

            - `BetaManagedAgentsAlwaysAskPolicy object`

              Tool calls require user confirmation before execution.

            - `BetaManagedAgentsAutoPolicy object`

              The server decides each tool call individually: it judges, from the tool, its input, and the session content so far, whether the call is safe to execute or high-risk, and evaluates it to allow when judged safe and to deny when judged high-risk. A call the server cannot reach a judgement on evaluates to ask, or for some causes to deny, for example when the organization is out of credits or has reached a spend limit.

          - `url_sources: optional BetaManagedAgentsWebFetchURLSourcesParams or null`

            Which sources contribute URLs the tool may fetch. Omit to allow every source.

            - `client_tool_results: optional BetaManagedAgentsWebFetchURLSourceToolFilterParams or null`

              Which custom tools' results contribute URLs that may be fetched: "all" (the default), "none", or an only or except list. Each name in a list must be a custom tool in the same tools array.

              - `BetaManagedAgentsWebFetchURLSourceShorthand = "all" or "none"`

                String form of a url_sources value that has no field other than its type: "all" means {"type": "all"} and "none" means {"type": "none"}.

                - `"all"`

                - `"none"`

              - `BetaManagedAgentsWebFetchURLSourceToolFilter = BetaManagedAgentsWebFetchURLSourceAll or BetaManagedAgentsWebFetchURLSourceNone or BetaManagedAgentsWebFetchURLSourceOnly or BetaManagedAgentsWebFetchURLSourceExcept`

                Which tools' results contribute URLs that may be fetched.

                - `BetaManagedAgentsWebFetchURLSourceAll object`

                  Every URL from this source may be fetched. This is the default.

                  - `type: "all"`

                - `BetaManagedAgentsWebFetchURLSourceNone object`

                  This source contributes no URLs that may be fetched.

                  - `type: "none"`

                - `BetaManagedAgentsWebFetchURLSourceOnly object`

                  Only the named tools' results contribute URLs that may be fetched.

                  - `type: "only"`

                  - `tools: array of BetaManagedAgentsWebFetchURLSourceToolReference`

                    The tools whose results contribute. Between 1 and 128 entries, each with a different name. An empty list is rejected; use "none" to allow no tool's results.

                    - `type: "tool_reference"`

                      Must be "tool_reference".

                    - `name: string`

                      Name of the tool. Compared exactly, so upper and lower case letters are different.

                      minLength: 1, maxLength: 128

                - `BetaManagedAgentsWebFetchURLSourceExcept object`

                  Every tool's results contribute URLs that may be fetched, except the named tools' results.

                  - `type: "except"`

                  - `tools: array of BetaManagedAgentsWebFetchURLSourceToolReference`

                    The tools whose results do not contribute. Between 1 and 128 entries, each with a different name. An empty list is rejected; use "all" to leave out no tool's results.

                    - `type: "tool_reference"`

                      Must be "tool_reference".

                    - `name: string`

                      Name of the tool. Compared exactly, so upper and lower case letters are different.

                      minLength: 1, maxLength: 128

            - `server_tool_results: optional BetaManagedAgentsWebFetchURLSourceToolFilterParams or null`

              Which of the web_search and web_fetch tools' results contribute URLs that may be fetched: "all" (the default), "none", or an only or except list. Each name in a list must be "web_search" or "web_fetch".

            - `user_input: optional BetaManagedAgentsWebFetchURLSourceUserInputParams or null`

              Whether URLs in the text of user messages may be fetched: "all" (the default) or "none".

              - `BetaManagedAgentsWebFetchURLSourceShorthand = "all" or "none"`

                String form of a url_sources value that has no field other than its type: "all" means {"type": "all"} and "none" means {"type": "none"}.

              - `BetaManagedAgentsWebFetchURLSourceUserInput = BetaManagedAgentsWebFetchURLSourceAll or BetaManagedAgentsWebFetchURLSourceNone`

                Whether URLs in the text of user messages may be fetched.

                - `BetaManagedAgentsWebFetchURLSourceAll object`

                  Every URL from this source may be fetched. This is the default.

                - `BetaManagedAgentsWebFetchURLSourceNone object`

                  This source contributes no URLs that may be fetched.

        - `BetaManagedAgentsWebSearchToolConfigParams object`

          Configuration override for the web_search tool.

          - `type: optional "web_search"`

          - `name: "web_search"`

            Must be "web_search".

          - `allowed_domains: optional array of string`

            Only return search results whose host is one of these domains or a subdomain of one. Each entry is a plain hostname like "docs.example.com" (no scheme or port; an optional path suffix is accepted). At most 64 entries; an empty list is rejected (omit the field instead). Cannot be combined with blocked_domains.

          - `blocked_domains: optional array of string`

            Never return search results whose host is one of these domains or a subdomain of one. Each entry is a plain hostname like "ads.example.com" (no scheme or port; an optional path suffix is accepted). At most 64 entries; an empty list is rejected (omit the field instead). Cannot be combined with allowed_domains.

          - `enabled: optional boolean or null`

            Whether this tool is enabled and available to Claude. Overrides the default_config setting.

          - `permission_policy: optional BetaManagedAgentsAlwaysAllowPolicy or BetaManagedAgentsAlwaysAskPolicy or BetaManagedAgentsAutoPolicy or null`

            Permission policy for this tool. Controls whether tool calls are auto-approved or require confirmation.

            - `BetaManagedAgentsAlwaysAllowPolicy object`

              Tool calls are automatically approved without user confirmation.

            - `BetaManagedAgentsAlwaysAskPolicy object`

              Tool calls require user confirmation before execution.

            - `BetaManagedAgentsAutoPolicy object`

              The server decides each tool call individually: it judges, from the tool, its input, and the session content so far, whether the call is safe to execute or high-risk, and evaluates it to allow when judged safe and to deny when judged high-risk. A call the server cannot reach a judgement on evaluates to ask, or for some causes to deny, for example when the organization is out of credits or has reached a spend limit.

          - `user_location: optional BetaManagedAgentsUserLocation or null`

            Approximate user location for search result localization.

            - `type: "approximate"`

              Location precision. Only "approximate" is supported.

            - `city: optional string or null`

              City name.

              minLength: 1, maxLength: 255

            - `country: optional string or null`

              Two-letter ISO 3166-1 country code, uppercase.

              pattern: ^[A-Z]{2}$

            - `region: optional string or null`

              Region or state name.

              minLength: 1, maxLength: 255

            - `timezone: optional string or null`

              IANA timezone identifier, e.g. "America/Los_Angeles".

              minLength: 1, maxLength: 255

      - `default_config: optional BetaManagedAgentsAgentToolsetDefaultConfigParams or null`

        Default configuration applied to all tools in this set.

        - `enabled: optional boolean or null`

          Whether tools are enabled and available to Claude by default. Defaults to true if not specified.

        - `permission_policy: optional BetaManagedAgentsAlwaysAllowPolicy or BetaManagedAgentsAlwaysAskPolicy or BetaManagedAgentsAutoPolicy or null`

          Default permission policy for tools. Controls whether tool calls are auto-approved or require confirmation.

          - `BetaManagedAgentsAlwaysAllowPolicy object`

            Tool calls are automatically approved without user confirmation.

          - `BetaManagedAgentsAlwaysAskPolicy object`

            Tool calls require user confirmation before execution.

          - `BetaManagedAgentsAutoPolicy object`

            The server decides each tool call individually: it judges, from the tool, its input, and the session content so far, whether the call is safe to execute or high-risk, and evaluates it to allow when judged safe and to deny when judged high-risk. A call the server cannot reach a judgement on evaluates to ask, or for some causes to deny, for example when the organization is out of credits or has reached a spend limit.

    - `BetaManagedAgentsMCPToolsetParams object`

      Configuration for tools from an MCP server defined in `mcp_servers`.

      - `type: "mcp_toolset"`

      - `mcp_server_name: string`

        Name of the MCP server. Must match a server name from the mcp_servers array. 1-255 characters.

        minLength: 1, maxLength: 255

      - `configs: optional array of BetaManagedAgentsMCPToolConfigParams`

        Per-tool configuration overrides.

        - `name: string`

          Name of the MCP tool to configure. 1-128 characters.

          minLength: 1, maxLength: 128

        - `enabled: optional boolean or null`

          Whether this tool is enabled. Overrides the `default_config` setting.

        - `permission_policy: optional BetaManagedAgentsAlwaysAllowPolicy or BetaManagedAgentsAlwaysAskPolicy or BetaManagedAgentsAutoPolicy or null`

          Permission policy for this tool. Overrides the `default_config` setting.

          - `BetaManagedAgentsAlwaysAllowPolicy object`

            Tool calls are automatically approved without user confirmation.

          - `BetaManagedAgentsAlwaysAskPolicy object`

            Tool calls require user confirmation before execution.

          - `BetaManagedAgentsAutoPolicy object`

            The server decides each tool call individually: it judges, from the tool, its input, and the session content so far, whether the call is safe to execute or high-risk, and evaluates it to allow when judged safe and to deny when judged high-risk. A call the server cannot reach a judgement on evaluates to ask, or for some causes to deny, for example when the organization is out of credits or has reached a spend limit.

      - `default_config: optional BetaManagedAgentsMCPToolsetDefaultConfigParams or null`

        Default configuration for all tools from this server.

        - `enabled: optional boolean or null`

          Whether tools are enabled by default. Defaults to true if not specified.

        - `permission_policy: optional BetaManagedAgentsAlwaysAllowPolicy or BetaManagedAgentsAlwaysAskPolicy or BetaManagedAgentsAutoPolicy or null`

          Default permission policy for tools from this server.

          - `BetaManagedAgentsAlwaysAllowPolicy object`

            Tool calls are automatically approved without user confirmation.

          - `BetaManagedAgentsAlwaysAskPolicy object`

            Tool calls require user confirmation before execution.

          - `BetaManagedAgentsAutoPolicy object`

            The server decides each tool call individually: it judges, from the tool, its input, and the session content so far, whether the call is safe to execute or high-risk, and evaluates it to allow when judged safe and to deny when judged high-risk. A call the server cannot reach a judgement on evaluates to ask, or for some causes to deny, for example when the organization is out of credits or has reached a spend limit.

    - `BetaManagedAgentsCustomToolParams object`

      A custom tool that the API client runs rather than the agent. Calls reach the client as `agent.custom_tool_use` events, and each event says what the client does next. The tool's `permission_policy` sets how the server decides each call: it allows the call (`always_allow`), asks for a `user.tool_confirmation` first (`always_ask`), or judges each call and can allow it, ask or refuse it (`auto`).

      - `type: "custom"`

      - `description: string`

        Description of what the tool does, shown to the agent to help it decide when to use the tool.

        minLength: 1

      - `input_schema: BetaManagedAgentsCustomToolInputSchema`

        JSON Schema defining the expected input parameters for the tool.

        - `type: "object"`

        - `properties: optional map[unknown] or null`

        - `required: optional array of string or null`

      - `name: string`

        Unique name for the tool. 1-128 characters; letters, digits, underscores, and hyphens.

        minLength: 1, maxLength: 128, pattern: ^[a-zA-Z0-9_-]{1,128}$

      - `permission_policy: optional BetaManagedAgentsAlwaysAllowPolicy or BetaManagedAgentsAlwaysAskPolicy or BetaManagedAgentsAutoPolicy or null`

        Permission policy for this tool, evaluated by the server for each call. The decision is in `evaluated_permission` on the call's `agent.custom_tool_use` event. On allow the client runs the tool and sends `user.custom_tool_result`. On ask the client first answers with `user.tool_confirmation` naming the event id and, if it allowed the call, runs the tool and sends `user.custom_tool_result` for the same id. On deny the client does not run the tool: the server closes the call with an error result itself, any result the client sends for that id has no effect, and the agent continues. Defaults to always_allow.

        - `BetaManagedAgentsAlwaysAllowPolicy object`

          Tool calls are automatically approved without user confirmation.

        - `BetaManagedAgentsAlwaysAskPolicy object`

          Tool calls require user confirmation before execution.

        - `BetaManagedAgentsAutoPolicy object`

          The server decides each tool call individually: it judges, from the tool, its input, and the session content so far, whether the call is safe to execute or high-risk, and evaluates it to allow when judged safe and to deny when judged high-risk. A call the server cannot reach a judgement on evaluates to ask, or for some causes to deny, for example when the organization is out of credits or has reached a spend limit.

    - `BetaManagedAgentsMemoryToolset20261030Params object`

      Gives an agent the memory tools, through which it reads and writes the memory stores attached to its session. An entry with `type` alone enables every memory tool with `always_allow`.

      A thread is offered a memory tool only if its own agent's entry enables it and the session has a `memory_store` resource. A writing tool also needs a store attached `read_write`.

      - `type: "memory_toolset_20261030"`

      - `configs: optional array of BetaManagedAgentsMemoryToolConfigParams or null`

        Per-tool configuration overrides. Null is treated as an empty array.

        - `type: optional BetaManagedAgentsMemoryToolName`

          Optional. Must equal `name`.

          - `"memory_list"`

          - `"memory_read"`

          - `"memory_search"`

          - `"memory_write"`

          - `"memory_str_replace"`

          - `"memory_append"`

          - `"memory_delete"`

        - `name: BetaManagedAgentsMemoryToolName`

          The memory tool this entry configures. At most one entry per tool.

        - `enabled: optional boolean or null`

          Whether this tool is enabled and available to Claude. Overrides the default_config setting.

        - `permission_policy: optional BetaManagedAgentsAlwaysAllowPolicy or BetaManagedAgentsAlwaysAskPolicy or BetaManagedAgentsAutoPolicy or null`

          Permission policy for this tool. Overrides the default_config setting.

          - `BetaManagedAgentsAlwaysAllowPolicy object`

            Tool calls are automatically approved without user confirmation.

          - `BetaManagedAgentsAlwaysAskPolicy object`

            Tool calls require user confirmation before execution.

          - `BetaManagedAgentsAutoPolicy object`

            The server decides each tool call individually: it judges, from the tool, its input, and the session content so far, whether the call is safe to execute or high-risk, and evaluates it to allow when judged safe and to deny when judged high-risk. A call the server cannot reach a judgement on evaluates to ask, or for some causes to deny, for example when the organization is out of credits or has reached a spend limit.

      - `default_config: optional BetaManagedAgentsAgentToolsetDefaultConfigParams or null`

        Default configuration applied to all tools in this set. Defaults: `enabled` true, `permission_policy` `always_allow`.

- `budget: optional BetaManagedAgentsBudgetLimit or null`

  Enforced spend ceiling for the session. Set an object to replace the budget of a session that was created with one, or `null` to remove it; omit this field to keep the budget. A budget cannot be added to a session created without one, and a removed budget cannot be re-added. You can change the budget until the session is terminated. An object fails with a 400 error if its `max_list_cost` is at or below the session's consumed list cost, or if the session has used a model that has no list price. `null` skips those two checks, and changes nothing on a session that has no budget. A change restarts the work that the budget stopped, with no new event from the client. In a session that has an `s3_mount` or `s3_object` resource, restarting the work also starts the sandbox if none is running. If the sandbox does not start, the update still succeeds. In such a session, `session.error` events report a failed mount or copy, or a `working_directory` that cannot be created, and can report other causes. If the service does not support this field, the request fails with a 400 error that names `budget`, even with `null`, and nothing is saved. A retry does not help. To make the other changes, send the request again without this field. The session's budget then stays as it was.

  - `type: "limit"`

  - `max_list_cost: BetaMonetaryAmount`

    Maximum list cost the session may accrue. List price is used regardless of any negotiated discount, so the cap fires at or before the actual charge.

    - `amount: string`

      Amount in minor units of the currency, as an integer decimal string with no leading zeros: "2500" is $25.00 and "50" is fifty cents. A string rather than a number so no float rounding is ever applied.

      maxLength: 19, pattern: ^(0|[1-9]\d*)$

    - `currency: BetaCurrency`

      Uppercase ISO-4217 currency code. `USD` is the only currency currently supported; the accepted set is closed and grows only when a new currency is priced.

- `metadata: optional map[string] or null`

  Changes to the metadata. Set a key to a string to add or replace it, or to null to delete it. Omit this field to keep the metadata as it is. Do not set the whole field to null. It does not clear the metadata: the service either ignores the null or fails the request with a 400 error and saves nothing. To clear the metadata, set each key to null.

- `title: optional string or null`

  Human-readable session title. Null leaves the title unchanged.

  minLength: 1, maxLength: 500

## Returns

- `BetaManagedAgentsBedrockSession object`

  A Managed Agents `session` on Amazon Bedrock.

  - `type: "session"`

  - `id: string`

    Unique identifier of the session.

    maxLength: 64, pattern: ^sesn_(local_)?01[1-9A-HJ-NP-Za-km-z]{22,}$

  - `agent: BetaManagedAgentsBedrockSessionAgent`

    The session's copy of its agent.

    - `type: "agent"`

    - `id: string`

      Unique identifier of the agent.

    - `description: string or null`

      Description of what the agent does. Null if unset.

    - `mcp_servers: array of BetaManagedAgentsGatewayMCPServer`

      MCP servers the agent connects to.

      - `BetaManagedAgentsAWSAgentCoreGatewayMCPServer object`

        MCP server connection through an Amazon Bedrock AgentCore gateway as returned in API responses.

        - `type: "aws_agentcore_gateway"`

        - `gateway_arn: string`

          ARN of the gateway.

        - `name: string`

          Unique name of this server, referenced by mcp_toolset configurations.

    - `model: BetaManagedAgentsModelConfig`

      Model the agent uses.

      - `id: BetaManagedAgentsModel`

        The model that will power your agent.

        See [models](https://docs.anthropic.com/en/docs/models-overview) for additional details and options.

        - `"claude-opus-5-6"`

          Powerful intelligence for coding, knowledge work, and long-running agents

        - `"claude-sonnet-5-6"`

          Efficient model for coding and agents

        - `"claude-fable-5-2"`

          Built for the most ambitious work in coding, enterprise workflows, and the sciences

        - `"claude-haiku-5-5"`

          Fastest model for high-volume, real-time tasks

        - `"claude-sonnet-5-5"`

          Efficient model for coding and agents

        - `"claude-opus-5-5"`

          Powerful intelligence for coding, knowledge work, and long-running agents

        - `"claude-fable-5-1"`

          Frontier intelligence for ambitious tasks across coding, scientific discovery, and enterprise workflows

        - `"claude-sonnet-5"`

          Efficient model for coding and agents

        - `"claude-fable-5"`

          Next generation of intelligence for the hardest knowledge work and coding problems

        - `"claude-opus-5"`

          Powerful intelligence for long-running agents and coding

        - `"claude-opus-4-8"`

          Powerful intelligence for long-running agents and coding

        - `"claude-opus-4-7"`

          Powerful intelligence for long-running agents and coding

        - `"claude-opus-4-6"`

          Powerful intelligence for long-running agents and coding

        - `"claude-sonnet-4-6"`

          Best combination of speed and intelligence

        - `"claude-haiku-4-5"`

        - `"claude-haiku-4-5-20251001"`

        - `"claude-opus-4-5"`

          **Deprecated**: Will reach end-of-life on January 22, 2027. Please migrate to claude-opus-5-5. Visit https://docs.anthropic.com/en/docs/resources/model-deprecations for more information.

          Powerful intelligence for long-running agents and coding

        - `"claude-opus-4-5-20251101"`

          **Deprecated**: Will reach end-of-life on January 22, 2027. Please migrate to claude-opus-5-5. Visit https://docs.anthropic.com/en/docs/resources/model-deprecations for more information.

          Powerful intelligence for long-running agents and coding

        - `string`

      - `effort: optional BetaManagedAgentsEffortLow or BetaManagedAgentsEffortMedium or BetaManagedAgentsEffortHigh or 2 more`

        How hard Claude works on each inference call. One of `low`, `medium`, `high`, `xhigh`, `max`. Always present; resolved to the per-model default at save time when not supplied.

        - `BetaManagedAgentsEffortLow object`

          Low effort. Favors latency over reasoning depth.

          - `type: "low"`

        - `BetaManagedAgentsEffortMedium object`

          Medium effort. Balances latency and reasoning depth.

          - `type: "medium"`

        - `BetaManagedAgentsEffortHigh object`

          High effort. Favors reasoning depth.

          - `type: "high"`

        - `BetaManagedAgentsEffortXHigh object`

          Extra-high effort. Not all models accept this level.

          - `type: "xhigh"`

        - `BetaManagedAgentsEffortMax object`

          Maximum effort. Favors reasoning depth over latency.

          - `type: "max"`

      - `inference_geo: optional string`

        Geographic region for model inference. When unset, requests fall through to the workspace's default_inference_geo.

      - `speed: optional "standard" or "fast"`

        Inference speed mode. `fast` provides significantly faster output token generation at premium pricing. Defaults to `standard`. Not all models support `fast`; invalid combinations are rejected at create time.

        - `"standard"`

        - `"fast"`

    - `multiagent: BetaManagedAgentsBedrockSessionMultiagent or null`

      Resolved multiagent orchestration configuration. Null when the agent is single-threaded.

      - `BetaManagedAgentsBedrockSessionMultiagentCoordinator object`

        Resolved coordinator topology with full agent definitions for each roster member.

        - `type: "coordinator"`

        - `agents: array of BetaManagedAgentsBedrockSessionRosterEntry`

          Full `agent` definitions the coordinator may spawn as session threads.

          - `BetaManagedAgentsBedrockSessionThreadAgent object`

            Resolved `agent` definition for a single `session_thread` on Amazon Bedrock. Snapshot of the agent at thread creation time. The multiagent roster is not repeated here; read it from the session's `agent`.

            - `type: "agent"`

            - `id: string`

              Unique identifier of the agent.

            - `description: string or null`

              Description of what the agent does. Null if unset.

            - `mcp_servers: array of BetaManagedAgentsGatewayMCPServer`

              MCP servers the agent connects to.

              - `BetaManagedAgentsAWSAgentCoreGatewayMCPServer object`

                MCP server connection through an Amazon Bedrock AgentCore gateway as returned in API responses.

            - `model: BetaManagedAgentsModelConfig`

              Model the agent uses.

            - `name: string`

              Human-readable name of the agent.

            - `skills: array of BetaManagedAgentsSandboxSkill`

              Folders of skills available to the agent, with `{session_id}` filled in.

              - `BetaManagedAgentsSandboxPathSkill object`

                A folder in the session's sandbox that contains skills, as returned in API responses.

                - `type: "sandbox_path"`

                - `path: string`

                  Absolute path of the folder.

              - `BetaManagedAgentsS3MountSkill object`

                An S3 folder that contains skills, as returned in API responses.

                - `type: "s3_mount"`

                - `mount_path: string`

                  Where the folder is mounted in the sandbox.

                - `region: string`

                  AWS Region of the bucket.

                - `s3_uri: string`

                  The S3 folder, with exactly one trailing `/`. `{session_id}` is returned as written.

            - `system: string or null`

              System prompt. Null if unset.

            - `tools: array of BetaManagedAgentsBedrockAgentTool`

              Tool configurations available to the agent.

              - `BetaManagedAgentsAgentToolset20260401 object`

                - `type: "agent_toolset_20260401"`

                - `configs: array of BetaManagedAgentsAgentToolConfig`

                  - `BetaManagedAgentsBashToolConfig object`

                    Configuration for the bash tool.

                    - `type: "bash"`

                    - `enabled: boolean`

                    - `name: "bash"`

                    - `permission_policy: BetaManagedAgentsAlwaysAllowPolicy or BetaManagedAgentsAlwaysAskPolicy or BetaManagedAgentsAutoPolicy`

                      Permission policy for tool execution.

                      - `BetaManagedAgentsAlwaysAllowPolicy object`

                        Tool calls are automatically approved without user confirmation.

                        - `type: "always_allow"`

                      - `BetaManagedAgentsAlwaysAskPolicy object`

                        Tool calls require user confirmation before execution.

                        - `type: "always_ask"`

                      - `BetaManagedAgentsAutoPolicy object`

                        The server decides each tool call individually: it judges, from the tool, its input, and the session content so far, whether the call is safe to execute or high-risk, and evaluates it to allow when judged safe and to deny when judged high-risk. A call the server cannot reach a judgement on evaluates to ask, or for some causes to deny, for example when the organization is out of credits or has reached a spend limit.

                        - `type: "auto"`

                  - `BetaManagedAgentsEditToolConfig object`

                    Configuration for the edit tool.

                    - `type: "edit"`

                    - `enabled: boolean`

                    - `name: "edit"`

                    - `permission_policy: BetaManagedAgentsAlwaysAllowPolicy or BetaManagedAgentsAlwaysAskPolicy or BetaManagedAgentsAutoPolicy`

                      Permission policy for tool execution.

                      - `BetaManagedAgentsAlwaysAllowPolicy object`

                        Tool calls are automatically approved without user confirmation.

                      - `BetaManagedAgentsAlwaysAskPolicy object`

                        Tool calls require user confirmation before execution.

                      - `BetaManagedAgentsAutoPolicy object`

                        The server decides each tool call individually: it judges, from the tool, its input, and the session content so far, whether the call is safe to execute or high-risk, and evaluates it to allow when judged safe and to deny when judged high-risk. A call the server cannot reach a judgement on evaluates to ask, or for some causes to deny, for example when the organization is out of credits or has reached a spend limit.

                  - `BetaManagedAgentsReadToolConfig object`

                    Configuration for the read tool.

                    - `type: "read"`

                    - `enabled: boolean`

                    - `name: "read"`

                    - `permission_policy: BetaManagedAgentsAlwaysAllowPolicy or BetaManagedAgentsAlwaysAskPolicy or BetaManagedAgentsAutoPolicy`

                      Permission policy for tool execution.

                      - `BetaManagedAgentsAlwaysAllowPolicy object`

                        Tool calls are automatically approved without user confirmation.

                      - `BetaManagedAgentsAlwaysAskPolicy object`

                        Tool calls require user confirmation before execution.

                      - `BetaManagedAgentsAutoPolicy object`

                        The server decides each tool call individually: it judges, from the tool, its input, and the session content so far, whether the call is safe to execute or high-risk, and evaluates it to allow when judged safe and to deny when judged high-risk. A call the server cannot reach a judgement on evaluates to ask, or for some causes to deny, for example when the organization is out of credits or has reached a spend limit.

                  - `BetaManagedAgentsWriteToolConfig object`

                    Configuration for the write tool.

                    - `type: "write"`

                    - `enabled: boolean`

                    - `name: "write"`

                    - `permission_policy: BetaManagedAgentsAlwaysAllowPolicy or BetaManagedAgentsAlwaysAskPolicy or BetaManagedAgentsAutoPolicy`

                      Permission policy for tool execution.

                      - `BetaManagedAgentsAlwaysAllowPolicy object`

                        Tool calls are automatically approved without user confirmation.

                      - `BetaManagedAgentsAlwaysAskPolicy object`

                        Tool calls require user confirmation before execution.

                      - `BetaManagedAgentsAutoPolicy object`

                        The server decides each tool call individually: it judges, from the tool, its input, and the session content so far, whether the call is safe to execute or high-risk, and evaluates it to allow when judged safe and to deny when judged high-risk. A call the server cannot reach a judgement on evaluates to ask, or for some causes to deny, for example when the organization is out of credits or has reached a spend limit.

                  - `BetaManagedAgentsGlobToolConfig object`

                    Configuration for the glob tool.

                    - `type: "glob"`

                    - `enabled: boolean`

                    - `name: "glob"`

                    - `permission_policy: BetaManagedAgentsAlwaysAllowPolicy or BetaManagedAgentsAlwaysAskPolicy or BetaManagedAgentsAutoPolicy`

                      Permission policy for tool execution.

                      - `BetaManagedAgentsAlwaysAllowPolicy object`

                        Tool calls are automatically approved without user confirmation.

                      - `BetaManagedAgentsAlwaysAskPolicy object`

                        Tool calls require user confirmation before execution.

                      - `BetaManagedAgentsAutoPolicy object`

                        The server decides each tool call individually: it judges, from the tool, its input, and the session content so far, whether the call is safe to execute or high-risk, and evaluates it to allow when judged safe and to deny when judged high-risk. A call the server cannot reach a judgement on evaluates to ask, or for some causes to deny, for example when the organization is out of credits or has reached a spend limit.

                  - `BetaManagedAgentsGrepToolConfig object`

                    Configuration for the grep tool.

                    - `type: "grep"`

                    - `enabled: boolean`

                    - `name: "grep"`

                    - `permission_policy: BetaManagedAgentsAlwaysAllowPolicy or BetaManagedAgentsAlwaysAskPolicy or BetaManagedAgentsAutoPolicy`

                      Permission policy for tool execution.

                      - `BetaManagedAgentsAlwaysAllowPolicy object`

                        Tool calls are automatically approved without user confirmation.

                      - `BetaManagedAgentsAlwaysAskPolicy object`

                        Tool calls require user confirmation before execution.

                      - `BetaManagedAgentsAutoPolicy object`

                        The server decides each tool call individually: it judges, from the tool, its input, and the session content so far, whether the call is safe to execute or high-risk, and evaluates it to allow when judged safe and to deny when judged high-risk. A call the server cannot reach a judgement on evaluates to ask, or for some causes to deny, for example when the organization is out of credits or has reached a spend limit.

                  - `BetaManagedAgentsWebFetchToolConfig object`

                    Configuration for the web_fetch tool.

                    - `type: "web_fetch"`

                    - `enabled: boolean`

                    - `name: "web_fetch"`

                    - `permission_policy: BetaManagedAgentsAlwaysAllowPolicy or BetaManagedAgentsAlwaysAskPolicy or BetaManagedAgentsAutoPolicy`

                      Permission policy for tool execution.

                      - `BetaManagedAgentsAlwaysAllowPolicy object`

                        Tool calls are automatically approved without user confirmation.

                      - `BetaManagedAgentsAlwaysAskPolicy object`

                        Tool calls require user confirmation before execution.

                      - `BetaManagedAgentsAutoPolicy object`

                        The server decides each tool call individually: it judges, from the tool, its input, and the session content so far, whether the call is safe to execute or high-risk, and evaluates it to allow when judged safe and to deny when judged high-risk. A call the server cannot reach a judgement on evaluates to ask, or for some causes to deny, for example when the organization is out of credits or has reached a spend limit.

                    - `url_sources: BetaManagedAgentsWebFetchURLSources or null`

                      Which sources contribute URLs the tool may fetch, always in the object form. Null when not set, which allows every source.

                      - `client_tool_results: BetaManagedAgentsWebFetchURLSourceToolFilter or null`

                        Which custom tools' results contribute URLs that may be fetched. Null when not set, which allows every custom tool's results.

                        - `BetaManagedAgentsWebFetchURLSourceAll object`

                          Every URL from this source may be fetched. This is the default.

                          - `type: "all"`

                        - `BetaManagedAgentsWebFetchURLSourceNone object`

                          This source contributes no URLs that may be fetched.

                          - `type: "none"`

                        - `BetaManagedAgentsWebFetchURLSourceOnly object`

                          Only the named tools' results contribute URLs that may be fetched.

                          - `type: "only"`

                          - `tools: array of BetaManagedAgentsWebFetchURLSourceToolReference`

                            The tools whose results contribute. Between 1 and 128 entries, each with a different name. An empty list is rejected; use "none" to allow no tool's results.

                            - `type: "tool_reference"`

                              Must be "tool_reference".

                            - `name: string`

                              Name of the tool. Compared exactly, so upper and lower case letters are different.

                              minLength: 1, maxLength: 128

                        - `BetaManagedAgentsWebFetchURLSourceExcept object`

                          Every tool's results contribute URLs that may be fetched, except the named tools' results.

                          - `type: "except"`

                          - `tools: array of BetaManagedAgentsWebFetchURLSourceToolReference`

                            The tools whose results do not contribute. Between 1 and 128 entries, each with a different name. An empty list is rejected; use "all" to leave out no tool's results.

                            - `type: "tool_reference"`

                              Must be "tool_reference".

                            - `name: string`

                              Name of the tool. Compared exactly, so upper and lower case letters are different.

                              minLength: 1, maxLength: 128

                      - `server_tool_results: BetaManagedAgentsWebFetchURLSourceToolFilter or null`

                        Which of the web_search and web_fetch tools' results contribute URLs that may be fetched. Null when not set, which allows both.

                      - `user_input: BetaManagedAgentsWebFetchURLSourceUserInput or null`

                        Whether URLs in the text of user messages may be fetched. Null when not set, which allows them.

                        - `BetaManagedAgentsWebFetchURLSourceAll object`

                          Every URL from this source may be fetched. This is the default.

                        - `BetaManagedAgentsWebFetchURLSourceNone object`

                          This source contributes no URLs that may be fetched.

                    - `allowed_domains: optional array of string`

                    - `blocked_domains: optional array of string`

                    - `max_content_tokens: optional number or null`

                      format: int32

                  - `BetaManagedAgentsWebSearchToolConfig object`

                    Configuration for the web_search tool.

                    - `type: "web_search"`

                    - `enabled: boolean`

                    - `name: "web_search"`

                    - `permission_policy: BetaManagedAgentsAlwaysAllowPolicy or BetaManagedAgentsAlwaysAskPolicy or BetaManagedAgentsAutoPolicy`

                      Permission policy for tool execution.

                      - `BetaManagedAgentsAlwaysAllowPolicy object`

                        Tool calls are automatically approved without user confirmation.

                      - `BetaManagedAgentsAlwaysAskPolicy object`

                        Tool calls require user confirmation before execution.

                      - `BetaManagedAgentsAutoPolicy object`

                        The server decides each tool call individually: it judges, from the tool, its input, and the session content so far, whether the call is safe to execute or high-risk, and evaluates it to allow when judged safe and to deny when judged high-risk. A call the server cannot reach a judgement on evaluates to ask, or for some causes to deny, for example when the organization is out of credits or has reached a spend limit.

                    - `allowed_domains: optional array of string`

                    - `blocked_domains: optional array of string`

                    - `user_location: optional BetaManagedAgentsUserLocation or null`

                      Approximate user location for search result localization.

                      - `type: "approximate"`

                        Location precision. Only "approximate" is supported.

                      - `city: optional string or null`

                        City name.

                        minLength: 1, maxLength: 255

                      - `country: optional string or null`

                        Two-letter ISO 3166-1 country code, uppercase.

                        pattern: ^[A-Z]{2}$

                      - `region: optional string or null`

                        Region or state name.

                        minLength: 1, maxLength: 255

                      - `timezone: optional string or null`

                        IANA timezone identifier, e.g. "America/Los_Angeles".

                        minLength: 1, maxLength: 255

                - `default_config: BetaManagedAgentsAgentToolsetDefaultConfig`

                  Resolved default configuration for agent tools.

                  - `enabled: boolean`

                  - `permission_policy: BetaManagedAgentsAlwaysAllowPolicy or BetaManagedAgentsAlwaysAskPolicy or BetaManagedAgentsAutoPolicy`

                    Permission policy for tool execution.

                    - `BetaManagedAgentsAlwaysAllowPolicy object`

                      Tool calls are automatically approved without user confirmation.

                    - `BetaManagedAgentsAlwaysAskPolicy object`

                      Tool calls require user confirmation before execution.

                    - `BetaManagedAgentsAutoPolicy object`

                      The server decides each tool call individually: it judges, from the tool, its input, and the session content so far, whether the call is safe to execute or high-risk, and evaluates it to allow when judged safe and to deny when judged high-risk. A call the server cannot reach a judgement on evaluates to ask, or for some causes to deny, for example when the organization is out of credits or has reached a spend limit.

              - `BetaManagedAgentsMCPToolset object`

                - `type: "mcp_toolset"`

                - `configs: array of BetaManagedAgentsMCPToolConfig`

                  - `enabled: boolean`

                  - `name: string`

                  - `permission_policy: BetaManagedAgentsAlwaysAllowPolicy or BetaManagedAgentsAlwaysAskPolicy or BetaManagedAgentsAutoPolicy`

                    Permission policy for tool execution.

                    - `BetaManagedAgentsAlwaysAllowPolicy object`

                      Tool calls are automatically approved without user confirmation.

                    - `BetaManagedAgentsAlwaysAskPolicy object`

                      Tool calls require user confirmation before execution.

                    - `BetaManagedAgentsAutoPolicy object`

                      The server decides each tool call individually: it judges, from the tool, its input, and the session content so far, whether the call is safe to execute or high-risk, and evaluates it to allow when judged safe and to deny when judged high-risk. A call the server cannot reach a judgement on evaluates to ask, or for some causes to deny, for example when the organization is out of credits or has reached a spend limit.

                - `default_config: BetaManagedAgentsMCPToolsetDefaultConfig`

                  Resolved default configuration for all tools from an MCP server.

                  - `enabled: boolean`

                  - `permission_policy: BetaManagedAgentsAlwaysAllowPolicy or BetaManagedAgentsAlwaysAskPolicy or BetaManagedAgentsAutoPolicy`

                    Permission policy for tool execution.

                    - `BetaManagedAgentsAlwaysAllowPolicy object`

                      Tool calls are automatically approved without user confirmation.

                    - `BetaManagedAgentsAlwaysAskPolicy object`

                      Tool calls require user confirmation before execution.

                    - `BetaManagedAgentsAutoPolicy object`

                      The server decides each tool call individually: it judges, from the tool, its input, and the session content so far, whether the call is safe to execute or high-risk, and evaluates it to allow when judged safe and to deny when judged high-risk. A call the server cannot reach a judgement on evaluates to ask, or for some causes to deny, for example when the organization is out of credits or has reached a spend limit.

                - `mcp_server_name: string`

              - `BetaManagedAgentsCustomTool object`

                A custom tool as returned in API responses.

                - `type: "custom"`

                - `description: string`

                - `input_schema: BetaManagedAgentsCustomToolInputSchema`

                  JSON Schema for custom tool input parameters.

                  - `type: "object"`

                  - `properties: optional map[unknown] or null`

                  - `required: optional array of string or null`

                - `name: string`

                - `permission_policy: optional BetaManagedAgentsAlwaysAllowPolicy or BetaManagedAgentsAlwaysAskPolicy or BetaManagedAgentsAutoPolicy`

                  Permission policy for this tool. Can be absent when none was set, which means always_allow.

                  - `BetaManagedAgentsAlwaysAllowPolicy object`

                    Tool calls are automatically approved without user confirmation.

                  - `BetaManagedAgentsAlwaysAskPolicy object`

                    Tool calls require user confirmation before execution.

                  - `BetaManagedAgentsAutoPolicy object`

                    The server decides each tool call individually: it judges, from the tool, its input, and the session content so far, whether the call is safe to execute or high-risk, and evaluates it to allow when judged safe and to deny when judged high-risk. A call the server cannot reach a judgement on evaluates to ask, or for some causes to deny, for example when the organization is out of credits or has reached a spend limit.

              - `BetaManagedAgentsMemoryToolset20261030 object`

                The memory toolset of an agent, with every default filled in.

                - `type: "memory_toolset_20261030"`

                - `configs: array of BetaManagedAgentsMemoryToolConfig`

                  The entries the request sent, in its order. Empty if it sent none.

                  - `type: BetaManagedAgentsMemoryToolName`

                    The same value as `name`.

                    - `"memory_list"`

                    - `"memory_read"`

                    - `"memory_search"`

                    - `"memory_write"`

                    - `"memory_str_replace"`

                    - `"memory_append"`

                    - `"memory_delete"`

                  - `enabled: boolean`

                  - `name: BetaManagedAgentsMemoryToolName`

                    Memory tool identifier. `memory_list`, `memory_read` and `memory_search` read. `memory_write`, `memory_str_replace`, `memory_append` and `memory_delete` write.

                  - `permission_policy: BetaManagedAgentsAlwaysAllowPolicy or BetaManagedAgentsAlwaysAskPolicy or BetaManagedAgentsAutoPolicy`

                    Permission policy for tool execution.

                    - `BetaManagedAgentsAlwaysAllowPolicy object`

                      Tool calls are automatically approved without user confirmation.

                    - `BetaManagedAgentsAlwaysAskPolicy object`

                      Tool calls require user confirmation before execution.

                    - `BetaManagedAgentsAutoPolicy object`

                      The server decides each tool call individually: it judges, from the tool, its input, and the session content so far, whether the call is safe to execute or high-risk, and evaluates it to allow when judged safe and to deny when judged high-risk. A call the server cannot reach a judgement on evaluates to ask, or for some causes to deny, for example when the organization is out of credits or has reached a spend limit.

                - `default_config: BetaManagedAgentsAgentToolsetDefaultConfig`

                  Resolved default configuration for agent tools.

            - `version: number`

              Version of the agent the snapshot was taken from.

              format: int32

    - `name: string`

      Human-readable name of the agent.

    - `skills: array of BetaManagedAgentsSandboxSkill`

      Folders of skills available to the agent, with `{session_id}` filled in.

      - `BetaManagedAgentsSandboxPathSkill object`

        A folder in the session's sandbox that contains skills, as returned in API responses.

      - `BetaManagedAgentsS3MountSkill object`

        An S3 folder that contains skills, as returned in API responses.

    - `system: string or null`

      System prompt. Null if unset.

    - `tools: array of BetaManagedAgentsBedrockAgentTool`

      Tool configurations available to the agent.

      - `BetaManagedAgentsAgentToolset20260401 object`

      - `BetaManagedAgentsMCPToolset object`

      - `BetaManagedAgentsCustomTool object`

        A custom tool as returned in API responses.

      - `BetaManagedAgentsMemoryToolset20261030 object`

        The memory toolset of an agent, with every default filled in.

    - `version: number`

      Version of the agent the session was created from.

      format: int32

  - `archived_at: string or null`

    When the session was archived. Null if not archived.

    format: date-time

  - `budget: BetaManagedAgentsBudgetLimit or null`

    The session's enforced spend ceiling, or null when no budget is set. The field can also be absent: read that as no budget.

    - `type: "limit"`

    - `max_list_cost: BetaMonetaryAmount`

      Maximum list cost the session may accrue. List price is used regardless of any negotiated discount, so the cap fires at or before the actual charge.

      - `amount: string`

        Amount in minor units of the currency, as an integer decimal string with no leading zeros: "2500" is $25.00 and "50" is fifty cents. A string rather than a number so no float rounding is ever applied.

        maxLength: 19, pattern: ^(0|[1-9]\d*)$

      - `currency: BetaCurrency`

        Uppercase ISO-4217 currency code. `USD` is the only currency currently supported; the accepted set is closed and grows only when a new currency is priced.

  - `created_at: string`

    When the session was created.

    format: date-time

  - `created_by: BetaManagedAgentsCallerIdentity or null`

    The caller that created the session. Null when no creator was recorded.

    - `BetaManagedAgentsPersonActor object`

      A person who signed in through an identity provider.

      - `type: "person_actor"`

      - `issuer: string`

        The person's identity provider.

        maxLength: 512

      - `subject: string`

        The person's subject at that identity provider.

        maxLength: 1024

    - `BetaManagedAgentsRoleActor object`

      An IAM role.

      - `type: "role_actor"`

      - `arn: string`

        The IAM role's ARN.

        maxLength: 768

      - `role_id: string`

        The IAM role's unique ID.

        maxLength: 128

    - `BetaManagedAgentsIAMUserActor object`

      An IAM user.

      - `type: "iam_user_actor"`

      - `arn: string`

        The IAM user's ARN at the time of the request. Renaming the user changes its ARN and not its ID.

        maxLength: 768

      - `iam_user_id: string`

        The IAM user's unique ID.

        maxLength: 128

    - `BetaManagedAgentsRootUserActor object`

      The root user of an AWS account.

      - `type: "root_user_actor"`

      - `arn: string`

        The root user's ARN.

        maxLength: 768

  - `environment_id: string`

    ARN of the sandbox where the session's built-in tools run.

  - `metadata: map[string]`

    Arbitrary key-value metadata.

  - `outcome_evaluations: array of BetaManagedAgentsOutcomeEvaluationResource`

    Per-outcome evaluation state. Amazon Bedrock does not support outcomes, so the list is empty unless the session already holds one.

    - `type: "outcome_evaluation"`

    - `completed_at: string or null`

      When the outcome reached a terminal result. Null while `pending`/`running`/`evaluating`.

      format: date-time

    - `description: string`

      What the agent should produce.

    - `explanation: string or null`

      Grader's verdict text from the most recent evaluation. For `satisfied`, explains why criteria are met; for `needs_revision` (intermediate), what's missing; for `failed`, why unrecoverable.

    - `iteration: number`

      0-indexed revision cycle the outcome is currently on.

      format: int32

    - `outcome_id: string`

      Server-generated outc_ ID for this outcome.

    - `result: string`

      Current evaluation state. `pending` before the agent begins work; `running` while producing or revising; `evaluating` while the grader scores; `satisfied`/`max_iterations_reached`/`failed`/`interrupted` are terminal.

  - `resource_arn: string or null`

    ARN of the session itself, not of an IAM role. It never changes. Null for a session that was created without one.

    maxLength: 512

  - `resources: array of BetaManagedAgentsBedrockSessionResource`

    Resources of the session's sandbox. They cannot be changed after the session is created.

    - `BetaManagedAgentsBedrockMemoryStoreResource object`

      A memory store attached to an agent session on Amazon Bedrock. `name` and `description` are copied from the memory store when the session is created.

      - `type: "memory_store"`

      - `id: string`

        Unique identifier of the resource.

        pattern: ^sesrsc_(local_)?01[1-9A-HJ-NP-Za-km-z]{22}$

      - `access: "read_write" or "read_only"`

        Access mode for the store. `read_write` if the request didn't set it.

        - `"read_write"`

        - `"read_only"`

      - `created_at: string`

        When the resource was created.

        format: date-time

      - `description: string`

        Description of the memory store when the session was created. Empty string when the store has none.

      - `instructions: string or null`

        Per-attachment guidance for the agent on how to use this store. Null if unset.

      - `memory_store_id: string`

        ID of the attached memory store (`memstore_...`).

      - `name: string`

        Display name of the memory store when the session was created.

      - `updated_at: string`

        When the resource was last updated.

        format: date-time

    - `BetaManagedAgentsS3MountResource object`

      An S3 folder mounted into the session's sandbox.

      - `type: "s3_mount"`

      - `id: string`

        Unique identifier of the resource.

        pattern: ^sesrsc_(local_)?01[1-9A-HJ-NP-Za-km-z]{22}$

      - `created_at: string`

        When the resource was created.

        format: date-time

      - `description: string or null`

        What the folder holds. Null if unset.

      - `instructions: string or null`

        How the agent should use the folder. Null if unset.

      - `is_output: boolean`

        Whether the agent writes finished work here.

      - `mount_as: "read_write" or "read_only"`

        The mode the folder is mounted in each time the sandbox starts, as set when the session was created. It does not report the folder's current mode.

        - `"read_write"`

        - `"read_only"`

      - `mount_path: string`

        Where the folder is mounted in the sandbox.

      - `region: string`

        AWS Region of the bucket.

      - `s3_uri: string`

        The S3 folder, with `{session_id}` filled in and exactly one trailing `/`.

      - `updated_at: string`

        When the resource was last updated.

        format: date-time

    - `BetaManagedAgentsS3ObjectResource object`

      One S3 object copied into the session's sandbox.

      - `type: "s3_object"`

      - `id: string`

        Unique identifier of the resource.

        pattern: ^sesrsc_(local_)?01[1-9A-HJ-NP-Za-km-z]{22}$

      - `created_at: string`

        When the resource was created.

        format: date-time

      - `description: string or null`

        What the file holds. Null if unset.

      - `instructions: string or null`

        How the agent should use the file. Null if unset.

      - `mount_path: string`

        Full path of the copied file in the sandbox.

      - `region: string`

        AWS Region of the bucket.

      - `s3_uri: string`

        The S3 object, with `{session_id}` filled in.

      - `updated_at: string`

        When the resource was last updated.

        format: date-time

    - `BetaManagedAgentsSandboxPathResource object`

      A folder or file that the session's sandbox already holds.

      - `type: "sandbox_path"`

      - `id: string`

        Unique identifier of the resource.

        pattern: ^sesrsc_(local_)?01[1-9A-HJ-NP-Za-km-z]{22}$

      - `created_at: string`

        When the resource was created.

        format: date-time

      - `description: string or null`

        What the path holds. Null if unset.

      - `instructions: string or null`

        How the agent should use the path. Null if unset.

      - `is_output: boolean`

        Whether the agent writes finished work here.

      - `path: string`

        Absolute path of the folder or file.

      - `updated_at: string`

        When the resource was last updated.

        format: date-time

  - `stats: BetaManagedAgentsSessionStats`

    Timing statistics for the session.

    - `active_seconds: optional number`

      Cumulative time in seconds the session spent in `running` status. Excludes idle time.

      format: double

    - `duration_seconds: optional number`

      Elapsed time since session creation in seconds. For terminated sessions, frozen at the final update.

      format: double

  - `status: "rescheduling" or "running" or "idle" or "terminated"`

    Current status of the session.

    - `"rescheduling"`

      Transient error occurred, retrying automatically.

    - `"running"`

      Agent is actively executing.

    - `"idle"`

      Agent is waiting for input, including user messages or tool confirmations. Sessions start in idle.

    - `"terminated"`

      Session has ended, either due to an error or completion.

  - `title: string or null`

    Human-readable session title. Null until set.

  - `updated_at: string`

    When the session was last updated.

    format: date-time

  - `usage: BetaManagedAgentsSessionUsage`

    Cumulative token usage for the session.

    - `active_seconds: optional number`

      Cumulative time in seconds during which the session had at least one thread in running status. Overlapping activity from concurrent threads is counted once, unlike `stats.active_seconds`, which sums each thread's own active time. This is the duration the session's runtime cost is priced on.

      format: double

    - `cache_creation: optional BetaManagedAgentsCacheCreationUsage`

      Tokens used to create prompt cache entries, broken down by cache TTL.

      - `ephemeral_1h_input_tokens: optional number`

        Tokens used to create 1-hour ephemeral cache entries.

        format: int64

      - `ephemeral_5m_input_tokens: optional number`

        Tokens used to create 5-minute ephemeral cache entries.

        format: int64

    - `cache_read_input_tokens: optional number`

      Total tokens read from prompt cache.

      format: int64

    - `input_tokens: optional number`

      Total input tokens consumed across all turns.

      format: int64

    - `list_cost: optional BetaMonetaryAmount or null`

      Cumulative list cost of the session across all turns, priced at public list rates. Absent until cost tracking is available for the session.

    - `output_tokens: optional number`

      Total output tokens generated across all turns.

      format: int64

    - `server_tool_use: optional BetaManagedAgentsServerToolUsage or null`

      Cumulative server-executed tool usage across all turns. Absent until server-tool tracking is available for the session.

      - `web_fetch_requests: optional number`

        Number of server-executed web fetch requests.

        format: int32

      - `web_search_requests: optional number`

        Number of server-executed web search requests.

        format: int32

  - `working_directory: string`

    Absolute path in the sandbox where the session's built-in tools start.

  - `execution_identity: optional BetaManagedAgentsBedrockExecutionIdentity or null`

    The IAM role that the session runs as, as an object: `{"type": "aws_role", "role_arn": "<role ARN>"}`. The role is set when the session is created and does not change. It is not the execution role of the sandbox that `environment_id` names. This field is null only for a session that was stored with no role, which no request can create.

    - `BetaManagedAgentsAWSRoleExecutionIdentity object`

      An AWS IAM role principal as returned in API responses.

      - `type: "aws_role"`

      - `role_arn: string`

        The IAM role's ARN.

## Example

```bash
curl https://bedrock.$AWS_REGION.amazonaws.com/anthropic/v1/sessions/$SESSION_ID \
    -H 'Content-Type: application/json' \
    -H 'anthropic-version: 2026-10-21' \
    -H 'anthropic-beta: managed-agents-2026-04-01' \
    --aws-sigv4 "aws:amz:$AWS_REGION:bedrock" \
    --user "$AWS_ACCESS_KEY_ID:$AWS_SECRET_ACCESS_KEY" \
    -H "x-amz-security-token: $AWS_SESSION_TOKEN" \
    -d '{
          "title": "Claim 2291"
        }'
```

### Response (200)

```json
{
  "id": "sesn_011CZkZAtmR3yMPDzynEDxu7",
  "agent": {
    "id": "agent_011CZkYpogX7uDKUyvBTophP",
    "description": "A general-purpose starter agent.",
    "mcp_servers": [],
    "model": {
      "id": "us.anthropic.claude-sonnet-5-5",
      "effort": {
        "type": "low"
      },
      "inference_geo": "inference_geo",
      "speed": "standard"
    },
    "multiagent": null,
    "name": "My First Agent",
    "skills": [
      {
        "path": "/opt/company-skills",
        "type": "sandbox_path"
      }
    ],
    "system": "You are a general-purpose agent that can research, write code, run commands, and use connected tools to complete the user's task end to end.",
    "tools": [
      {
        "configs": [],
        "default_config": {
          "enabled": true,
          "permission_policy": {
            "type": "always_ask"
          }
        },
        "type": "agent_toolset_20260401"
      }
    ],
    "type": "agent",
    "version": 1
  },
  "archived_at": null,
  "budget": null,
  "created_at": "2026-03-15T10:00:00Z",
  "created_by": {
    "arn": "arn:aws:iam::111122223333:role/ExampleRole",
    "role_id": "AROAEXAMPLEID",
    "type": "role_actor"
  },
  "environment_id": "arn:aws:bedrock-agentcore:us-east-1:111122223333:runtime/example-sandbox-a1b2c3d4e5",
  "metadata": {
    "foo": "bar"
  },
  "outcome_evaluations": [],
  "resource_arn": null,
  "resources": [
    {
      "id": "sesrsc_011CZkZB2nPq8yVxKdE4wQ1b",
      "created_at": "2026-03-15T10:00:00Z",
      "description": "The finished claim report",
      "instructions": null,
      "is_output": true,
      "mount_as": "read_write",
      "mount_path": "/mnt/outputs",
      "region": "us-east-1",
      "s3_uri": "s3://acme-agents/outputs/sesn_011CZkZAtmR3yMPDzynEDxu7/",
      "type": "s3_mount",
      "updated_at": "2026-03-15T10:00:00Z"
    }
  ],
  "stats": {
    "active_seconds": 0,
    "duration_seconds": 0
  },
  "status": "idle",
  "title": "Claim 2291",
  "type": "session",
  "updated_at": "2026-03-15T10:00:00Z",
  "usage": {
    "active_seconds": 0,
    "cache_creation": {
      "ephemeral_1h_input_tokens": 0,
      "ephemeral_5m_input_tokens": 0
    },
    "cache_read_input_tokens": 0,
    "input_tokens": 0,
    "list_cost": {
      "amount": "2500",
      "currency": "USD"
    },
    "output_tokens": 0,
    "server_tool_use": {
      "web_fetch_requests": 0,
      "web_search_requests": 3
    }
  },
  "working_directory": "/mnt/workspace",
  "execution_identity": {
    "role_arn": "arn:aws:iam::111122223333:role/ExampleRole",
    "type": "aws_role"
  }
}
```