---
title: Update Session
url: https://platform.claude.com/docs/en/api/beta/sessions/update
---

# Update Session

See the [Amazon Bedrock version](/docs/en/api/http/beta/bedrock/sessions/update.md) of this page.

**POST** `/v1/sessions/{session_id}`

Update Session

## Path parameters

- `session_id: string`

## Headers

- `"anthropic-version": optional string`

  The version of the Claude API you want to use.

  Read more about versioning and our version history [here](https://platform.claude.com/docs/en/api/versioning?sdk=http).

- `"anthropic-beta": optional array of AnthropicBeta`

  This endpoint is in beta: requests must send `managed-agents-2026-04-01` in this header.

  - `string`

  - `"computer-use-2024-10-22"`

  - `"computer-use-2025-01-24"`

  - `"output-128k-2025-02-19"`

  - `"mcp-client-2025-04-04"`

  - `"mcp-client-2025-11-20"`

  - `"dev-full-thinking-2025-05-14"`

  - `"interleaved-thinking-2025-05-14"`

  - `"code-execution-2025-05-22"`

  - `"context-1m-2025-08-07"`

  - `"context-management-2025-06-27"`

  - `"model-context-window-exceeded-2025-08-26"`

  - `"fast-mode-2026-02-01"`

  - `"output-300k-2026-03-24"`

  - `"user-profiles-2026-03-24"`

  - `"user-profiles-2026-08-18"`

  - `"user-profiles-2026-09-04"`

  - `"advisor-tool-2026-03-01"`

  - `"managed-agents-2026-04-01"`

  - `"dreaming-2026-04-21"`

  - `"thinking-token-count-2026-05-13"`

  - `"server-side-fallback-2026-06-01"`

  - `"server-side-fallback-2026-07-01"`

  - `"fallback-credit-2026-06-01"`

  - `"fallback-credit-2026-07-01"`

  - `"agent-memory-2026-07-22"`

  - `"mid-conversation-tool-changes-2026-07-01"`

  - `"compact-2026-01-12"`

  - `"computer-use-2025-11-24"`

  - `"mcp-tunnels-2026-06-22"`

  - `"structured-outputs-2025-11-13"`

  - `"task-budgets-2026-03-13"`

  - `"thinking-display-updates-2026-08-18"`

  - `"mid-conversation-output-config-2026-07-01"`

  - `"thinking-binding-controls-2026-08-01"`

  - `"mid-conversation-system-clear-at-2026-08-21"`

  - `"compact-2026-09-04"`

  - `"inline-tools-2026-09-15"`

  - `"mcp-client-2026-09-15"`

  - `"ce-plugins-2026-09-01"`

  - `"spend-limit-reads-2026-09-26"`

  - `"telemetry-destinations-2026-08-11"`

  - `"webhooks-2026-10-07"`

  - `"admin-user-sign-out-2026-10-08"`

  - `"message-threads-2026-08-12"`

  - `"analytics-usage-cost-2026-08-24"`

  - `"experimental-claude-tag-2026-10-21"`

  - `"admin-ip-allowlist-2026-10-22"`

  - `"ce-claude-code-managed-settings-2026-10-06"`

  - `"ce-connectors-2026-09-16"`

  - `"ce-project-tags-2026-10-09"`

  - `"efs-2026-10-01"`

  - `"google-managed-data-controls-2026-09-01"`

  - `"mcp-client-2026-11-21"`

  - `"platform-efs-attestation-2026-11-05"`

  - `"resumption-2026-10-08"`

  - `"thinking-display-titles-2026-12-01"`

  - `"user-profiles-billing-2026-10-01"`

- `"anthropic-workspace-id": optional string`

  Optional header to select the Workspace for this request. The value is a Workspace ID (for example, `wrkspc_011CZkZaBF1tNoB5wlCeusgy`).

  Only needed for credentials that can act on more than one Workspace. A credential that belongs to a specific Workspace may omit it; if sent, it must match that Workspace.

## Body parameters

- `agent: optional BetaManagedAgentsSessionAgentUpdate`

  Agent configuration update. Only `tools` and `mcp_servers` are updatable mid-session. Only valid for sessions created from an agent or deployment reference. The session must not be running.

  - `mcp_servers: optional array of BetaManagedAgentsURLMCPServerParams`

    Replacement MCP server list. Full replacement: the provided array becomes the new value. Send an empty array to clear; omit to preserve.

    - `type: "url"`

    - `name: string`

      Unique name for this server, referenced by mcp_toolset configurations. 1-255 characters.

      minLength: 1, maxLength: 255

    - `url: string`

      Endpoint URL for the MCP server.

      maxLength: 2048

  - `tools: optional array of BetaManagedAgentsAgentToolset20260401Params or BetaManagedAgentsMCPToolsetParams or BetaManagedAgentsCustomToolParams`

    Replacement tool list. Full replacement: the provided array becomes the new value. Send an empty array to clear; omit to preserve.

    - `BetaManagedAgentsAgentToolset20260401Params object`

      Configuration for built-in agent tools. Use this to enable or disable groups of tools available to the agent.

      - `type: "agent_toolset_20260401"`

      - `configs: optional array of BetaManagedAgentsAgentToolConfigParams`

        Per-tool configuration overrides.

        - `BetaManagedAgentsBashToolConfigParams object`

          Configuration override for the bash tool.

          - `type: optional "bash"`

          - `name: "bash"`

            Must be "bash".

          - `enabled: optional boolean or null`

            Whether this tool is enabled and available to Claude. Overrides the default_config setting.

          - `permission_policy: optional BetaManagedAgentsAlwaysAllowPolicy or BetaManagedAgentsAlwaysAskPolicy or BetaManagedAgentsAutoPolicy or null`

            Permission policy for this tool. Controls whether tool calls are auto-approved or require confirmation.

            - `BetaManagedAgentsAlwaysAllowPolicy object`

              Tool calls are automatically approved without user confirmation.

              - `type: "always_allow"`

            - `BetaManagedAgentsAlwaysAskPolicy object`

              Tool calls require user confirmation before execution.

              - `type: "always_ask"`

            - `BetaManagedAgentsAutoPolicy object`

              The server decides each tool call individually: it judges, from the tool, its input, and the session content so far, whether the call is safe to execute or high-risk, and evaluates it to allow when judged safe and to deny when judged high-risk. A call the server cannot reach a judgement on evaluates to ask, or for some causes to deny, for example when the organization is out of credits or has reached a spend limit.

              - `type: "auto"`

        - `BetaManagedAgentsEditToolConfigParams object`

          Configuration override for the edit tool.

          - `type: optional "edit"`

          - `name: "edit"`

            Must be "edit".

          - `enabled: optional boolean or null`

            Whether this tool is enabled and available to Claude. Overrides the default_config setting.

          - `permission_policy: optional BetaManagedAgentsAlwaysAllowPolicy or BetaManagedAgentsAlwaysAskPolicy or BetaManagedAgentsAutoPolicy or null`

            Permission policy for this tool. Controls whether tool calls are auto-approved or require confirmation.

            - `BetaManagedAgentsAlwaysAllowPolicy object`

              Tool calls are automatically approved without user confirmation.

            - `BetaManagedAgentsAlwaysAskPolicy object`

              Tool calls require user confirmation before execution.

            - `BetaManagedAgentsAutoPolicy object`

              The server decides each tool call individually: it judges, from the tool, its input, and the session content so far, whether the call is safe to execute or high-risk, and evaluates it to allow when judged safe and to deny when judged high-risk. A call the server cannot reach a judgement on evaluates to ask, or for some causes to deny, for example when the organization is out of credits or has reached a spend limit.

        - `BetaManagedAgentsReadToolConfigParams object`

          Configuration override for the read tool.

          - `type: optional "read"`

          - `name: "read"`

            Must be "read".

          - `enabled: optional boolean or null`

            Whether this tool is enabled and available to Claude. Overrides the default_config setting.

          - `permission_policy: optional BetaManagedAgentsAlwaysAllowPolicy or BetaManagedAgentsAlwaysAskPolicy or BetaManagedAgentsAutoPolicy or null`

            Permission policy for this tool. Controls whether tool calls are auto-approved or require confirmation.

            - `BetaManagedAgentsAlwaysAllowPolicy object`

              Tool calls are automatically approved without user confirmation.

            - `BetaManagedAgentsAlwaysAskPolicy object`

              Tool calls require user confirmation before execution.

            - `BetaManagedAgentsAutoPolicy object`

              The server decides each tool call individually: it judges, from the tool, its input, and the session content so far, whether the call is safe to execute or high-risk, and evaluates it to allow when judged safe and to deny when judged high-risk. A call the server cannot reach a judgement on evaluates to ask, or for some causes to deny, for example when the organization is out of credits or has reached a spend limit.

        - `BetaManagedAgentsWriteToolConfigParams object`

          Configuration override for the write tool.

          - `type: optional "write"`

          - `name: "write"`

            Must be "write".

          - `enabled: optional boolean or null`

            Whether this tool is enabled and available to Claude. Overrides the default_config setting.

          - `permission_policy: optional BetaManagedAgentsAlwaysAllowPolicy or BetaManagedAgentsAlwaysAskPolicy or BetaManagedAgentsAutoPolicy or null`

            Permission policy for this tool. Controls whether tool calls are auto-approved or require confirmation.

            - `BetaManagedAgentsAlwaysAllowPolicy object`

              Tool calls are automatically approved without user confirmation.

            - `BetaManagedAgentsAlwaysAskPolicy object`

              Tool calls require user confirmation before execution.

            - `BetaManagedAgentsAutoPolicy object`

              The server decides each tool call individually: it judges, from the tool, its input, and the session content so far, whether the call is safe to execute or high-risk, and evaluates it to allow when judged safe and to deny when judged high-risk. A call the server cannot reach a judgement on evaluates to ask, or for some causes to deny, for example when the organization is out of credits or has reached a spend limit.

        - `BetaManagedAgentsGlobToolConfigParams object`

          Configuration override for the glob tool.

          - `type: optional "glob"`

          - `name: "glob"`

            Must be "glob".

          - `enabled: optional boolean or null`

            Whether this tool is enabled and available to Claude. Overrides the default_config setting.

          - `permission_policy: optional BetaManagedAgentsAlwaysAllowPolicy or BetaManagedAgentsAlwaysAskPolicy or BetaManagedAgentsAutoPolicy or null`

            Permission policy for this tool. Controls whether tool calls are auto-approved or require confirmation.

            - `BetaManagedAgentsAlwaysAllowPolicy object`

              Tool calls are automatically approved without user confirmation.

            - `BetaManagedAgentsAlwaysAskPolicy object`

              Tool calls require user confirmation before execution.

            - `BetaManagedAgentsAutoPolicy object`

              The server decides each tool call individually: it judges, from the tool, its input, and the session content so far, whether the call is safe to execute or high-risk, and evaluates it to allow when judged safe and to deny when judged high-risk. A call the server cannot reach a judgement on evaluates to ask, or for some causes to deny, for example when the organization is out of credits or has reached a spend limit.

        - `BetaManagedAgentsGrepToolConfigParams object`

          Configuration override for the grep tool.

          - `type: optional "grep"`

          - `name: "grep"`

            Must be "grep".

          - `enabled: optional boolean or null`

            Whether this tool is enabled and available to Claude. Overrides the default_config setting.

          - `permission_policy: optional BetaManagedAgentsAlwaysAllowPolicy or BetaManagedAgentsAlwaysAskPolicy or BetaManagedAgentsAutoPolicy or null`

            Permission policy for this tool. Controls whether tool calls are auto-approved or require confirmation.

            - `BetaManagedAgentsAlwaysAllowPolicy object`

              Tool calls are automatically approved without user confirmation.

            - `BetaManagedAgentsAlwaysAskPolicy object`

              Tool calls require user confirmation before execution.

            - `BetaManagedAgentsAutoPolicy object`

              The server decides each tool call individually: it judges, from the tool, its input, and the session content so far, whether the call is safe to execute or high-risk, and evaluates it to allow when judged safe and to deny when judged high-risk. A call the server cannot reach a judgement on evaluates to ask, or for some causes to deny, for example when the organization is out of credits or has reached a spend limit.

        - `BetaManagedAgentsWebFetchToolConfigParams object`

          Configuration override for the web_fetch tool.

          - `type: optional "web_fetch"`

          - `name: "web_fetch"`

            Must be "web_fetch".

          - `allowed_domains: optional array of string`

            Only fetch URLs whose host is one of these domains or a subdomain of one. Each entry is a plain hostname like "docs.example.com" (no scheme, port, or path). At most 64 entries; an empty list is rejected (omit the field instead). Cannot be combined with blocked_domains.

          - `blocked_domains: optional array of string`

            Never fetch URLs whose host is one of these domains or a subdomain of one. Each entry is a plain hostname like "ads.example.com" (no scheme, port, or path). At most 64 entries; an empty list is rejected (omit the field instead). Cannot be combined with allowed_domains.

          - `enabled: optional boolean or null`

            Whether this tool is enabled and available to Claude. Overrides the default_config setting.

          - `max_content_tokens: optional number or null`

            Maximum number of tokens of fetched text content to include in context per call. Does not apply to binary content such as PDFs.

            format: int32

          - `permission_policy: optional BetaManagedAgentsAlwaysAllowPolicy or BetaManagedAgentsAlwaysAskPolicy or BetaManagedAgentsAutoPolicy or null`

            Permission policy for this tool. Controls whether tool calls are auto-approved or require confirmation.

            - `BetaManagedAgentsAlwaysAllowPolicy object`

              Tool calls are automatically approved without user confirmation.

            - `BetaManagedAgentsAlwaysAskPolicy object`

              Tool calls require user confirmation before execution.

            - `BetaManagedAgentsAutoPolicy object`

              The server decides each tool call individually: it judges, from the tool, its input, and the session content so far, whether the call is safe to execute or high-risk, and evaluates it to allow when judged safe and to deny when judged high-risk. A call the server cannot reach a judgement on evaluates to ask, or for some causes to deny, for example when the organization is out of credits or has reached a spend limit.

          - `url_sources: optional BetaManagedAgentsWebFetchURLSourcesParams or null`

            Which sources contribute URLs the tool may fetch. Omit to allow every source.

            - `client_tool_results: optional BetaManagedAgentsWebFetchURLSourceToolFilterParams or null`

              Which custom tools' results contribute URLs that may be fetched: "all" (the default), "none", or an only or except list. Each name in a list must be a custom tool in the same tools array.

              - `BetaManagedAgentsWebFetchURLSourceShorthand = "all" or "none"`

                String form of a url_sources value that has no field other than its type: "all" means {"type": "all"} and "none" means {"type": "none"}.

                - `"all"`

                - `"none"`

              - `BetaManagedAgentsWebFetchURLSourceToolFilter = BetaManagedAgentsWebFetchURLSourceAll or BetaManagedAgentsWebFetchURLSourceNone or BetaManagedAgentsWebFetchURLSourceOnly or BetaManagedAgentsWebFetchURLSourceExcept`

                Which tools' results contribute URLs that may be fetched.

                - `BetaManagedAgentsWebFetchURLSourceAll object`

                  Every URL from this source may be fetched. This is the default.

                  - `type: "all"`

                - `BetaManagedAgentsWebFetchURLSourceNone object`

                  This source contributes no URLs that may be fetched.

                  - `type: "none"`

                - `BetaManagedAgentsWebFetchURLSourceOnly object`

                  Only the named tools' results contribute URLs that may be fetched.

                  - `type: "only"`

                  - `tools: array of BetaManagedAgentsWebFetchURLSourceToolReference`

                    The tools whose results contribute. Between 1 and 128 entries, each with a different name. An empty list is rejected; use "none" to allow no tool's results.

                    - `type: "tool_reference"`

                      Must be "tool_reference".

                    - `name: string`

                      Name of the tool. Compared exactly, so upper and lower case letters are different.

                      minLength: 1, maxLength: 128

                - `BetaManagedAgentsWebFetchURLSourceExcept object`

                  Every tool's results contribute URLs that may be fetched, except the named tools' results.

                  - `type: "except"`

                  - `tools: array of BetaManagedAgentsWebFetchURLSourceToolReference`

                    The tools whose results do not contribute. Between 1 and 128 entries, each with a different name. An empty list is rejected; use "all" to leave out no tool's results.

                    - `type: "tool_reference"`

                      Must be "tool_reference".

                    - `name: string`

                      Name of the tool. Compared exactly, so upper and lower case letters are different.

                      minLength: 1, maxLength: 128

            - `server_tool_results: optional BetaManagedAgentsWebFetchURLSourceToolFilterParams or null`

              Which of the web_search and web_fetch tools' results contribute URLs that may be fetched: "all" (the default), "none", or an only or except list. Each name in a list must be "web_search" or "web_fetch".

            - `user_input: optional BetaManagedAgentsWebFetchURLSourceUserInputParams or null`

              Whether URLs in the text of user messages may be fetched: "all" (the default) or "none".

              - `BetaManagedAgentsWebFetchURLSourceShorthand = "all" or "none"`

                String form of a url_sources value that has no field other than its type: "all" means {"type": "all"} and "none" means {"type": "none"}.

              - `BetaManagedAgentsWebFetchURLSourceUserInput = BetaManagedAgentsWebFetchURLSourceAll or BetaManagedAgentsWebFetchURLSourceNone`

                Whether URLs in the text of user messages may be fetched.

                - `BetaManagedAgentsWebFetchURLSourceAll object`

                  Every URL from this source may be fetched. This is the default.

                - `BetaManagedAgentsWebFetchURLSourceNone object`

                  This source contributes no URLs that may be fetched.

        - `BetaManagedAgentsWebSearchToolConfigParams object`

          Configuration override for the web_search tool.

          - `type: optional "web_search"`

          - `name: "web_search"`

            Must be "web_search".

          - `allowed_domains: optional array of string`

            Only return search results whose host is one of these domains or a subdomain of one. Each entry is a plain hostname like "docs.example.com" (no scheme or port; an optional path suffix is accepted). At most 64 entries; an empty list is rejected (omit the field instead). Cannot be combined with blocked_domains.

          - `blocked_domains: optional array of string`

            Never return search results whose host is one of these domains or a subdomain of one. Each entry is a plain hostname like "ads.example.com" (no scheme or port; an optional path suffix is accepted). At most 64 entries; an empty list is rejected (omit the field instead). Cannot be combined with allowed_domains.

          - `enabled: optional boolean or null`

            Whether this tool is enabled and available to Claude. Overrides the default_config setting.

          - `permission_policy: optional BetaManagedAgentsAlwaysAllowPolicy or BetaManagedAgentsAlwaysAskPolicy or BetaManagedAgentsAutoPolicy or null`

            Permission policy for this tool. Controls whether tool calls are auto-approved or require confirmation.

            - `BetaManagedAgentsAlwaysAllowPolicy object`

              Tool calls are automatically approved without user confirmation.

            - `BetaManagedAgentsAlwaysAskPolicy object`

              Tool calls require user confirmation before execution.

            - `BetaManagedAgentsAutoPolicy object`

              The server decides each tool call individually: it judges, from the tool, its input, and the session content so far, whether the call is safe to execute or high-risk, and evaluates it to allow when judged safe and to deny when judged high-risk. A call the server cannot reach a judgement on evaluates to ask, or for some causes to deny, for example when the organization is out of credits or has reached a spend limit.

          - `user_location: optional BetaManagedAgentsUserLocation or null`

            Approximate user location for search result localization.

            - `type: "approximate"`

              Location precision. Only "approximate" is supported.

            - `city: optional string or null`

              City name.

              minLength: 1, maxLength: 255

            - `country: optional string or null`

              Two-letter ISO 3166-1 country code, uppercase.

              pattern: ^[A-Z]{2}$

            - `region: optional string or null`

              Region or state name.

              minLength: 1, maxLength: 255

            - `timezone: optional string or null`

              IANA timezone identifier, e.g. "America/Los_Angeles".

              minLength: 1, maxLength: 255

      - `default_config: optional BetaManagedAgentsAgentToolsetDefaultConfigParams or null`

        Default configuration applied to all tools in this set.

        - `enabled: optional boolean or null`

          Whether tools are enabled and available to Claude by default. Defaults to true if not specified.

        - `permission_policy: optional BetaManagedAgentsAlwaysAllowPolicy or BetaManagedAgentsAlwaysAskPolicy or BetaManagedAgentsAutoPolicy or null`

          Default permission policy for tools. Controls whether tool calls are auto-approved or require confirmation.

          - `BetaManagedAgentsAlwaysAllowPolicy object`

            Tool calls are automatically approved without user confirmation.

          - `BetaManagedAgentsAlwaysAskPolicy object`

            Tool calls require user confirmation before execution.

          - `BetaManagedAgentsAutoPolicy object`

            The server decides each tool call individually: it judges, from the tool, its input, and the session content so far, whether the call is safe to execute or high-risk, and evaluates it to allow when judged safe and to deny when judged high-risk. A call the server cannot reach a judgement on evaluates to ask, or for some causes to deny, for example when the organization is out of credits or has reached a spend limit.

    - `BetaManagedAgentsMCPToolsetParams object`

      Configuration for tools from an MCP server defined in `mcp_servers`.

      - `type: "mcp_toolset"`

      - `mcp_server_name: string`

        Name of the MCP server. Must match a server name from the mcp_servers array. 1-255 characters.

        minLength: 1, maxLength: 255

      - `configs: optional array of BetaManagedAgentsMCPToolConfigParams`

        Per-tool configuration overrides.

        - `name: string`

          Name of the MCP tool to configure. 1-128 characters.

          minLength: 1, maxLength: 128

        - `enabled: optional boolean or null`

          Whether this tool is enabled. Overrides the `default_config` setting.

        - `permission_policy: optional BetaManagedAgentsAlwaysAllowPolicy or BetaManagedAgentsAlwaysAskPolicy or BetaManagedAgentsAutoPolicy or null`

          Permission policy for this tool. Overrides the `default_config` setting.

          - `BetaManagedAgentsAlwaysAllowPolicy object`

            Tool calls are automatically approved without user confirmation.

          - `BetaManagedAgentsAlwaysAskPolicy object`

            Tool calls require user confirmation before execution.

          - `BetaManagedAgentsAutoPolicy object`

            The server decides each tool call individually: it judges, from the tool, its input, and the session content so far, whether the call is safe to execute or high-risk, and evaluates it to allow when judged safe and to deny when judged high-risk. A call the server cannot reach a judgement on evaluates to ask, or for some causes to deny, for example when the organization is out of credits or has reached a spend limit.

      - `default_config: optional BetaManagedAgentsMCPToolsetDefaultConfigParams or null`

        Default configuration for all tools from this server.

        - `enabled: optional boolean or null`

          Whether tools are enabled by default. Defaults to true if not specified.

        - `permission_policy: optional BetaManagedAgentsAlwaysAllowPolicy or BetaManagedAgentsAlwaysAskPolicy or BetaManagedAgentsAutoPolicy or null`

          Default permission policy for tools from this server.

          - `BetaManagedAgentsAlwaysAllowPolicy object`

            Tool calls are automatically approved without user confirmation.

          - `BetaManagedAgentsAlwaysAskPolicy object`

            Tool calls require user confirmation before execution.

          - `BetaManagedAgentsAutoPolicy object`

            The server decides each tool call individually: it judges, from the tool, its input, and the session content so far, whether the call is safe to execute or high-risk, and evaluates it to allow when judged safe and to deny when judged high-risk. A call the server cannot reach a judgement on evaluates to ask, or for some causes to deny, for example when the organization is out of credits or has reached a spend limit.

    - `BetaManagedAgentsCustomToolParams object`

      A custom tool that the API client runs rather than the agent. Calls reach the client as `agent.custom_tool_use` events, and each event says what the client does next. The tool's `permission_policy` sets how the server decides each call: it allows the call (`always_allow`), asks for a `user.tool_confirmation` first (`always_ask`), or judges each call and can allow it, ask or refuse it (`auto`).

      - `type: "custom"`

      - `description: string`

        Description of what the tool does, shown to the agent to help it decide when to use the tool.

        minLength: 1

      - `input_schema: BetaManagedAgentsCustomToolInputSchema`

        JSON Schema defining the expected input parameters for the tool.

        - `type: "object"`

        - `properties: optional map[unknown] or null`

        - `required: optional array of string or null`

      - `name: string`

        Unique name for the tool. 1-128 characters; letters, digits, underscores, and hyphens.

        minLength: 1, maxLength: 128, pattern: ^[a-zA-Z0-9_-]{1,128}$

      - `permission_policy: optional BetaManagedAgentsAlwaysAllowPolicy or BetaManagedAgentsAlwaysAskPolicy or BetaManagedAgentsAutoPolicy or null`

        Permission policy for this tool, evaluated by the server for each call. The decision is in `evaluated_permission` on the call's `agent.custom_tool_use` event. On allow the client runs the tool and sends `user.custom_tool_result`. On ask the client first answers with `user.tool_confirmation` naming the event id and, if it allowed the call, runs the tool and sends `user.custom_tool_result` for the same id. On deny the client does not run the tool: the server closes the call with an error result itself, any result the client sends for that id has no effect, and the agent continues. Defaults to always_allow.

        - `BetaManagedAgentsAlwaysAllowPolicy object`

          Tool calls are automatically approved without user confirmation.

        - `BetaManagedAgentsAlwaysAskPolicy object`

          Tool calls require user confirmation before execution.

        - `BetaManagedAgentsAutoPolicy object`

          The server decides each tool call individually: it judges, from the tool, its input, and the session content so far, whether the call is safe to execute or high-risk, and evaluates it to allow when judged safe and to deny when judged high-risk. A call the server cannot reach a judgement on evaluates to ask, or for some causes to deny, for example when the organization is out of credits or has reached a spend limit.

- `budget: optional BetaManagedAgentsBudgetLimit or null`

  Enforced spend ceiling for the session. Set an object to replace the budget of a session that was created with one, or `null` to remove it; omit to preserve. A budget cannot be added to a session created without one (rejected with reason `budget_create_only`), and a removed budget cannot be re-added. Allowed in any non-terminated status. Lowering `max_list_cost` to at or below the session's consumed list cost is rejected with reason `budget_not_raised`, and every model the session can run must have a public list price or the request is rejected with reason `model_not_budgetable`.

  - `type: "limit"`

  - `max_list_cost: BetaMonetaryAmount`

    Maximum list cost the session may accrue. List price is used regardless of any negotiated discount, so the cap fires at or before the actual charge.

    - `amount: string`

      Amount in minor units of the currency, as an integer decimal string with no leading zeros: "2500" is $25.00 and "50" is fifty cents. A string rather than a number so no float rounding is ever applied.

      maxLength: 19, pattern: ^(0|[1-9]\d*)$

    - `currency: BetaCurrency`

      Uppercase ISO-4217 currency code. `USD` is the only currency currently supported; the accepted set is closed and grows only when a new currency is priced.

- `metadata: optional map[string] or null`

  Metadata patch. Set a key to a string to upsert it, or to null to delete it. Omit the field to preserve.

- `title: optional string or null`

  Human-readable session title.

  minLength: 1, maxLength: 500

- `vault_ids: optional array of string`

  Vault IDs (`vlt_*`) to attach to the session. Not yet supported; requests setting this field are rejected. Reserved for future use.

## Returns

- `BetaManagedAgentsSession object`

  A Managed Agents `session`.

  - `type: "session"`

  - `id: string`

  - `agent: BetaManagedAgentsSessionAgent`

    Resolved `agent` definition for a `session`. Snapshot of the `agent` at `session` creation time.

    - `type: "agent"`

    - `id: string`

    - `description: string or null`

    - `execution_identity: BetaManagedAgentsExecutionIdentity`

      Execution principal snapshotted from the agent at session creation. Always present; `{"type": "service_account"}` when runs carry no customer-named principal.

      - `BetaManagedAgentsAWSRoleExecutionIdentity object`

        An AWS IAM role principal as returned in API responses.

        - `type: "aws_role"`

        - `role_arn: string`

          The IAM role's ARN.

      - `BetaManagedAgentsServiceAccountExecutionIdentity object`

        The Anthropic-managed service account as returned in API responses.

        - `type: "service_account"`

    - `mcp_servers: array of BetaManagedAgentsMCPServerURLDefinition`

      - `type: "url"`

      - `name: string`

      - `url: string`

    - `model: BetaManagedAgentsModelConfig`

      Model identifier and configuration.

      - `id: BetaManagedAgentsModel`

        The model that will power your agent.

        See [models](https://docs.anthropic.com/en/docs/models-overview) for additional details and options.

        - `"claude-opus-5-6"`

          Powerful intelligence for coding, knowledge work, and long-running agents

        - `"claude-sonnet-5-6"`

          Efficient model for coding and agents

        - `"claude-fable-5-2"`

          Built for the most ambitious work in coding, enterprise workflows, and the sciences

        - `"claude-haiku-5-5"`

          Fastest model for high-volume, real-time tasks

        - `"claude-sonnet-5-5"`

          Efficient model for coding and agents

        - `"claude-opus-5-5"`

          Powerful intelligence for coding, knowledge work, and long-running agents

        - `"claude-fable-5-1"`

          Frontier intelligence for ambitious tasks across coding, scientific discovery, and enterprise workflows

        - `"claude-sonnet-5"`

          Efficient model for coding and agents

        - `"claude-fable-5"`

          Next generation of intelligence for the hardest knowledge work and coding problems

        - `"claude-opus-5"`

          Powerful intelligence for long-running agents and coding

        - `"claude-opus-4-8"`

          Powerful intelligence for long-running agents and coding

        - `"claude-opus-4-7"`

          Powerful intelligence for long-running agents and coding

        - `"claude-opus-4-6"`

          Powerful intelligence for long-running agents and coding

        - `"claude-sonnet-4-6"`

          Best combination of speed and intelligence

        - `"claude-haiku-4-5"`

        - `"claude-haiku-4-5-20251001"`

        - `"claude-opus-4-5"`

          **Deprecated**: Will reach end-of-life on January 22, 2027. Please migrate to claude-opus-5-5. Visit https://docs.anthropic.com/en/docs/resources/model-deprecations for more information.

          Powerful intelligence for long-running agents and coding

        - `"claude-opus-4-5-20251101"`

          **Deprecated**: Will reach end-of-life on January 22, 2027. Please migrate to claude-opus-5-5. Visit https://docs.anthropic.com/en/docs/resources/model-deprecations for more information.

          Powerful intelligence for long-running agents and coding

        - `string`

      - `effort: optional BetaManagedAgentsEffortLow or BetaManagedAgentsEffortMedium or BetaManagedAgentsEffortHigh or 2 more`

        How hard Claude works on each inference call. One of `low`, `medium`, `high`, `xhigh`, `max`. Always present; resolved to the per-model default at save time when not supplied.

        - `BetaManagedAgentsEffortLow object`

          Low effort. Favors latency over reasoning depth.

          - `type: "low"`

        - `BetaManagedAgentsEffortMedium object`

          Medium effort. Balances latency and reasoning depth.

          - `type: "medium"`

        - `BetaManagedAgentsEffortHigh object`

          High effort. Favors reasoning depth.

          - `type: "high"`

        - `BetaManagedAgentsEffortXHigh object`

          Extra-high effort. Not all models accept this level.

          - `type: "xhigh"`

        - `BetaManagedAgentsEffortMax object`

          Maximum effort. Favors reasoning depth over latency.

          - `type: "max"`

      - `inference_geo: optional string`

        Geographic region for model inference. When unset, requests fall through to the workspace's default_inference_geo.

      - `speed: optional "standard" or "fast"`

        Inference speed mode. `fast` provides significantly faster output token generation at premium pricing. Defaults to `standard`. Not all models support `fast`; invalid combinations are rejected at create time.

        - `"standard"`

        - `"fast"`

    - `multiagent: BetaManagedAgentsSessionMultiagent or null`

      Resolved multiagent orchestration configuration. Null when the agent is single-threaded.

      - `BetaManagedAgentsSessionMultiagentCoordinator object`

        Resolved coordinator topology with full agent definitions for each roster member.

        - `type: "coordinator"`

        - `agents: array of BetaManagedAgentsSessionThreadAgent or BetaManagedAgentsAdvisor`

          Full `agent` definitions the coordinator may spawn as session threads.

          - `BetaManagedAgentsSessionThreadAgent object`

            Resolved `agent` definition for a single `session_thread`. Snapshot of the agent at thread creation time. The multiagent roster is not repeated here; read it from `Session.agent`.

            - `type: "agent"`

            - `id: string`

            - `description: string or null`

            - `execution_identity: BetaManagedAgentsExecutionIdentity`

              Execution principal snapshotted from the agent at session creation. Always present; `{"type": "service_account"}` when runs carry no customer-named principal.

            - `mcp_servers: array of BetaManagedAgentsMCPServerURLDefinition`

              - `type: "url"`

              - `name: string`

              - `url: string`

            - `model: BetaManagedAgentsModelConfig`

              Model identifier and configuration.

            - `name: string`

            - `skills: array of BetaManagedAgentsAnthropicSkill or BetaManagedAgentsCustomSkill`

              - `BetaManagedAgentsAnthropicSkill object`

                A resolved Anthropic-managed skill.

                - `type: "anthropic"`

                - `skill_id: string`

                - `version: string`

              - `BetaManagedAgentsCustomSkill object`

                A resolved user-created custom skill.

                - `type: "custom"`

                - `skill_id: string`

                - `version: string`

            - `system: string or null`

            - `tools: array of BetaManagedAgentsAgentToolset20260401 or BetaManagedAgentsMCPToolset or BetaManagedAgentsCustomTool`

              - `BetaManagedAgentsAgentToolset20260401 object`

                - `type: "agent_toolset_20260401"`

                - `configs: array of BetaManagedAgentsAgentToolConfig`

                  - `BetaManagedAgentsBashToolConfig object`

                    Configuration for the bash tool.

                    - `type: "bash"`

                    - `enabled: boolean`

                    - `name: "bash"`

                    - `permission_policy: BetaManagedAgentsAlwaysAllowPolicy or BetaManagedAgentsAlwaysAskPolicy or BetaManagedAgentsAutoPolicy`

                      Permission policy for tool execution.

                      - `BetaManagedAgentsAlwaysAllowPolicy object`

                        Tool calls are automatically approved without user confirmation.

                        - `type: "always_allow"`

                      - `BetaManagedAgentsAlwaysAskPolicy object`

                        Tool calls require user confirmation before execution.

                        - `type: "always_ask"`

                      - `BetaManagedAgentsAutoPolicy object`

                        The server decides each tool call individually: it judges, from the tool, its input, and the session content so far, whether the call is safe to execute or high-risk, and evaluates it to allow when judged safe and to deny when judged high-risk. A call the server cannot reach a judgement on evaluates to ask, or for some causes to deny, for example when the organization is out of credits or has reached a spend limit.

                        - `type: "auto"`

                  - `BetaManagedAgentsEditToolConfig object`

                    Configuration for the edit tool.

                    - `type: "edit"`

                    - `enabled: boolean`

                    - `name: "edit"`

                    - `permission_policy: BetaManagedAgentsAlwaysAllowPolicy or BetaManagedAgentsAlwaysAskPolicy or BetaManagedAgentsAutoPolicy`

                      Permission policy for tool execution.

                      - `BetaManagedAgentsAlwaysAllowPolicy object`

                        Tool calls are automatically approved without user confirmation.

                      - `BetaManagedAgentsAlwaysAskPolicy object`

                        Tool calls require user confirmation before execution.

                      - `BetaManagedAgentsAutoPolicy object`

                        The server decides each tool call individually: it judges, from the tool, its input, and the session content so far, whether the call is safe to execute or high-risk, and evaluates it to allow when judged safe and to deny when judged high-risk. A call the server cannot reach a judgement on evaluates to ask, or for some causes to deny, for example when the organization is out of credits or has reached a spend limit.

                  - `BetaManagedAgentsReadToolConfig object`

                    Configuration for the read tool.

                    - `type: "read"`

                    - `enabled: boolean`

                    - `name: "read"`

                    - `permission_policy: BetaManagedAgentsAlwaysAllowPolicy or BetaManagedAgentsAlwaysAskPolicy or BetaManagedAgentsAutoPolicy`

                      Permission policy for tool execution.

                      - `BetaManagedAgentsAlwaysAllowPolicy object`

                        Tool calls are automatically approved without user confirmation.

                      - `BetaManagedAgentsAlwaysAskPolicy object`

                        Tool calls require user confirmation before execution.

                      - `BetaManagedAgentsAutoPolicy object`

                        The server decides each tool call individually: it judges, from the tool, its input, and the session content so far, whether the call is safe to execute or high-risk, and evaluates it to allow when judged safe and to deny when judged high-risk. A call the server cannot reach a judgement on evaluates to ask, or for some causes to deny, for example when the organization is out of credits or has reached a spend limit.

                  - `BetaManagedAgentsWriteToolConfig object`

                    Configuration for the write tool.

                    - `type: "write"`

                    - `enabled: boolean`

                    - `name: "write"`

                    - `permission_policy: BetaManagedAgentsAlwaysAllowPolicy or BetaManagedAgentsAlwaysAskPolicy or BetaManagedAgentsAutoPolicy`

                      Permission policy for tool execution.

                      - `BetaManagedAgentsAlwaysAllowPolicy object`

                        Tool calls are automatically approved without user confirmation.

                      - `BetaManagedAgentsAlwaysAskPolicy object`

                        Tool calls require user confirmation before execution.

                      - `BetaManagedAgentsAutoPolicy object`

                        The server decides each tool call individually: it judges, from the tool, its input, and the session content so far, whether the call is safe to execute or high-risk, and evaluates it to allow when judged safe and to deny when judged high-risk. A call the server cannot reach a judgement on evaluates to ask, or for some causes to deny, for example when the organization is out of credits or has reached a spend limit.

                  - `BetaManagedAgentsGlobToolConfig object`

                    Configuration for the glob tool.

                    - `type: "glob"`

                    - `enabled: boolean`

                    - `name: "glob"`

                    - `permission_policy: BetaManagedAgentsAlwaysAllowPolicy or BetaManagedAgentsAlwaysAskPolicy or BetaManagedAgentsAutoPolicy`

                      Permission policy for tool execution.

                      - `BetaManagedAgentsAlwaysAllowPolicy object`

                        Tool calls are automatically approved without user confirmation.

                      - `BetaManagedAgentsAlwaysAskPolicy object`

                        Tool calls require user confirmation before execution.

                      - `BetaManagedAgentsAutoPolicy object`

                        The server decides each tool call individually: it judges, from the tool, its input, and the session content so far, whether the call is safe to execute or high-risk, and evaluates it to allow when judged safe and to deny when judged high-risk. A call the server cannot reach a judgement on evaluates to ask, or for some causes to deny, for example when the organization is out of credits or has reached a spend limit.

                  - `BetaManagedAgentsGrepToolConfig object`

                    Configuration for the grep tool.

                    - `type: "grep"`

                    - `enabled: boolean`

                    - `name: "grep"`

                    - `permission_policy: BetaManagedAgentsAlwaysAllowPolicy or BetaManagedAgentsAlwaysAskPolicy or BetaManagedAgentsAutoPolicy`

                      Permission policy for tool execution.

                      - `BetaManagedAgentsAlwaysAllowPolicy object`

                        Tool calls are automatically approved without user confirmation.

                      - `BetaManagedAgentsAlwaysAskPolicy object`

                        Tool calls require user confirmation before execution.

                      - `BetaManagedAgentsAutoPolicy object`

                        The server decides each tool call individually: it judges, from the tool, its input, and the session content so far, whether the call is safe to execute or high-risk, and evaluates it to allow when judged safe and to deny when judged high-risk. A call the server cannot reach a judgement on evaluates to ask, or for some causes to deny, for example when the organization is out of credits or has reached a spend limit.

                  - `BetaManagedAgentsWebFetchToolConfig object`

                    Configuration for the web_fetch tool.

                    - `type: "web_fetch"`

                    - `enabled: boolean`

                    - `name: "web_fetch"`

                    - `permission_policy: BetaManagedAgentsAlwaysAllowPolicy or BetaManagedAgentsAlwaysAskPolicy or BetaManagedAgentsAutoPolicy`

                      Permission policy for tool execution.

                      - `BetaManagedAgentsAlwaysAllowPolicy object`

                        Tool calls are automatically approved without user confirmation.

                      - `BetaManagedAgentsAlwaysAskPolicy object`

                        Tool calls require user confirmation before execution.

                      - `BetaManagedAgentsAutoPolicy object`

                        The server decides each tool call individually: it judges, from the tool, its input, and the session content so far, whether the call is safe to execute or high-risk, and evaluates it to allow when judged safe and to deny when judged high-risk. A call the server cannot reach a judgement on evaluates to ask, or for some causes to deny, for example when the organization is out of credits or has reached a spend limit.

                    - `url_sources: BetaManagedAgentsWebFetchURLSources or null`

                      Which sources contribute URLs the tool may fetch, always in the object form. Null when not set, which allows every source.

                      - `client_tool_results: BetaManagedAgentsWebFetchURLSourceToolFilter or null`

                        Which custom tools' results contribute URLs that may be fetched. Null when not set, which allows every custom tool's results.

                        - `BetaManagedAgentsWebFetchURLSourceAll object`

                          Every URL from this source may be fetched. This is the default.

                          - `type: "all"`

                        - `BetaManagedAgentsWebFetchURLSourceNone object`

                          This source contributes no URLs that may be fetched.

                          - `type: "none"`

                        - `BetaManagedAgentsWebFetchURLSourceOnly object`

                          Only the named tools' results contribute URLs that may be fetched.

                          - `type: "only"`

                          - `tools: array of BetaManagedAgentsWebFetchURLSourceToolReference`

                            The tools whose results contribute. Between 1 and 128 entries, each with a different name. An empty list is rejected; use "none" to allow no tool's results.

                            - `type: "tool_reference"`

                              Must be "tool_reference".

                            - `name: string`

                              Name of the tool. Compared exactly, so upper and lower case letters are different.

                              minLength: 1, maxLength: 128

                        - `BetaManagedAgentsWebFetchURLSourceExcept object`

                          Every tool's results contribute URLs that may be fetched, except the named tools' results.

                          - `type: "except"`

                          - `tools: array of BetaManagedAgentsWebFetchURLSourceToolReference`

                            The tools whose results do not contribute. Between 1 and 128 entries, each with a different name. An empty list is rejected; use "all" to leave out no tool's results.

                            - `type: "tool_reference"`

                              Must be "tool_reference".

                            - `name: string`

                              Name of the tool. Compared exactly, so upper and lower case letters are different.

                              minLength: 1, maxLength: 128

                      - `server_tool_results: BetaManagedAgentsWebFetchURLSourceToolFilter or null`

                        Which of the web_search and web_fetch tools' results contribute URLs that may be fetched. Null when not set, which allows both.

                      - `user_input: BetaManagedAgentsWebFetchURLSourceUserInput or null`

                        Whether URLs in the text of user messages may be fetched. Null when not set, which allows them.

                        - `BetaManagedAgentsWebFetchURLSourceAll object`

                          Every URL from this source may be fetched. This is the default.

                        - `BetaManagedAgentsWebFetchURLSourceNone object`

                          This source contributes no URLs that may be fetched.

                    - `allowed_domains: optional array of string`

                    - `blocked_domains: optional array of string`

                    - `max_content_tokens: optional number or null`

                      format: int32

                  - `BetaManagedAgentsWebSearchToolConfig object`

                    Configuration for the web_search tool.

                    - `type: "web_search"`

                    - `enabled: boolean`

                    - `name: "web_search"`

                    - `permission_policy: BetaManagedAgentsAlwaysAllowPolicy or BetaManagedAgentsAlwaysAskPolicy or BetaManagedAgentsAutoPolicy`

                      Permission policy for tool execution.

                      - `BetaManagedAgentsAlwaysAllowPolicy object`

                        Tool calls are automatically approved without user confirmation.

                      - `BetaManagedAgentsAlwaysAskPolicy object`

                        Tool calls require user confirmation before execution.

                      - `BetaManagedAgentsAutoPolicy object`

                        The server decides each tool call individually: it judges, from the tool, its input, and the session content so far, whether the call is safe to execute or high-risk, and evaluates it to allow when judged safe and to deny when judged high-risk. A call the server cannot reach a judgement on evaluates to ask, or for some causes to deny, for example when the organization is out of credits or has reached a spend limit.

                    - `allowed_domains: optional array of string`

                    - `blocked_domains: optional array of string`

                    - `user_location: optional BetaManagedAgentsUserLocation or null`

                      Approximate user location for search result localization.

                      - `type: "approximate"`

                        Location precision. Only "approximate" is supported.

                      - `city: optional string or null`

                        City name.

                        minLength: 1, maxLength: 255

                      - `country: optional string or null`

                        Two-letter ISO 3166-1 country code, uppercase.

                        pattern: ^[A-Z]{2}$

                      - `region: optional string or null`

                        Region or state name.

                        minLength: 1, maxLength: 255

                      - `timezone: optional string or null`

                        IANA timezone identifier, e.g. "America/Los_Angeles".

                        minLength: 1, maxLength: 255

                - `default_config: BetaManagedAgentsAgentToolsetDefaultConfig`

                  Resolved default configuration for agent tools.

                  - `enabled: boolean`

                  - `permission_policy: BetaManagedAgentsAlwaysAllowPolicy or BetaManagedAgentsAlwaysAskPolicy or BetaManagedAgentsAutoPolicy`

                    Permission policy for tool execution.

                    - `BetaManagedAgentsAlwaysAllowPolicy object`

                      Tool calls are automatically approved without user confirmation.

                    - `BetaManagedAgentsAlwaysAskPolicy object`

                      Tool calls require user confirmation before execution.

                    - `BetaManagedAgentsAutoPolicy object`

                      The server decides each tool call individually: it judges, from the tool, its input, and the session content so far, whether the call is safe to execute or high-risk, and evaluates it to allow when judged safe and to deny when judged high-risk. A call the server cannot reach a judgement on evaluates to ask, or for some causes to deny, for example when the organization is out of credits or has reached a spend limit.

              - `BetaManagedAgentsMCPToolset object`

                - `type: "mcp_toolset"`

                - `configs: array of BetaManagedAgentsMCPToolConfig`

                  - `enabled: boolean`

                  - `name: string`

                  - `permission_policy: BetaManagedAgentsAlwaysAllowPolicy or BetaManagedAgentsAlwaysAskPolicy or BetaManagedAgentsAutoPolicy`

                    Permission policy for tool execution.

                    - `BetaManagedAgentsAlwaysAllowPolicy object`

                      Tool calls are automatically approved without user confirmation.

                    - `BetaManagedAgentsAlwaysAskPolicy object`

                      Tool calls require user confirmation before execution.

                    - `BetaManagedAgentsAutoPolicy object`

                      The server decides each tool call individually: it judges, from the tool, its input, and the session content so far, whether the call is safe to execute or high-risk, and evaluates it to allow when judged safe and to deny when judged high-risk. A call the server cannot reach a judgement on evaluates to ask, or for some causes to deny, for example when the organization is out of credits or has reached a spend limit.

                - `default_config: BetaManagedAgentsMCPToolsetDefaultConfig`

                  Resolved default configuration for all tools from an MCP server.

                  - `enabled: boolean`

                  - `permission_policy: BetaManagedAgentsAlwaysAllowPolicy or BetaManagedAgentsAlwaysAskPolicy or BetaManagedAgentsAutoPolicy`

                    Permission policy for tool execution.

                    - `BetaManagedAgentsAlwaysAllowPolicy object`

                      Tool calls are automatically approved without user confirmation.

                    - `BetaManagedAgentsAlwaysAskPolicy object`

                      Tool calls require user confirmation before execution.

                    - `BetaManagedAgentsAutoPolicy object`

                      The server decides each tool call individually: it judges, from the tool, its input, and the session content so far, whether the call is safe to execute or high-risk, and evaluates it to allow when judged safe and to deny when judged high-risk. A call the server cannot reach a judgement on evaluates to ask, or for some causes to deny, for example when the organization is out of credits or has reached a spend limit.

                - `mcp_server_name: string`

              - `BetaManagedAgentsCustomTool object`

                A custom tool as returned in API responses.

                - `type: "custom"`

                - `description: string`

                - `input_schema: BetaManagedAgentsCustomToolInputSchema`

                  JSON Schema for custom tool input parameters.

                  - `type: "object"`

                  - `properties: optional map[unknown] or null`

                  - `required: optional array of string or null`

                - `name: string`

                - `permission_policy: optional BetaManagedAgentsAlwaysAllowPolicy or BetaManagedAgentsAlwaysAskPolicy or BetaManagedAgentsAutoPolicy`

                  Permission policy for this tool. Can be absent when none was set, which means always_allow.

                  - `BetaManagedAgentsAlwaysAllowPolicy object`

                    Tool calls are automatically approved without user confirmation.

                  - `BetaManagedAgentsAlwaysAskPolicy object`

                    Tool calls require user confirmation before execution.

                  - `BetaManagedAgentsAutoPolicy object`

                    The server decides each tool call individually: it judges, from the tool, its input, and the session content so far, whether the call is safe to execute or high-risk, and evaluates it to allow when judged safe and to deny when judged high-risk. A call the server cannot reach a judgement on evaluates to ask, or for some causes to deny, for example when the organization is out of credits or has reached a spend limit.

            - `version: number`

              format: int32

          - `BetaManagedAgentsAdvisor object`

            Platform advisor roster entry: a model the session's primary thread may consult mid-turn.

            - `type: "advisor"`

            - `model: string`

              The advisor model id.

      - `BetaManagedAgentsSessionMultiagent20261001 object`

        Resolved multiagent configuration with three members, as copied to the `session` at creation.

        - `type: "multiagent_20261001"`

        - `advisor: BetaManagedAgentsMultiagentAdvisor`

          Whether the session's primary thread can consult an advisor model.

          - `BetaManagedAgentsMultiagentAdvisorEnabled object`

            The session's primary thread can consult `model` mid-turn.

            - `type: "enabled"`

            - `model: string`

              The advisor model id.

          - `BetaManagedAgentsMultiagentAdvisorDisabled object`

            The agent has no advisor.

            - `type: "disabled"`

        - `subagents: BetaManagedAgentsSessionMultiagentSubagents`

          Whether the agent can spawn session threads.

          - `BetaManagedAgentsSessionMultiagentSubagentsEnabled object`

            The agent can spawn session threads.

            - `type: "enabled"`

            - `inline_agents: BetaManagedAgentsMultiagentInlineAgents`

              Whether the agent can define inline agents, which are not saved, when it spawns session threads.

              - `BetaManagedAgentsMultiagentInlineAgentsEnabled object`

                The agent can define inline agents.

                - `type: "enabled"`

              - `BetaManagedAgentsMultiagentInlineAgentsDisabled object`

                The agent cannot define inline agents.

                - `type: "disabled"`

            - `predefined_agents: array of BetaManagedAgentsSessionThreadAgent`

              Full `agent` definitions of the predefined agents, which are saved agents that this agent can spawn as session threads.

              - `type: "agent"`

              - `id: string`

              - `description: string or null`

              - `execution_identity: BetaManagedAgentsExecutionIdentity`

                Execution principal snapshotted from the agent at session creation. Always present; `{"type": "service_account"}` when runs carry no customer-named principal.

              - `mcp_servers: array of BetaManagedAgentsMCPServerURLDefinition`

              - `model: BetaManagedAgentsModelConfig`

                Model identifier and configuration.

              - `name: string`

              - `skills: array of BetaManagedAgentsAnthropicSkill or BetaManagedAgentsCustomSkill`

              - `system: string or null`

              - `tools: array of BetaManagedAgentsAgentToolset20260401 or BetaManagedAgentsMCPToolset or BetaManagedAgentsCustomTool`

              - `version: number`

                format: int32

          - `BetaManagedAgentsMultiagentSubagentsDisabled object`

            The agent cannot spawn session threads.

            - `type: "disabled"`

        - `workflows: BetaManagedAgentsSessionMultiagentWorkflows`

          Whether the agent can start workflow runs.

          - `BetaManagedAgentsSessionMultiagentWorkflowsEnabled object`

            The agent can start workflow runs.

            - `type: "enabled"`

            - `inline_agents: BetaManagedAgentsMultiagentInlineAgents`

              Whether a run's plan can define inline agents, which are not saved.

            - `predefined_agents: array of BetaManagedAgentsSessionThreadAgent`

              Full `agent` definitions of the predefined agents, which are saved agents that a run's plan can use.

              - `type: "agent"`

              - `id: string`

              - `description: string or null`

              - `execution_identity: BetaManagedAgentsExecutionIdentity`

                Execution principal snapshotted from the agent at session creation. Always present; `{"type": "service_account"}` when runs carry no customer-named principal.

              - `mcp_servers: array of BetaManagedAgentsMCPServerURLDefinition`

              - `model: BetaManagedAgentsModelConfig`

                Model identifier and configuration.

              - `name: string`

              - `skills: array of BetaManagedAgentsAnthropicSkill or BetaManagedAgentsCustomSkill`

              - `system: string or null`

              - `tools: array of BetaManagedAgentsAgentToolset20260401 or BetaManagedAgentsMCPToolset or BetaManagedAgentsCustomTool`

              - `version: number`

                format: int32

          - `BetaManagedAgentsMultiagentWorkflowsDisabled object`

            The agent cannot start workflow runs.

            - `type: "disabled"`

    - `name: string`

    - `skills: array of BetaManagedAgentsAnthropicSkill or BetaManagedAgentsCustomSkill`

      - `BetaManagedAgentsAnthropicSkill object`

        A resolved Anthropic-managed skill.

      - `BetaManagedAgentsCustomSkill object`

        A resolved user-created custom skill.

    - `system: string or null`

    - `tools: array of BetaManagedAgentsAgentToolset20260401 or BetaManagedAgentsMCPToolset or BetaManagedAgentsCustomTool`

      - `BetaManagedAgentsAgentToolset20260401 object`

      - `BetaManagedAgentsMCPToolset object`

      - `BetaManagedAgentsCustomTool object`

        A custom tool as returned in API responses.

    - `version: number`

      format: int32

  - `archived_at: string or null`

    When the session was archived. Null if not archived.

    format: date-time

  - `async_tools: BetaManagedAgentsSessionAsyncTools`

    Whether the agent can keep working and respond to messages while its tool calls run.

    - `BetaManagedAgentsSessionAsyncToolsEnabled object`

      The agent can keep working while its tool calls run.

      - `type: "enabled"`

    - `BetaManagedAgentsSessionAsyncToolsDisabled object`

      The agent waits for the results of its tool calls before resuming work.

      - `type: "disabled"`

  - `budget: BetaManagedAgentsBudgetLimit or null`

    The session's enforced spend ceiling, or null when no budget is set.

    - `type: "limit"`

    - `max_list_cost: BetaMonetaryAmount`

      Maximum list cost the session may accrue. List price is used regardless of any negotiated discount, so the cap fires at or before the actual charge.

      - `amount: string`

        Amount in minor units of the currency, as an integer decimal string with no leading zeros: "2500" is $25.00 and "50" is fifty cents. A string rather than a number so no float rounding is ever applied.

        maxLength: 19, pattern: ^(0|[1-9]\d*)$

      - `currency: BetaCurrency`

        Uppercase ISO-4217 currency code. `USD` is the only currency currently supported; the accepted set is closed and grows only when a new currency is priced.

  - `created_at: string`

    A timestamp in RFC 3339 format

    format: date-time

  - `environment_id: string`

  - `metadata: map[string]`

  - `outcome_evaluations: array of BetaManagedAgentsOutcomeEvaluationResource`

    Per-outcome evaluation state. One entry per `define_outcome` event sent to the session.

    - `type: "outcome_evaluation"`

    - `completed_at: string or null`

      When the outcome reached a terminal result. Null while `pending`/`running`/`evaluating`.

      format: date-time

    - `description: string`

      What the agent should produce.

    - `explanation: string or null`

      Grader's verdict text from the most recent evaluation. For `satisfied`, explains why criteria are met; for `needs_revision` (intermediate), what's missing; for `failed`, why unrecoverable.

    - `iteration: number`

      0-indexed revision cycle the outcome is currently on.

      format: int32

    - `outcome_id: string`

      Server-generated outc_ ID for this outcome.

    - `result: string`

      Current evaluation state. `pending` before the agent begins work; `running` while producing or revising; `evaluating` while the grader scores; `satisfied`/`max_iterations_reached`/`failed`/`interrupted` are terminal.

  - `resources: array of BetaManagedAgentsSessionResource`

    - `BetaManagedAgentsGitHubRepositoryResource object`

      - `type: "github_repository"`

      - `id: string`

      - `created_at: string`

        A timestamp in RFC 3339 format

        format: date-time

      - `mount_path: string`

      - `updated_at: string`

        A timestamp in RFC 3339 format

        format: date-time

      - `url: string`

      - `checkout: optional BetaManagedAgentsBranchCheckout or BetaManagedAgentsCommitCheckout or null`

        - `BetaManagedAgentsBranchCheckout object`

          - `type: "branch"`

          - `name: string`

            Branch name to check out.

            minLength: 1, maxLength: 255

        - `BetaManagedAgentsCommitCheckout object`

          - `type: "commit"`

          - `sha: string`

            Full commit SHA to check out.

            minLength: 7, maxLength: 64, pattern: ^[0-9a-fA-F]+$

    - `BetaManagedAgentsFileResource object`

      - `type: "file"`

      - `id: string`

      - `created_at: string`

        A timestamp in RFC 3339 format

        format: date-time

      - `file_id: string`

      - `mount_path: string`

      - `updated_at: string`

        A timestamp in RFC 3339 format

        format: date-time

    - `BetaManagedAgentsMemoryStoreResource object`

      A memory store attached to an agent session.

      - `type: "memory_store"`

      - `memory_store_id: string`

        The memory store ID (memstore_...). Must belong to the caller's organization and workspace.

        pattern: ^memstore_[a-zA-Z0-9_]+$

      - `access: optional "read_write" or "read_only" or null`

        Access mode for the mounted store. Defaults to `read_write`. `read_only` mounts the store as a read-only filesystem.

        - `"read_write"`

        - `"read_only"`

      - `description: optional string`

        Description of the memory store, snapshotted at attach time. Rendered into the agent's system prompt. Empty string when the store has no description.

      - `instructions: optional string or null`

        Per-attachment guidance for the agent on how to use this store. Rendered into the memory section of the system prompt. Max 4096 chars.

        maxLength: 4096

      - `mount_path: optional string or null`

        Filesystem path where the store is mounted in the session container, e.g. /mnt/memory/user-preferences. Derived from the store's name. Output-only.

      - `name: optional string or null`

        Display name of the memory store, snapshotted at attach time. Later edits to the store's name do not propagate to this resource.

  - `stats: BetaManagedAgentsSessionStats`

    Timing statistics for the session.

    - `active_seconds: optional number`

      Cumulative time in seconds the session spent in `running` status. Excludes idle time.

      format: double

    - `duration_seconds: optional number`

      Elapsed time since session creation in seconds. For terminated sessions, frozen at the final update.

      format: double

  - `status: "rescheduling" or "running" or "idle" or "terminated"`

    - `"rescheduling"`

      Transient error occurred, retrying automatically.

    - `"running"`

      Agent is actively executing.

    - `"idle"`

      Agent is waiting for input, including user messages or tool confirmations. Sessions start in idle.

    - `"terminated"`

      Session has ended, either due to an error or completion.

  - `title: string or null`

  - `updated_at: string`

    A timestamp in RFC 3339 format

    format: date-time

  - `usage: BetaManagedAgentsSessionUsage`

    Cumulative token usage for the session.

    - `active_seconds: optional number`

      Cumulative time in seconds during which the session had at least one thread in running status. Overlapping activity from concurrent threads is counted once, unlike `stats.active_seconds`, which sums each thread's own active time. This is the duration the session's runtime cost is priced on.

      format: double

    - `cache_creation: optional BetaManagedAgentsCacheCreationUsage`

      Tokens used to create prompt cache entries, broken down by cache TTL.

      - `ephemeral_1h_input_tokens: optional number`

        Tokens used to create 1-hour ephemeral cache entries.

        format: int64

      - `ephemeral_5m_input_tokens: optional number`

        Tokens used to create 5-minute ephemeral cache entries.

        format: int64

    - `cache_read_input_tokens: optional number`

      Total tokens read from prompt cache.

      format: int64

    - `input_tokens: optional number`

      Total input tokens consumed across all turns.

      format: int64

    - `list_cost: optional BetaMonetaryAmount or null`

      Cumulative list cost of the session across all turns, priced at public list rates. Absent until cost tracking is available for the session.

    - `output_tokens: optional number`

      Total output tokens generated across all turns.

      format: int64

    - `server_tool_use: optional BetaManagedAgentsServerToolUsage or null`

      Cumulative server-executed tool usage across all turns. Absent until server-tool tracking is available for the session.

      - `web_fetch_requests: optional number`

        Number of server-executed web fetch requests.

        format: int32

      - `web_search_requests: optional number`

        Number of server-executed web search requests.

        format: int32

  - `vault_ids: array of string`

    Vault IDs attached to the session at creation. Empty when no vaults were supplied.

  - `deployment_id: optional string or null`

    Deployment ID when the session was created from a deployment reference. Null otherwise.

## Example

```bash
curl https://api.anthropic.com/v1/sessions/$SESSION_ID \
    -H 'Content-Type: application/json' \
    -H 'anthropic-version: 2026-10-21' \
    -H 'anthropic-beta: managed-agents-2026-04-01' \
    -H "Authorization: Bearer $ANTHROPIC_API_KEY" \
    -d '{
          "title": "Order #1234 inquiry"
        }'
```

### Response (200)

```json
{
  "id": "sesn_011CZkZAtmR3yMPDzynEDxu7",
  "agent": {
    "id": "agent_011CZkYpogX7uDKUyvBTophP",
    "description": "A general-purpose starter agent.",
    "execution_identity": {
      "type": "service_account"
    },
    "mcp_servers": [
      {
        "name": "example-mcp",
        "type": "url",
        "url": "https://example-server.modelcontextprotocol.io/sse"
      }
    ],
    "model": {
      "id": "claude-opus-5-5",
      "effort": {
        "type": "low"
      },
      "inference_geo": "inference_geo",
      "speed": "standard"
    },
    "multiagent": null,
    "name": "My First Agent",
    "skills": [
      {
        "skill_id": "xlsx",
        "type": "anthropic",
        "version": "1"
      },
      {
        "skill_id": "skill_011CZkZFNu9hAbo3jZPRgTmx",
        "type": "custom",
        "version": "2"
      }
    ],
    "system": "You are a general-purpose agent that can research, write code, run commands, and use connected tools to complete the user's task end to end.",
    "tools": [
      {
        "configs": [],
        "default_config": {
          "enabled": true,
          "permission_policy": {
            "type": "always_ask"
          }
        },
        "type": "agent_toolset_20260401"
      }
    ],
    "type": "agent",
    "version": 1
  },
  "archived_at": null,
  "async_tools": {
    "type": "disabled"
  },
  "budget": null,
  "created_at": "2026-03-15T10:00:00Z",
  "environment_id": "env_011CZkZ9X2dpNyB7HsEFoRfW",
  "metadata": {},
  "outcome_evaluations": [
    {
      "completed_at": "2026-03-15T10:02:31Z",
      "description": "Produce a 2-page summary as summary.md",
      "explanation": "All five sections present with inline citations.",
      "iteration": 0,
      "outcome_id": "outc_011CZkZRSw2kEfs6ncTVmjxP",
      "result": "satisfied",
      "type": "outcome_evaluation"
    }
  ],
  "resources": [
    {
      "id": "sesrsc_011CZkZBJq5dWxk9fVLNcPht",
      "created_at": "2026-03-15T10:00:00Z",
      "file_id": "file_011CNha8iCJcU1wXNR6q4V8w",
      "mount_path": "/uploads/receipt.pdf",
      "type": "file",
      "updated_at": "2026-03-15T10:00:00Z"
    },
    {
      "id": "sesrsc_011CZkZCKr6eXym1gWMPdQiu",
      "created_at": "2026-03-15T10:00:00Z",
      "mount_path": "/workspace/example-repo",
      "type": "github_repository",
      "updated_at": "2026-03-15T10:00:00Z",
      "url": "https://github.com/example-org/example-repo",
      "checkout": {
        "name": "main",
        "type": "branch"
      }
    }
  ],
  "stats": {
    "active_seconds": 0,
    "duration_seconds": 0
  },
  "status": "idle",
  "title": "Order #1234 inquiry",
  "type": "session",
  "updated_at": "2026-03-15T10:00:00Z",
  "usage": {
    "active_seconds": 0,
    "cache_creation": {
      "ephemeral_1h_input_tokens": 0,
      "ephemeral_5m_input_tokens": 0
    },
    "cache_read_input_tokens": 0,
    "input_tokens": 0,
    "list_cost": {
      "amount": "2500",
      "currency": "USD"
    },
    "output_tokens": 0,
    "server_tool_use": {
      "web_fetch_requests": 0,
      "web_search_requests": 3
    }
  },
  "vault_ids": [
    "vlt_011CZkZDLs7fYzm1hXNPeRjv"
  ],
  "deployment_id": "deployment_id"
}
```

## Example (Claude Platform on AWS)

```bash
curl https://aws-external-anthropic.$AWS_REGION.api.aws/v1/sessions/$SESSION_ID \
    -H 'Content-Type: application/json' \
    -H 'anthropic-version: 2026-10-21' \
    -H 'anthropic-beta: managed-agents-2026-04-01' \
    --aws-sigv4 "aws:amz:$AWS_REGION:aws-external-anthropic" \
    --user "$AWS_ACCESS_KEY_ID:$AWS_SECRET_ACCESS_KEY" \
    -H "x-amz-security-token: $AWS_SESSION_TOKEN" \
    -H "anthropic-workspace-id: $ANTHROPIC_AWS_WORKSPACE_ID" \
    -d '{
          "title": "Order #1234 inquiry"
        }'
```

## Example (Google Cloud, Anthropic managed)

```bash
curl https://claude.googleapis.com/v1/projects/$ANTHROPIC_GOOGLE_CLOUD_PROJECT/locations/global/workspaces/$ANTHROPIC_GOOGLE_CLOUD_WORKSPACE_ID/invoke/v1/sessions/$SESSION_ID \
    -H 'Content-Type: application/json' \
    -H 'anthropic-version: 2026-10-21' \
    -H 'anthropic-beta: managed-agents-2026-04-01' \
    -H "Authorization: Bearer $(gcloud auth application-default print-access-token)" \
    -d '{
          "title": "Order #1234 inquiry"
        }'
```