---
title: Update Session Resource
url: https://platform.claude.com/docs/en/api/beta/sessions/resources/update
---

# Update Session Resource

**POST** `/v1/sessions/{session_id}/resources/{resource_id}`

Update Session Resource

## Path parameters

- `session_id: string`

- `resource_id: string`

## Headers

- `"anthropic-version": optional string`

  The version of the Claude API you want to use.

  Read more about versioning and our version history [here](https://platform.claude.com/docs/en/api/versioning?sdk=http).

- `"anthropic-beta": optional array of AnthropicBeta`

  This endpoint is in beta: requests must send `managed-agents-2026-04-01` in this header.

  - `string`

  - `"computer-use-2024-10-22"`

  - `"computer-use-2025-01-24"`

  - `"output-128k-2025-02-19"`

  - `"mcp-client-2025-04-04"`

  - `"mcp-client-2025-11-20"`

  - `"dev-full-thinking-2025-05-14"`

  - `"interleaved-thinking-2025-05-14"`

  - `"code-execution-2025-05-22"`

  - `"context-1m-2025-08-07"`

  - `"context-management-2025-06-27"`

  - `"model-context-window-exceeded-2025-08-26"`

  - `"fast-mode-2026-02-01"`

  - `"output-300k-2026-03-24"`

  - `"user-profiles-2026-03-24"`

  - `"user-profiles-2026-08-18"`

  - `"user-profiles-2026-09-04"`

  - `"advisor-tool-2026-03-01"`

  - `"managed-agents-2026-04-01"`

  - `"dreaming-2026-04-21"`

  - `"thinking-token-count-2026-05-13"`

  - `"server-side-fallback-2026-06-01"`

  - `"server-side-fallback-2026-07-01"`

  - `"fallback-credit-2026-06-01"`

  - `"fallback-credit-2026-07-01"`

  - `"agent-memory-2026-07-22"`

  - `"mid-conversation-tool-changes-2026-07-01"`

  - `"compact-2026-01-12"`

  - `"computer-use-2025-11-24"`

  - `"mcp-tunnels-2026-06-22"`

  - `"structured-outputs-2025-11-13"`

  - `"task-budgets-2026-03-13"`

  - `"thinking-display-updates-2026-08-18"`

  - `"mid-conversation-output-config-2026-07-01"`

  - `"thinking-binding-controls-2026-08-01"`

  - `"mid-conversation-system-clear-at-2026-08-21"`

  - `"compact-2026-09-04"`

  - `"inline-tools-2026-09-15"`

  - `"mcp-client-2026-09-15"`

  - `"ce-plugins-2026-09-01"`

  - `"spend-limit-reads-2026-09-26"`

  - `"telemetry-destinations-2026-08-11"`

  - `"webhooks-2026-10-07"`

  - `"admin-user-sign-out-2026-10-08"`

  - `"message-threads-2026-08-12"`

  - `"analytics-usage-cost-2026-08-24"`

  - `"experimental-claude-tag-2026-10-21"`

  - `"admin-ip-allowlist-2026-10-22"`

  - `"ce-claude-code-managed-settings-2026-10-06"`

  - `"ce-connectors-2026-09-16"`

  - `"ce-project-tags-2026-10-09"`

  - `"efs-2026-10-01"`

  - `"google-managed-data-controls-2026-09-01"`

  - `"mcp-client-2026-11-21"`

  - `"platform-efs-attestation-2026-11-05"`

  - `"resumption-2026-10-08"`

  - `"thinking-display-titles-2026-12-01"`

  - `"user-profiles-billing-2026-10-01"`

- `"anthropic-workspace-id": optional string`

  Optional header to select the Workspace for this request. The value is a Workspace ID (for example, `wrkspc_011CZkZaBF1tNoB5wlCeusgy`).

  Only needed for credentials that can act on more than one Workspace. A credential that belongs to a specific Workspace may omit it; if sent, it must match that Workspace.

## Body parameters

- `authorization_token: string`

  New authorization token for the resource. Currently only `github_repository` resources support token rotation.

  minLength: 1, maxLength: 4096

## Returns

- `BetaManagedAgentsGitHubRepositoryResource object`

  - `type: "github_repository"`

  - `id: string`

  - `created_at: string`

    A timestamp in RFC 3339 format

    format: date-time

  - `mount_path: string`

  - `updated_at: string`

    A timestamp in RFC 3339 format

    format: date-time

  - `url: string`

  - `checkout: optional BetaManagedAgentsBranchCheckout or BetaManagedAgentsCommitCheckout or null`

    - `BetaManagedAgentsBranchCheckout object`

      - `type: "branch"`

      - `name: string`

        Branch name to check out.

        minLength: 1, maxLength: 255

    - `BetaManagedAgentsCommitCheckout object`

      - `type: "commit"`

      - `sha: string`

        Full commit SHA to check out.

        minLength: 7, maxLength: 64, pattern: ^[0-9a-fA-F]+$

- `BetaManagedAgentsFileResource object`

  - `type: "file"`

  - `id: string`

  - `created_at: string`

    A timestamp in RFC 3339 format

    format: date-time

  - `file_id: string`

  - `mount_path: string`

  - `updated_at: string`

    A timestamp in RFC 3339 format

    format: date-time

- `BetaManagedAgentsMemoryStoreResource object`

  A memory store attached to an agent session.

  - `type: "memory_store"`

  - `memory_store_id: string`

    The memory store ID (memstore_...). Must belong to the caller's organization and workspace.

    pattern: ^memstore_[a-zA-Z0-9_]+$

  - `access: optional "read_write" or "read_only" or null`

    Access mode for the mounted store. Defaults to `read_write`. `read_only` mounts the store as a read-only filesystem.

    - `"read_write"`

    - `"read_only"`

  - `description: optional string`

    Description of the memory store, snapshotted at attach time. Rendered into the agent's system prompt. Empty string when the store has no description.

  - `instructions: optional string or null`

    Per-attachment guidance for the agent on how to use this store. Rendered into the memory section of the system prompt. Max 4096 chars.

    maxLength: 4096

  - `mount_path: optional string or null`

    Filesystem path where the store is mounted in the session container, e.g. /mnt/memory/user-preferences. Derived from the store's name. Output-only.

  - `name: optional string or null`

    Display name of the memory store, snapshotted at attach time. Later edits to the store's name do not propagate to this resource.

## Example

```bash
curl https://api.anthropic.com/v1/sessions/$SESSION_ID/resources/$RESOURCE_ID \
    -H 'Content-Type: application/json' \
    -H 'anthropic-version: 2026-10-21' \
    -H 'anthropic-beta: managed-agents-2026-04-01' \
    -H "Authorization: Bearer $ANTHROPIC_API_KEY" \
    -d '{
          "authorization_token": "ghp_exampletoken"
        }'
```

### Response (200)

```json
{
  "id": "sesrsc_011CZkZCKr6eXym1gWMPdQiu",
  "created_at": "2026-03-15T10:00:00Z",
  "mount_path": "/workspace/example-repo",
  "type": "github_repository",
  "updated_at": "2026-03-15T10:00:00Z",
  "url": "https://github.com/example-org/example-repo",
  "checkout": {
    "name": "main",
    "type": "branch"
  }
}
```

## Example (Claude Platform on AWS)

```bash
curl https://aws-external-anthropic.$AWS_REGION.api.aws/v1/sessions/$SESSION_ID/resources/$RESOURCE_ID \
    -H 'Content-Type: application/json' \
    -H 'anthropic-version: 2026-10-21' \
    -H 'anthropic-beta: managed-agents-2026-04-01' \
    --aws-sigv4 "aws:amz:$AWS_REGION:aws-external-anthropic" \
    --user "$AWS_ACCESS_KEY_ID:$AWS_SECRET_ACCESS_KEY" \
    -H "x-amz-security-token: $AWS_SESSION_TOKEN" \
    -H "anthropic-workspace-id: $ANTHROPIC_AWS_WORKSPACE_ID" \
    -d '{
          "authorization_token": "ghp_exampletoken"
        }'
```

## Example (Google Cloud, Anthropic managed)

```bash
curl https://claude.googleapis.com/v1/projects/$ANTHROPIC_GOOGLE_CLOUD_PROJECT/locations/global/workspaces/$ANTHROPIC_GOOGLE_CLOUD_WORKSPACE_ID/invoke/v1/sessions/$SESSION_ID/resources/$RESOURCE_ID \
    -H 'Content-Type: application/json' \
    -H 'anthropic-version: 2026-10-21' \
    -H 'anthropic-beta: managed-agents-2026-04-01' \
    -H "Authorization: Bearer $(gcloud auth application-default print-access-token)" \
    -d '{
          "authorization_token": "ghp_exampletoken"
        }'
```