---
title: Update Slack Channel
url: https://platform.claude.com/docs/en/api/beta/organization/claude_tag/slack_channels/update
---

# Update Slack Channel

**POST** `/v1/organizations/claude_tag/slack_channels/{id}`

Change the settings a Slack channel stores. The update is partial: a setting left out is unchanged, and a setting sent as null is cleared, so the channel inherits it. If any value is refused, no setting in the request is stored. A group direct message takes no settings and returns 400.

## Path parameters

- `id: string`

  The channel's identifier, starting with `slch_`.

## Headers

- `"anthropic-version": optional string`

  The version of the Claude API you want to use.

  Read more about versioning and our version history [here](https://platform.claude.com/docs/en/api/versioning?sdk=http).

- `"anthropic-beta": optional array of AnthropicBeta`

  This endpoint is in beta: requests must send `experimental-claude-tag-2026-10-21` in this header.

  - `string`

  - `"computer-use-2024-10-22"`

  - `"computer-use-2025-01-24"`

  - `"output-128k-2025-02-19"`

  - `"mcp-client-2025-04-04"`

  - `"mcp-client-2025-11-20"`

  - `"dev-full-thinking-2025-05-14"`

  - `"interleaved-thinking-2025-05-14"`

  - `"code-execution-2025-05-22"`

  - `"context-1m-2025-08-07"`

  - `"context-management-2025-06-27"`

  - `"model-context-window-exceeded-2025-08-26"`

  - `"fast-mode-2026-02-01"`

  - `"output-300k-2026-03-24"`

  - `"user-profiles-2026-03-24"`

  - `"user-profiles-2026-08-18"`

  - `"user-profiles-2026-09-04"`

  - `"advisor-tool-2026-03-01"`

  - `"managed-agents-2026-04-01"`

  - `"dreaming-2026-04-21"`

  - `"thinking-token-count-2026-05-13"`

  - `"server-side-fallback-2026-06-01"`

  - `"server-side-fallback-2026-07-01"`

  - `"fallback-credit-2026-06-01"`

  - `"fallback-credit-2026-07-01"`

  - `"agent-memory-2026-07-22"`

  - `"mid-conversation-tool-changes-2026-07-01"`

  - `"compact-2026-01-12"`

  - `"computer-use-2025-11-24"`

  - `"mcp-tunnels-2026-06-22"`

  - `"structured-outputs-2025-11-13"`

  - `"task-budgets-2026-03-13"`

  - `"thinking-display-updates-2026-08-18"`

  - `"mid-conversation-output-config-2026-07-01"`

  - `"thinking-binding-controls-2026-08-01"`

  - `"mid-conversation-system-clear-at-2026-08-21"`

  - `"compact-2026-09-04"`

  - `"inline-tools-2026-09-15"`

  - `"mcp-client-2026-09-15"`

  - `"ce-plugins-2026-09-01"`

  - `"spend-limit-reads-2026-09-26"`

  - `"telemetry-destinations-2026-08-11"`

  - `"webhooks-2026-10-07"`

  - `"admin-user-sign-out-2026-10-08"`

  - `"message-threads-2026-08-12"`

  - `"analytics-usage-cost-2026-08-24"`

  - `"experimental-claude-tag-2026-10-21"`

  - `"admin-ip-allowlist-2026-10-22"`

  - `"ce-claude-code-managed-settings-2026-10-06"`

  - `"ce-connectors-2026-09-16"`

  - `"ce-project-tags-2026-10-09"`

  - `"efs-2026-10-01"`

  - `"google-managed-data-controls-2026-09-01"`

  - `"mcp-client-2026-11-21"`

  - `"platform-efs-attestation-2026-11-05"`

  - `"resumption-2026-10-08"`

  - `"thinking-display-titles-2026-12-01"`

  - `"user-profiles-billing-2026-10-01"`

## Body parameters

- `settings: BetaClaudeTagSettingsUpdate`

  The settings to change.

  - `enabled: optional boolean or null`

    Whether Claude is on. `true` on a channel turns Claude on in it even when its workspace stores `false`. Null clears it.

  - `environment_id: optional string or null`

    The environment Claude's sessions run in: the identifier of an active environment of the organization, starting with `env_`, or of a self-hosted runner pool of the organization that every member may use, starting with `ccpool_`. Null clears it.

    minLength: 1, maxLength: 64

  - `guest_policy: optional BetaClaudeTagGuestPolicy or null`

    What Claude does in a channel while a Slack guest is in it. Null clears it.

    - `BetaClaudeTagGuestPolicyAllow object`

      Claude answers in the channel.

      - `type: "allow"`

    - `BetaClaudeTagGuestPolicyRestrict object`

      Claude does not answer in the channel.

      - `type: "restrict"`

    - `BetaClaudeTagGuestPolicyChannelOnly object`

      Claude answers with only the Bundles attached to the channel itself.

      - `type: "channel_only"`

  - `instructions: optional string or null`

    Instructions for Claude, up to 8,192 characters after leading and trailing white space is trimmed. Null or blank text clears them.

  - `model: optional string or null`

    The model Claude uses: the identifier of a model, or the name of a model line, that the organization is entitled to for Claude Tag. Null clears it.

    minLength: 1, maxLength: 128

  - `reply_mode: optional BetaClaudeTagReplyMode or null`

    How Claude takes part in the channel: `automatic`, `mention_only`, `always_awake` or `thread`. Only a channel takes one: an update of a workspace that sends a value is refused, and one that sends null changes nothing. Null never clears it: sent to a channel that stores none it changes nothing, and sent to a channel that stores one it is refused, because a stored reply mode can be changed but never cleared; a caller that wants Claude's default behavior sends `automatic`.

    - `BetaClaudeTagReplyModeAutomatic object`

      Claude reads along and joins in when it can help, and pauses on its own in quiet or busy channels.

      - `type: "automatic"`

    - `BetaClaudeTagReplyModeMentionOnly object`

      Claude replies only when it is @-mentioned.

      - `type: "mention_only"`

    - `BetaClaudeTagReplyModeAlwaysAwake object`

      Like `automatic`, but Claude never pauses on its own. Available where it is enabled for the channel.

      - `type: "always_awake"`

    - `BetaClaudeTagReplyModeThread object`

      Every new top-level message in the channel gets its own reply from Claude, in a thread under it. Available where it is enabled for the channel, and only once Claude has been used in the channel.

      - `type: "thread"`

## Returns

- `BetaClaudeTagSlackChannel object`

  A Slack channel set up for Claude Tag, with the settings it stores or, with `include_inherited`, the settings that apply in it.

  - `type: "slack_channel"`

  - `id: string`

    The channel's identifier. Starts with `slch_`. It does not change for as long as the channel is set up, with one exception: a channel that is not configured can get a new one. A channel that is removed and set up again also has a new one. The old one keeps returning 404; look the channel up by its Slack identifiers for the new one.

  - `created_at: string`

    Time the channel was set up, by whichever route. It does not change for as long as `id` does not.

    format: date-time

  - `settings: BetaClaudeTagSettings`

    What the channel itself stores or, with `include_inherited`, what applies in it. `sources` says which.

    - `enabled: boolean or null`

      Whether Claude is on. The nearest settings level that sets it decides.

    - `environment_id: string or null`

      The environment Claude's sessions run in, starting with `env_`, or the identifier of a self-hosted runner pool, starting with `ccpool_`. The nearest settings level that sets it decides.

    - `guest_policy: BetaClaudeTagGuestPolicy or null`

      What Claude does in a channel while a Slack guest is in it. The nearest settings level that sets it decides.

      - `BetaClaudeTagGuestPolicyAllow object`

        Claude answers in the channel.

        - `type: "allow"`

      - `BetaClaudeTagGuestPolicyRestrict object`

        Claude does not answer in the channel.

        - `type: "restrict"`

      - `BetaClaudeTagGuestPolicyChannelOnly object`

        Claude answers with only the Bundles attached to the channel itself.

        - `type: "channel_only"`

    - `instructions: string or null`

      Instructions for Claude. Instructions add up: the text of every settings level that sets it is joined, broadest first.

    - `model: string or null`

      The model Claude uses: a model identifier or the name of a model line. The nearest settings level that sets it decides. When none does, Claude uses the product's default model.

    - `reply_mode: BetaClaudeTagReplyMode or null`

      How Claude takes part in the channel. Only a channel stores one, and no settings level passes one on, so it is always null on a workspace. Null on a channel means the channel stores none yet: Claude then follows the reply mode chosen in Slack, if one was, else `automatic`. A stored reply mode can be changed but never cleared.

      - `BetaClaudeTagReplyModeAutomatic object`

        Claude reads along and joins in when it can help, and pauses on its own in quiet or busy channels.

        - `type: "automatic"`

      - `BetaClaudeTagReplyModeMentionOnly object`

        Claude replies only when it is @-mentioned.

        - `type: "mention_only"`

      - `BetaClaudeTagReplyModeAlwaysAwake object`

        Like `automatic`, but Claude never pauses on its own. Available where it is enabled for the channel.

        - `type: "always_awake"`

      - `BetaClaudeTagReplyModeThread object`

        Every new top-level message in the channel gets its own reply from Claude, in a thread under it. Available where it is enabled for the channel, and only once Claude has been used in the channel.

        - `type: "thread"`

  - `slack: BetaClaudeTagSlackChannelIdentifiers`

    Slack's own identifiers for the channel.

    - `channel_id: string`

      Slack's identifier for the channel, starting with `C` or `G`, such as `C0456EFGH`.

      minLength: 2, maxLength: 32

    - `workspace_id: string`

      Slack's identifier for the workspace the channel is in, starting with `T`, such as `T0123ABCD`.

      minLength: 2, maxLength: 32

  - `sources: BetaClaudeTagSettingSources`

    For each setting, the settings level its value in `settings` comes from.

    - `enabled: BetaClaudeTagSettingSource or null`

      The settings level `enabled` comes from.

      - `BetaClaudeTagSlackChannelSettingSource object`

        The value comes from the addressed Slack channel itself.

        - `type: "slack_channel"`

        - `slack_channel_id: string`

          The channel's identifier, starting with `slch_`.

      - `BetaClaudeTagSlackWorkspaceSettingSource object`

        The value comes from a Slack workspace of the organization.

        - `type: "slack_workspace"`

        - `slack_workspace_id: string`

          The workspace's identifier, starting with `slws_`.

      - `BetaClaudeTagSlackParentChannelSettingSource object`

        The value comes from the channel that a code channel was started from. A parent channel contributes `instructions` and `environment_id` only.

        - `type: "slack_parent_channel"`

        - `slack_channel_id: string`

          The parent channel's identifier, starting with `slch_`.

      - `BetaClaudeTagSlackDefaultSettingSource object`

        The value comes from the organization's Slack defaults, which have no identifier.

        - `type: "slack_default"`

      - `BetaClaudeTagDefaultSettingSource object`

        No settings level sets a value, and the built-in default applies.

        - `type: "default"`

      - `BetaClaudeTagSlackGridChannelSettingSource object`

        The value comes from the addressed channel as it is set up under another workspace of its Enterprise Grid: a channel shared across the Grid keeps one Slack channel identifier in every workspace that sees it.

        - `type: "slack_grid_channel"`

        - `slack: BetaClaudeTagSlackChannelIdentifiers`

          Slack's own identifiers for the channel under that other workspace.

    - `environment_id: BetaClaudeTagSettingSource or null`

      The settings level `environment_id` comes from.

    - `guest_policy: BetaClaudeTagSettingSource or null`

      The settings level `guest_policy` comes from.

    - `instructions: array of BetaClaudeTagSettingSource`

      Every settings level that contributes text to `instructions`, broadest first, in the order their text is joined. Empty when none does.

      - `BetaClaudeTagSlackChannelSettingSource object`

        The value comes from the addressed Slack channel itself.

      - `BetaClaudeTagSlackWorkspaceSettingSource object`

        The value comes from a Slack workspace of the organization.

      - `BetaClaudeTagSlackParentChannelSettingSource object`

        The value comes from the channel that a code channel was started from. A parent channel contributes `instructions` and `environment_id` only.

      - `BetaClaudeTagSlackDefaultSettingSource object`

        The value comes from the organization's Slack defaults, which have no identifier.

      - `BetaClaudeTagDefaultSettingSource object`

        No settings level sets a value, and the built-in default applies.

      - `BetaClaudeTagSlackGridChannelSettingSource object`

        The value comes from the addressed channel as it is set up under another workspace of its Enterprise Grid: a channel shared across the Grid keeps one Slack channel identifier in every workspace that sees it.

    - `model: BetaClaudeTagSettingSource or null`

      The settings level `model` comes from.

    - `reply_mode: BetaClaudeTagSettingSource or null`

      The settings level `reply_mode` comes from: the channel when it stores one. With `include_inherited=true` and no stored mode it is `default`.

  - `updated_at: string`

    Time Claude Tag's record of the channel last changed. It moves on every change to a setting, and can also move when something no response holds changes, so a later value says to read the channel again, not that a setting changed. Attaching or detaching a Bundle does not by itself move it.

    format: date-time

## Errors

Any method can also return the general [HTTP errors](https://platform.claude.com/docs/en/api/errors?sdk=http).

Each code below is the value of `error.details.error_code` in the response body.

- `api_key_scope_missing` (HTTP status 403)

  The API key lacks the scope the request needs: `read:claude_tag` for a read, `write:claude_tag` for a change.

- `claude_tag_writes_not_enabled` (HTTP status 403)

  Changes through the Claude Tag API are not enabled for the organization.

- `compliance_configuration_restricted` (HTTP status 403)

  The organization's compliance configuration does not let Claude Tag store anything new.

- `organization_level_scoped_api_key_required` (HTTP status 403)

  The credential is not a scoped API key that is bound at the organization level.

- `environment_not_found` (HTTP status 404)

  `settings.environment_id` names no Environment within the organization's reach.

- `slack_channel_set_up_environment_not_found` (HTTP status 404)

  `settings.environment_id` names no Environment within the organization's reach, and the request had set the channel up by then. The channel stays set up with every setting unset.

- `slack_channel_set_up_settings_conflict` (HTTP status 409)

  The request set the channel up, and something else then changed the channel or removed it. Nothing of `settings` was stored.

## Example

```bash
curl https://api.anthropic.com/v1/organizations/claude_tag/slack_channels/$ID \
    -H 'Content-Type: application/json' \
    -H 'anthropic-version: 2026-10-21' \
    -H 'anthropic-beta: experimental-claude-tag-2026-10-21' \
    -H "Authorization: Bearer $ANTHROPIC_API_KEY" \
    -d '{
          "settings": {}
        }'
```

### Response (200)

```json
{
  "id": "id",
  "created_at": "2019-12-27T18:11:19.117Z",
  "settings": {
    "enabled": true,
    "environment_id": "environment_id",
    "guest_policy": {
      "type": "allow"
    },
    "instructions": "instructions",
    "model": "model",
    "reply_mode": {
      "type": "automatic"
    }
  },
  "slack": {
    "channel_id": "C0456EFGH",
    "workspace_id": "T0123ABCD"
  },
  "sources": {
    "enabled": {
      "slack_channel_id": "slack_channel_id",
      "type": "slack_channel"
    },
    "environment_id": {
      "slack_channel_id": "slack_channel_id",
      "type": "slack_channel"
    },
    "guest_policy": {
      "slack_channel_id": "slack_channel_id",
      "type": "slack_channel"
    },
    "instructions": [
      {
        "slack_channel_id": "slack_channel_id",
        "type": "slack_channel"
      }
    ],
    "model": {
      "slack_channel_id": "slack_channel_id",
      "type": "slack_channel"
    },
    "reply_mode": {
      "slack_channel_id": "slack_channel_id",
      "type": "slack_channel"
    }
  },
  "type": "slack_channel",
  "updated_at": "2019-12-27T18:11:19.117Z"
}
```