---
title: Update Slack Workspace
url: https://platform.claude.com/docs/en/api/beta/organization/claude_tag/slack_workspaces/update
---

# Update Slack Workspace

**POST** `/v1/organizations/claude_tag/slack_workspaces/{id}`

Change the settings a Slack workspace stores. The update is partial: a setting left out is unchanged, and a setting sent as null is cleared, so the workspace inherits it. If any value is refused, no setting in the request is stored.

## Path parameters

- `id: string`

  The workspace's identifier, starting with `slws_`.

## Headers

- `"anthropic-version": optional string`

  The version of the Claude API you want to use.

  Read more about versioning and our version history [here](https://platform.claude.com/docs/en/api/versioning?sdk=http).

- `"anthropic-beta": optional array of AnthropicBeta`

  This endpoint is in beta: requests must send `experimental-claude-tag-2026-10-21` in this header.

  - `string`

  - `"computer-use-2024-10-22"`

  - `"computer-use-2025-01-24"`

  - `"output-128k-2025-02-19"`

  - `"mcp-client-2025-04-04"`

  - `"mcp-client-2025-11-20"`

  - `"dev-full-thinking-2025-05-14"`

  - `"interleaved-thinking-2025-05-14"`

  - `"code-execution-2025-05-22"`

  - `"context-1m-2025-08-07"`

  - `"context-management-2025-06-27"`

  - `"model-context-window-exceeded-2025-08-26"`

  - `"fast-mode-2026-02-01"`

  - `"output-300k-2026-03-24"`

  - `"user-profiles-2026-03-24"`

  - `"user-profiles-2026-08-18"`

  - `"user-profiles-2026-09-04"`

  - `"advisor-tool-2026-03-01"`

  - `"managed-agents-2026-04-01"`

  - `"dreaming-2026-04-21"`

  - `"thinking-token-count-2026-05-13"`

  - `"server-side-fallback-2026-06-01"`

  - `"server-side-fallback-2026-07-01"`

  - `"fallback-credit-2026-06-01"`

  - `"fallback-credit-2026-07-01"`

  - `"agent-memory-2026-07-22"`

  - `"mid-conversation-tool-changes-2026-07-01"`

  - `"compact-2026-01-12"`

  - `"computer-use-2025-11-24"`

  - `"mcp-tunnels-2026-06-22"`

  - `"structured-outputs-2025-11-13"`

  - `"task-budgets-2026-03-13"`

  - `"thinking-display-updates-2026-08-18"`

  - `"mid-conversation-output-config-2026-07-01"`

  - `"thinking-binding-controls-2026-08-01"`

  - `"mid-conversation-system-clear-at-2026-08-21"`

  - `"compact-2026-09-04"`

  - `"inline-tools-2026-09-15"`

  - `"mcp-client-2026-09-15"`

  - `"ce-plugins-2026-09-01"`

  - `"spend-limit-reads-2026-09-26"`

  - `"telemetry-destinations-2026-08-11"`

  - `"webhooks-2026-10-07"`

  - `"admin-user-sign-out-2026-10-08"`

  - `"message-threads-2026-08-12"`

  - `"analytics-usage-cost-2026-08-24"`

  - `"experimental-claude-tag-2026-10-21"`

  - `"admin-ip-allowlist-2026-10-22"`

  - `"ce-claude-code-managed-settings-2026-10-06"`

  - `"ce-connectors-2026-09-16"`

  - `"ce-project-tags-2026-10-09"`

  - `"efs-2026-10-01"`

  - `"google-managed-data-controls-2026-09-01"`

  - `"mcp-client-2026-11-21"`

  - `"platform-efs-attestation-2026-11-05"`

  - `"resumption-2026-10-08"`

  - `"thinking-display-titles-2026-12-01"`

  - `"user-profiles-billing-2026-10-01"`

## Body parameters

- `settings: BetaClaudeTagSettingsUpdate`

  The settings to change.

  - `enabled: optional boolean or null`

    Whether Claude is on. `true` on a channel turns Claude on in it even when its workspace stores `false`. Null clears it.

  - `environment_id: optional string or null`

    The environment Claude's sessions run in: the identifier of an active environment of the organization, starting with `env_`, or of a self-hosted runner pool of the organization that every member may use, starting with `ccpool_`. Null clears it.

    minLength: 1, maxLength: 64

  - `guest_policy: optional BetaClaudeTagGuestPolicy or null`

    What Claude does in a channel while a Slack guest is in it. Null clears it.

    - `BetaClaudeTagGuestPolicyAllow object`

      Claude answers in the channel.

      - `type: "allow"`

    - `BetaClaudeTagGuestPolicyRestrict object`

      Claude does not answer in the channel.

      - `type: "restrict"`

    - `BetaClaudeTagGuestPolicyChannelOnly object`

      Claude answers with only the Bundles attached to the channel itself.

      - `type: "channel_only"`

  - `instructions: optional string or null`

    Instructions for Claude, up to 8,192 characters after leading and trailing white space is trimmed. Null or blank text clears them.

  - `model: optional string or null`

    The model Claude uses: the identifier of a model, or the name of a model line, that the organization is entitled to for Claude Tag. Null clears it.

    minLength: 1, maxLength: 128

  - `reply_mode: optional BetaClaudeTagReplyMode or null`

    How Claude takes part in the channel: `automatic`, `mention_only`, `always_awake` or `thread`. Only a channel takes one: an update of a workspace that sends a value is refused, and one that sends null changes nothing. Null never clears it: sent to a channel that stores none it changes nothing, and sent to a channel that stores one it is refused, because a stored reply mode can be changed but never cleared; a caller that wants Claude's default behavior sends `automatic`.

    - `BetaClaudeTagReplyModeAutomatic object`

      Claude reads along and joins in when it can help, and pauses on its own in quiet or busy channels.

      - `type: "automatic"`

    - `BetaClaudeTagReplyModeMentionOnly object`

      Claude replies only when it is @-mentioned.

      - `type: "mention_only"`

    - `BetaClaudeTagReplyModeAlwaysAwake object`

      Like `automatic`, but Claude never pauses on its own. Available where it is enabled for the channel.

      - `type: "always_awake"`

    - `BetaClaudeTagReplyModeThread object`

      Every new top-level message in the channel gets its own reply from Claude, in a thread under it. Available where it is enabled for the channel, and only once Claude has been used in the channel.

      - `type: "thread"`

## Returns

- `BetaClaudeTagSlackWorkspace object`

  A Slack workspace the organization has connected, itself or through its Slack Enterprise Grid, with the settings it stores or, with `include_inherited`, the settings that apply in it.

  - `type: "slack_workspace"`

  - `id: string`

    The workspace's identifier. Starts with `slws_`. It does not change for as long as the workspace is set up. A workspace that is removed and set up again has a new one, and the old one keeps returning 404; look the workspace up by its Slack identifier for the new one.

  - `created_at: string`

    Time the workspace was set up, by whichever route. It does not change for as long as `id` does not.

    format: date-time

  - `settings: BetaClaudeTagSettings`

    What the workspace itself stores or, with `include_inherited`, what applies in it. `sources` says which.

    - `enabled: boolean or null`

      Whether Claude is on. The nearest settings level that sets it decides.

    - `environment_id: string or null`

      The environment Claude's sessions run in, starting with `env_`, or the identifier of a self-hosted runner pool, starting with `ccpool_`. The nearest settings level that sets it decides.

    - `guest_policy: BetaClaudeTagGuestPolicy or null`

      What Claude does in a channel while a Slack guest is in it. The nearest settings level that sets it decides.

      - `BetaClaudeTagGuestPolicyAllow object`

        Claude answers in the channel.

        - `type: "allow"`

      - `BetaClaudeTagGuestPolicyRestrict object`

        Claude does not answer in the channel.

        - `type: "restrict"`

      - `BetaClaudeTagGuestPolicyChannelOnly object`

        Claude answers with only the Bundles attached to the channel itself.

        - `type: "channel_only"`

    - `instructions: string or null`

      Instructions for Claude. Instructions add up: the text of every settings level that sets it is joined, broadest first.

    - `model: string or null`

      The model Claude uses: a model identifier or the name of a model line. The nearest settings level that sets it decides. When none does, Claude uses the product's default model.

    - `reply_mode: BetaClaudeTagReplyMode or null`

      How Claude takes part in the channel. Only a channel stores one, and no settings level passes one on, so it is always null on a workspace. Null on a channel means the channel stores none yet: Claude then follows the reply mode chosen in Slack, if one was, else `automatic`. A stored reply mode can be changed but never cleared.

      - `BetaClaudeTagReplyModeAutomatic object`

        Claude reads along and joins in when it can help, and pauses on its own in quiet or busy channels.

        - `type: "automatic"`

      - `BetaClaudeTagReplyModeMentionOnly object`

        Claude replies only when it is @-mentioned.

        - `type: "mention_only"`

      - `BetaClaudeTagReplyModeAlwaysAwake object`

        Like `automatic`, but Claude never pauses on its own. Available where it is enabled for the channel.

        - `type: "always_awake"`

      - `BetaClaudeTagReplyModeThread object`

        Every new top-level message in the channel gets its own reply from Claude, in a thread under it. Available where it is enabled for the channel, and only once Claude has been used in the channel.

        - `type: "thread"`

  - `slack: BetaClaudeTagSlackWorkspaceIdentifiers`

    Slack's own identifier for the workspace.

    - `workspace_id: string`

      Slack's identifier for the workspace, starting with `T`, such as `T0123ABCD`.

  - `sources: BetaClaudeTagSettingSources`

    For each setting, the settings level its value in `settings` comes from.

    - `enabled: BetaClaudeTagSettingSource or null`

      The settings level `enabled` comes from.

      - `BetaClaudeTagSlackChannelSettingSource object`

        The value comes from the addressed Slack channel itself.

        - `type: "slack_channel"`

        - `slack_channel_id: string`

          The channel's identifier, starting with `slch_`.

      - `BetaClaudeTagSlackWorkspaceSettingSource object`

        The value comes from a Slack workspace of the organization.

        - `type: "slack_workspace"`

        - `slack_workspace_id: string`

          The workspace's identifier, starting with `slws_`.

      - `BetaClaudeTagSlackParentChannelSettingSource object`

        The value comes from the channel that a code channel was started from. A parent channel contributes `instructions` and `environment_id` only.

        - `type: "slack_parent_channel"`

        - `slack_channel_id: string`

          The parent channel's identifier, starting with `slch_`.

      - `BetaClaudeTagSlackDefaultSettingSource object`

        The value comes from the organization's Slack defaults, which have no identifier.

        - `type: "slack_default"`

      - `BetaClaudeTagDefaultSettingSource object`

        No settings level sets a value, and the built-in default applies.

        - `type: "default"`

      - `BetaClaudeTagSlackGridChannelSettingSource object`

        The value comes from the addressed channel as it is set up under another workspace of its Enterprise Grid: a channel shared across the Grid keeps one Slack channel identifier in every workspace that sees it.

        - `type: "slack_grid_channel"`

        - `slack: BetaClaudeTagSlackChannelIdentifiers`

          Slack's own identifiers for the channel under that other workspace.

          - `channel_id: string`

            Slack's identifier for the channel, starting with `C` or `G`, such as `C0456EFGH`.

            minLength: 2, maxLength: 32

          - `workspace_id: string`

            Slack's identifier for the workspace the channel is in, starting with `T`, such as `T0123ABCD`.

            minLength: 2, maxLength: 32

    - `environment_id: BetaClaudeTagSettingSource or null`

      The settings level `environment_id` comes from.

    - `guest_policy: BetaClaudeTagSettingSource or null`

      The settings level `guest_policy` comes from.

    - `instructions: array of BetaClaudeTagSettingSource`

      Every settings level that contributes text to `instructions`, broadest first, in the order their text is joined. Empty when none does.

      - `BetaClaudeTagSlackChannelSettingSource object`

        The value comes from the addressed Slack channel itself.

      - `BetaClaudeTagSlackWorkspaceSettingSource object`

        The value comes from a Slack workspace of the organization.

      - `BetaClaudeTagSlackParentChannelSettingSource object`

        The value comes from the channel that a code channel was started from. A parent channel contributes `instructions` and `environment_id` only.

      - `BetaClaudeTagSlackDefaultSettingSource object`

        The value comes from the organization's Slack defaults, which have no identifier.

      - `BetaClaudeTagDefaultSettingSource object`

        No settings level sets a value, and the built-in default applies.

      - `BetaClaudeTagSlackGridChannelSettingSource object`

        The value comes from the addressed channel as it is set up under another workspace of its Enterprise Grid: a channel shared across the Grid keeps one Slack channel identifier in every workspace that sees it.

    - `model: BetaClaudeTagSettingSource or null`

      The settings level `model` comes from.

    - `reply_mode: BetaClaudeTagSettingSource or null`

      The settings level `reply_mode` comes from: the channel when it stores one. With `include_inherited=true` and no stored mode it is `default`.

  - `updated_at: string`

    Time Claude Tag's record of the workspace last changed. It moves on every change to a setting, and can also move when something no response holds changes, so a later value says to read the workspace again, not that a setting changed. Attaching or detaching a Bundle does not by itself move it.

    format: date-time

## Errors

Any method can also return the general [HTTP errors](https://platform.claude.com/docs/en/api/errors?sdk=http).

Each code below is the value of `error.details.error_code` in the response body.

- `api_key_scope_missing` (HTTP status 403)

  The API key lacks the scope the request needs: `read:claude_tag` for a read, `write:claude_tag` for a change.

- `claude_tag_writes_not_enabled` (HTTP status 403)

  Changes through the Claude Tag API are not enabled for the organization.

- `compliance_configuration_restricted` (HTTP status 403)

  The organization's compliance configuration does not let Claude Tag store anything new.

- `organization_level_scoped_api_key_required` (HTTP status 403)

  The credential is not a scoped API key that is bound at the organization level.

- `environment_not_found` (HTTP status 404)

  `settings.environment_id` names no Environment within the organization's reach.

- `slack_channel_set_up_environment_not_found` (HTTP status 404)

  `settings.environment_id` names no Environment within the organization's reach, and the request had set the channel up by then. The channel stays set up with every setting unset.

- `slack_channel_set_up_settings_conflict` (HTTP status 409)

  The request set the channel up, and something else then changed the channel or removed it. Nothing of `settings` was stored.

## Example

```bash
curl https://api.anthropic.com/v1/organizations/claude_tag/slack_workspaces/$ID \
    -H 'Content-Type: application/json' \
    -H 'anthropic-version: 2026-10-21' \
    -H 'anthropic-beta: experimental-claude-tag-2026-10-21' \
    -H "Authorization: Bearer $ANTHROPIC_API_KEY" \
    -d '{
          "settings": {
            "enabled": true,
            "instructions": "Keep replies short."
          }
        }'
```

### Response (200)

```json
{
  "id": "id",
  "created_at": "2019-12-27T18:11:19.117Z",
  "settings": {
    "enabled": true,
    "environment_id": "environment_id",
    "guest_policy": {
      "type": "allow"
    },
    "instructions": "instructions",
    "model": "model",
    "reply_mode": {
      "type": "automatic"
    }
  },
  "slack": {
    "workspace_id": "workspace_id"
  },
  "sources": {
    "enabled": {
      "slack_channel_id": "slack_channel_id",
      "type": "slack_channel"
    },
    "environment_id": {
      "slack_channel_id": "slack_channel_id",
      "type": "slack_channel"
    },
    "guest_policy": {
      "slack_channel_id": "slack_channel_id",
      "type": "slack_channel"
    },
    "instructions": [
      {
        "slack_channel_id": "slack_channel_id",
        "type": "slack_channel"
      }
    ],
    "model": {
      "slack_channel_id": "slack_channel_id",
      "type": "slack_channel"
    },
    "reply_mode": {
      "slack_channel_id": "slack_channel_id",
      "type": "slack_channel"
    }
  },
  "type": "slack_workspace",
  "updated_at": "2019-12-27T18:11:19.117Z"
}
```