---
title: Update User
url: https://platform.claude.com/docs/en/api/beta/organization/users/update
---

# Update User

**POST** `/v1/organizations/users/{user_id}`

Update a member's organization role.

## Path parameters

- `user_id: string`

  ID of the User.

## Headers

- `"anthropic-version": optional string`

  The version of the Claude API you want to use.

  Read more about versioning and our version history [here](https://platform.claude.com/docs/en/api/versioning?sdk=http).

## Body parameters

- `role: "billing" or "claude_code_user" or "developer" or 2 more`

  New role for the User.

  The accepted values depend on the organization type. Console and API organizations accept `user`, `developer`, `billing`, and `claude_code_user`; `admin` cannot be assigned through the API. Claude Enterprise organizations accept `user` and `managed`; changing a User's role to `managed` requires the `write:rbac_groups` scope in addition to `write:members`.

  - `"billing"`

  - `"claude_code_user"`

  - `"developer"`

  - `"managed"`

  - `"user"`

## Returns

- `BetaOrganizationUser object`

  - `type: "user"`

    Object type.

    For Users, this is always `"user"`.

    default: user

  - `id: string`

    ID of the User.

  - `added_at: string`

    RFC 3339 datetime string indicating when the User joined the Organization.

    format: date-time

  - `email: string`

    Email of the User.

  - `name: string`

    Name of the User.

  - `role: BetaOrganizationRole`

    Organization role of the User.

    - `"admin"`

    - `"billing"`

    - `"claude_code_user"`

    - `"developer"`

    - `"managed"`

    - `"membership_admin"`

    - `"owner"`

    - `"primary_owner"`

    - `"user"`

## Errors

Any method can also return the general [HTTP errors](https://platform.claude.com/docs/en/api/errors?sdk=http).

Each code below is the value of `error.details.error_code` in the response body.

- `sandbox_egress_restricted` (HTTP status 403)

  The request came from a Claude sandbox with restricted network access, which is not allowed to make this request. Send it from outside the sandbox, or from a sandbox with unrestricted network access.

## Example

```bash
curl https://api.anthropic.com/v1/organizations/users/$USER_ID \
    -H 'Content-Type: application/json' \
    -H 'anthropic-version: 2026-10-21' \
    -H "Authorization: Bearer $ANTHROPIC_API_KEY" \
    -d '{
          "role": "user"
        }'
```

### Response (200)

```json
{
  "id": "user_01WxYzAbCdEfGhJkMnPqRsTu",
  "added_at": "2024-10-30T23:58:27.427722Z",
  "email": "user@example.com",
  "name": "Jane Doe",
  "role": "admin",
  "type": "user"
}
```