---
title: Update User Profile
url: https://platform.claude.com/docs/en/api/beta/user_profiles/update
---

# Update User Profile

**POST** `/v1/user_profiles/{user_profile_id}`

Change the details of a user profile, leaving the fields that you don't send as they are.

See the [User profiles guide](https://platform.claude.com/docs/en/manage-claude/user-profiles?sdk=http#update-a-profile) for how each field is updated.

## Path parameters

- `user_profile_id: string`

  The ID of the user profile to update (`uprof_...`).

## Headers

- `"anthropic-version": optional string`

  The version of the Claude API you want to use.

  Read more about versioning and our version history [here](https://platform.claude.com/docs/en/api/versioning?sdk=http).

- `"anthropic-beta": optional array of AnthropicBeta`

  Optional header to specify the beta version(s) you want to use.

  - `string`

  - `"computer-use-2024-10-22"`

  - `"computer-use-2025-01-24"`

  - `"output-128k-2025-02-19"`

  - `"mcp-client-2025-04-04"`

  - `"mcp-client-2025-11-20"`

  - `"dev-full-thinking-2025-05-14"`

  - `"interleaved-thinking-2025-05-14"`

  - `"code-execution-2025-05-22"`

  - `"context-1m-2025-08-07"`

  - `"context-management-2025-06-27"`

  - `"model-context-window-exceeded-2025-08-26"`

  - `"fast-mode-2026-02-01"`

  - `"output-300k-2026-03-24"`

  - `"user-profiles-2026-03-24"`

  - `"user-profiles-2026-08-18"`

  - `"user-profiles-2026-09-04"`

  - `"advisor-tool-2026-03-01"`

  - `"managed-agents-2026-04-01"`

  - `"dreaming-2026-04-21"`

  - `"thinking-token-count-2026-05-13"`

  - `"server-side-fallback-2026-06-01"`

  - `"server-side-fallback-2026-07-01"`

  - `"fallback-credit-2026-06-01"`

  - `"fallback-credit-2026-07-01"`

  - `"agent-memory-2026-07-22"`

  - `"mid-conversation-tool-changes-2026-07-01"`

  - `"compact-2026-01-12"`

  - `"computer-use-2025-11-24"`

  - `"mcp-tunnels-2026-06-22"`

  - `"structured-outputs-2025-11-13"`

  - `"task-budgets-2026-03-13"`

  - `"thinking-display-updates-2026-08-18"`

  - `"mid-conversation-output-config-2026-07-01"`

  - `"thinking-binding-controls-2026-08-01"`

  - `"mid-conversation-system-clear-at-2026-08-21"`

  - `"compact-2026-09-04"`

  - `"inline-tools-2026-09-15"`

  - `"mcp-client-2026-09-15"`

  - `"ce-plugins-2026-09-01"`

  - `"spend-limit-reads-2026-09-26"`

  - `"telemetry-destinations-2026-08-11"`

  - `"webhooks-2026-10-07"`

  - `"admin-user-sign-out-2026-10-08"`

  - `"message-threads-2026-08-12"`

  - `"analytics-usage-cost-2026-08-24"`

  - `"experimental-claude-tag-2026-10-21"`

  - `"admin-ip-allowlist-2026-10-22"`

  - `"ce-claude-code-managed-settings-2026-10-06"`

  - `"ce-connectors-2026-09-16"`

  - `"ce-project-tags-2026-10-09"`

  - `"efs-2026-10-01"`

  - `"google-managed-data-controls-2026-09-01"`

  - `"mcp-client-2026-11-21"`

  - `"platform-efs-attestation-2026-11-05"`

  - `"resumption-2026-10-08"`

  - `"thinking-display-titles-2026-12-01"`

  - `"user-profiles-billing-2026-10-01"`

- `"anthropic-workspace-id": optional string`

  Optional header to select the Workspace for this request. The value is a Workspace ID (for example, `wrkspc_011CZkZaBF1tNoB5wlCeusgy`).

  Only needed for credentials that can act on more than one Workspace. A credential that belongs to a specific Workspace may omit it; if sent, it must match that Workspace.

## Body parameters

- `access_type: optional "application" or "passthrough" or null`

  If present, replaces the stored access type. Omit to leave unchanged.

  - `"application"`

    The user profile represents an individual end-user of a product that the platform builds on the API. New profiles get this value by default.

  - `"passthrough"`

    The user profile represents a company that the platform resells Claude access to.

- `external_user_details: optional BetaUserProfileExternalUserDetailsParams`

  Details about the entity this profile represents, as the platform states them. Each field sent replaces the stored value; omit a field to leave it unchanged. Once set, a value cannot be cleared and `null` is rejected. Not accepted under the legacy `user-profiles-2026-03-24` and `user-profiles-2026-08-18` beta headers.

  - `account_status: optional "active" or "suspended" or "blocked" or null`

    The status of the entity's account on the platform: `active`, `suspended` or `blocked`.

    - `"active"`

      The platform has neither restricted nor barred the account of the entity that the user profile represents.

    - `"suspended"`

      The platform has restricted the account of the entity that the user profile represents and may restore it.

    - `"blocked"`

      The platform has barred the account of the entity that the user profile represents.

  - `country: optional string or null`

    The country of the entity (not of the platform), as the platform determines it: an ISO 3166-1 alpha-2 code in upper case, for example `US`. Only the form, two uppercase ASCII letters, is checked.

    pattern: ^[A-Z]{2}$

  - `email_hash: optional string or null`

    A hash of the entity's email address, computed by the platform. Anthropic treats it as an opaque string and does not prescribe the hash function. 1 to 255 characters.

    minLength: 1, maxLength: 255

  - `entity_type: optional "individual" or "business" or "non_profit" or "government" or null`

    What kind of entity the profile represents: `individual`, `business`, `non_profit` or `government`.

    - `"individual"`

    - `"business"`

    - `"non_profit"`

    - `"government"`

  - `name_hash: optional string or null`

    A hash of the entity's name, computed by the platform. Anthropic treats it as an opaque string and does not prescribe the hash function. 1 to 255 characters.

    minLength: 1, maxLength: 255

  - `onboarded_at: optional string`

    When the entity opened its account with the platform, in RFC 3339 format: for an `application` profile, when the end-user signed up; for a `passthrough` profile, when the company became the platform's customer. Must be a complete timestamp no more than 1 minute in the future.

    format: date-time

  - `reference_id: optional string or null`

    The platform's own reference for the entity, for example the key of the end-user's row in the platform's database. Not interpreted by Anthropic and not enforced unique. 1 to 255 characters.

    minLength: 1, maxLength: 255

- `metadata: optional map[string]`

  Key-value pairs to merge into the stored metadata. Keys provided overwrite existing values. To remove a key, set its value to an empty string. Keys not provided are left unchanged. Maximum 16 keys, with keys up to 64 characters and values up to 512 characters.

- `name: optional string or null`

  If present, replaces the stored name. Omit to leave unchanged. Maximum 255 characters.

  minLength: 1, maxLength: 255

- `policy_attestations: optional map[BetaUserProfilePolicyAttestationParams]`

  Policy attestations to merge into the stored set, keyed by attestation key (for example `efs_edc_20261119`). Each value says how the platform established the attestation, and replaces the stored value whole. A key sent with `null` is withdrawn. Keys not provided are left unchanged. Keys must be attestation keys that Anthropic has published; any other key is rejected. Needs the `platform-efs-attestation-2026-11-05` beta header, and only platforms that Anthropic has approved for this can send it.

  - `BetaUserProfilePolicyAttestationListMatch object`

    The platform found the end customer in a version of the attestation key's eligibility list.

    - `type: "list"`

    - `eligibility_list_id: string`

      ID of the version of the attestation key's eligibility list in which the platform found the end customer, prefixed `elst_`.

  - `BetaUserProfilePolicyAttestationDefinition object`

    The platform itself applied the definition in the attestation key's policy. Only platforms that Anthropic has approved to apply the definition themselves may use this type. Others use `list`.

    - `type: "policy"`

## Returns

- `BetaUserProfile object`

  A record of an entity that the platform serves through the API, such as an end-user of the platform's product or a company that the platform resells Claude access to.

  A Messages, Message Batches or token counting request can send a profile's `id` in the `anthropic-user-profile-id` header to attribute the request to that entity.

  - `type: "user_profile"`

    Object type. Always `user_profile`.

  - `id: string`

    Unique identifier for this user profile, prefixed `uprof_`.

  - `access_type: "application" or "passthrough"`

    How the platform uses the API for this entity: `application` (default) or `passthrough`. Absent under the legacy `user-profiles-2026-03-24` beta header.

    - `"application"`

      The user profile represents an individual end-user of a product that the platform builds on the API. New profiles get this value by default.

    - `"passthrough"`

      The user profile represents a company that the platform resells Claude access to.

  - `created_at: string`

    When this user profile was created, in RFC 3339 format.

    format: date-time

  - `enforcement_actions: array of BetaUserProfileEnforcementAction`

    The enforcement actions open on this profile; empty when none is open. Absent under the `user-profiles-2026-09-04` and earlier beta headers.

    - `BetaUserProfileEnforcementActionRestriction object`

      Anthropic has limited how it serves the end user until the action is resolved. The end user may still be served in part.

      - `type: "restriction"`

      - `id: string`

        The action's ID (`enac_...`), stable while the action is open.

      - `action: BetaUserProfileEnforcementActionNextStep or null`

        The next step on the action: `verify` or `null`. `verify`: the end user can clear it now by passing an identity check. `null`: there is nothing the end user can do now to clear it, including while Anthropic reviews an identity check the end user submitted.

      - `expires_at: string or null`

        When the action ends on its own, in RFC 3339 format; it stops showing once this time has passed. `null` when it has no end date, and always `null` when `reason` is `account_compromise`.

        format: date-time

      - `opened_at: string`

        When Anthropic opened the action, in RFC 3339 format.

        format: date-time

      - `reason: BetaUserProfileEnforcementActionReason`

        Why Anthropic placed the limit: `unsupported_region`, `fraud_or_abuse`, `high_harm`, `usage_policy_violation`, `account_compromise` or `unspecified`.

        - `"unsupported_region"`

        - `"fraud_or_abuse"`

        - `"high_harm"`

        - `"usage_policy_violation"`

        - `"account_compromise"`

        - `"unspecified"`

    - `BetaUserProfileEnforcementActionBan object`

      Anthropic has stopped serving the end user where the ban applies and does not plan to serve them there again.

      - `type: "ban"`

      - `id: string`

        The action's ID (`enac_...`), stable while the action is open.

      - `action: BetaUserProfileEnforcementActionNextStep or null`

        Always `null`: the end user cannot clear a ban.

      - `expires_at: string or null`

        Always `null`: a ban has no end date.

        format: date-time

      - `opened_at: string`

        When Anthropic opened the action, in RFC 3339 format.

        format: date-time

      - `reason: BetaUserProfileEnforcementActionReason`

        Why Anthropic placed the limit: `unsupported_region`, `fraud_or_abuse`, `high_harm`, `usage_policy_violation`, `account_compromise` or `unspecified`.

  - `enforcement_status: BetaUserProfileEnforcementStatus`

    Anthropic's enforcement status of this profile, from its open enforcement actions and any identity check under review, by the first rule that applies: `banned` while any open action is a `ban`; `pending` while a restriction that an identity check can clear is open, the end user has submitted that check, Anthropic's review of it has not ended, and no open action's `reason` is `account_compromise`; `restricted` while any action is open; `unrestricted` while none is. Absent under the `user-profiles-2026-09-04` and earlier beta headers.

    - `"unrestricted"`

    - `"pending"`

    - `"restricted"`

    - `"banned"`

  - `external_user_details: BetaUserProfileExternalUserDetails`

    Details about the entity this profile represents, as the platform states them; not verified by Anthropic. Every field is present, `null` until the platform supplies a value. Absent under the legacy `user-profiles-2026-03-24` and `user-profiles-2026-08-18` beta headers, which serve `reference_id` as the top-level `external_id` and, under `user-profiles-2026-08-18`, `onboarded_at` as `external_user_onboarded_at`.

    - `account_status: "active" or "suspended" or "blocked" or null`

      The status of the entity's account on the platform: `active`, `suspended` or `blocked`. `null` until the platform supplies one.

      - `"active"`

        The platform has neither restricted nor barred the account of the entity that the user profile represents.

      - `"suspended"`

        The platform has restricted the account of the entity that the user profile represents and may restore it.

      - `"blocked"`

        The platform has barred the account of the entity that the user profile represents.

    - `country: string or null`

      The country the platform associates with the entity, as an ISO 3166-1 alpha-2 code. `null` until the platform supplies one.

    - `email_hash: string or null`

      The platform-computed hash of the entity's email address. `null` until the platform supplies one.

    - `entity_type: "individual" or "business" or "non_profit" or "government" or null`

      What kind of entity the profile represents: `individual`, `business`, `non_profit` or `government`. `null` until the platform supplies one.

      - `"individual"`

      - `"business"`

      - `"non_profit"`

      - `"government"`

    - `name_hash: string or null`

      The platform-computed hash of the entity's name. `null` until the platform supplies one.

    - `onboarded_at: string or null`

      When the entity opened its account with the platform, as stated by the platform, in RFC 3339 format (UTC). `null` until the platform supplies one.

      format: date-time

    - `reference_id: string or null`

      The platform's own reference for the entity. `null` until the platform supplies one.

  - `metadata: map[string]`

    Arbitrary key-value metadata. Maximum 16 pairs, keys up to 64 chars, values up to 512 chars.

  - `name: string or null`

    Real-world name of the entity this profile represents (company or individual). For a company the platform resells Claude access to (`access_type` `passthrough`) this is that company's name. `null` until the platform supplies one.

  - `policy_attestations: map[BetaUserProfilePolicyAttestation]`

    Policy attestations recorded on this profile, keyed by attestation key (for example `efs_edc_20261119`). Each value says how the platform established the attestation. Send the `platform-efs-attestation-2026-11-05` beta header to read these; without that header this can be `{}` whatever the profile holds.

    - `BetaUserProfilePolicyAttestationListMatch object`

      The platform found the end customer in a version of the attestation key's eligibility list.

      - `type: "list"`

      - `eligibility_list_id: string`

        ID of the version of the attestation key's eligibility list in which the platform found the end customer, prefixed `elst_`.

    - `BetaUserProfilePolicyAttestationDefinition object`

      The platform itself applied the definition in the attestation key's policy. Only platforms that Anthropic has approved to apply the definition themselves may use this type. Others use `list`.

      - `type: "policy"`

    - `BetaUserProfilePolicyAttestationUnspecified object`

      The attestation was recorded without saying how it was established.

      - `type: "unspecified"`

  - `programs: BetaUserProfilePrograms`

    The profile's standing in each Anthropic program, such as the Cyber Verification Program. Present when the request sends no user-profiles beta header; absent under the `user-profiles-2026-09-04` and earlier beta headers, which serve `trust_grants` instead.

    - `cyber: BetaUserProfileCyberProgram or null`

      The profile's standing in the Cyber Verification Program. `null` when the profile has no status in it. Only retrieving the profile gives the full answer: a list or update response can show `null`, or a status other than `active`, for a profile that reads `active` when retrieved.

      - `requirements: BetaUserProfileCyberRequirements or null`

        What a request that names the profile must allow to get the relaxed safeguards of every `active` tier. `null` when no tier is `active`, and wherever `tiers` is `{}`.

        - `data_retention: boolean`

          Whether Anthropic must be able to retain the request's inference data.

        - `human_review: boolean`

          Whether Anthropic personnel must be allowed to review the data retained from the request.

      - `status: BetaUserProfileProgramStatus`

        `active` when at least one tier is `active`, or when the profile has the program's access to earlier models. That access is not a tier: a profile that has it alone reads `active` with every tier `inactive`, or with `tiers` `{}` on a response that does not report tiers. When nothing is `active`, `pending` means that an application or enrollment is under review, or that what Anthropic approved does not yet apply to this profile, and `rejected` means that the application or enrollment was declined.

        - `"active"`

          The profile is in the program.

        - `"pending"`

          The profile is not in the program yet, and something is still awaited.

        - `"rejected"`

          The profile is not in the program and nothing is awaited: Anthropic has declined, or has withdrawn an earlier approval.

      - `tiers: map[BetaUserProfileCyberTier]`

        The program's tiers, keyed by tier: `a` (Specialized Access), `b` (Red Team Access) and `c` (Defense Access). A response reports either every tier or none. When it reports them, as retrieving the profile normally does, every tier has a key, whether or not it applies to the profile. When it does not, as in the list of user profiles, `tiers` is `{}`, which does not mean that the tiers are inactive. No tier implies another, so read the tier you need. Anthropic may add tiers; ignore a key you do not recognize.

        - `status: "active" or "inactive"`

          `active` when the tier applies to the profile, otherwise `inactive`. The response does not say why a tier is `inactive`: it can be in review, declined, withdrawn, never applied for, or approved but not applied to this profile.

          - `"active"`

          - `"inactive"`

    - `efs: BetaUserProfileEfsProgram or null`

      The profile's standing in Enterprise Frontier Safeguards. `null` unless the platform's attestation for the program is in place on this profile, or the entity it represents has applied to the program. A list of user profiles does not report this program: there it reads `null` for every profile, so retrieve the profile to read it.

      - `features: map[BetaUserProfileEfsFeature]`

        The program's features, keyed by feature: `data_retention_exemption` (use of models that normally require data retention, without the data being retained), `cmek` (customer-managed encryption keys) and `storage` (customer-owned storage). Every feature that the caller's organization may read has a key, whether or not it is approved; a missing key does not mean that the feature is inactive. Anthropic may add features; ignore a key you do not recognize.

        - `status: "active" or "inactive"`

          `active` when Anthropic has approved the entity the profile represents to use the feature, otherwise `inactive`. `active` does not mean that the feature is set up or switched on, which is a separate step.

          - `"active"`

          - `"inactive"`

      - `status: BetaUserProfileProgramStatus`

        Anthropic's decision on the entity the profile represents: `pending` while it is awaited, `active` once Anthropic has approved the entity for the program, or `rejected` once Anthropic has declined or has removed the entity from the program. `active` does not mean that any one feature is approved: read the feature you need in `features`.

  - `updated_at: string`

    When this user profile was last modified, in RFC 3339 format. It normally also updates shortly after Anthropic gives the profile an approval or withdraws one. Other changes to the statuses that Anthropic reports do not always update it, so read the status itself rather than watching this timestamp.

    format: date-time

## Example

```bash
curl https://api.anthropic.com/v1/user_profiles/$USER_PROFILE_ID \
    -H 'Content-Type: application/json' \
    -H 'anthropic-version: 2026-10-21' \
    -H "Authorization: Bearer $ANTHROPIC_API_KEY" \
    -d '{
          "external_user_details": {
            "account_status": "suspended"
          }
        }'
```

### Response (200)

```json
{
  "id": "uprof_011CZkZCu8hGbp5mYRQgUmz9",
  "access_type": "application",
  "created_at": "2026-03-15T10:00:00Z",
  "enforcement_actions": [],
  "enforcement_status": "unrestricted",
  "external_user_details": {
    "account_status": "active",
    "country": "US",
    "email_hash": null,
    "entity_type": "business",
    "name_hash": null,
    "onboarded_at": "2024-11-02T08:15:00Z",
    "reference_id": "user_12345"
  },
  "metadata": {},
  "name": "Example User",
  "policy_attestations": {},
  "programs": {
    "cyber": {
      "requirements": null,
      "status": "active",
      "tiers": {
        "a": {
          "status": "inactive"
        },
        "b": {
          "status": "inactive"
        },
        "c": {
          "status": "inactive"
        }
      }
    },
    "efs": null
  },
  "type": "user_profile",
  "updated_at": "2026-03-15T10:00:00Z"
}
```

## Example (Claude Platform on AWS)

```bash
curl https://aws-external-anthropic.$AWS_REGION.api.aws/v1/user_profiles/$USER_PROFILE_ID \
    -H 'Content-Type: application/json' \
    -H 'anthropic-version: 2026-10-21' \
    --aws-sigv4 "aws:amz:$AWS_REGION:aws-external-anthropic" \
    --user "$AWS_ACCESS_KEY_ID:$AWS_SECRET_ACCESS_KEY" \
    -H "x-amz-security-token: $AWS_SESSION_TOKEN" \
    -H "anthropic-workspace-id: $ANTHROPIC_AWS_WORKSPACE_ID" \
    -d '{
          "external_user_details": {
            "account_status": "suspended"
          }
        }'
```

## Example (Google Cloud, Anthropic managed)

```bash
curl https://claude.googleapis.com/v1/projects/$ANTHROPIC_GOOGLE_CLOUD_PROJECT/locations/global/claudeOrganization/invoke/v1/user_profiles/$USER_PROFILE_ID \
    -H 'Content-Type: application/json' \
    -H 'anthropic-version: 2026-10-21' \
    -H "Authorization: Bearer $(gcloud auth application-default print-access-token)" \
    -d '{
          "external_user_details": {
            "account_status": "suspended"
          }
        }'
```