---
title: Update Work Item
url: https://platform.claude.com/docs/en/api/beta/environments/work/update
---

# Update Work Item

**POST** `/v1/environments/{environment_id}/work/{work_id}`

Update work item metadata with merge semantics.

This endpoint accepts a Claude API key. It rejects the environment key and the work item's `secret`. On [Claude Platform on AWS](https://platform.claude.com/docs/en/build-with-claude/claude-platform-on-aws?sdk=http) or [Claude Models on Google Cloud (Anthropic managed)](https://platform.claude.com/docs/en/build-with-claude/claude-models-on-google-cloud/anthropic-managed?sdk=http), use that platform's credentials instead.

## Path parameters

- `environment_id: string`

- `work_id: string`

## Headers

- `"anthropic-version": optional string`

  The version of the Claude API you want to use.

  Read more about versioning and our version history [here](https://platform.claude.com/docs/en/api/versioning?sdk=http).

- `"anthropic-beta": optional array of AnthropicBeta`

  Optional header to specify the beta version(s) you want to use.

  - `string`

  - `"computer-use-2024-10-22"`

  - `"computer-use-2025-01-24"`

  - `"output-128k-2025-02-19"`

  - `"mcp-client-2025-04-04"`

  - `"mcp-client-2025-11-20"`

  - `"dev-full-thinking-2025-05-14"`

  - `"interleaved-thinking-2025-05-14"`

  - `"code-execution-2025-05-22"`

  - `"context-1m-2025-08-07"`

  - `"context-management-2025-06-27"`

  - `"model-context-window-exceeded-2025-08-26"`

  - `"fast-mode-2026-02-01"`

  - `"output-300k-2026-03-24"`

  - `"user-profiles-2026-03-24"`

  - `"user-profiles-2026-08-18"`

  - `"user-profiles-2026-09-04"`

  - `"advisor-tool-2026-03-01"`

  - `"managed-agents-2026-04-01"`

  - `"dreaming-2026-04-21"`

  - `"thinking-token-count-2026-05-13"`

  - `"server-side-fallback-2026-06-01"`

  - `"server-side-fallback-2026-07-01"`

  - `"fallback-credit-2026-06-01"`

  - `"fallback-credit-2026-07-01"`

  - `"agent-memory-2026-07-22"`

  - `"mid-conversation-tool-changes-2026-07-01"`

  - `"compact-2026-01-12"`

  - `"computer-use-2025-11-24"`

  - `"mcp-tunnels-2026-06-22"`

  - `"structured-outputs-2025-11-13"`

  - `"task-budgets-2026-03-13"`

  - `"thinking-display-updates-2026-08-18"`

  - `"mid-conversation-output-config-2026-07-01"`

  - `"thinking-binding-controls-2026-08-01"`

  - `"mid-conversation-system-clear-at-2026-08-21"`

  - `"compact-2026-09-04"`

  - `"inline-tools-2026-09-15"`

  - `"mcp-client-2026-09-15"`

  - `"ce-plugins-2026-09-01"`

  - `"spend-limit-reads-2026-09-26"`

  - `"telemetry-destinations-2026-08-11"`

  - `"webhooks-2026-10-07"`

  - `"admin-user-sign-out-2026-10-08"`

  - `"message-threads-2026-08-12"`

  - `"analytics-usage-cost-2026-08-24"`

  - `"experimental-claude-tag-2026-10-21"`

  - `"admin-ip-allowlist-2026-10-22"`

  - `"ce-claude-code-managed-settings-2026-10-06"`

  - `"ce-connectors-2026-09-16"`

  - `"ce-project-tags-2026-10-09"`

  - `"efs-2026-10-01"`

  - `"google-managed-data-controls-2026-09-01"`

  - `"mcp-client-2026-11-21"`

  - `"platform-efs-attestation-2026-11-05"`

  - `"resumption-2026-10-08"`

  - `"thinking-display-titles-2026-12-01"`

  - `"user-profiles-billing-2026-10-01"`

- `"anthropic-workspace-id": optional string`

  Optional header to select the Workspace for this request. The value is a Workspace ID (for example, `wrkspc_011CZkZaBF1tNoB5wlCeusgy`).

  Only needed for credentials that can act on more than one Workspace. A credential that belongs to a specific Workspace may omit it; if sent, it must match that Workspace.

## Body parameters

- `metadata: map[string]`

  Metadata patch. Set a key to a string to upsert it, or to null to delete it. Omit the field to preserve existing metadata.

## Returns

- `BetaSelfHostedWork object`

  Work resource representing a unit of work in a self-hosted environment.

  Work items are queued when sessions are created or when long-dormant sessions
  receive new messages. The environment worker polls for work to execute in a
  self-hosted sandbox.

  - `type: "work"`

    The type of object (always 'work')

    default: work

  - `id: string`

    Work identifier (e.g., 'work_...')

  - `acknowledged_at: string or null`

    RFC 3339 timestamp when the work item was acknowledged and assigned to a self-hosted sandbox

  - `created_at: string`

    RFC 3339 timestamp when work was created

  - `data: BetaSessionWorkData`

    The actual work to be performed

    - `type: "session"`

      Type of work data

    - `id: string`

      Session identifier (e.g., 'session_...')

  - `environment_id: string`

    Environment identifier this work belongs to (e.g., `env_...`)

  - `latest_heartbeat_at: string or null`

    RFC 3339 timestamp of the most recent heartbeat

  - `metadata: map[string]`

    User-provided metadata key-value pairs associated with this work item

  - `secret: string or null`

    Credential payload used by the environment worker to execute this work item. May be populated when polling for work; null on all other retrieval paths.

  - `started_at: string or null`

    RFC 3339 timestamp when work execution started

  - `state: "queued" or "starting" or "active" or 2 more`

    Current state of the work item

    - `"queued"`

    - `"starting"`

    - `"active"`

    - `"stopping"`

    - `"stopped"`

  - `stop_requested_at: string or null`

    RFC 3339 timestamp when stop was requested

  - `stopped_at: string or null`

    RFC 3339 timestamp when work execution stopped

## Errors

Any method can also return the general [HTTP errors](https://platform.claude.com/docs/en/api/errors?sdk=http).

Each code below is the value of `error.details.error_code` in the response body.

- `claude_code_key_creator_not_member` (HTTP status 400)

  The API key belongs to the Claude Code workspace, and the user who created it is no longer a member of the organization or of that workspace.

- `invalid_metadata` (HTTP status 400)

  `metadata` has too many keys, a key or value that is too long, or a reserved key. The message names each problem.

- `organization_on_hold` (HTTP status 400)

  Anthropic has disabled the organization for trust and safety reasons. An organization disabled for any other reason, such as billing, does not get this code. `appeal_url`, when present, is where the organization can appeal.

## Example

```bash
curl https://api.anthropic.com/v1/environments/$ENVIRONMENT_ID/work/$WORK_ID \
    -H 'Content-Type: application/json' \
    -H 'anthropic-version: 2026-10-21' \
    -H 'anthropic-beta: managed-agents-2026-04-01' \
    -H "Authorization: Bearer $ANTHROPIC_API_KEY" \
    -d '{
          "metadata": {
            "foo": "string"
          }
        }'
```

### Response (200)

```json
{
  "id": "id",
  "acknowledged_at": "acknowledged_at",
  "created_at": "created_at",
  "data": {
    "id": "id",
    "type": "session"
  },
  "environment_id": "environment_id",
  "latest_heartbeat_at": "latest_heartbeat_at",
  "metadata": {
    "foo": "string"
  },
  "secret": "secret",
  "started_at": "started_at",
  "state": "queued",
  "stop_requested_at": "stop_requested_at",
  "stopped_at": "stopped_at",
  "type": "work"
}
```

## Example (Claude Platform on AWS)

```bash
curl https://aws-external-anthropic.$AWS_REGION.api.aws/v1/environments/$ENVIRONMENT_ID/work/$WORK_ID \
    -H 'Content-Type: application/json' \
    -H 'anthropic-version: 2026-10-21' \
    -H 'anthropic-beta: managed-agents-2026-04-01' \
    --aws-sigv4 "aws:amz:$AWS_REGION:aws-external-anthropic" \
    --user "$AWS_ACCESS_KEY_ID:$AWS_SECRET_ACCESS_KEY" \
    -H "x-amz-security-token: $AWS_SESSION_TOKEN" \
    -H "anthropic-workspace-id: $ANTHROPIC_AWS_WORKSPACE_ID" \
    -d '{
          "metadata": {
            "foo": "string"
          }
        }'
```

## Example (Google Cloud, Anthropic managed)

```bash
curl https://claude.googleapis.com/v1/projects/$ANTHROPIC_GOOGLE_CLOUD_PROJECT/locations/global/workspaces/$ANTHROPIC_GOOGLE_CLOUD_WORKSPACE_ID/invoke/v1/environments/$ENVIRONMENT_ID/work/$WORK_ID \
    -H 'Content-Type: application/json' \
    -H 'anthropic-version: 2026-10-21' \
    -H 'anthropic-beta: managed-agents-2026-04-01' \
    -H "Authorization: Bearer $(gcloud auth application-default print-access-token)" \
    -d '{
          "metadata": {
            "foo": "string"
          }
        }'
```