---
title: Update Workspace
url: https://platform.claude.com/docs/en/api/beta/organization/workspaces/update
---

# Update Workspace

**POST** `/v1/organizations/workspaces/{workspace_id}`

Update Workspace

## Path parameters

- `workspace_id: string`

## Headers

- `"anthropic-version": optional string`

  The version of the Claude API you want to use.

  Read more about versioning and our version history [here](https://platform.claude.com/docs/en/api/versioning?sdk=http).

- `"anthropic-beta": optional array of AnthropicBeta`

  Optional. Send `efs-2026-10-01` in this header to use this endpoint's beta features: additional parameters, accepted values and response fields.

  - `string`

  - `"computer-use-2024-10-22"`

  - `"computer-use-2025-01-24"`

  - `"output-128k-2025-02-19"`

  - `"mcp-client-2025-04-04"`

  - `"mcp-client-2025-11-20"`

  - `"dev-full-thinking-2025-05-14"`

  - `"interleaved-thinking-2025-05-14"`

  - `"code-execution-2025-05-22"`

  - `"context-1m-2025-08-07"`

  - `"context-management-2025-06-27"`

  - `"model-context-window-exceeded-2025-08-26"`

  - `"fast-mode-2026-02-01"`

  - `"output-300k-2026-03-24"`

  - `"user-profiles-2026-03-24"`

  - `"user-profiles-2026-08-18"`

  - `"user-profiles-2026-09-04"`

  - `"advisor-tool-2026-03-01"`

  - `"managed-agents-2026-04-01"`

  - `"dreaming-2026-04-21"`

  - `"thinking-token-count-2026-05-13"`

  - `"server-side-fallback-2026-06-01"`

  - `"server-side-fallback-2026-07-01"`

  - `"fallback-credit-2026-06-01"`

  - `"fallback-credit-2026-07-01"`

  - `"agent-memory-2026-07-22"`

  - `"mid-conversation-tool-changes-2026-07-01"`

  - `"compact-2026-01-12"`

  - `"computer-use-2025-11-24"`

  - `"mcp-tunnels-2026-06-22"`

  - `"structured-outputs-2025-11-13"`

  - `"task-budgets-2026-03-13"`

  - `"thinking-display-updates-2026-08-18"`

  - `"mid-conversation-output-config-2026-07-01"`

  - `"thinking-binding-controls-2026-08-01"`

  - `"mid-conversation-system-clear-at-2026-08-21"`

  - `"compact-2026-09-04"`

  - `"inline-tools-2026-09-15"`

  - `"mcp-client-2026-09-15"`

  - `"ce-plugins-2026-09-01"`

  - `"spend-limit-reads-2026-09-26"`

  - `"telemetry-destinations-2026-08-11"`

  - `"webhooks-2026-10-07"`

  - `"admin-user-sign-out-2026-10-08"`

  - `"message-threads-2026-08-12"`

  - `"analytics-usage-cost-2026-08-24"`

  - `"experimental-claude-tag-2026-10-21"`

  - `"admin-ip-allowlist-2026-10-22"`

  - `"ce-claude-code-managed-settings-2026-10-06"`

  - `"ce-connectors-2026-09-16"`

  - `"ce-project-tags-2026-10-09"`

  - `"efs-2026-10-01"`

  - `"google-managed-data-controls-2026-09-01"`

  - `"mcp-client-2026-11-21"`

  - `"platform-efs-attestation-2026-11-05"`

  - `"resumption-2026-10-08"`

  - `"thinking-display-titles-2026-12-01"`

  - `"user-profiles-billing-2026-10-01"`

## Body parameters

- `data_residency: optional BetaDataResidencyUpdateConfig or null`

  Data residency configuration for the workspace.

  - `allowed_inference_geos: optional array of BetaAllowedInferenceGeo or "unrestricted" or null`

    Permitted inference geo values. Use 'unrestricted' to allow all geos, or a list of specific geos.

    - `Geos = array of BetaAllowedInferenceGeo`

      - `"global"`

      - `"us"`

    - `"unrestricted"`

  - `default_inference_geo: optional "global" or "us" or null`

    Default inference geo applied when requests omit the parameter. Must be a member of `allowed_inference_geos` unless `allowed_inference_geos` is `"unrestricted"`.

    - `"global"`

    - `"us"`

- `display_color: optional string`

  Hex color code representing the Workspace in the Anthropic Console.

  maxLength: 7, pattern: ^#[0-9A-Fa-f]{6}$

- `external_key_id: optional string`

  ID of the customer-managed encryption key (CMEK) configuration to use for this
  Workspace. Setting this field requires CMEK to be enabled for your
  organization. When set, data stored for this Workspace is encrypted with the
  referenced key. Create key configurations with the External Keys API. On
  Claude Platform on AWS the value for an AWS KMS key is the key's ARN, and your
  organization's own key must be a single-Region key in the same Region as the
  Workspace. If that key is outside the Workspace's AWS account, it can be attached
  only by updating an active Workspace. On that platform the key is validated
  against this Workspace when it is attached, so a key-policy problem is reported
  as an error on this request. This field is write-once: once a key is attached to
  a Workspace it cannot be detached or replaced. To rotate key material, rotate
  the underlying key on your cloud KMS; the `external_key_id` stays the same.

- `inference_data_privacy: optional BetaInferenceDataPrivacyUpdateParam`

  Changes to where the Workspace's retained inference data and transcript copies go, and to whether Anthropic's human review applies. Requires the `efs-2026-10-01` `anthropic-beta` value. An omitted member is unchanged. Cannot be null. To set this field, use an OAuth token or an API key that belongs to a user or a service account. An Admin API key can only set `safeguards_storage` to `none`, and only if the organization is on zero data retention and the change doesn't detach storage.

  - `human_review: optional BetaAnthropicHumanReviewParam`

    Whether Anthropic's human review applies to the Workspace from now on. `disabled` needs Anthropic's approval. When omitted, unchanged. Cannot be null.

    - `type: "disabled" or "enabled"`

      - `"disabled"`

      - `"enabled"`

  - `safeguards_storage: optional BetaStorageMemberParam`

    Where the data Anthropic's safeguards systems retain for the Workspace goes once the change takes effect. `external` sends it to the External Storage that `external_storage_id` names. `internal` means no External Storage: it goes to Anthropic's storage or, on a cloud provider's platform, to that provider's storage. Organizations with zero data retention must use the Console to change to `internal`. For these organizations, `none` turns retention off and detaches this field's External Storage, while changing to `external` turns retention on. If an existing Workspace can't change to `external`, create a new one with that storage. When omitted, unchanged. Cannot be null.

    - `BetaInternalStorageParam object`

      No External Storage for this purpose.

      - `type: "internal"`

    - `BetaExternalStorageMemberParam object`

      The organization's External Storage that `external_storage_id` names.

      - `type: "external"`

      - `external_storage_id: string`

        The External Storage ID, which starts with `estrg_`. Through Claude Platform on AWS, storage whose `provider_config.type` is `aws` has its bucket ARN as its ID instead: `arn:<partition>:s3:::<bucket_name>`, where `<partition>` is the partition of the bucket's region.

    - `BetaNoStorageParam object`

      The organization's zero data retention applies. For `safeguards_storage` only.

      - `type: "none"`

  - `transcripts_storage: optional BetaStorageMemberParam`

    Where copies of the Workspace's transcripts and its cases (Anthropic's safety findings about those transcripts) go once the change takes effect. `external` sends them to the External Storage that `external_storage_id` names. `internal` means no External Storage, so no more copies are made. When omitted, unchanged. Cannot be null.

- `name: optional string`

  Name of the Workspace.

  minLength: 1, maxLength: 255

- `tags: optional map[string] or null`

  User-defined tags as string key-value pairs. Keys may not begin with `anthropic`.

- `user_profile_id: optional string`

  ID of a user profile to attach to the Workspace. Every inference request through the Workspace must then name this user profile; the API rejects a request that names none or a different one. Once set, it can't be replaced or removed (sending the same ID again changes nothing), and the user profile can't be deleted until every Workspace that has it is archived. It can't be set on a Workspace whose External Key isn't bound to this user profile. The default Workspace can't have a user profile.

## Returns

- `BetaWorkspace object`

  - `type: "workspace"`

    Object type.

    For Workspaces, this is always `"workspace"`.

    default: workspace

  - `id: string`

    ID of the Workspace.

  - `archived_at: string or null`

    RFC 3339 datetime string indicating when the Workspace was archived, or `null` if the Workspace is not archived.

    format: date-time

  - `compartment_id: string`

    Identifier for this Workspace's encryption compartment. When you configure an
    AWS KMS customer-managed encryption key (CMEK) that isn't bound to a user
    profile, reference this value in your KMS key-policy condition so the key is
    scoped to this compartment. On GCP and Azure, Anthropic enforces the compartment
    binding automatically; you do not need to reference this value in your key
    configuration. See the CMEK integration guide for the required key
    configuration; unless your organization is on Claude Platform on AWS, it
    includes a separate value used during key validation. On Claude Platform on AWS
    there is no separate validation value: your organization's own key is validated
    against this Workspace's own value when it is attached, so if its key policy
    uses the compartment condition, add this value to it before attaching the key.

  - `created_at: string`

    RFC 3339 datetime string indicating when the Workspace was created.

    format: date-time

  - `data_residency: BetaDataResidency`

    Data residency configuration.

    - `allowed_inference_geos: array of BetaAllowedInferenceGeo or "unrestricted"`

      Permitted inference geo values. 'unrestricted' means all geos are allowed.

      - `Geos = array of BetaAllowedInferenceGeo`

        - `"global"`

        - `"us"`

      - `"unrestricted"`

    - `default_inference_geo: "global" or "us"`

      Default inference geo applied when requests omit the parameter.

      - `"global"`

      - `"us"`

    - `workspace_geo: "us"`

      Geographic region for workspace data storage. Immutable after creation.

  - `display_color: string`

    Hex color code representing the Workspace in the Anthropic Console.

  - `external_key_id: string or null`

    ID of the customer-managed encryption key (CMEK) configuration to use for this
    Workspace. Setting this field requires CMEK to be enabled for your
    organization. When set, data stored for this Workspace is encrypted with the
    referenced key. Create key configurations with the External Keys API. On
    Claude Platform on AWS the value for an AWS KMS key is the key's ARN, and your
    organization's own key must be a single-Region key in the same Region as the
    Workspace. If that key is outside the Workspace's AWS account, it can be attached
    only by updating an active Workspace. On that platform the key is validated
    against this Workspace when it is attached, so a key-policy problem is reported
    as an error on this request. This field is write-once: once a key is attached to
    a Workspace it cannot be detached or replaced. To rotate key material, rotate
    the underlying key on your cloud KMS; the `external_key_id` stays the same.

  - `name: string`

    Name of the Workspace.

  - `tags: map[string]`

    User-defined tags as string key-value pairs. Keys may not begin with `anthropic`.

  - `user_profile_id: string or null`

    ID of the user profile attached to the Workspace, or null if it has none. Every inference request through a Workspace that has a user profile must name that profile.

  - `inference_data_privacy: optional BetaInferenceDataPrivacy`

    Where the Workspace's retained inference data and transcript copies go, and whether Anthropic's human review applies. The API returns this object only if you send `efs-2026-10-01` in the `anthropic-beta` header. The object includes `safeguards_storage` even if your organization doesn't have External Storage enabled. Each of the object's other fields appears only if the corresponding feature is enabled.

    - `human_review: optional BetaAnthropicHumanReview`

      The Workspace's human review setting. Human review is off only while this is `disabled` and Anthropic's approval stands.

      - `type: "disabled" or "enabled"`

        - `"disabled"`

        - `"enabled"`

    - `safeguards_storage: optional BetaStorageMember`

      Where the data Anthropic's safeguards systems retain for the Workspace goes. `external` sends it to the External Storage that `external_storage_id` names. `internal` means no External Storage: it goes to Anthropic's storage or, on a cloud provider's platform, to that provider's storage. `none` means that the organization's zero data retention applies, even if External Storage is still attached. A recent change may not have taken effect yet.

      - `BetaInternalStorage object`

        No External Storage for this purpose.

        - `type: "internal"`

          default: internal

      - `BetaExternalStorageMember object`

        The organization's External Storage that `external_storage_id` names.

        - `type: "external"`

          default: external

        - `external_storage_id: string`

          The External Storage ID, which starts with `estrg_`. Through Claude Platform on AWS, storage whose `provider_config.type` is `aws` has its bucket ARN as its ID instead: `arn:<partition>:s3:::<bucket_name>`, where `<partition>` is the partition of the bucket's region.

      - `BetaNoStorage object`

        The organization's zero data retention applies. For `safeguards_storage` only.

        - `type: "none"`

          default: none

    - `transcripts_storage: optional BetaStorageMember`

      Where copies of the Workspace's transcripts and its cases (Anthropic's safety findings about those transcripts) go. `external` sends them to the External Storage that `external_storage_id` names. `internal` means no External Storage, so no copies are made. A recent change may not have taken effect yet.

## Errors

Any method can also return the general [HTTP errors](https://platform.claude.com/docs/en/api/errors?sdk=http).

Each code below is the value of `error.details.error_code` in the response body.

- `access_transparency_required` (HTTP status 400)

  The request needs Access Transparency, which is off, and can't turn it on. The error's `message` says what to do next.

- `approval_required` (HTTP status 400)

  Turning human review off needs Anthropic's approval for the organization, and the organization doesn't have it. Contact Anthropic support to request approval.

- `baa_confirmation_required` (HTTP status 400)

  The organization has a Business Associate Agreement (BAA), which does not cover Enterprise Frontier Safeguards, so the request changed nothing. Make the change in the Claude Console and confirm that no protected health information (PHI) will be sent to the Workspace.

- `external_key_validation_failed` (HTTP status 400)

  The External Key failed Anthropic's validation, so the request was refused. The message gives the reason, if there is one.

- `external_key_validation_timed_out` (HTTP status 400)

  Anthropic's validation of the External Key did not finish in time, so the request was refused. Wait a moment, then send the request again.

- `external_storage_not_available` (HTTP status 400)

  External Storage isn't available for this Workspace, so only `internal` storage is accepted. The error's `message` says why.

- `grant_required` (HTTP status 400)

  Anthropic has not approved External Storage for the organization, for the Workspace or, for storage bound to a user profile, for that user profile. Contact your Anthropic account team.

- `human_review_not_available` (HTTP status 400)

  Human review can't be set as requested on this Workspace, so the request changed nothing. The error's `message` says what to do instead.

- `human_review_on_with_external_storage` (HTTP status 400)

  The request would leave the Workspace with `inference_data_privacy.safeguards_storage` set to External Storage and `inference_data_privacy.human_review` enabled. Anthropic doesn't offer human review of data in a customer's own storage. Set `human_review` to `disabled`, or `safeguards_storage` to `internal`.

- `invalid_storage_arn` (HTTP status 400)

  On Claude Platform on AWS, the External Storage ID in the request is neither a bucket ARN nor an `estrg_` ID, or is the `estrg_` ID of AWS storage. Name AWS storage by its bucket ARN, `arn:<partition>:s3:::<bucket_name>`, which responses return as its `id`.

- `key_profile_mismatch` (HTTP status 400)

  After this request, the External Key and the Workspace would not have the same user profile. A key and its Workspace must have the same user profile, or both have none.

- `organization_not_eligible` (HTTP status 400)

  The feature isn't offered to this organization. The error's `message` names the kind of organization or, when it names none, says to contact your Anthropic account team.

- `storage_attach_limit_reached` (HTTP status 400)

  The Workspace has reached its limit of 100 different External Storage resources attached over its lifetime. Detached storage counts toward the limit until it is deleted.

- `storage_capacity_reached` (HTTP status 400)

  Anthropic has no room for this External Storage at the moment. Contact your Anthropic account team.

- `storage_not_attachable` (HTTP status 400)

  This External Storage can't be attached to the setting named in `field`. The error's `message` says why.

- `storage_profile_mismatch` (HTTP status 400)

  The Workspace's storage and its user profile don't match: the Workspace and its storage must have the same user profile, or both have none.

- `storage_profile_still_required` (HTTP status 400)

  This storage is bound to a different user profile from storage the Workspace has attached, or from active or draining storage it once had for safeguards data. Detaching storage the Workspace uses only for transcripts clears this. Detaching safeguards storage doesn't, so use a new Workspace instead.

- `storage_verification_failed` (HTTP status 400)

  The External Storage failed verification, so the request changed nothing. `failed_checks` lists what to fix.

- `transcripts_storage_required` (HTTP status 400)

  The request would leave the Workspace with `inference_data_privacy.human_review` disabled and `inference_data_privacy.transcripts_storage` not set to External Storage. With human review disabled, the organization reviews its own flagged requests, and for this Workspace it can receive them only in that storage.

- `user_profile_cleared` (HTTP status 400)

  An earlier delete of a user profile removed it from the Workspace, and a user profile can't be attached to that Workspace again. Create a new Workspace for the user profile.

- `user_profile_not_found` (HTTP status 400)

  The request depends on a user profile that does not exist in the organization or is no longer active. The request either names this user profile by ID, or names a resource, such as an External Key, that is bound to it.

- `workspace_policy_violation` (HTTP status 400)

  The request breaks the organization's Workspace Policy. The message says which rule it broke; an organization admin can see and change the policy in the Console.

- `sandbox_egress_restricted` (HTTP status 403)

  The request came from a Claude sandbox with restricted network access, which is not allowed to make this request. Send it from outside the sandbox, or from a sandbox with unrestricted network access.

- `external_key_changed` (HTTP status 409)

  The external key changed while the request was validating it. Send the request again.

- `storage_changed_concurrently` (HTTP status 409)

  Another request changed this storage setting while this one was running, so this request left it as it is. Read the Workspace and send the request again if you still want the change.

- `workspace_changed_concurrently` (HTTP status 409)

  Another request changed the Workspace, so this request left the setting named in `field` as it is. The error's `message` says which of this request's other changes are in place. Read the Workspace and send the request again if you still want the change.

- `authorization_check_unavailable` (HTTP status 503)

  One of the organization's approvals from Anthropic could not be read right now, so nothing was done. Retry, after the `Retry-After` delay if the response gives one.

- `change_outcome_unknown` (HTTP status 503)

  Some of the request's changes may have been saved and others not. Send the same request again to finish it; changes already saved aren't repeated.

## Example

```bash
curl https://api.anthropic.com/v1/organizations/workspaces/$WORKSPACE_ID \
    -H 'Content-Type: application/json' \
    -H 'anthropic-version: 2026-10-21' \
    -H "Authorization: Bearer $ANTHROPIC_API_KEY" \
    -d '{
          "display_color": "#6C5BB9",
          "external_key_id": "ekey_01SDCCSbTxrXDpWc1phhtcfK",
          "name": "Workspace Name",
          "tags": {
            "env": "prod",
            "team": "platform"
          },
          "user_profile_id": "uprof_01SDCCSbTxrXDpWc1phhtcfK"
        }'
```

### Response (200)

```json
{
  "id": "wrkspc_01AbCdEfGhJkLmNpQrStUvWx",
  "archived_at": "2024-11-01T23:59:27.427722Z",
  "compartment_id": "f8a7b6c5-4d3e-4f1a-8b9c-0d1e2f3a4b5c",
  "created_at": "2024-10-30T23:58:27.427722Z",
  "data_residency": {
    "allowed_inference_geos": "unrestricted",
    "default_inference_geo": "global",
    "workspace_geo": "us"
  },
  "display_color": "#6C5BB9",
  "external_key_id": "ekey_01SDCCSbTxrXDpWc1phhtcfK",
  "name": "Workspace Name",
  "tags": {
    "env": "prod",
    "team": "platform"
  },
  "type": "workspace",
  "user_profile_id": "uprof_01SDCCSbTxrXDpWc1phhtcfK",
  "inference_data_privacy": {
    "human_review": {
      "type": "disabled"
    },
    "safeguards_storage": {
      "type": "internal"
    },
    "transcripts_storage": {
      "type": "internal"
    }
  }
}
```

## Example (Claude Platform on AWS)

```bash
curl https://aws-external-anthropic.$AWS_REGION.api.aws/v1/organizations/workspaces/$WORKSPACE_ID \
    -H 'Content-Type: application/json' \
    -H 'anthropic-version: 2026-10-21' \
    --aws-sigv4 "aws:amz:$AWS_REGION:aws-external-anthropic" \
    --user "$AWS_ACCESS_KEY_ID:$AWS_SECRET_ACCESS_KEY" \
    -H "x-amz-security-token: $AWS_SESSION_TOKEN" \
    -H "anthropic-workspace-id: $ANTHROPIC_AWS_WORKSPACE_ID" \
    -d '{
          "display_color": "#6C5BB9",
          "external_key_id": "ekey_01SDCCSbTxrXDpWc1phhtcfK",
          "name": "Workspace Name",
          "tags": {
            "env": "prod",
            "team": "platform"
          },
          "user_profile_id": "uprof_01SDCCSbTxrXDpWc1phhtcfK"
        }'
```

## Example (Google Cloud, Anthropic managed)

```bash
curl https://claude.googleapis.com/v1/projects/$ANTHROPIC_GOOGLE_CLOUD_PROJECT/locations/global/claudeOrganization/invoke/v1/organizations/workspaces/$WORKSPACE_ID \
    -H 'Content-Type: application/json' \
    -H 'anthropic-version: 2026-10-21' \
    -H "Authorization: Bearer $(gcloud auth application-default print-access-token)" \
    -d '{
          "display_color": "#6C5BB9",
          "external_key_id": "ekey_01SDCCSbTxrXDpWc1phhtcfK",
          "name": "Workspace Name",
          "tags": {
            "env": "prod",
            "team": "platform"
          },
          "user_profile_id": "uprof_01SDCCSbTxrXDpWc1phhtcfK"
        }'
```