---
title: Update Workspace Member
url: https://platform.claude.com/docs/en/api/beta/organization/workspaces/members/update
---

# Update Workspace Member

**POST** `/v1/organizations/workspaces/{workspace_id}/members/{user_id}`

Update Workspace Member

## Path parameters

- `workspace_id: string`

  ID of the Workspace.

- `user_id: string`

  ID of the User.

## Headers

- `"anthropic-version": optional string`

  The version of the Claude API you want to use.

  Read more about versioning and our version history [here](https://platform.claude.com/docs/en/api/versioning?sdk=http).

## Body parameters

- `workspace_role: BetaWorkspaceRole`

  New workspace role for the User.

  - `"workspace_admin"`

  - `"workspace_billing"`

  - `"workspace_developer"`

  - `"workspace_restricted_developer"`

  - `"workspace_user"`

## Returns

- `BetaWorkspaceMember object`

  - `type: "workspace_member"`

    Object type.

    For Workspace Members, this is always `"workspace_member"`.

    default: workspace_member

  - `user_id: string`

    ID of the User.

  - `workspace_id: string`

    ID of the Workspace.

  - `workspace_role: BetaWorkspaceRole`

    Role of the Workspace Member.

    - `"workspace_admin"`

    - `"workspace_billing"`

    - `"workspace_developer"`

    - `"workspace_restricted_developer"`

    - `"workspace_user"`

## Errors

Any method can also return the general [HTTP errors](https://platform.claude.com/docs/en/api/errors?sdk=http).

Each code below is the value of `error.details.error_code` in the response body.

- `workspace_member_limit_exceeded` (HTTP status 400)

  The workspace has reached the member limit that Anthropic set for it.

- `sandbox_egress_restricted` (HTTP status 403)

  The request came from a Claude sandbox with restricted network access, which is not allowed to make this request. Send it from outside the sandbox, or from a sandbox with unrestricted network access.

## Example

```bash
curl https://api.anthropic.com/v1/organizations/workspaces/$WORKSPACE_ID/members/$USER_ID \
    -H 'Content-Type: application/json' \
    -H 'anthropic-version: 2026-10-21' \
    -H "Authorization: Bearer $ANTHROPIC_API_KEY" \
    -d '{
          "workspace_role": "workspace_admin"
        }'
```

### Response (200)

```json
{
  "type": "workspace_member",
  "user_id": "user_01WxYzAbCdEfGhJkMnPqRsTu",
  "workspace_id": "wrkspc_01AbCdEfGhJkLmNpQrStUvWx",
  "workspace_role": "workspace_admin"
}
```