---
title: Upload File
url: https://platform.claude.com/docs/en/api/beta/files/upload
---

# Upload File

**POST** `/v1/files`

Upload File

## Headers

- `"anthropic-version": optional string`

  The version of the Claude API you want to use.

  Read more about versioning and our version history [here](https://platform.claude.com/docs/en/api/versioning?sdk=http).

- `"anthropic-beta": optional array of AnthropicBeta`

  Optional header to specify the beta version(s) you want to use.

  - `string`

  - `"computer-use-2024-10-22"`

  - `"computer-use-2025-01-24"`

  - `"output-128k-2025-02-19"`

  - `"mcp-client-2025-04-04"`

  - `"mcp-client-2025-11-20"`

  - `"dev-full-thinking-2025-05-14"`

  - `"interleaved-thinking-2025-05-14"`

  - `"code-execution-2025-05-22"`

  - `"context-1m-2025-08-07"`

  - `"context-management-2025-06-27"`

  - `"model-context-window-exceeded-2025-08-26"`

  - `"fast-mode-2026-02-01"`

  - `"output-300k-2026-03-24"`

  - `"user-profiles-2026-03-24"`

  - `"user-profiles-2026-08-18"`

  - `"user-profiles-2026-09-04"`

  - `"advisor-tool-2026-03-01"`

  - `"managed-agents-2026-04-01"`

  - `"dreaming-2026-04-21"`

  - `"thinking-token-count-2026-05-13"`

  - `"server-side-fallback-2026-06-01"`

  - `"server-side-fallback-2026-07-01"`

  - `"fallback-credit-2026-06-01"`

  - `"fallback-credit-2026-07-01"`

  - `"agent-memory-2026-07-22"`

  - `"mid-conversation-tool-changes-2026-07-01"`

  - `"compact-2026-01-12"`

  - `"computer-use-2025-11-24"`

  - `"mcp-tunnels-2026-06-22"`

  - `"structured-outputs-2025-11-13"`

  - `"task-budgets-2026-03-13"`

  - `"thinking-display-updates-2026-08-18"`

  - `"mid-conversation-output-config-2026-07-01"`

  - `"thinking-binding-controls-2026-08-01"`

  - `"mid-conversation-system-clear-at-2026-08-21"`

  - `"compact-2026-09-04"`

  - `"inline-tools-2026-09-15"`

  - `"mcp-client-2026-09-15"`

  - `"ce-plugins-2026-09-01"`

  - `"spend-limit-reads-2026-09-26"`

  - `"telemetry-destinations-2026-08-11"`

  - `"webhooks-2026-10-07"`

  - `"admin-user-sign-out-2026-10-08"`

  - `"message-threads-2026-08-12"`

  - `"analytics-usage-cost-2026-08-24"`

  - `"experimental-claude-tag-2026-10-21"`

  - `"admin-ip-allowlist-2026-10-22"`

  - `"ce-claude-code-managed-settings-2026-10-06"`

  - `"ce-connectors-2026-09-16"`

  - `"ce-project-tags-2026-10-09"`

  - `"efs-2026-10-01"`

  - `"google-managed-data-controls-2026-09-01"`

  - `"mcp-client-2026-11-21"`

  - `"platform-efs-attestation-2026-11-05"`

  - `"resumption-2026-10-08"`

  - `"thinking-display-titles-2026-12-01"`

  - `"user-profiles-billing-2026-10-01"`

- `"anthropic-workspace-id": optional string`

  Optional header to select the Workspace for this request. The value is a Workspace ID (for example, `wrkspc_011CZkZaBF1tNoB5wlCeusgy`).

  Only needed for credentials that can act on more than one Workspace. A credential that belongs to a specific Workspace may omit it; if sent, it must match that Workspace.

## Body parameters (form-data)

- `file: file`

  The file to upload. Only the final path component of the part's `filename` is kept; an absent or empty `filename` is replaced with `unnamed` plus the extension for the file's stored `mime_type`, when known.

  format: binary

- `expires_in_seconds: optional number`

  Seconds from upload until the file expires and its bytes become permanently unavailable. Must be between 3600 (one hour) and 7776000 (ninety days).

  minimum: 3600, maximum: 7776000

## Returns

- `BetaFileMetadata object`

  - `type: "file"`

    Object type.

    For files, this is always `"file"`.

  - `id: string`

    Unique object identifier.

    The format and length of IDs may change over time.

  - `created_at: string`

    RFC 3339 datetime string representing when the file was created.

    format: date-time

  - `filename: string`

    Original filename of the uploaded file.

    minLength: 1, maxLength: 500

  - `mime_type: string`

    MIME type of the file.

    minLength: 1, maxLength: 255

  - `size_bytes: number`

    Size of the file in bytes.

    minimum: 0

  - `downloadable: optional boolean`

    Whether the file can be downloaded.

    default: false

  - `expires_at: optional string or null`

    RFC 3339 datetime string representing when the file will expire and become unavailable for download. Null if the file does not expire. For files uploaded with `expires_in_seconds`, this is the upload time plus that value.

    format: date-time

  - `scope: optional BetaFileScope or null`

    The scope of this file, indicating the context in which it was created (e.g., a session).

    - `type: "session"`

      The type of scope (e.g., `"session"`).

    - `id: string`

      The ID of the scoping resource (e.g., the session ID).

## Errors

Any method can also return the general [HTTP errors](https://platform.claude.com/docs/en/api/errors?sdk=http).

Each code below is the value of `error.details.error_code` in the response body.

- `claude_code_key_creator_not_member` (HTTP status 400)

  The API key belongs to the Claude Code workspace, and the user who created it is no longer a member of the organization or of that workspace.

- `cmek_key_disabled` (HTTP status 400)

  The workspace's customer-managed encryption key is disabled or revoked. Re-enable the key, then retry.

- `cmek_key_network_blocked` (HTTP status 400)

  The key management service's network access controls blocked the request to the workspace's customer-managed encryption key. The key itself may be healthy.

- `organization_on_hold` (HTTP status 400)

  Anthropic has disabled the organization for trust and safety reasons. An organization disabled for any other reason, such as billing, does not get this code. `appeal_url`, when present, is where the organization can appeal.

- `storage_quota_exceeded` (HTTP status 400)

  The organization's file storage quota is exhausted. Delete files to free up space, then retry the upload.

## Example

```bash
curl https://api.anthropic.com/v1/files \
    -H 'Content-Type: multipart/form-data' \
    -H 'anthropic-version: 2026-10-21' \
    -H "Authorization: Bearer $ANTHROPIC_API_KEY" \
    -F 'file=@/path/to/file'
```

### Response (200)

```json
{
  "id": "file_011CNha8iCJcU1wXNR6q4V8w",
  "created_at": "2025-04-15T18:37:24.100435Z",
  "filename": "document.pdf",
  "mime_type": "application/pdf",
  "size_bytes": 102400,
  "type": "file",
  "downloadable": false,
  "expires_at": "2025-05-15T18:37:24.100435Z",
  "scope": {
    "id": "id",
    "type": "session"
  }
}
```

## Example (Claude Platform on AWS)

```bash
curl https://aws-external-anthropic.$AWS_REGION.api.aws/v1/files \
    -H 'Content-Type: multipart/form-data' \
    -H 'anthropic-version: 2026-10-21' \
    -H "Authorization: Bearer $ANTHROPIC_AWS_API_KEY" \
    -H "anthropic-workspace-id: $ANTHROPIC_AWS_WORKSPACE_ID" \
    -F 'file=@/path/to/file'
```

## Example (Google Cloud, Anthropic managed)

```bash
curl https://claude.googleapis.com/v1/projects/$ANTHROPIC_GOOGLE_CLOUD_PROJECT/locations/global/workspaces/$ANTHROPIC_GOOGLE_CLOUD_WORKSPACE_ID/invoke/v1/files \
    -H 'Content-Type: multipart/form-data' \
    -H 'anthropic-version: 2026-10-21' \
    -H "Authorization: Bearer $(gcloud auth application-default print-access-token)" \
    -F 'file=@/path/to/file'
```

## Example (Microsoft Foundry)

```bash
curl https://$ANTHROPIC_FOUNDRY_RESOURCE.services.ai.azure.com/anthropic/v1/files \
    -H 'Content-Type: multipart/form-data' \
    -H 'anthropic-version: 2026-10-21' \
    -H "api-key: $ANTHROPIC_FOUNDRY_API_KEY" \
    -F 'file=@/path/to/file'
```