---
title: Usage
url: https://platform.claude.com/docs/en/api/beta/organization/analytics/usage
---

# Usage

## Get Token Usage By Dimension

**GET** `/v1/organizations/analytics/usage`

Get token usage across a date range, broken out by dimension.

Returns one row per combination of the requested `group_by[]`
dimensions (and time bucket, when `time_bucket_width` is set) that has
usage in the range, ranked by the `order_by` metric or ordered by time
bucket; every combination is returned across pages. With no `group_by[]`
and no `time_bucket_width`, a single row aggregates the whole range.
Includes all usage, whether or not it is attributable to a seat user.
Requires an API key with the `read:analytics` scope, or an Admin API key.
This endpoint is in beta and is not available to organizations with HIPAA
readiness enabled: their API requests return a 400 error. A parent
organization's report across its child organizations leaves out the child
organizations that have HIPAA readiness enabled. If the parent has child
organizations and all of them have HIPAA readiness enabled, the request
returns a 400 error.

### Query parameters

- `starting_at: string`

  Start of range, inclusive. RFC 3339 tz-aware. Must be no earlier than 2026-01-01T00:00:00Z and, on the first page, on a UTC day no more than 456 days before the current UTC day.

  format: date-time

- `"actor_ids[]": optional array of string`

  Filter to usage attributed to specific identities, by tagged ID: a `user_...`, `svac_...` (service account), or `apikey_...` ID. An `apikey_` entry matches only usage attributed to the key itself, not usage on that key attributed to a user or service account (use `api_key_ids[]` for every request a key authenticated). Federated identities have no tagged ID; select them with `actor_types[]`. Use `group_by[]=actor` to break out per-identity values.

  maxItems: 100

- `"actor_types[]": optional array of BetaAnalyticsActorType`

  Filter to usage attributed to specific kinds of identity. Use `group_by[]=actor_type` to break out per-kind values.

  maxItems: 100

  - `"api_actor"`

  - `"federated_actor"`

  - `"service_account_actor"`

  - `"user_actor"`

- `"agent_ids[]": optional array of string`

  Filter to usage incurred by sessions of specific Claude Managed Agents agents. Use `group_by[]=agent_id` to break out per-agent values.

  maxItems: 100

- `"api_key_ids[]": optional array of string`

  Filter to usage authenticated by specific API keys, by tagged API key ID (`apikey_...`), whichever identity the usage is attributed to. Include an empty entry (`api_key_ids[]=`) to also match usage that no API key authenticated. Use `group_by[]=api_key_id` to break out per-key values; usage without a key has a null `api_key_id`.

  maxItems: 100

- `"claude_project_ids[]": optional array of string`

  Filter to usage in specific claude.ai Projects, by Project ID (for example `claude_proj_...` or `chan_...`), matched exactly. Usage outside a Project never matches. Use `group_by[]=claude_project_id` to break out per-Project values.

  maxItems: 100

- `"claude_tag_categories[]": optional array of BetaAnalyticsClaudeTagCategory`

  Filter to Claude Tag (Claude in Slack) usage in specific spend categories. Usage with no category never matches. Use `group_by[]=claude_tag_category` to break out per-category values.

  maxItems: 100

  - `"dm"`

  - `"engaged"`

  - `"monitoring"`

  - `"proactive"`

  - `"scheduled"`

- `"claude_tag_user_ids[]": optional array of string`

  Filter to Claude Tag (Claude in Slack) usage attributed to specific Slack users, by Slack user ID (for example `U0123ABCDEF`), not claude.ai user ID. Usage that is not Claude Tag, and Claude Tag usage not attributed to a single user, never matches. Use `group_by[]=claude_tag_user_id` to break out per-user values.

  maxItems: 100

- `"context_windows[]": optional array of BetaAnalyticsContextWindow`

  Filter to specific context-window pricing tiers. Use `group_by[]=context_window` to break out per-tier values.

  maxItems: 100

  - `"0-200k"`

  - `"200k-1M"`

- `"deployment_ids[]": optional array of string`

  Filter to usage incurred by Claude Managed Agents sessions that specific deployments started. Use `group_by[]=deployment_id` to break out per-deployment values.

  maxItems: 100

- `ending_at: optional string`

  End of range, exclusive. Required when `time_bucket_width` is set. Without `time_bucket_width`, defaults to the earlier of now and `starting_at` + 31 days. The range may span at most 31 days. With `claude_project_id` or a tag in `group_by[]`, the limit can be lower and `ending_at` can be required: see the `claude_project_id` row field and `group_by[]`. A `starting_at` or `ending_at` in the last second of a minute, such as 23:59:59, counts as the start of the next minute.

  format: date-time

- `"environment_ids[]": optional array of string`

  Filter to usage incurred by Claude Managed Agents sessions that ran in specific environments. Use `group_by[]=environment_id` to break out per-environment values.

  maxItems: 100

- `exclude_deleted_users: optional boolean`

  If true, omit rows whose `actor` is a `user_actor` with `deleted: true`. Requires `group_by[]=actor`. Rows for other actor types, and rows whose `actor` is null, are always kept. A page may contain fewer than `limit` rows; use `has_more` and `next_page` to paginate as usual.

  default: false

- `"group_by[]": optional array of BetaAnalyticsUsageGroupBy or string`

  Dimensions to break usage out by (at most 5): one row per combination of their values with usage in the range (and per time bucket, when `time_bucket_width` is set), every combination returned across pages rather than a capped top set. When omitted, a single row aggregates the whole range. Also takes up to 5 claude.ai Project tags, as `tags.claude_project[<key>]`, such as `tags.claude_project[cost_code]`; these don't count toward the 5 dimensions. `tags.claude_apps[<key>]` tags work the same way, and the two kinds share the limit of 5. A `tags.claude_apps[<key>]` tag shows the chat or session's value for usage with no `claude_project_id`, and otherwise the Project's value. If the Project has no value for the key, it's null. A value set on a chat or session while it's in that Project may or may not count. With `time_bucket_width` "1h" or "1m", `group_by[]` takes only 1 tag. Grouping by a tag has the date-range limits given on the `claude_project_id` row field, and cannot be combined with `group_by[]=rbac_group_id` or the `rbac_group_ids[]` filter. For those date-range limits, one `tags.claude_apps[<key>]` key counts as grouping by Project. Beside `claude_project_id`, it needs daily buckets or none. Beside a Project tag or another `tags.claude_apps[<key>]` key, it counts as another dimension for those limits, though not toward the 5 dimensions. For a parent organization's API key, or where the organization can't use these tags, a request that groups by one gets a 400.

  maxItems: 100

  - `BetaAnalyticsUsageGroupBy = "actor" or "actor_type" or "agent_id" or 18 more`

    - `"actor"`

    - `"actor_type"`

    - `"agent_id"`

    - `"api_key_id"`

    - `"claude_project_id"`

    - `"claude_tag_category"`

    - `"claude_tag_user_id"`

    - `"context_window"`

    - `"deployment_id"`

    - `"environment_id"`

    - `"inference_geo"`

    - `"model"`

    - `"organization_id"`

    - `"product"`

    - `"rbac_group_id"`

    - `"service_tier"`

    - `"session_id"`

    - `"slack_channel_id"`

    - `"speed"`

    - `"user_profile_id"`

    - `"workspace_id"`

  - `string`

- `"inference_geos[]": optional array of BetaAnalyticsInferenceGeoFilter`

  Filter to specific inference regions. `not_available` matches rows where the region is unset. Use `group_by[]=inference_geo` to break out per-region values.

  maxItems: 100

  - `"global"`

  - `"not_available"`

  - `"us"`

- `limit: optional number`

  Number of rows per page (1-1000, default 20). `cost_type`/`token_type` fan-out rows (cost endpoint only) do not count toward this limit, so `data` can exceed it.

  default: 20, minimum: 1, maximum: 1000

- `"models[]": optional array of string`

  Models to include. Defaults to all models. Use `group_by[]=model` to break out per-model values.

  maxItems: 100

- `order: optional BetaAnalyticsUsageCostSortOrder`

  Sort direction of the `order_by` metric, or of the time buckets when `order_by` is `time` and `time_bucket_width` is set. Defaults to `desc`.

  - `"asc"`

  - `"desc"`

- `order_by: optional BetaAnalyticsUsageOrderBy`

  Row order. A metric ranks rows by that metric in the `order` direction. `time` orders rows by time bucket in the `order` direction (newest first by default) and, within a bucket, by `total_tokens`, highest first. `time` takes effect only with `time_bucket_width`; without it, `time` is the same as `total_tokens`. Defaults to `total_tokens`.

  - `"output_tokens"`

  - `"requests"`

  - `"time"`

  - `"total_tokens"`

  - `"uncached_input_tokens"`

- `"organization_ids[]": optional array of string`

  Filter a parent organization's report to specific child organizations, by organization UUID or `org_` ID; an ID that is not one of its child organizations matches nothing. The report leaves out child organizations with HIPAA readiness enabled, and naming one returns a 400 error. Requires an API key created at the parent organization level. Use `group_by[]=organization_id` to break out per-organization values.

  maxItems: 100

- `page: optional string`

  Opaque cursor from a previous response's `next_page` field.

- `"products[]": optional array of BetaAnalyticsUsageCostProductFilter`

  Product surfaces to include. Defaults to all products.

  maxItems: 100

  - `"chat"`

  - `"chat_cowork_unified"`

  - `"claude_code"`

  - `"claude_console"`

  - `"claude_design"`

  - `"claude_in_chrome"`

  - `"claude_meetings"`

  - `"claude_tag"`

  - `"cowork"`

  - `"managed_agents_api"`

  - `"message_batches_api"`

  - `"messages_api"`

  - `"office_agent"`

  - `"science"`

- `"rbac_group_ids[]": optional array of string`

  Filter to usage attributed to specific RBAC groups. Accepts tagged RBAC group IDs (`rbac_group_...`) or bare group UUIDs. A row matches when the user belonged to any of the listed groups on the (UTC) day the usage occurred; usage with no group attribution never matches.

  maxItems: 100

- `"service_tiers[]": optional array of BetaAnalyticsServiceTier`

  Filter to specific service tiers. Use `group_by[]=service_tier` to break out per-tier values.

  maxItems: 100

  - `"batch"`

  - `"flex"`

  - `"flex_discount"`

  - `"priority"`

  - `"priority_on_demand"`

  - `"standard"`

- `"session_ids[]": optional array of string`

  Filter to usage incurred by specific Claude Managed Agents sessions, by tagged session ID (`sesn_...`). Use `group_by[]=session_id` to break out per-session values.

  maxItems: 100

- `"slack_channel_ids[]": optional array of string`

  Filter to usage originating from specific Slack channels. Use `group_by[]=slack_channel_id` to break out per-channel values.

  maxItems: 100

- `"speeds[]": optional array of BetaAnalyticsSpeed`

  Filter to fast or standard inference mode. Use `group_by[]=speed` to break out per-mode values.

  maxItems: 100

  - `"fast"`

  - `"standard"`

- `tags: optional object`

  Filters by tag value. `tags[claude_project][cost_code][]=CC4410` matches the tags of the claude.ai Project the usage ran in. `tags[claude_apps][cost_code][]=CC4410` matches the value that `tags.claude_apps[cost_code]` shows in `group_by[]`. Values for one key combine with OR, and different keys combine with AND. An empty value matches usage with no value for that key. A request may hold at most 20 values across all keys. A filter's keys and values are part of the URL, so they can appear in request logs. For a parent organization's API key, or where the organization can't use these tags, a request with this filter gets a 400.

  - `claude_apps: optional map[array of string]`

  - `claude_project: optional map[array of string]`

- `time_bucket_width: optional BetaAnalyticsTimeBucketWidth`

  Time-bucket granularity. When set, rows are returned per time bucket (one per bucket and dimension combination with usage) and each row's `starting_at` and `ending_at` are that bucket's bounds; the time bucket counts toward `limit`. `ending_at` is required when `time_bucket_width` is set, and with `time_bucket_width="1m"` the range may span at most 24 hours, or 6 hours when `group_by[]` has `claude_project_id` or a tag. When omitted, each row aggregates the requested range with `starting_at` and `ending_at` each rounded down to the hour.

  - `"1d"`

  - `"1h"`

  - `"1m"`

- `"user_profile_ids[]": optional array of string`

  Filter to usage attributed to specific user profiles, by tagged user profile ID (`uprof_...`). Use `group_by[]=user_profile_id` to break out per-profile values.

  maxItems: 100

- `"workspace_ids[]": optional array of string`

  Filter to usage in specific workspaces, by tagged workspace ID (`wrkspc_...`). Use `group_by[]=workspace_id` to break out per-workspace values.

  maxItems: 100

### Headers

- `"anthropic-version": optional string`

  The version of the Claude API you want to use.

  Read more about versioning and our version history [here](https://platform.claude.com/docs/en/api/versioning?sdk=http).

- `"anthropic-beta": array of AnthropicBeta`

  This endpoint is in beta: requests must send `analytics-usage-cost-2026-08-24` in this header.

  - `string`

  - `"computer-use-2024-10-22"`

  - `"computer-use-2025-01-24"`

  - `"output-128k-2025-02-19"`

  - `"mcp-client-2025-04-04"`

  - `"mcp-client-2025-11-20"`

  - `"dev-full-thinking-2025-05-14"`

  - `"interleaved-thinking-2025-05-14"`

  - `"code-execution-2025-05-22"`

  - `"context-1m-2025-08-07"`

  - `"context-management-2025-06-27"`

  - `"model-context-window-exceeded-2025-08-26"`

  - `"fast-mode-2026-02-01"`

  - `"output-300k-2026-03-24"`

  - `"user-profiles-2026-03-24"`

  - `"user-profiles-2026-08-18"`

  - `"user-profiles-2026-09-04"`

  - `"advisor-tool-2026-03-01"`

  - `"managed-agents-2026-04-01"`

  - `"dreaming-2026-04-21"`

  - `"thinking-token-count-2026-05-13"`

  - `"server-side-fallback-2026-06-01"`

  - `"server-side-fallback-2026-07-01"`

  - `"fallback-credit-2026-06-01"`

  - `"fallback-credit-2026-07-01"`

  - `"agent-memory-2026-07-22"`

  - `"mid-conversation-tool-changes-2026-07-01"`

  - `"compact-2026-01-12"`

  - `"computer-use-2025-11-24"`

  - `"mcp-tunnels-2026-06-22"`

  - `"structured-outputs-2025-11-13"`

  - `"task-budgets-2026-03-13"`

  - `"thinking-display-updates-2026-08-18"`

  - `"mid-conversation-output-config-2026-07-01"`

  - `"thinking-binding-controls-2026-08-01"`

  - `"mid-conversation-system-clear-at-2026-08-21"`

  - `"compact-2026-09-04"`

  - `"inline-tools-2026-09-15"`

  - `"mcp-client-2026-09-15"`

  - `"ce-plugins-2026-09-01"`

  - `"spend-limit-reads-2026-09-26"`

  - `"telemetry-destinations-2026-08-11"`

  - `"webhooks-2026-10-07"`

  - `"admin-user-sign-out-2026-10-08"`

  - `"message-threads-2026-08-12"`

  - `"analytics-usage-cost-2026-08-24"`

  - `"experimental-claude-tag-2026-10-21"`

  - `"admin-ip-allowlist-2026-10-22"`

  - `"ce-claude-code-managed-settings-2026-10-06"`

  - `"ce-connectors-2026-09-16"`

  - `"ce-project-tags-2026-10-09"`

  - `"efs-2026-10-01"`

  - `"google-managed-data-controls-2026-09-01"`

  - `"mcp-client-2026-11-21"`

  - `"platform-efs-attestation-2026-11-05"`

  - `"resumption-2026-10-08"`

  - `"thinking-display-titles-2026-12-01"`

  - `"user-profiles-billing-2026-10-01"`

### Returns

- `data: array of BetaAnalyticsUsageItem`

  Rows for this page, in the order set by `order_by` and `order`: one per combination of the `group_by[]` dimensions (and per time bucket, when `time_bucket_width` is set) with usage or cost in the range, or a single row when neither is set. Rows split out by `cost_type` or `token_type` (cost endpoint only) stay adjacent and are ranked as one unit.

  - `ending_at: string`

    End of the period this row covers (exclusive), as an RFC 3339 UTC timestamp: the end of the row's time bucket when a time-bucket width is set; otherwise the requested `ending_at` (or, when omitted, the earlier of now and `starting_at` plus 31 days) rounded down to the hour, because without a time bucket the report covers whole hours.

    format: date-time

  - `group: BetaAnalyticsUsageGroup`

    The dimension values this row's usage is broken out by.

    - `actor: BetaAnalyticsActor or null`

      The identity the usage is attributed to: the user if one is attributed, else the service account, else the federated (cloud-platform) identity, else the API key. Populated only when `actor` is in `group_by[]`; null for usage with no attributable identity, and for users' and federated identities' usage when the reader is a member who can see only some workspaces. Distinct identities the server cannot render also read null, each as its own row.

      - `BetaAnalyticsReportUserActor object`

        - `type: "user_actor"`

          Actor type. Always `"user_actor"`.

        - `deleted: boolean`

          True when the account has been deleted, or when the user is no longer a member of the organization or its associated organizations (for example, their membership was removed or they were deprovisioned via your identity provider). `email_address` and `name` follow the rules described on those fields. The `user_id` is still populated for reconciliation.

        - `email_address: string or null`

          The user's current email address, including for most users who are no longer members of the organization. Null when the account has been deleted and for system-minted service accounts. Can also be withheld (null) for a user who is no longer a member.

        - `name: string or null`

          The user's current full name. `"Deleted User"` when the account has been deleted, or when the user is no longer a member and the organization hides removed users' names. Otherwise null when the user has not set one, or when `email_address` is withheld.

        - `user_id: string`

          Tagged user ID.

      - `BetaAnalyticsServiceAccountActor object`

        - `type: "service_account_actor"`

        - `service_account_id: string`

          Tagged service account ID.

      - `BetaAnalyticsFederatedActor object`

        - `type: "federated_actor"`

        - `provider: BetaAnalyticsFederatedActorProvider`

          The trusted provider that asserted the caller's identity.

          - `BetaAnalyticsFederatedActorAWSProvider object`

            - `type: "aws"`

            - `account_id: string`

              The AWS account the organization is bound to.

            - `signed_principal: string`

              The AWS-signed ARN of the IAM principal that made the requests.

          - `BetaAnalyticsFederatedActorAzureProvider object`

            - `type: "azure"`

            - `subscription_id: string`

              The Azure subscription the organization is bound to.

          - `BetaAnalyticsFederatedActorGCPProvider object`

            - `type: "gcp"`

            - `project_number: string`

              The Google Cloud project the organization is bound to.

          - `BetaAnalyticsFederatedActorOIDCProvider object`

            - `type: "oidc"`

            - `issuer: string or null`

              The federation issuer's URL.

        - `subject: string or null`

          The provider's identifier for the caller: on `aws`, the IAM principal ARN (one role is one actor across its sessions); on `gcp`, the caller's IAM principal identifier as Google Cloud reports it, such as `serviceAccount:<email>`, `user:<email>`, or a `principal://...` URI.

      - `BetaAnalyticsAPIActor object`

        - `type: "api_actor"`

        - `api_key_id: string`

          Tagged API key ID.

    - `actor_type: BetaAnalyticsActorType or null`

      Kind of identity the usage is attributed to; matches `actor.type` when `actor` is set. Populated only when `actor_type` is in `group_by[]`.

      - `"api_actor"`

      - `"federated_actor"`

      - `"service_account_actor"`

      - `"user_actor"`

    - `agent_id: string or null`

      Claude Managed Agents agent whose session incurred the usage. Populated only when `agent_id` is in `group_by[]`; null for usage outside a managed session.

    - `api_key_id: string or null`

      API key that authenticated the requests, as a tagged API key ID, whichever identity `actor` resolves to. Populated only when `api_key_id` is in `group_by[]`; null for usage not authenticated by an API key.

    - `claude_project_id: string or null`

      claude.ai Project the usage ran in, as its Project ID (for example `claude_proj_...` or `chan_...`), never the Project name. Claude Enterprise organizations only: where the organization can't use this dimension, a request that groups or filters by it gets a 400. Null unless `claude_project_id` is in `group_by[]`; also null for usage outside a Project, for products that do not record a Project, for most usage from before Project IDs were captured, and for some usage that had no Project assigned when it ran. Grouping by it cannot be combined with `group_by[]=rbac_group_id` or the `rbac_group_ids[]` filter. Grouped only by it, by Project tags, or by both (on `/cost`, `cost_type` and `token_type` don't count as other dimensions), the date range may span at most 3 days with `time_bucket_width` "1h" and at most 6 hours with "1m"; a parent organization's API key can group by it only with daily buckets or none, and can't group by a Project tag. Grouping by it or a Project tag with any other dimension needs daily buckets or none, an `ending_at`, and a date range of at most 3 days; a parent organization's API key can't group that way.

    - `claude_tag_category: BetaAnalyticsClaudeTagCategory or null`

      Claude Tag (Claude in Slack) spend category: `engaged` (a person addressed Claude in a channel or thread), `proactive` (Claude responded without being addressed), `scheduled` (a scheduled routine ran), `monitoring` (Claude watching a channel it was asked to monitor), or `dm` (direct messages with Claude). Populated only when `claude_tag_category` is in `group_by[]`; null for usage that is not Claude Tag. New categories may be added over time.

      - `"dm"`

      - `"engaged"`

      - `"monitoring"`

      - `"proactive"`

      - `"scheduled"`

    - `claude_tag_user_id: string or null`

      Slack user ID (for example `U0123ABCDEF`) of the member the Claude Tag (Claude in Slack) usage is attributed to, not a claude.ai user ID. Populated only when `claude_tag_user_id` is in `group_by[]`; null for usage that is not Claude Tag and for Claude Tag usage that is not attributed to a single user (for example `monitoring`, and `proactive` usage Claude initiated), so per-user rows can sum to less than the Claude Tag total. Cannot be combined with `group_by[]=rbac_group_id` or the `rbac_group_ids[]` filter.

    - `context_window: BetaAnalyticsContextWindow or null`

      Context-window pricing tier of the usage or cost. Null unless `context_window` is in `group_by[]`; it can also be null on grouped rows with no context-window tier, such as code execution.

      - `"0-200k"`

      - `"200k-1M"`

    - `deployment_id: string or null`

      Deployment that started the Claude Managed Agents session. Populated only when `deployment_id` is in `group_by[]`; null for usage outside a managed session and for sessions no deployment started.

    - `environment_id: string or null`

      Claude Managed Agents environment the session ran in. Populated only when `environment_id` is in `group_by[]`; null for usage outside a managed session.

    - `inference_geo: BetaAnalyticsUsageCostInferenceGeo or null`

      Inference region of the usage or cost. Null unless `inference_geo` is in `group_by[]`; it can also be null on grouped rows where the region is not set (the rows that `inference_geos[]=not_available` matches).

      - `"global"`

      - `"us"`

    - `model: string or null`

      Model that produced the usage or cost, as a model name in the form the `models[]` filter accepts (for example, `claude-opus-5-5`). Null unless `model` is in `group_by[]`; it can also be null on grouped rows whose usage or cost is not attributed to a specific model, such as code execution or some flat fees.

    - `organization_id: string or null`

      UUID of the child organization the usage belongs to, on a parent organization's report across its children. Null unless `organization_id` is in `group_by[]`.

    - `product: string or null`

      Product surface that produced the usage or cost. Null unless product is in `group_by[]`; it can also be null on grouped rows whose usage cannot be attributed to a known surface. Values include `chat`, `claude_code`, `cowork`, `office_agent`, `claude_in_chrome`, `claude_design`, `claude_tag`, `chat_cowork_unified`, `claude_meetings`, and `science`. `claude_tag` is Claude Tag, the Claude product in Slack. `chat_cowork_unified` is Chat and Cowork unified, Cowork's features inside claude.ai chat: chat and Cowork usage by a member who has it turned on is reported under this value instead of `chat` or `cowork`. It is accepted as a filter only where Chat and Cowork unified is available. `claude_meetings` is work that Claude Meetings runs for the organization rather than for a user account. Some of that work is reported under `claude_code` instead, including work from before the organization's reports began to show `claude_meetings`. Other Claude Meetings usage, such as Claude using a member's connectors in a meeting, is reported as a member's own usage and not under `claude_meetings`. `science` is Claude Science. Use of the Claude Science plugin in chat and Cowork can be reported under `chat`, `cowork`, or `chat_cowork_unified` instead. `cc_security_autopatch` is work that Claude Security runs for the organization. Some unattributed usage is reported as "other".

    - `rbac_group_id: string or null`

      RBAC group (team) the usage is attributed to, in the public tagged `rbac_group_...` spelling — the same spelling the activity resources use for this key, so the same team has one id across resources and it round-trips as an `rbac_group_ids[]` filter value. Populated only when `rbac_group_id` is in `group_by[]`. Any-membership semantics: a user in several groups contributes their full usage to each of those groups' rows, so the named-group rows overlap and their sum can exceed the org total. A null value is the single unassigned row: users in no group on that (UTC) day. For the true org total, run the same query without `group_by[]`.

    - `service_tier: BetaAnalyticsServiceTier or null`

      Service tier the usage was served at. Populated only when `service_tier` is in `group_by[]`; null for usage with no service tier (for example, code execution).

      - `"batch"`

      - `"flex"`

      - `"flex_discount"`

      - `"priority"`

      - `"priority_on_demand"`

      - `"standard"`

    - `session_id: string or null`

      Claude Managed Agents session that incurred the usage. Populated only when `session_id` is in `group_by[]`; null for usage outside a managed session.

    - `slack_channel_id: string or null`

      Slack channel the usage originated from. Populated only when `slack_channel_id` is in `group_by[]`; null for usage outside Slack, for some Claude Tag usage that has no channel recorded, and for usage recorded before channel attribution was enabled.

    - `speed: BetaAnalyticsSpeed or null`

      Inference speed mode of the usage or cost: `fast` or `standard`. Null unless `speed` is in `group_by[]`.

      - `"fast"`

      - `"standard"`

    - `tags: map[map[string]] or null`

      The row's value for each tag in `group_by[]`, under its namespace, as in `{"claude_project": {"cost_code": "CC4410"}}`. A value is null for usage with no value for that key. Keys match ignoring case, so a row's key can differ in case from the key you sent. Under `claude_apps`, a value that isn't one of the key's values shows as `anthropic:unknown:<id>`, where `<id>` is the value's ID, or as `anthropic:unknown` if it has no ID. You can filter on these labels. Null unless a tag is in `group_by[]`.

    - `user_profile_id: string or null`

      User profile the usage was attributed to, as a tagged `uprof_` ID. Populated only when `user_profile_id` is in `group_by[]`; null for usage that named no profile.

    - `workspace_id: string or null`

      Workspace the usage occurred in, as a tagged workspace ID, including a Claude Platform organization's default workspace. Populated only when `workspace_id` is in `group_by[]`; null for usage in a Claude Enterprise organization's default workspace, which is its only workspace.

  - `starting_at: string`

    Start of the period this row covers (inclusive), as an RFC 3339 UTC timestamp: the start of the row's time bucket when a time-bucket width is set, otherwise the requested `starting_at` rounded down to the hour.

    format: date-time

  - `usage: BetaAnalyticsUsageMetrics`

    Token usage for this row.

    - `cache_creation: BetaCacheCreation`

      The number of input tokens for cache creation.

      - `ephemeral_1h_input_tokens: number`

        The number of input tokens used to create the 1 hour cache entry.

        default: 0, minimum: 0

      - `ephemeral_5m_input_tokens: number`

        The number of input tokens used to create the 5 minute cache entry.

        default: 0, minimum: 0

    - `cache_read_input_tokens: number`

      The number of input tokens read from the cache.

    - `output_tokens: number`

      The number of output tokens generated.

    - `requests: number or null`

      Number of API requests in this row's scope. For sandbox / code-execution events, this counts execution spans rather than HTTP requests (these rows surface with `product: null`).

    - `server_tool_use: BetaAnalyticsServerToolUse`

      Server-side tool usage metrics.

      - `web_search_requests: number`

        The number of web search requests made.

    - `total_tokens: number`

      Total token count across all token types. This is the value the default `order_by` (`total_tokens`) sorts on.

    - `uncached_input_tokens: number`

      The number of uncached input tokens processed.

- `data_refreshed_at: string or null`

  RFC 3339 timestamp of the export this response was served from. Null when no export yet covers any part of the requested range, in which case `data` is empty. Data beyond this watermark is incomplete; for stable results, set `ending_at` to this value or earlier. Data is typically refreshed every 4 hours. Values can be revised as late events arrive and reconciliation runs, until about 7 days after the end of the calendar month the usage falls in; for example, values for October 1 can change until about November 7.

  format: date-time

- `has_more: boolean`

  Whether another page is available. When true, pass `next_page` as the `page` parameter to fetch it.

- `next_page: string or null`

  Opaque cursor for the next page, or null when `has_more` is false. Pass it as the `page` parameter, keeping the other parameters unchanged. A cursor can expire after the underlying data refreshes; the request then returns HTTP 410 and pagination must restart from the first page.

### Errors

Any method can also return the general [HTTP errors](https://platform.claude.com/docs/en/api/errors?sdk=http).

Each code below is the value of `error.details.error_code` in the response body.

- `cmek_key_disabled` (HTTP status 400)

  The workspace's customer-managed encryption key is disabled or revoked. Re-enable the key, then retry.

### Example

```bash
curl -G https://api.anthropic.com/v1/organizations/analytics/usage \
    -H 'anthropic-version: 2026-10-21' \
    -H 'anthropic-beta: analytics-usage-cost-2026-08-24' \
    -H "Authorization: Bearer $ANTHROPIC_API_KEY" \
    -d 'starting_at=2026-09-01T00:00:00Z'
```

#### Response (200)

```json
{
  "data": [
    {
      "ending_at": "2026-10-01T00:00:00Z",
      "group": {
        "actor": {
          "deleted": false,
          "email_address": "user@example.com",
          "name": "Jane Doe",
          "type": "user_actor",
          "user_id": "user_01WxYzAbCdEfGhJkMnPqRsTu"
        },
        "actor_type": "user_actor",
        "agent_id": "agent_01VHd3EAGJ6PLkP9LM7DDu3f",
        "api_key_id": "apikey_01BcDeFgHjKmNpQrStUvWxYz",
        "claude_project_id": "claude_proj_01Nm7PqRsTuVwXyZaBcDeFgH",
        "claude_tag_category": "dm",
        "claude_tag_user_id": "U0123ABCDEF",
        "context_window": "0-200k",
        "deployment_id": "depl_01JFC6ihzZHtAuyHsaENdJhY",
        "environment_id": "env_017oTjuGedHtjhJauVC5xGJD",
        "inference_geo": "global",
        "model": "claude-opus-5-5",
        "organization_id": "12345678-1234-5678-1234-567812345678",
        "product": "chat",
        "rbac_group_id": "rbac_group_012rppKaSVsmTo6NqRDXQXNF",
        "service_tier": "standard",
        "session_id": "sesn_0187kPDyNCwibNNvfaPEApCJ",
        "slack_channel_id": "C0123ABCDEF",
        "speed": "fast",
        "tags": {
          "foo": {
            "foo": "string"
          }
        },
        "user_profile_id": "uprof_01M33NeYUQK2WV9PpYcsPHLi",
        "workspace_id": "wrkspc_01AbCdEfGhJkLmNpQrStUvWx"
      },
      "starting_at": "2026-09-01T00:00:00Z",
      "usage": {
        "cache_creation": {
          "ephemeral_1h_input_tokens": 0,
          "ephemeral_5m_input_tokens": 0
        },
        "cache_read_input_tokens": 3200000,
        "output_tokens": 891000,
        "requests": 128,
        "server_tool_use": {
          "web_search_requests": 10
        },
        "total_tokens": 5375500,
        "uncached_input_tokens": 1284500
      }
    }
  ],
  "data_refreshed_at": "2026-10-01T04:02:11Z",
  "has_more": true,
  "next_page": "next_page"
}
```

### Example (Claude Platform on AWS)

```bash
curl -G https://aws-external-anthropic.$AWS_REGION.api.aws/v1/organizations/analytics/usage \
    -H 'anthropic-version: 2026-10-21' \
    -H 'anthropic-beta: analytics-usage-cost-2026-08-24' \
    --aws-sigv4 "aws:amz:$AWS_REGION:aws-external-anthropic" \
    --user "$AWS_ACCESS_KEY_ID:$AWS_SECRET_ACCESS_KEY" \
    -H "x-amz-security-token: $AWS_SESSION_TOKEN" \
    -H "anthropic-workspace-id: $ANTHROPIC_AWS_WORKSPACE_ID" \
    -d 'starting_at=2026-09-01T00:00:00Z'
```

### Example (Google Cloud, Anthropic managed)

```bash
curl -G https://claude.googleapis.com/v1/projects/$ANTHROPIC_GOOGLE_CLOUD_PROJECT/locations/global/claudeOrganization/invoke/v1/organizations/analytics/usage \
    -H 'anthropic-version: 2026-10-21' \
    -H 'anthropic-beta: analytics-usage-cost-2026-08-24' \
    -H "Authorization: Bearer $(gcloud auth application-default print-access-token)" \
    -d 'starting_at=2026-09-01T00:00:00Z'
```

## Domain types

### Beta Analytics Usage Group

- `BetaAnalyticsUsageGroup object`

  The dimension values one usage row is broken out by; each is null
  unless its dimension is in `group_by[]`.

  - `actor: BetaAnalyticsActor or null`

    The identity the usage is attributed to: the user if one is attributed, else the service account, else the federated (cloud-platform) identity, else the API key. Populated only when `actor` is in `group_by[]`; null for usage with no attributable identity, and for users' and federated identities' usage when the reader is a member who can see only some workspaces. Distinct identities the server cannot render also read null, each as its own row.

    - `BetaAnalyticsReportUserActor object`

      - `type: "user_actor"`

        Actor type. Always `"user_actor"`.

      - `deleted: boolean`

        True when the account has been deleted, or when the user is no longer a member of the organization or its associated organizations (for example, their membership was removed or they were deprovisioned via your identity provider). `email_address` and `name` follow the rules described on those fields. The `user_id` is still populated for reconciliation.

      - `email_address: string or null`

        The user's current email address, including for most users who are no longer members of the organization. Null when the account has been deleted and for system-minted service accounts. Can also be withheld (null) for a user who is no longer a member.

      - `name: string or null`

        The user's current full name. `"Deleted User"` when the account has been deleted, or when the user is no longer a member and the organization hides removed users' names. Otherwise null when the user has not set one, or when `email_address` is withheld.

      - `user_id: string`

        Tagged user ID.

    - `BetaAnalyticsServiceAccountActor object`

      - `type: "service_account_actor"`

      - `service_account_id: string`

        Tagged service account ID.

    - `BetaAnalyticsFederatedActor object`

      - `type: "federated_actor"`

      - `provider: BetaAnalyticsFederatedActorProvider`

        The trusted provider that asserted the caller's identity.

        - `BetaAnalyticsFederatedActorAWSProvider object`

          - `type: "aws"`

          - `account_id: string`

            The AWS account the organization is bound to.

          - `signed_principal: string`

            The AWS-signed ARN of the IAM principal that made the requests.

        - `BetaAnalyticsFederatedActorAzureProvider object`

          - `type: "azure"`

          - `subscription_id: string`

            The Azure subscription the organization is bound to.

        - `BetaAnalyticsFederatedActorGCPProvider object`

          - `type: "gcp"`

          - `project_number: string`

            The Google Cloud project the organization is bound to.

        - `BetaAnalyticsFederatedActorOIDCProvider object`

          - `type: "oidc"`

          - `issuer: string or null`

            The federation issuer's URL.

      - `subject: string or null`

        The provider's identifier for the caller: on `aws`, the IAM principal ARN (one role is one actor across its sessions); on `gcp`, the caller's IAM principal identifier as Google Cloud reports it, such as `serviceAccount:<email>`, `user:<email>`, or a `principal://...` URI.

    - `BetaAnalyticsAPIActor object`

      - `type: "api_actor"`

      - `api_key_id: string`

        Tagged API key ID.

  - `actor_type: BetaAnalyticsActorType or null`

    Kind of identity the usage is attributed to; matches `actor.type` when `actor` is set. Populated only when `actor_type` is in `group_by[]`.

    - `"api_actor"`

    - `"federated_actor"`

    - `"service_account_actor"`

    - `"user_actor"`

  - `agent_id: string or null`

    Claude Managed Agents agent whose session incurred the usage. Populated only when `agent_id` is in `group_by[]`; null for usage outside a managed session.

  - `api_key_id: string or null`

    API key that authenticated the requests, as a tagged API key ID, whichever identity `actor` resolves to. Populated only when `api_key_id` is in `group_by[]`; null for usage not authenticated by an API key.

  - `claude_project_id: string or null`

    claude.ai Project the usage ran in, as its Project ID (for example `claude_proj_...` or `chan_...`), never the Project name. Claude Enterprise organizations only: where the organization can't use this dimension, a request that groups or filters by it gets a 400. Null unless `claude_project_id` is in `group_by[]`; also null for usage outside a Project, for products that do not record a Project, for most usage from before Project IDs were captured, and for some usage that had no Project assigned when it ran. Grouping by it cannot be combined with `group_by[]=rbac_group_id` or the `rbac_group_ids[]` filter. Grouped only by it, by Project tags, or by both (on `/cost`, `cost_type` and `token_type` don't count as other dimensions), the date range may span at most 3 days with `time_bucket_width` "1h" and at most 6 hours with "1m"; a parent organization's API key can group by it only with daily buckets or none, and can't group by a Project tag. Grouping by it or a Project tag with any other dimension needs daily buckets or none, an `ending_at`, and a date range of at most 3 days; a parent organization's API key can't group that way.

  - `claude_tag_category: BetaAnalyticsClaudeTagCategory or null`

    Claude Tag (Claude in Slack) spend category: `engaged` (a person addressed Claude in a channel or thread), `proactive` (Claude responded without being addressed), `scheduled` (a scheduled routine ran), `monitoring` (Claude watching a channel it was asked to monitor), or `dm` (direct messages with Claude). Populated only when `claude_tag_category` is in `group_by[]`; null for usage that is not Claude Tag. New categories may be added over time.

    - `"dm"`

    - `"engaged"`

    - `"monitoring"`

    - `"proactive"`

    - `"scheduled"`

  - `claude_tag_user_id: string or null`

    Slack user ID (for example `U0123ABCDEF`) of the member the Claude Tag (Claude in Slack) usage is attributed to, not a claude.ai user ID. Populated only when `claude_tag_user_id` is in `group_by[]`; null for usage that is not Claude Tag and for Claude Tag usage that is not attributed to a single user (for example `monitoring`, and `proactive` usage Claude initiated), so per-user rows can sum to less than the Claude Tag total. Cannot be combined with `group_by[]=rbac_group_id` or the `rbac_group_ids[]` filter.

  - `context_window: BetaAnalyticsContextWindow or null`

    Context-window pricing tier of the usage or cost. Null unless `context_window` is in `group_by[]`; it can also be null on grouped rows with no context-window tier, such as code execution.

    - `"0-200k"`

    - `"200k-1M"`

  - `deployment_id: string or null`

    Deployment that started the Claude Managed Agents session. Populated only when `deployment_id` is in `group_by[]`; null for usage outside a managed session and for sessions no deployment started.

  - `environment_id: string or null`

    Claude Managed Agents environment the session ran in. Populated only when `environment_id` is in `group_by[]`; null for usage outside a managed session.

  - `inference_geo: BetaAnalyticsUsageCostInferenceGeo or null`

    Inference region of the usage or cost. Null unless `inference_geo` is in `group_by[]`; it can also be null on grouped rows where the region is not set (the rows that `inference_geos[]=not_available` matches).

    - `"global"`

    - `"us"`

  - `model: string or null`

    Model that produced the usage or cost, as a model name in the form the `models[]` filter accepts (for example, `claude-opus-5-5`). Null unless `model` is in `group_by[]`; it can also be null on grouped rows whose usage or cost is not attributed to a specific model, such as code execution or some flat fees.

  - `organization_id: string or null`

    UUID of the child organization the usage belongs to, on a parent organization's report across its children. Null unless `organization_id` is in `group_by[]`.

  - `product: string or null`

    Product surface that produced the usage or cost. Null unless product is in `group_by[]`; it can also be null on grouped rows whose usage cannot be attributed to a known surface. Values include `chat`, `claude_code`, `cowork`, `office_agent`, `claude_in_chrome`, `claude_design`, `claude_tag`, `chat_cowork_unified`, `claude_meetings`, and `science`. `claude_tag` is Claude Tag, the Claude product in Slack. `chat_cowork_unified` is Chat and Cowork unified, Cowork's features inside claude.ai chat: chat and Cowork usage by a member who has it turned on is reported under this value instead of `chat` or `cowork`. It is accepted as a filter only where Chat and Cowork unified is available. `claude_meetings` is work that Claude Meetings runs for the organization rather than for a user account. Some of that work is reported under `claude_code` instead, including work from before the organization's reports began to show `claude_meetings`. Other Claude Meetings usage, such as Claude using a member's connectors in a meeting, is reported as a member's own usage and not under `claude_meetings`. `science` is Claude Science. Use of the Claude Science plugin in chat and Cowork can be reported under `chat`, `cowork`, or `chat_cowork_unified` instead. `cc_security_autopatch` is work that Claude Security runs for the organization. Some unattributed usage is reported as "other".

  - `rbac_group_id: string or null`

    RBAC group (team) the usage is attributed to, in the public tagged `rbac_group_...` spelling — the same spelling the activity resources use for this key, so the same team has one id across resources and it round-trips as an `rbac_group_ids[]` filter value. Populated only when `rbac_group_id` is in `group_by[]`. Any-membership semantics: a user in several groups contributes their full usage to each of those groups' rows, so the named-group rows overlap and their sum can exceed the org total. A null value is the single unassigned row: users in no group on that (UTC) day. For the true org total, run the same query without `group_by[]`.

  - `service_tier: BetaAnalyticsServiceTier or null`

    Service tier the usage was served at. Populated only when `service_tier` is in `group_by[]`; null for usage with no service tier (for example, code execution).

    - `"batch"`

    - `"flex"`

    - `"flex_discount"`

    - `"priority"`

    - `"priority_on_demand"`

    - `"standard"`

  - `session_id: string or null`

    Claude Managed Agents session that incurred the usage. Populated only when `session_id` is in `group_by[]`; null for usage outside a managed session.

  - `slack_channel_id: string or null`

    Slack channel the usage originated from. Populated only when `slack_channel_id` is in `group_by[]`; null for usage outside Slack, for some Claude Tag usage that has no channel recorded, and for usage recorded before channel attribution was enabled.

  - `speed: BetaAnalyticsSpeed or null`

    Inference speed mode of the usage or cost: `fast` or `standard`. Null unless `speed` is in `group_by[]`.

    - `"fast"`

    - `"standard"`

  - `tags: map[map[string]] or null`

    The row's value for each tag in `group_by[]`, under its namespace, as in `{"claude_project": {"cost_code": "CC4410"}}`. A value is null for usage with no value for that key. Keys match ignoring case, so a row's key can differ in case from the key you sent. Under `claude_apps`, a value that isn't one of the key's values shows as `anthropic:unknown:<id>`, where `<id>` is the value's ID, or as `anthropic:unknown` if it has no ID. You can filter on these labels. Null unless a tag is in `group_by[]`.

  - `user_profile_id: string or null`

    User profile the usage was attributed to, as a tagged `uprof_` ID. Populated only when `user_profile_id` is in `group_by[]`; null for usage that named no profile.

  - `workspace_id: string or null`

    Workspace the usage occurred in, as a tagged workspace ID, including a Claude Platform organization's default workspace. Populated only when `workspace_id` is in `group_by[]`; null for usage in a Claude Enterprise organization's default workspace, which is its only workspace.

### Beta Analytics Usage Group By

- `BetaAnalyticsUsageGroupBy = "actor" or "actor_type" or "agent_id" or 18 more`

  - `"actor"`

  - `"actor_type"`

  - `"agent_id"`

  - `"api_key_id"`

  - `"claude_project_id"`

  - `"claude_tag_category"`

  - `"claude_tag_user_id"`

  - `"context_window"`

  - `"deployment_id"`

  - `"environment_id"`

  - `"inference_geo"`

  - `"model"`

  - `"organization_id"`

  - `"product"`

  - `"rbac_group_id"`

  - `"service_tier"`

  - `"session_id"`

  - `"slack_channel_id"`

  - `"speed"`

  - `"user_profile_id"`

  - `"workspace_id"`

### Beta Analytics Usage Item

- `BetaAnalyticsUsageItem object`

  - `ending_at: string`

    End of the period this row covers (exclusive), as an RFC 3339 UTC timestamp: the end of the row's time bucket when a time-bucket width is set; otherwise the requested `ending_at` (or, when omitted, the earlier of now and `starting_at` plus 31 days) rounded down to the hour, because without a time bucket the report covers whole hours.

    format: date-time

  - `group: BetaAnalyticsUsageGroup`

    The dimension values this row's usage is broken out by.

    - `actor: BetaAnalyticsActor or null`

      The identity the usage is attributed to: the user if one is attributed, else the service account, else the federated (cloud-platform) identity, else the API key. Populated only when `actor` is in `group_by[]`; null for usage with no attributable identity, and for users' and federated identities' usage when the reader is a member who can see only some workspaces. Distinct identities the server cannot render also read null, each as its own row.

      - `BetaAnalyticsReportUserActor object`

        - `type: "user_actor"`

          Actor type. Always `"user_actor"`.

        - `deleted: boolean`

          True when the account has been deleted, or when the user is no longer a member of the organization or its associated organizations (for example, their membership was removed or they were deprovisioned via your identity provider). `email_address` and `name` follow the rules described on those fields. The `user_id` is still populated for reconciliation.

        - `email_address: string or null`

          The user's current email address, including for most users who are no longer members of the organization. Null when the account has been deleted and for system-minted service accounts. Can also be withheld (null) for a user who is no longer a member.

        - `name: string or null`

          The user's current full name. `"Deleted User"` when the account has been deleted, or when the user is no longer a member and the organization hides removed users' names. Otherwise null when the user has not set one, or when `email_address` is withheld.

        - `user_id: string`

          Tagged user ID.

      - `BetaAnalyticsServiceAccountActor object`

        - `type: "service_account_actor"`

        - `service_account_id: string`

          Tagged service account ID.

      - `BetaAnalyticsFederatedActor object`

        - `type: "federated_actor"`

        - `provider: BetaAnalyticsFederatedActorProvider`

          The trusted provider that asserted the caller's identity.

          - `BetaAnalyticsFederatedActorAWSProvider object`

            - `type: "aws"`

            - `account_id: string`

              The AWS account the organization is bound to.

            - `signed_principal: string`

              The AWS-signed ARN of the IAM principal that made the requests.

          - `BetaAnalyticsFederatedActorAzureProvider object`

            - `type: "azure"`

            - `subscription_id: string`

              The Azure subscription the organization is bound to.

          - `BetaAnalyticsFederatedActorGCPProvider object`

            - `type: "gcp"`

            - `project_number: string`

              The Google Cloud project the organization is bound to.

          - `BetaAnalyticsFederatedActorOIDCProvider object`

            - `type: "oidc"`

            - `issuer: string or null`

              The federation issuer's URL.

        - `subject: string or null`

          The provider's identifier for the caller: on `aws`, the IAM principal ARN (one role is one actor across its sessions); on `gcp`, the caller's IAM principal identifier as Google Cloud reports it, such as `serviceAccount:<email>`, `user:<email>`, or a `principal://...` URI.

      - `BetaAnalyticsAPIActor object`

        - `type: "api_actor"`

        - `api_key_id: string`

          Tagged API key ID.

    - `actor_type: BetaAnalyticsActorType or null`

      Kind of identity the usage is attributed to; matches `actor.type` when `actor` is set. Populated only when `actor_type` is in `group_by[]`.

      - `"api_actor"`

      - `"federated_actor"`

      - `"service_account_actor"`

      - `"user_actor"`

    - `agent_id: string or null`

      Claude Managed Agents agent whose session incurred the usage. Populated only when `agent_id` is in `group_by[]`; null for usage outside a managed session.

    - `api_key_id: string or null`

      API key that authenticated the requests, as a tagged API key ID, whichever identity `actor` resolves to. Populated only when `api_key_id` is in `group_by[]`; null for usage not authenticated by an API key.

    - `claude_project_id: string or null`

      claude.ai Project the usage ran in, as its Project ID (for example `claude_proj_...` or `chan_...`), never the Project name. Claude Enterprise organizations only: where the organization can't use this dimension, a request that groups or filters by it gets a 400. Null unless `claude_project_id` is in `group_by[]`; also null for usage outside a Project, for products that do not record a Project, for most usage from before Project IDs were captured, and for some usage that had no Project assigned when it ran. Grouping by it cannot be combined with `group_by[]=rbac_group_id` or the `rbac_group_ids[]` filter. Grouped only by it, by Project tags, or by both (on `/cost`, `cost_type` and `token_type` don't count as other dimensions), the date range may span at most 3 days with `time_bucket_width` "1h" and at most 6 hours with "1m"; a parent organization's API key can group by it only with daily buckets or none, and can't group by a Project tag. Grouping by it or a Project tag with any other dimension needs daily buckets or none, an `ending_at`, and a date range of at most 3 days; a parent organization's API key can't group that way.

    - `claude_tag_category: BetaAnalyticsClaudeTagCategory or null`

      Claude Tag (Claude in Slack) spend category: `engaged` (a person addressed Claude in a channel or thread), `proactive` (Claude responded without being addressed), `scheduled` (a scheduled routine ran), `monitoring` (Claude watching a channel it was asked to monitor), or `dm` (direct messages with Claude). Populated only when `claude_tag_category` is in `group_by[]`; null for usage that is not Claude Tag. New categories may be added over time.

      - `"dm"`

      - `"engaged"`

      - `"monitoring"`

      - `"proactive"`

      - `"scheduled"`

    - `claude_tag_user_id: string or null`

      Slack user ID (for example `U0123ABCDEF`) of the member the Claude Tag (Claude in Slack) usage is attributed to, not a claude.ai user ID. Populated only when `claude_tag_user_id` is in `group_by[]`; null for usage that is not Claude Tag and for Claude Tag usage that is not attributed to a single user (for example `monitoring`, and `proactive` usage Claude initiated), so per-user rows can sum to less than the Claude Tag total. Cannot be combined with `group_by[]=rbac_group_id` or the `rbac_group_ids[]` filter.

    - `context_window: BetaAnalyticsContextWindow or null`

      Context-window pricing tier of the usage or cost. Null unless `context_window` is in `group_by[]`; it can also be null on grouped rows with no context-window tier, such as code execution.

      - `"0-200k"`

      - `"200k-1M"`

    - `deployment_id: string or null`

      Deployment that started the Claude Managed Agents session. Populated only when `deployment_id` is in `group_by[]`; null for usage outside a managed session and for sessions no deployment started.

    - `environment_id: string or null`

      Claude Managed Agents environment the session ran in. Populated only when `environment_id` is in `group_by[]`; null for usage outside a managed session.

    - `inference_geo: BetaAnalyticsUsageCostInferenceGeo or null`

      Inference region of the usage or cost. Null unless `inference_geo` is in `group_by[]`; it can also be null on grouped rows where the region is not set (the rows that `inference_geos[]=not_available` matches).

      - `"global"`

      - `"us"`

    - `model: string or null`

      Model that produced the usage or cost, as a model name in the form the `models[]` filter accepts (for example, `claude-opus-5-5`). Null unless `model` is in `group_by[]`; it can also be null on grouped rows whose usage or cost is not attributed to a specific model, such as code execution or some flat fees.

    - `organization_id: string or null`

      UUID of the child organization the usage belongs to, on a parent organization's report across its children. Null unless `organization_id` is in `group_by[]`.

    - `product: string or null`

      Product surface that produced the usage or cost. Null unless product is in `group_by[]`; it can also be null on grouped rows whose usage cannot be attributed to a known surface. Values include `chat`, `claude_code`, `cowork`, `office_agent`, `claude_in_chrome`, `claude_design`, `claude_tag`, `chat_cowork_unified`, `claude_meetings`, and `science`. `claude_tag` is Claude Tag, the Claude product in Slack. `chat_cowork_unified` is Chat and Cowork unified, Cowork's features inside claude.ai chat: chat and Cowork usage by a member who has it turned on is reported under this value instead of `chat` or `cowork`. It is accepted as a filter only where Chat and Cowork unified is available. `claude_meetings` is work that Claude Meetings runs for the organization rather than for a user account. Some of that work is reported under `claude_code` instead, including work from before the organization's reports began to show `claude_meetings`. Other Claude Meetings usage, such as Claude using a member's connectors in a meeting, is reported as a member's own usage and not under `claude_meetings`. `science` is Claude Science. Use of the Claude Science plugin in chat and Cowork can be reported under `chat`, `cowork`, or `chat_cowork_unified` instead. `cc_security_autopatch` is work that Claude Security runs for the organization. Some unattributed usage is reported as "other".

    - `rbac_group_id: string or null`

      RBAC group (team) the usage is attributed to, in the public tagged `rbac_group_...` spelling — the same spelling the activity resources use for this key, so the same team has one id across resources and it round-trips as an `rbac_group_ids[]` filter value. Populated only when `rbac_group_id` is in `group_by[]`. Any-membership semantics: a user in several groups contributes their full usage to each of those groups' rows, so the named-group rows overlap and their sum can exceed the org total. A null value is the single unassigned row: users in no group on that (UTC) day. For the true org total, run the same query without `group_by[]`.

    - `service_tier: BetaAnalyticsServiceTier or null`

      Service tier the usage was served at. Populated only when `service_tier` is in `group_by[]`; null for usage with no service tier (for example, code execution).

      - `"batch"`

      - `"flex"`

      - `"flex_discount"`

      - `"priority"`

      - `"priority_on_demand"`

      - `"standard"`

    - `session_id: string or null`

      Claude Managed Agents session that incurred the usage. Populated only when `session_id` is in `group_by[]`; null for usage outside a managed session.

    - `slack_channel_id: string or null`

      Slack channel the usage originated from. Populated only when `slack_channel_id` is in `group_by[]`; null for usage outside Slack, for some Claude Tag usage that has no channel recorded, and for usage recorded before channel attribution was enabled.

    - `speed: BetaAnalyticsSpeed or null`

      Inference speed mode of the usage or cost: `fast` or `standard`. Null unless `speed` is in `group_by[]`.

      - `"fast"`

      - `"standard"`

    - `tags: map[map[string]] or null`

      The row's value for each tag in `group_by[]`, under its namespace, as in `{"claude_project": {"cost_code": "CC4410"}}`. A value is null for usage with no value for that key. Keys match ignoring case, so a row's key can differ in case from the key you sent. Under `claude_apps`, a value that isn't one of the key's values shows as `anthropic:unknown:<id>`, where `<id>` is the value's ID, or as `anthropic:unknown` if it has no ID. You can filter on these labels. Null unless a tag is in `group_by[]`.

    - `user_profile_id: string or null`

      User profile the usage was attributed to, as a tagged `uprof_` ID. Populated only when `user_profile_id` is in `group_by[]`; null for usage that named no profile.

    - `workspace_id: string or null`

      Workspace the usage occurred in, as a tagged workspace ID, including a Claude Platform organization's default workspace. Populated only when `workspace_id` is in `group_by[]`; null for usage in a Claude Enterprise organization's default workspace, which is its only workspace.

  - `starting_at: string`

    Start of the period this row covers (inclusive), as an RFC 3339 UTC timestamp: the start of the row's time bucket when a time-bucket width is set, otherwise the requested `starting_at` rounded down to the hour.

    format: date-time

  - `usage: BetaAnalyticsUsageMetrics`

    Token usage for this row.

    - `cache_creation: BetaCacheCreation`

      The number of input tokens for cache creation.

      - `ephemeral_1h_input_tokens: number`

        The number of input tokens used to create the 1 hour cache entry.

        default: 0, minimum: 0

      - `ephemeral_5m_input_tokens: number`

        The number of input tokens used to create the 5 minute cache entry.

        default: 0, minimum: 0

    - `cache_read_input_tokens: number`

      The number of input tokens read from the cache.

    - `output_tokens: number`

      The number of output tokens generated.

    - `requests: number or null`

      Number of API requests in this row's scope. For sandbox / code-execution events, this counts execution spans rather than HTTP requests (these rows surface with `product: null`).

    - `server_tool_use: BetaAnalyticsServerToolUse`

      Server-side tool usage metrics.

      - `web_search_requests: number`

        The number of web search requests made.

    - `total_tokens: number`

      Total token count across all token types. This is the value the default `order_by` (`total_tokens`) sorts on.

    - `uncached_input_tokens: number`

      The number of uncached input tokens processed.

### Beta Analytics Usage Metrics

- `BetaAnalyticsUsageMetrics object`

  The token usage of one row.

  - `cache_creation: BetaCacheCreation`

    The number of input tokens for cache creation.

    - `ephemeral_1h_input_tokens: number`

      The number of input tokens used to create the 1 hour cache entry.

      default: 0, minimum: 0

    - `ephemeral_5m_input_tokens: number`

      The number of input tokens used to create the 5 minute cache entry.

      default: 0, minimum: 0

  - `cache_read_input_tokens: number`

    The number of input tokens read from the cache.

  - `output_tokens: number`

    The number of output tokens generated.

  - `requests: number or null`

    Number of API requests in this row's scope. For sandbox / code-execution events, this counts execution spans rather than HTTP requests (these rows surface with `product: null`).

  - `server_tool_use: BetaAnalyticsServerToolUse`

    Server-side tool usage metrics.

    - `web_search_requests: number`

      The number of web search requests made.

  - `total_tokens: number`

    Total token count across all token types. This is the value the default `order_by` (`total_tokens`) sorts on.

  - `uncached_input_tokens: number`

    The number of uncached input tokens processed.

### Beta Analytics Usage Order By

- `BetaAnalyticsUsageOrderBy = "output_tokens" or "requests" or "time" or 2 more`

  - `"output_tokens"`

  - `"requests"`

  - `"time"`

  - `"total_tokens"`

  - `"uncached_input_tokens"`