---
title: Usage Report
url: https://platform.claude.com/docs/en/api/beta/organization/usage_report
---

# Usage Report

## Get Messages Usage Report

**GET** `/v1/organizations/usage_report/messages`

[Legacy] Get a report of your organization's Messages API usage, aggregated into time buckets.

This endpoint is part of the legacy Usage and Cost API. For new integrations, use [`GET /v1/organizations/analytics/usage`](https://platform.claude.com/docs/en/api/beta/organization/analytics/usage/list?sdk=http) in the Usage and Cost Analytics API instead. To move an existing integration, see [Migrate from the Usage and Cost API](https://platform.claude.com/docs/en/manage-claude/usage-cost-analytics-api?sdk=http#migrate-from-usage-cost-api).

### Query parameters

- `starting_at: string`

  Time buckets that start on or after this RFC 3339 timestamp will be returned.
  Each time bucket will be snapped to the start of the minute/hour/day in UTC.

  format: date-time

- `"account_ids[]": optional array of string`

  Restrict usage returned to the specified user account ID(s).

- `"api_key_ids[]": optional array of string`

  Restrict usage returned to the specified API key ID(s).

- `bucket_width: optional "1d" or "1h" or "1m"`

  Time granularity of the response data.

  default: 1d

  - `"1d"`

  - `"1h"`

  - `"1m"`

- `"context_window[]": optional array of BetaAnalyticsContextWindow`

  Restrict usage returned to the specified context window(s). See the `context_window` response field for how a request is classified.

  - `"0-200k"`

  - `"200k-1M"`

- `ending_at: optional string`

  Time buckets that end before this RFC 3339 timestamp will be returned.

  format: date-time

- `"group_by[]": optional array of "account_id" or "api_key_id" or "context_window" or 6 more`

  Group by any subset of the available options.

  - `"account_id"`

  - `"api_key_id"`

  - `"context_window"`

  - `"inference_geo"`

  - `"model"`

  - `"service_account_id"`

  - `"service_tier"`

  - `"speed"`

  - `"workspace_id"`

- `"inference_geos[]": optional array of BetaAnalyticsInferenceGeoFilter`

  Restrict usage returned to the specified inference geo(s). Use `not_available` for models that do not support specifying `inference_geo`.

  - `"global"`

  - `"not_available"`

  - `"us"`

- `limit: optional number`

  Maximum number of time buckets to return in the response.

  The default and max limits depend on `bucket_width`:
  • `"1d"`: Default of 7 days, maximum of 31 days
  • `"1h"`: Default of 24 hours, maximum of 168 hours
  • `"1m"`: Default of 60 minutes, maximum of 1440 minutes

- `"models[]": optional array of string`

  Restrict usage returned to the specified model(s).

- `page: optional string`

  Optionally set to the `next_page` token from the previous response.

- `"service_account_ids[]": optional array of string`

  Restrict usage returned to the specified service account ID(s).

- `"service_tiers[]": optional array of BetaAnalyticsServiceTier`

  Restrict usage returned to the specified service tier(s).

  - `"batch"`

  - `"flex"`

  - `"flex_discount"`

  - `"priority"`

  - `"priority_on_demand"`

  - `"standard"`

- `"speeds[]": optional array of "standard" or "fast"`

  Restrict usage returned to the specified speed(s).

  - `"standard"`

  - `"fast"`

- `"workspace_ids[]": optional array of string`

  Restrict usage returned to the specified workspace ID(s).

### Headers

- `"anthropic-version": optional string`

  The version of the Claude API you want to use.

  Read more about versioning and our version history [here](https://platform.claude.com/docs/en/api/versioning?sdk=http).

- `"anthropic-beta": optional array of AnthropicBeta`

  Optional header to specify the beta version(s) you want to use.

  - `string`

  - `"computer-use-2024-10-22"`

  - `"computer-use-2025-01-24"`

  - `"output-128k-2025-02-19"`

  - `"mcp-client-2025-04-04"`

  - `"mcp-client-2025-11-20"`

  - `"dev-full-thinking-2025-05-14"`

  - `"interleaved-thinking-2025-05-14"`

  - `"code-execution-2025-05-22"`

  - `"context-1m-2025-08-07"`

  - `"context-management-2025-06-27"`

  - `"model-context-window-exceeded-2025-08-26"`

  - `"fast-mode-2026-02-01"`

  - `"output-300k-2026-03-24"`

  - `"user-profiles-2026-03-24"`

  - `"user-profiles-2026-08-18"`

  - `"user-profiles-2026-09-04"`

  - `"advisor-tool-2026-03-01"`

  - `"managed-agents-2026-04-01"`

  - `"dreaming-2026-04-21"`

  - `"thinking-token-count-2026-05-13"`

  - `"server-side-fallback-2026-06-01"`

  - `"server-side-fallback-2026-07-01"`

  - `"fallback-credit-2026-06-01"`

  - `"fallback-credit-2026-07-01"`

  - `"agent-memory-2026-07-22"`

  - `"mid-conversation-tool-changes-2026-07-01"`

  - `"compact-2026-01-12"`

  - `"computer-use-2025-11-24"`

  - `"mcp-tunnels-2026-06-22"`

  - `"structured-outputs-2025-11-13"`

  - `"task-budgets-2026-03-13"`

  - `"thinking-display-updates-2026-08-18"`

  - `"mid-conversation-output-config-2026-07-01"`

  - `"thinking-binding-controls-2026-08-01"`

  - `"mid-conversation-system-clear-at-2026-08-21"`

  - `"compact-2026-09-04"`

  - `"inline-tools-2026-09-15"`

  - `"mcp-client-2026-09-15"`

  - `"ce-plugins-2026-09-01"`

  - `"spend-limit-reads-2026-09-26"`

  - `"telemetry-destinations-2026-08-11"`

  - `"webhooks-2026-10-07"`

  - `"admin-user-sign-out-2026-10-08"`

  - `"message-threads-2026-08-12"`

  - `"analytics-usage-cost-2026-08-24"`

  - `"experimental-claude-tag-2026-10-21"`

  - `"admin-ip-allowlist-2026-10-22"`

  - `"ce-claude-code-managed-settings-2026-10-06"`

  - `"ce-connectors-2026-09-16"`

  - `"ce-project-tags-2026-10-09"`

  - `"efs-2026-10-01"`

  - `"google-managed-data-controls-2026-09-01"`

  - `"mcp-client-2026-11-21"`

  - `"platform-efs-attestation-2026-11-05"`

  - `"resumption-2026-10-08"`

  - `"thinking-display-titles-2026-12-01"`

  - `"user-profiles-billing-2026-10-01"`

### Returns

- `BetaMessagesUsageReport object`

  - `data: array of object`

    List of time buckets for this page, oldest first: one per `bucket_width` interval, including intervals with no usage (their `results` list is empty). A page holds at most `limit` buckets.

    - `ending_at: string`

      End of the time bucket (exclusive) in RFC 3339 format.

      format: date-time

    - `results: array of object`

      List of usage items for this time bucket.  There may be multiple items if one or more `group_by[]` parameters are specified.

      - `account_id: string or null`

        ID of the user account that made the request. `null` if not grouping by account or if no user account made the request.

      - `api_key_id: string or null`

        ID of the API key used. `null` if not grouping by API key or if the request did not use an API key, as with usage in the Claude Console or from most Claude Managed Agents sessions.

      - `cache_creation: BetaCacheCreation`

        The number of input tokens for cache creation.

        - `ephemeral_1h_input_tokens: number`

          The number of input tokens used to create the 1 hour cache entry.

          default: 0, minimum: 0

        - `ephemeral_5m_input_tokens: number`

          The number of input tokens used to create the 5 minute cache entry.

          default: 0, minimum: 0

      - `cache_read_input_tokens: number`

        The number of input tokens read from the cache.

      - `context_window: BetaAnalyticsContextWindow or null`

        Context window used. `null` if not grouping by context window.

        A request is classified by comparing its prompt size with its model's own long-context boundary, the same boundary that billing uses. The two values are labels for the two classes, not literal ranges: where a model's boundary is below 200k, a request whose prompt exceeds that boundary is reported under `200k-1M`, and a `0-200k` filter does not return it. Where the report cannot determine a model's boundary, it uses 200k instead. Usage stored before this classification took effect may still be reported under its earlier value, at any `bucket_width`, until it expires. Billed amounts are not affected.

        - `"0-200k"`

        - `"200k-1M"`

      - `inference_geo: BetaAnalyticsInferenceGeoFilter or null`

        Inference geo used matching requests' `inference_geo` parameter if set, otherwise the workspace's `default_inference_geo`.
        For models that do not support specifying `inference_geo` the value is `"not_available"`. Always `null` if not grouping by inference geo.

        - `"global"`

        - `"not_available"`

        - `"us"`

      - `model: string or null`

        Model used. `null` if not grouping by model.

      - `output_tokens: number`

        The number of output tokens generated.

      - `server_tool_use: BetaAnalyticsServerToolUse`

        Server-side tool usage metrics.

        - `web_search_requests: number`

          The number of web search requests made.

      - `service_account_id: string or null`

        ID of the service account that made the request. `null` if not grouping by service account or if no service account made the request. This can be the ID of an Anthropic-managed service account, such as one that runs Claude Managed Agents sessions, which the Service Accounts endpoints do not return.

      - `service_tier: BetaAnalyticsServiceTier or null`

        Service tier used. `null` if not grouping by service tier.

        - `"batch"`

        - `"flex"`

        - `"flex_discount"`

        - `"priority"`

        - `"priority_on_demand"`

        - `"standard"`

      - `speed: "standard" or "fast" or null`

        Speed of the usage. `null` if not grouping by speed.

        - `"standard"`

        - `"fast"`

      - `uncached_input_tokens: number`

        The number of uncached input tokens processed.

      - `workspace_id: string or null`

        ID of the Workspace used. `null` if not grouping by workspace or for the default workspace.

    - `starting_at: string`

      Start of the time bucket (inclusive) in RFC 3339 format.

      format: date-time

  - `has_more: boolean`

    Indicates if there are more results.

  - `next_page: string or null`

    Opaque cursor for the next page, or `null` when `has_more` is false. Pass it as the `page` parameter in the next request.

### Example

```bash
curl -G https://api.anthropic.com/v1/organizations/usage_report/messages \
    -H 'anthropic-version: 2026-10-21' \
    -H "Authorization: Bearer $ANTHROPIC_API_KEY" \
    -d 'starting_at=2024-10-30T23:58:27.427722Z'
```

#### Response (200)

```json
{
  "data": [
    {
      "ending_at": "2025-08-02T00:00:00Z",
      "results": [
        {
          "account_id": "user_01WxYzAbCdEfGhJkMnPqRsTu",
          "api_key_id": "apikey_01BcDeFgHjKmNpQrStUvWxYz",
          "cache_creation": {
            "ephemeral_1h_input_tokens": 0,
            "ephemeral_5m_input_tokens": 0
          },
          "cache_read_input_tokens": 200,
          "context_window": "0-200k",
          "inference_geo": "global",
          "model": "claude-opus-5-5",
          "output_tokens": 500,
          "server_tool_use": {
            "web_search_requests": 10
          },
          "service_account_id": "svac_01Hk3R9TWxq7CfQak00OiVw4",
          "service_tier": "standard",
          "speed": "standard",
          "uncached_input_tokens": 1500,
          "workspace_id": "wrkspc_01AbCdEfGhJkLmNpQrStUvWx"
        }
      ],
      "starting_at": "2025-08-01T00:00:00Z"
    }
  ],
  "has_more": true,
  "next_page": "page_MjAyNS0wNS0xNFQwMDowMDowMFo="
}
```

### Example (Google Cloud, Anthropic managed)

```bash
curl -G https://claude.googleapis.com/v1/projects/$ANTHROPIC_GOOGLE_CLOUD_PROJECT/locations/global/claudeOrganization/invoke/v1/organizations/usage_report/messages \
    -H 'anthropic-version: 2026-10-21' \
    -H "Authorization: Bearer $(gcloud auth application-default print-access-token)" \
    -d 'starting_at=2024-10-30T23:58:27.427722Z'
```

## Get Claude Code Usage Report

**GET** `/v1/organizations/usage_report/claude_code`

Retrieve daily aggregated usage metrics for Claude Code users.
Enables organizations to analyze developer productivity and build custom dashboards.

### Query parameters

- `starting_at: string`

  UTC date in YYYY-MM-DD format. Returns metrics for this single day only.

  format: date, pattern: ^\d{4}-\d{2}-\d{2}$

- `limit: optional number`

  Number of records per page (default: 20, max: 1000).

  default: 20, minimum: 1, maximum: 1000

- `page: optional string`

  Opaque cursor token from previous response's `next_page` field.

### Headers

- `"anthropic-version": optional string`

  The version of the Claude API you want to use.

  Read more about versioning and our version history [here](https://platform.claude.com/docs/en/api/versioning?sdk=http).

### Returns

- `BetaClaudeCodeUsageReport object`

  - `data: array of object`

    List of Claude Code usage records for the requested date.

    - `actor: UserActor or APIActor`

      The user or API key that performed the Claude Code actions.

      - `UserActor object`

        - `type: "user_actor"`

          Actor type. Always `"user_actor"` for a user.

        - `email_address: string`

          Email address of the user who performed Claude Code actions.

      - `APIActor object`

        - `type: "api_actor"`

          Actor type. Always `"api_actor"` for an API key.

        - `api_key_name: string`

          Name of the API key used to perform Claude Code actions.

    - `core_metrics: object`

      Core productivity metrics measuring Claude Code usage and impact.

      - `commits_by_claude_code: number`

        Number of git commits created through Claude Code's commit functionality.

      - `lines_of_code: object`

        Statistics on code changes made through Claude Code.

        - `added: number`

          Total number of lines of code added across all files by Claude Code.

        - `removed: number`

          Total number of lines of code removed across all files by Claude Code.

      - `num_sessions: number`

        Number of distinct Claude Code sessions initiated by this actor.

      - `pull_requests_by_claude_code: number`

        Number of pull requests created through Claude Code's PR functionality.

    - `customer_type: "api" or "subscription"`

      Type of customer account (api for API customers, subscription for Pro/Team customers).

      - `"api"`

      - `"subscription"`

    - `date: string`

      UTC day the usage metrics cover, as an RFC 3339 timestamp at midnight UTC
      (for example `2025-08-08T00:00:00Z`).

      format: date-time

    - `is_remote: boolean`

      Whether the usage came from remote Claude Code sessions, such as Claude Code
      on the web. Remote and local usage are reported as separate rows.

    - `model_breakdown: array of object`

      Token usage and cost breakdown by AI model used.

      - `estimated_cost: object`

        Estimated cost for using this model

        - `amount: number`

          Estimated cost amount in minor currency units (e.g., cents for USD).

        - `currency: string`

          Currency code for the estimated cost (e.g., 'USD').

      - `model: string`

        Name of the AI model used for Claude Code interactions.

      - `tokens: object`

        Token usage breakdown for this model

        - `cache_creation: number`

          Number of cache creation tokens consumed by this model.

        - `cache_read: number`

          Number of cache read tokens consumed by this model.

        - `input: number`

          Number of input tokens consumed by this model.

        - `output: number`

          Number of output tokens generated by this model.

    - `organization_id: string`

      ID of the organization that owns the Claude Code usage.

    - `terminal_type: string`

      Type of terminal or environment where Claude Code was used.

    - `tool_actions: map[object]`

      Breakdown of tool action acceptance and rejection rates by tool type.

      - `accepted: number`

        Number of tool action proposals that the user accepted.

      - `rejected: number`

        Number of tool action proposals that the user rejected.

    - `subscription_type: optional "enterprise" or "team" or null`

      Subscription tier for subscription customers. `null` for API customers.

      - `"enterprise"`

      - `"team"`

  - `has_more: boolean`

    True if there are more records available beyond the current page.

  - `next_page: string or null`

    Opaque cursor token for fetching the next page of results, or null if no more pages are available.

### Example

```bash
curl -G https://api.anthropic.com/v1/organizations/usage_report/claude_code \
    -H 'anthropic-version: 2026-10-21' \
    -H "Authorization: Bearer $ANTHROPIC_API_KEY" \
    -d 'starting_at=2026-07-01'
```

#### Response (200)

```json
{
  "data": [
    {
      "actor": {
        "email_address": "user@example.com",
        "type": "user_actor"
      },
      "core_metrics": {
        "commits_by_claude_code": 8,
        "lines_of_code": {
          "added": 342,
          "removed": 128
        },
        "num_sessions": 15,
        "pull_requests_by_claude_code": 2
      },
      "customer_type": "api",
      "date": "2025-08-08T00:00:00Z",
      "is_remote": false,
      "model_breakdown": [
        {
          "estimated_cost": {
            "amount": 186,
            "currency": "USD"
          },
          "model": "claude-opus-5-5",
          "tokens": {
            "cache_creation": 2340,
            "cache_read": 8790,
            "input": 45230,
            "output": 12450
          }
        },
        {
          "estimated_cost": {
            "amount": 42,
            "currency": "USD"
          },
          "model": "claude-sonnet-5-5",
          "tokens": {
            "cache_creation": 890,
            "cache_read": 3420,
            "input": 23100,
            "output": 5680
          }
        }
      ],
      "organization_id": "12345678-1234-5678-1234-567812345678",
      "terminal_type": "iTerm.app",
      "tool_actions": {
        "edit_tool": {
          "accepted": 25,
          "rejected": 3
        },
        "multi_edit_tool": {
          "accepted": 12,
          "rejected": 1
        },
        "notebook_edit_tool": {
          "accepted": 5,
          "rejected": 2
        },
        "write_tool": {
          "accepted": 8,
          "rejected": 0
        }
      },
      "subscription_type": "enterprise"
    }
  ],
  "has_more": true,
  "next_page": "page_MjAyNS0wNS0xNFQwMDowMDowMFo="
}
```

## Domain types

### Beta Claude Code Usage Report

- `BetaClaudeCodeUsageReport object`

  - `data: array of object`

    List of Claude Code usage records for the requested date.

    - `actor: UserActor or APIActor`

      The user or API key that performed the Claude Code actions.

      - `UserActor object`

        - `type: "user_actor"`

          Actor type. Always `"user_actor"` for a user.

        - `email_address: string`

          Email address of the user who performed Claude Code actions.

      - `APIActor object`

        - `type: "api_actor"`

          Actor type. Always `"api_actor"` for an API key.

        - `api_key_name: string`

          Name of the API key used to perform Claude Code actions.

    - `core_metrics: object`

      Core productivity metrics measuring Claude Code usage and impact.

      - `commits_by_claude_code: number`

        Number of git commits created through Claude Code's commit functionality.

      - `lines_of_code: object`

        Statistics on code changes made through Claude Code.

        - `added: number`

          Total number of lines of code added across all files by Claude Code.

        - `removed: number`

          Total number of lines of code removed across all files by Claude Code.

      - `num_sessions: number`

        Number of distinct Claude Code sessions initiated by this actor.

      - `pull_requests_by_claude_code: number`

        Number of pull requests created through Claude Code's PR functionality.

    - `customer_type: "api" or "subscription"`

      Type of customer account (api for API customers, subscription for Pro/Team customers).

      - `"api"`

      - `"subscription"`

    - `date: string`

      UTC day the usage metrics cover, as an RFC 3339 timestamp at midnight UTC
      (for example `2025-08-08T00:00:00Z`).

      format: date-time

    - `is_remote: boolean`

      Whether the usage came from remote Claude Code sessions, such as Claude Code
      on the web. Remote and local usage are reported as separate rows.

    - `model_breakdown: array of object`

      Token usage and cost breakdown by AI model used.

      - `estimated_cost: object`

        Estimated cost for using this model

        - `amount: number`

          Estimated cost amount in minor currency units (e.g., cents for USD).

        - `currency: string`

          Currency code for the estimated cost (e.g., 'USD').

      - `model: string`

        Name of the AI model used for Claude Code interactions.

      - `tokens: object`

        Token usage breakdown for this model

        - `cache_creation: number`

          Number of cache creation tokens consumed by this model.

        - `cache_read: number`

          Number of cache read tokens consumed by this model.

        - `input: number`

          Number of input tokens consumed by this model.

        - `output: number`

          Number of output tokens generated by this model.

    - `organization_id: string`

      ID of the organization that owns the Claude Code usage.

    - `terminal_type: string`

      Type of terminal or environment where Claude Code was used.

    - `tool_actions: map[object]`

      Breakdown of tool action acceptance and rejection rates by tool type.

      - `accepted: number`

        Number of tool action proposals that the user accepted.

      - `rejected: number`

        Number of tool action proposals that the user rejected.

    - `subscription_type: optional "enterprise" or "team" or null`

      Subscription tier for subscription customers. `null` for API customers.

      - `"enterprise"`

      - `"team"`

  - `has_more: boolean`

    True if there are more records available beyond the current page.

  - `next_page: string or null`

    Opaque cursor token for fetching the next page of results, or null if no more pages are available.

### Beta Messages Usage Report

- `BetaMessagesUsageReport object`

  - `data: array of object`

    List of time buckets for this page, oldest first: one per `bucket_width` interval, including intervals with no usage (their `results` list is empty). A page holds at most `limit` buckets.

    - `ending_at: string`

      End of the time bucket (exclusive) in RFC 3339 format.

      format: date-time

    - `results: array of object`

      List of usage items for this time bucket.  There may be multiple items if one or more `group_by[]` parameters are specified.

      - `account_id: string or null`

        ID of the user account that made the request. `null` if not grouping by account or if no user account made the request.

      - `api_key_id: string or null`

        ID of the API key used. `null` if not grouping by API key or if the request did not use an API key, as with usage in the Claude Console or from most Claude Managed Agents sessions.

      - `cache_creation: BetaCacheCreation`

        The number of input tokens for cache creation.

        - `ephemeral_1h_input_tokens: number`

          The number of input tokens used to create the 1 hour cache entry.

          default: 0, minimum: 0

        - `ephemeral_5m_input_tokens: number`

          The number of input tokens used to create the 5 minute cache entry.

          default: 0, minimum: 0

      - `cache_read_input_tokens: number`

        The number of input tokens read from the cache.

      - `context_window: BetaAnalyticsContextWindow or null`

        Context window used. `null` if not grouping by context window.

        A request is classified by comparing its prompt size with its model's own long-context boundary, the same boundary that billing uses. The two values are labels for the two classes, not literal ranges: where a model's boundary is below 200k, a request whose prompt exceeds that boundary is reported under `200k-1M`, and a `0-200k` filter does not return it. Where the report cannot determine a model's boundary, it uses 200k instead. Usage stored before this classification took effect may still be reported under its earlier value, at any `bucket_width`, until it expires. Billed amounts are not affected.

        - `"0-200k"`

        - `"200k-1M"`

      - `inference_geo: BetaAnalyticsInferenceGeoFilter or null`

        Inference geo used matching requests' `inference_geo` parameter if set, otherwise the workspace's `default_inference_geo`.
        For models that do not support specifying `inference_geo` the value is `"not_available"`. Always `null` if not grouping by inference geo.

        - `"global"`

        - `"not_available"`

        - `"us"`

      - `model: string or null`

        Model used. `null` if not grouping by model.

      - `output_tokens: number`

        The number of output tokens generated.

      - `server_tool_use: BetaAnalyticsServerToolUse`

        Server-side tool usage metrics.

        - `web_search_requests: number`

          The number of web search requests made.

      - `service_account_id: string or null`

        ID of the service account that made the request. `null` if not grouping by service account or if no service account made the request. This can be the ID of an Anthropic-managed service account, such as one that runs Claude Managed Agents sessions, which the Service Accounts endpoints do not return.

      - `service_tier: BetaAnalyticsServiceTier or null`

        Service tier used. `null` if not grouping by service tier.

        - `"batch"`

        - `"flex"`

        - `"flex_discount"`

        - `"priority"`

        - `"priority_on_demand"`

        - `"standard"`

      - `speed: "standard" or "fast" or null`

        Speed of the usage. `null` if not grouping by speed.

        - `"standard"`

        - `"fast"`

      - `uncached_input_tokens: number`

        The number of uncached input tokens processed.

      - `workspace_id: string or null`

        ID of the Workspace used. `null` if not grouping by workspace or for the default workspace.

    - `starting_at: string`

      Start of the time bucket (inclusive) in RFC 3339 format.

      format: date-time

  - `has_more: boolean`

    Indicates if there are more results.

  - `next_page: string or null`

    Opaque cursor for the next page, or `null` when `has_more` is false. Pass it as the `page` parameter in the next request.