---
title: Usage Report
url: https://platform.claude.com/docs/en/api/beta/organization/analytics/usage_report
---

# Usage Report

## Get Token Usage Over Time

**GET** `/v1/organizations/analytics/usage_report`

[Legacy] Get token usage over time across a date range.

Returns token usage bucketed by minute, hour, or day, optionally broken down by one or more `group_by[]` dimensions, such as product or model. Available to organizations on a Claude Enterprise plan. Requires an API key with the `read:analytics` scope.

This endpoint is one of the legacy Claude Enterprise usage and cost reports. For new integrations, use [`GET /v1/organizations/analytics/usage`](https://platform.claude.com/docs/en/api/beta/organization/analytics/usage/list?sdk=http) in the Usage and Cost Analytics API instead. To move an existing integration, see [Migrate from the Claude Enterprise usage and cost reports](https://platform.claude.com/docs/en/manage-claude/usage-cost-analytics-api?sdk=http#migrate-from-enterprise-analytics-reports).

### Query parameters

- `starting_at: string`

  Start of range, inclusive. RFC 3339 tz-aware. Must be no earlier than 2026-01-01T00:00:00Z and, on the first page, on a UTC day no more than 456 days before the current UTC day.

  format: date-time

- `bucket_width: optional "1d" or "1h" or "1m"`

  Time bucket granularity.

  default: 1d

  - `"1d"`

  - `"1h"`

  - `"1m"`

- `"claude_tag_categories[]": optional array of BetaAnalyticsClaudeTagCategory`

  Filter to Claude Tag (Claude in Slack) usage in specific spend categories. Usage with no category never matches. Use `group_by[]=claude_tag_category` to break out per-category values.

  maxItems: 100

  - `"dm"`

  - `"engaged"`

  - `"monitoring"`

  - `"proactive"`

  - `"scheduled"`

- `"claude_tag_user_ids[]": optional array of string`

  Filter to Claude Tag (Claude in Slack) usage attributed to specific Slack users, by Slack user ID (for example `U0123ABCDEF`), not claude.ai user ID. Usage that is not Claude Tag, and Claude Tag usage not attributed to a single user, never matches. Use `group_by[]=claude_tag_user_id` to break out per-user values.

  maxItems: 100

- `"context_windows[]": optional array of BetaAnalyticsContextWindow`

  Filter to specific context-window pricing tiers. Use `group_by[]=context_window` to break out per-tier values.

  maxItems: 100

  - `"0-200k"`

  - `"200k-1M"`

- `ending_at: optional string`

  End of range, exclusive. When omitted, defaults to the earlier of now and `starting_at` + 31 days. The range may span at most 31 days. A `starting_at` or `ending_at` in the last second of a minute, such as 23:59:59, counts as the start of the next minute.

  format: date-time

- `"group_by[]": optional array of "claude_tag_category" or "claude_tag_user_id" or "context_window" or 6 more`

  Dimensions to break each time bucket out by. Defaults to no grouping (one total per bucket). Each bucket reports at most its top 100 groups; a group beyond that cap has no row in that bucket (there is no remainder row), so grouped buckets are not exhaustive when a dimension has more than 100 distinct values.

  maxItems: 100

  - `"claude_tag_category"`

  - `"claude_tag_user_id"`

  - `"context_window"`

  - `"inference_geo"`

  - `"model"`

  - `"product"`

  - `"rbac_group_id"`

  - `"slack_channel_id"`

  - `"speed"`

- `"inference_geos[]": optional array of BetaAnalyticsInferenceGeoFilter`

  Filter to specific inference regions. `not_available` matches rows where the region is unset. Use `group_by[]=inference_geo` to break out per-region values.

  maxItems: 100

  - `"global"`

  - `"not_available"`

  - `"us"`

- `limit: optional number`

  Maximum number of time buckets per page. Defaults and caps vary by `bucket_width` (`1d`: default 7, max 31; `1h`: default 24, max 168; `1m`: default 60, max 256).

  minimum: 1

- `"models[]": optional array of string`

  Models to include. Defaults to all models. Use `group_by[]=model` to break out per-model values.

  maxItems: 100

- `page: optional string`

  Opaque cursor from a previous response's `next_page` field.

- `"products[]": optional array of BetaAnalyticsProductFilter`

  Product surfaces to include. Defaults to all products. Use `group_by[]=product` to break out per-product values.

  maxItems: 100

  - `"chat"`

  - `"chat_cowork_unified"`

  - `"claude-tag"`

  - `"claude_code"`

  - `"claude_design"`

  - `"claude_in_chrome"`

  - `"claude_meetings"`

  - `"cowork"`

  - `"office_agent"`

  - `"science"`

- `"rbac_group_ids[]": optional array of string`

  Filter to usage attributed to specific RBAC groups. Accepts tagged RBAC group IDs (`rbac_group_...`) or bare group UUIDs. A row matches when the user belonged to any of the listed groups on the (UTC) day the usage occurred; usage with no group attribution never matches.

  maxItems: 100

- `"slack_channel_ids[]": optional array of string`

  Filter to usage originating from specific Slack channels. Use `group_by[]=slack_channel_id` to break out per-channel values.

  maxItems: 100

- `"speeds[]": optional array of "fast" or "standard"`

  Filter to fast or standard inference mode. Use `group_by[]=speed` to break out per-mode values.

  maxItems: 100

  - `"fast"`

  - `"standard"`

- `"user_ids[]": optional array of string`

  Filter to specific users by tagged user ID.

  maxItems: 100

### Headers

- `"anthropic-version": optional string`

  The version of the Claude API you want to use.

  Read more about versioning and our version history [here](https://platform.claude.com/docs/en/api/versioning?sdk=http).

### Returns

- `data: array of BetaAnalyticsUsageReportTimeBucket`

  Time buckets for this page, oldest first: one per `bucket_width` interval, including intervals with no data (their `results` list is empty). A page holds at most `limit` buckets.

  - `ending_at: string`

    End of the time bucket (exclusive) in RFC 3339 format.

    format: date-time

  - `results: array of BetaAnalyticsUsageBucketedResult`

    Rows for this time bucket. Empty when the bucket has no data; otherwise a single combined row when `group_by[]` is omitted, or one row per group (subject to the per-bucket group cap described on the `group_by[]` parameter).

    - `cache_creation: BetaCacheCreation`

      The number of input tokens for cache creation.

      - `ephemeral_1h_input_tokens: number`

        The number of input tokens used to create the 1 hour cache entry.

        default: 0, minimum: 0

      - `ephemeral_5m_input_tokens: number`

        The number of input tokens used to create the 5 minute cache entry.

        default: 0, minimum: 0

    - `cache_read_input_tokens: number`

      The number of input tokens read from the cache.

    - `claude_tag_category: BetaAnalyticsClaudeTagCategory or null`

      Claude Tag (Claude in Slack) spend category: `engaged` (a person addressed Claude in a channel or thread), `proactive` (Claude responded without being addressed), `scheduled` (a scheduled routine ran), `monitoring` (Claude watching a channel it was asked to monitor), or `dm` (direct messages with Claude). Populated only when `claude_tag_category` is in `group_by[]`; null for usage that is not Claude Tag. New categories may be added over time.

      - `"dm"`

      - `"engaged"`

      - `"monitoring"`

      - `"proactive"`

      - `"scheduled"`

    - `claude_tag_user_id: string or null`

      Slack user ID (for example `U0123ABCDEF`) of the member the Claude Tag (Claude in Slack) usage is attributed to, not a claude.ai user ID. Populated only when `claude_tag_user_id` is in `group_by[]`; null for usage that is not Claude Tag and for Claude Tag usage that is not attributed to a single user (for example `monitoring`, and `proactive` usage Claude initiated), so per-user rows can sum to less than the Claude Tag total. Cannot be combined with `group_by[]=rbac_group_id` or the `rbac_group_ids[]` filter.

    - `context_window: BetaAnalyticsContextWindow or null`

      Context-window pricing tier of the usage or cost. Null unless `context_window` is in `group_by[]`; it can also be null on grouped rows with no context-window tier, such as code execution.

      - `"0-200k"`

      - `"200k-1M"`

    - `inference_geo: "global" or "us" or null`

      Inference region of the usage or cost. Null unless `inference_geo` is in `group_by[]`; it can also be null on grouped rows where the region is not set (the rows that `inference_geos[]=not_available` matches).

      - `"global"`

      - `"us"`

    - `model: string or null`

      Model that produced the usage or cost, as a model name in the form the `models[]` filter accepts (for example, `claude-opus-5-5`). Null unless `model` is in `group_by[]`; it can also be null on grouped rows whose usage or cost is not attributed to a specific model, such as code execution or some flat fees.

    - `output_tokens: number`

      The number of output tokens generated.

    - `product: string or null`

      Product surface that produced the usage or cost. Null unless product is in `group_by[]`; it can also be null on grouped rows whose usage cannot be attributed to a known surface. Values include `chat`, `claude_code`, `cowork`, `office_agent`, `claude_in_chrome`, `claude_design`, `claude-tag`, `chat_cowork_unified`, `claude_meetings`, and `science`. `claude-tag` is Claude Tag, the Claude product in Slack. `chat_cowork_unified` is Chat and Cowork unified, Cowork's features inside claude.ai chat: chat and Cowork usage by a member who has it turned on is reported under this value instead of `chat` or `cowork`. It is accepted as a filter only where Chat and Cowork unified is available. `claude_meetings` is work that Claude Meetings runs for the organization rather than for a user account. Some of that work is reported under `claude_code` instead, including work from before the organization's reports began to show `claude_meetings`. Other Claude Meetings usage, such as Claude using a member's connectors in a meeting, is reported as a member's own usage and not under `claude_meetings`. `science` is Claude Science. Use of the Claude Science plugin in chat and Cowork can be reported under `chat`, `cowork`, or `chat_cowork_unified` instead. `cc_security_autopatch` is work that Claude Security runs for the organization. Some unattributed usage is reported as "other".

    - `rbac_group_id: string or null`

      RBAC group (team) the usage is attributed to, in the public tagged `rbac_group_...` spelling — the same spelling the activity resources use for this key, so the same team has one id across resources and it round-trips as an `rbac_group_ids[]` filter value. Populated only when `rbac_group_id` is in `group_by[]`. Any-membership semantics: a user in several groups contributes their full usage to each of those groups' rows, so the named-group rows overlap and their sum can exceed the org total. A null value is the single unassigned row: users in no group on that (UTC) day. For the true org total, run the same query without `group_by[]`.

    - `requests: number or null`

      Number of API requests in this row's scope. For sandbox / code-execution events, this counts execution spans rather than HTTP requests (these rows surface with `product: null`).

    - `server_tool_use: BetaAnalyticsServerToolUse`

      Server-side tool usage metrics.

      - `web_search_requests: number`

        The number of web search requests made.

    - `slack_channel_id: string or null`

      Slack channel the usage originated from. Populated only when `slack_channel_id` is in `group_by[]`; null for usage outside Slack, for some Claude Tag usage that has no channel recorded, and for usage recorded before channel attribution was enabled.

    - `speed: "fast" or "standard" or null`

      Inference speed mode of the usage or cost: `fast` or `standard`. Null unless `speed` is in `group_by[]`.

      - `"fast"`

      - `"standard"`

    - `uncached_input_tokens: number`

      The number of uncached input tokens processed.

  - `starting_at: string`

    Start of the time bucket (inclusive) in RFC 3339 format.

    format: date-time

- `data_refreshed_at: string or null`

  RFC 3339 timestamp of the newest data refresh this request reads, determined when the first page is served. Later pages return the same value unless the first page returned null. Null when no export yet covers any part of the requested range, in which case every bucket's `results` list is empty. Buckets beyond this watermark are incomplete; for stable results, set `ending_at` to this value or earlier. Data is typically refreshed every 4 hours. Values can be revised as late events arrive and reconciliation runs, until about 7 days after the end of the calendar month the usage falls in; for example, values for October 1 can change until about November 7.

  format: date-time

- `has_more: boolean`

  Whether another page is available. When true, pass `next_page` as the `page` parameter to fetch it.

- `next_page: string or null`

  Opaque cursor for the next page, or null when `has_more` is false. Pass it as the `page` parameter, keeping the other parameters unchanged. A cursor can expire after the underlying data refreshes; the request then returns HTTP 410 and pagination must restart from the first page.

- `organization_id: string`

  ID of the Organization.

### Example

```bash
curl -G https://api.anthropic.com/v1/organizations/analytics/usage_report \
    -H 'anthropic-version: 2026-10-21' \
    -H "Authorization: Bearer $ANTHROPIC_API_KEY" \
    -d 'starting_at=2026-09-01T00:00:00Z'
```

#### Response (200)

```json
{
  "data": [
    {
      "ending_at": "2019-12-27T18:11:19.117Z",
      "results": [
        {
          "cache_creation": {
            "ephemeral_1h_input_tokens": 0,
            "ephemeral_5m_input_tokens": 0
          },
          "cache_read_input_tokens": 0,
          "claude_tag_category": "dm",
          "claude_tag_user_id": "U0123ABCDEF",
          "context_window": "0-200k",
          "inference_geo": "global",
          "model": "claude-opus-5-5",
          "output_tokens": 0,
          "product": "chat",
          "rbac_group_id": "rbac_group_012rppKaSVsmTo6NqRDXQXNF",
          "requests": 0,
          "server_tool_use": {
            "web_search_requests": 10
          },
          "slack_channel_id": "C0123ABCDEF",
          "speed": "fast",
          "uncached_input_tokens": 0
        }
      ],
      "starting_at": "2019-12-27T18:11:19.117Z"
    }
  ],
  "data_refreshed_at": "2019-12-27T18:11:19.117Z",
  "has_more": true,
  "next_page": "next_page",
  "organization_id": "org_013FP9SaFPBg7Kw7fetjn6cF"
}
```