---
title: User Cost Report
url: https://platform.claude.com/docs/en/api/beta/organization/analytics/user_cost_report
---

# User Cost Report

## Get Per-User Cost

**GET** `/v1/organizations/analytics/user_cost_report`

[Legacy] Get per-user cost in USD across a date range.

Returns cost per user, ranked by spend; `group_by[]` or `bucket_width` splits a user across several rows. Use this to see which users account for the most cost. Only cost attributed to a user account is included, so cost with no user account, such as Code Review usage and Claude Tag usage in Slack channels, is left out. Claude Tag one-to-one direct messages are included, with product `claude-tag`, only for members who have connected a Claude account. To see all cost by product, call `GET /v1/organizations/analytics/cost_report` with `group_by[]=product`. Available to organizations on a Claude Enterprise plan. Requires an API key with the `read:analytics` scope.

This endpoint is one of the legacy Claude Enterprise usage and cost reports. For new integrations, use [`GET /v1/organizations/analytics/cost`](https://platform.claude.com/docs/en/api/beta/organization/analytics/cost/list?sdk=http) in the Usage and Cost Analytics API instead. To move an existing integration, see [Migrate from the Claude Enterprise usage and cost reports](https://platform.claude.com/docs/en/manage-claude/usage-cost-analytics-api?sdk=http#migrate-from-enterprise-analytics-reports).

### Query parameters

- `starting_at: string`

  Start of range, inclusive. RFC 3339 tz-aware. Must be no earlier than 2026-01-01T00:00:00Z and, on the first page, on a UTC day no more than 456 days before the current UTC day.

  format: date-time

- `bucket_width: optional "1d" or "1h" or "1m"`

  Time-bucket granularity. When set, each row's `starting_at` and `ending_at` are populated and one actor may span several rows (one per time bucket with usage). The time bucket counts toward `limit`, so one page can return multiple rows for the same actor. `ending_at` is required when `bucket_width` is set, and with `bucket_width="1m"` the range may span at most 24 hours. When omitted, each row aggregates the requested range with `starting_at` and `ending_at` each rounded down to the hour.

  - `"1d"`

  - `"1h"`

  - `"1m"`

- `"claude_tag_categories[]": optional array of BetaAnalyticsClaudeTagCategory`

  Filter to Claude Tag (Claude in Slack) usage in specific spend categories. Usage with no category never matches. Use `group_by[]=claude_tag_category` to break out per-category values.

  maxItems: 100

  - `"dm"`

  - `"engaged"`

  - `"monitoring"`

  - `"proactive"`

  - `"scheduled"`

- `"claude_tag_user_ids[]": optional array of string`

  Filter to Claude Tag (Claude in Slack) usage attributed to specific Slack users, by Slack user ID (for example `U0123ABCDEF`), not claude.ai user ID. Usage that is not Claude Tag, and Claude Tag usage not attributed to a single user, never matches. Use `group_by[]=claude_tag_user_id` to break out per-user values.

  maxItems: 100

- `"context_windows[]": optional array of BetaAnalyticsContextWindow`

  Filter to specific context-window pricing tiers. Use `group_by[]=context_window` to break out per-tier values.

  maxItems: 100

  - `"0-200k"`

  - `"200k-1M"`

- `ending_at: optional string`

  End of range, exclusive. When omitted, defaults to the earlier of now and `starting_at` + 31 days. The range may span at most 31 days. A `starting_at` or `ending_at` in the last second of a minute, such as 23:59:59, counts as the start of the next minute.

  format: date-time

- `exclude_deleted_users: optional boolean`

  If true, omit rows for users who are deleted (`deleted: true`). A page may contain fewer than `limit` rows; use `has_more` and `next_page` to paginate as usual.

  default: false

- `"group_by[]": optional array of "claude_tag_category" or "claude_tag_user_id" or "context_window" or 8 more`

  Break each actor's row out by the given dimensions. Accepts the same values as the bucketed `/cost_report` endpoint. The `product`, `model`, `context_window`, `inference_geo`, and `speed` dimensions — and the time bucket, when `bucket_width` is set — count toward `limit`. `cost_type` and `token_type` do not: `cost_type` returns one row per cost component (tokens, web search, code execution); `token_type` returns one row per token type, each with `cost_type: "tokens"`; combining both returns the per-token-type rows plus the web-search and code-execution rows. A page can therefore contain more rows than `limit` when `cost_type` or `token_type` is requested.

  maxItems: 100

  - `"claude_tag_category"`

  - `"claude_tag_user_id"`

  - `"context_window"`

  - `"cost_type"`

  - `"inference_geo"`

  - `"model"`

  - `"product"`

  - `"rbac_group_id"`

  - `"slack_channel_id"`

  - `"speed"`

  - `"token_type"`

- `"inference_geos[]": optional array of BetaAnalyticsInferenceGeoFilter`

  Filter to specific inference regions. `not_available` matches rows where the region is unset. Use `group_by[]=inference_geo` to break out per-region values.

  maxItems: 100

  - `"global"`

  - `"not_available"`

  - `"us"`

- `limit: optional number`

  Number of rows per page (1-1000, default 20). One row per actor unless `group_by[]` or `bucket_width` splits an actor across rows; `cost_type`/`token_type` fan-out rows (cost endpoint only) are the exception — they do not count toward this limit, so `data` can exceed it.

  default: 20, minimum: 1, maximum: 1000

- `"models[]": optional array of string`

  Models to include. Defaults to all models. Use `group_by[]=model` to break out per-model values.

  maxItems: 100

- `order: optional "asc" or "desc"`

  Sort direction. Defaults to `desc`.

  default: desc

  - `"asc"`

  - `"desc"`

- `order_by: optional "amount" or "list_amount"`

  Metric to rank actors by. Defaults to `amount`.

  default: amount

  - `"amount"`

  - `"list_amount"`

- `page: optional string`

  Opaque cursor from a previous response's `next_page` field.

- `"products[]": optional array of BetaAnalyticsProductFilter`

  Product surfaces to include. Defaults to all products.

  maxItems: 100

  - `"chat"`

  - `"chat_cowork_unified"`

  - `"claude-tag"`

  - `"claude_code"`

  - `"claude_design"`

  - `"claude_in_chrome"`

  - `"claude_meetings"`

  - `"cowork"`

  - `"office_agent"`

  - `"science"`

- `"rbac_group_ids[]": optional array of string`

  Filter to usage attributed to specific RBAC groups. Accepts tagged RBAC group IDs (`rbac_group_...`) or bare group UUIDs. A row matches when the user belonged to any of the listed groups on the (UTC) day the usage occurred; usage with no group attribution never matches.

  maxItems: 100

- `"slack_channel_ids[]": optional array of string`

  Filter to usage originating from specific Slack channels. Use `group_by[]=slack_channel_id` to break out per-channel values.

  maxItems: 100

- `"speeds[]": optional array of "fast" or "standard"`

  Filter to fast or standard inference mode. Use `group_by[]=speed` to break out per-mode values.

  maxItems: 100

  - `"fast"`

  - `"standard"`

- `"user_ids[]": optional array of string`

  Filter to specific users by tagged user ID.

  maxItems: 100

### Headers

- `"anthropic-version": optional string`

  The version of the Claude API you want to use.

  Read more about versioning and our version history [here](https://platform.claude.com/docs/en/api/versioning?sdk=http).

### Returns

- `data: array of BetaAnalyticsCostUsersItem`

  Rows for this page, ranked by `order_by` in the `order` direction. One row per user, or several per user when `group_by[]` or `bucket_width` breaks that user's usage or cost out across rows. Rows split out by `cost_type` or `token_type` (cost endpoint only) stay adjacent and are ranked as one unit.

  - `actor: BetaAnalyticsUserActor`

    The user this row's usage or cost is attributed to. Always a `user_actor`.

    - `BetaAnalyticsUserActor object`

      - `type: "user_actor"`

        Actor type. Always `"user_actor"`.

      - `deleted: boolean`

        True when the account has been deleted, or when the user is no longer a member of the organization or its associated organizations (for example, their membership was removed or they were deprovisioned via your identity provider). `email_address` and `name` follow the rules described on those fields. The `user_id` is still populated for reconciliation.

      - `email_address: string or null`

        The user's email address, including for most users who are no longer members of the organization or its associated organizations. Null when the account has been deleted and for system-minted service accounts, which have no person's mailbox behind them (check `name`). Can also be withheld (null) for a user who is no longer a member.

      - `name: string or null`

        The user's full name. Null when the user has not set a name. Returns `"Deleted User"` when the account itself has been deleted, or when the user is no longer a member of the organization or its associated organizations and the organization has chosen to hide the names of removed users. Otherwise, the name stays populated for removed users, unless `email_address` is withheld. The name is then null too. Rows for system-minted service accounts render the service name (for example, `"Claude Security"`) or null.

      - `user_id: string`

        Tagged user ID.

  - `amount: string`

    Amount (post-discount, pre-credit) in fractional cents (minor units).

  - `claude_tag_category: BetaAnalyticsClaudeTagCategory or null`

    Claude Tag (Claude in Slack) spend category: `engaged` (a person addressed Claude in a channel or thread), `proactive` (Claude responded without being addressed), `scheduled` (a scheduled routine ran), `monitoring` (Claude watching a channel it was asked to monitor), or `dm` (direct messages with Claude). Populated only when `claude_tag_category` is in `group_by[]`; null for usage that is not Claude Tag. New categories may be added over time.

    - `"dm"`

    - `"engaged"`

    - `"monitoring"`

    - `"proactive"`

    - `"scheduled"`

  - `claude_tag_user_id: string or null`

    Slack user ID (for example `U0123ABCDEF`) of the member the Claude Tag (Claude in Slack) usage is attributed to, not a claude.ai user ID. Populated only when `claude_tag_user_id` is in `group_by[]`; null for usage that is not Claude Tag and for Claude Tag usage that is not attributed to a single user (for example `monitoring`, and `proactive` usage Claude initiated), so per-user rows can sum to less than the Claude Tag total. Cannot be combined with `group_by[]=rbac_group_id` or the `rbac_group_ids[]` filter.

  - `context_window: BetaAnalyticsContextWindow or null`

    Context-window pricing tier of the usage or cost. Null unless `context_window` is in `group_by[]`; it can also be null on grouped rows with no context-window tier, such as code execution.

    - `"0-200k"`

    - `"200k-1M"`

  - `cost_type: BetaAnalyticsCostType or null`

    Cost component breakdown; null when returning the combined total.

    - `"code_execution"`

    - `"tokens"`

    - `"web_search"`

  - `currency: string`

    Currency code for the cost amount. Currently always `"USD"`.

    default: USD

  - `ending_at: string or null`

    End of the row's UTC time bucket (exclusive), as an RFC 3339 timestamp; equal to `starting_at` plus one `bucket_width`. Null unless `bucket_width` is set.

    format: date-time

  - `inference_geo: "global" or "us" or null`

    Inference region of the usage or cost. Null unless `inference_geo` is in `group_by[]`; it can also be null on grouped rows where the region is not set (the rows that `inference_geos[]=not_available` matches).

    - `"global"`

    - `"us"`

  - `list_amount: string`

    List-price amount (pre-discount) in fractional cents.

  - `model: string or null`

    Model that produced the usage or cost, as a model name in the form the `models[]` filter accepts (for example, `claude-opus-5-5`). Null unless `model` is in `group_by[]`; it can also be null on grouped rows whose usage or cost is not attributed to a specific model, such as code execution or some flat fees.

  - `product: string or null`

    Product surface that produced the usage or cost. Null unless product is in `group_by[]`; it can also be null on grouped rows whose usage cannot be attributed to a known surface. Values include `chat`, `claude_code`, `cowork`, `office_agent`, `claude_in_chrome`, `claude_design`, `claude-tag`, `chat_cowork_unified`, `claude_meetings`, and `science`. `claude-tag` is Claude Tag, the Claude product in Slack. `chat_cowork_unified` is Chat and Cowork unified, Cowork's features inside claude.ai chat: chat and Cowork usage by a member who has it turned on is reported under this value instead of `chat` or `cowork`. It is accepted as a filter only where Chat and Cowork unified is available. `claude_meetings` is work that Claude Meetings runs for the organization rather than for a user account. Some of that work is reported under `claude_code` instead, including work from before the organization's reports began to show `claude_meetings`. Other Claude Meetings usage, such as Claude using a member's connectors in a meeting, is reported as a member's own usage and not under `claude_meetings`. `science` is Claude Science. Use of the Claude Science plugin in chat and Cowork can be reported under `chat`, `cowork`, or `chat_cowork_unified` instead. `cc_security_autopatch` is work that Claude Security runs for the organization. Some unattributed usage is reported as "other".

  - `rbac_group_id: string or null`

    RBAC group (team) the usage is attributed to, in the public tagged `rbac_group_...` spelling — the same spelling the activity resources use for this key, so the same team has one id across resources and it round-trips as an `rbac_group_ids[]` filter value. Populated only when `rbac_group_id` is in `group_by[]`. Any-membership semantics: a user in several groups contributes their full usage to each of those groups' rows, so the named-group rows overlap and their sum can exceed the org total. A null value is the single unassigned row: users in no group on that (UTC) day. For the true org total, run the same query without `group_by[]`.

  - `requests: number or null`

    Number of API requests in this row's scope. Null when `group_by` includes `cost_type` or `token_type` (the count has no per-component attribution; read it from the ungrouped response). For sandbox / code-execution events, this counts execution spans rather than HTTP requests (these rows surface with `product: null`).

  - `slack_channel_id: string or null`

    Slack channel the usage originated from. Populated only when `slack_channel_id` is in `group_by[]`; null for usage outside Slack, for some Claude Tag usage that has no channel recorded, and for usage recorded before channel attribution was enabled.

  - `speed: "fast" or "standard" or null`

    Inference speed mode of the usage or cost: `fast` or `standard`. Null unless `speed` is in `group_by[]`.

    - `"fast"`

    - `"standard"`

  - `starting_at: string or null`

    Start of the row's UTC time bucket (inclusive), as an RFC 3339 timestamp. Null unless `bucket_width` is set; without `bucket_width`, each row aggregates the requested range with `starting_at` and `ending_at` each rounded down to the hour.

    format: date-time

  - `token_type: BetaAnalyticsTokenType or null`

    Token type when `cost_type` is `tokens`; null otherwise.

    - `"cache_creation.ephemeral_1h_input_tokens"`

    - `"cache_creation.ephemeral_5m_input_tokens"`

    - `"cache_read_input_tokens"`

    - `"output_tokens"`

    - `"uncached_input_tokens"`

- `data_refreshed_at: string or null`

  RFC 3339 timestamp of the export this response was served from. Null when no export yet covers any part of the requested range, in which case `data` is empty. Data beyond this watermark is incomplete; for stable results, set `ending_at` to this value or earlier. Data is typically refreshed every 4 hours. Values can be revised as late events arrive and reconciliation runs, until about 7 days after the end of the calendar month the usage falls in; for example, values for October 1 can change until about November 7.

  format: date-time

- `has_more: boolean`

  Whether another page is available. When true, pass `next_page` as the `page` parameter to fetch it.

- `next_page: string or null`

  Opaque cursor for the next page, or null when `has_more` is false. Pass it as the `page` parameter, keeping the other parameters unchanged. A cursor can expire after the underlying data refreshes; the request then returns HTTP 410 and pagination must restart from the first page.

- `organization_id: string`

  ID of the Organization.

### Example

```bash
curl -G https://api.anthropic.com/v1/organizations/analytics/user_cost_report \
    -H 'anthropic-version: 2026-10-21' \
    -H "Authorization: Bearer $ANTHROPIC_API_KEY" \
    -d 'starting_at=2026-09-01T00:00:00Z'
```

#### Response (200)

```json
{
  "data": [
    {
      "actor": {
        "deleted": true,
        "email_address": "jane@example.com",
        "name": "Jane Smith",
        "type": "user_actor",
        "user_id": "user_01AbCdEfGhIjKlMnOpQrSt"
      },
      "amount": "41280.000000",
      "claude_tag_category": "dm",
      "claude_tag_user_id": "U0123ABCDEF",
      "context_window": "0-200k",
      "cost_type": "code_execution",
      "currency": "USD",
      "ending_at": "2019-12-27T18:11:19.117Z",
      "inference_geo": "global",
      "list_amount": "51600.000000",
      "model": "claude-opus-5-5",
      "product": "chat",
      "rbac_group_id": "rbac_group_012rppKaSVsmTo6NqRDXQXNF",
      "requests": 128,
      "slack_channel_id": "C0123ABCDEF",
      "speed": "fast",
      "starting_at": "2019-12-27T18:11:19.117Z",
      "token_type": "cache_creation.ephemeral_1h_input_tokens"
    }
  ],
  "data_refreshed_at": "2019-12-27T18:11:19.117Z",
  "has_more": true,
  "next_page": "next_page",
  "organization_id": "org_013FP9SaFPBg7Kw7fetjn6cF"
}
```