---
title: User Profiles
url: https://platform.claude.com/docs/en/api/beta/user_profiles
---

# User Profiles

Register the end customers that your platform serves, so each request can name who it's for. To get started, see the [User profiles guide](https://platform.claude.com/docs/en/manage-claude/user-profiles?sdk=http).

## Create User Profile

**POST** `/v1/user_profiles`

Register one of your end customers and get the ID to send on the requests you make for them.

See the [User profiles guide](https://platform.claude.com/docs/en/manage-claude/user-profiles?sdk=http#create-a-profile-for-each-end-customer) for what to send.

### Headers

- `"anthropic-version": optional string`

  The version of the Claude API you want to use.

  Read more about versioning and our version history [here](https://platform.claude.com/docs/en/api/versioning?sdk=http).

- `"anthropic-beta": optional array of AnthropicBeta`

  Optional header to specify the beta version(s) you want to use.

  - `string`

  - `"computer-use-2024-10-22"`

  - `"computer-use-2025-01-24"`

  - `"output-128k-2025-02-19"`

  - `"mcp-client-2025-04-04"`

  - `"mcp-client-2025-11-20"`

  - `"dev-full-thinking-2025-05-14"`

  - `"interleaved-thinking-2025-05-14"`

  - `"code-execution-2025-05-22"`

  - `"context-1m-2025-08-07"`

  - `"context-management-2025-06-27"`

  - `"model-context-window-exceeded-2025-08-26"`

  - `"fast-mode-2026-02-01"`

  - `"output-300k-2026-03-24"`

  - `"user-profiles-2026-03-24"`

  - `"user-profiles-2026-08-18"`

  - `"user-profiles-2026-09-04"`

  - `"advisor-tool-2026-03-01"`

  - `"managed-agents-2026-04-01"`

  - `"dreaming-2026-04-21"`

  - `"thinking-token-count-2026-05-13"`

  - `"server-side-fallback-2026-06-01"`

  - `"server-side-fallback-2026-07-01"`

  - `"fallback-credit-2026-06-01"`

  - `"fallback-credit-2026-07-01"`

  - `"agent-memory-2026-07-22"`

  - `"mid-conversation-tool-changes-2026-07-01"`

  - `"compact-2026-01-12"`

  - `"computer-use-2025-11-24"`

  - `"mcp-tunnels-2026-06-22"`

  - `"structured-outputs-2025-11-13"`

  - `"task-budgets-2026-03-13"`

  - `"thinking-display-updates-2026-08-18"`

  - `"mid-conversation-output-config-2026-07-01"`

  - `"thinking-binding-controls-2026-08-01"`

  - `"mid-conversation-system-clear-at-2026-08-21"`

  - `"compact-2026-09-04"`

  - `"inline-tools-2026-09-15"`

  - `"mcp-client-2026-09-15"`

  - `"ce-plugins-2026-09-01"`

  - `"spend-limit-reads-2026-09-26"`

  - `"telemetry-destinations-2026-08-11"`

  - `"webhooks-2026-10-07"`

  - `"admin-user-sign-out-2026-10-08"`

  - `"message-threads-2026-08-12"`

  - `"analytics-usage-cost-2026-08-24"`

  - `"experimental-claude-tag-2026-10-21"`

  - `"admin-ip-allowlist-2026-10-22"`

  - `"ce-claude-code-managed-settings-2026-10-06"`

  - `"ce-connectors-2026-09-16"`

  - `"ce-project-tags-2026-10-09"`

  - `"efs-2026-10-01"`

  - `"google-managed-data-controls-2026-09-01"`

  - `"mcp-client-2026-11-21"`

  - `"platform-efs-attestation-2026-11-05"`

  - `"resumption-2026-10-08"`

  - `"thinking-display-titles-2026-12-01"`

  - `"user-profiles-billing-2026-10-01"`

- `"anthropic-workspace-id": optional string`

  Optional header to select the Workspace for this request. The value is a Workspace ID (for example, `wrkspc_011CZkZaBF1tNoB5wlCeusgy`).

  Only needed for credentials that can act on more than one Workspace. A credential that belongs to a specific Workspace may omit it; if sent, it must match that Workspace.

### Body parameters

- `access_type: optional "application" or "passthrough"`

  How the platform uses the API for this entity. `application` (default): the profile represents an individual end-user of the platform's product. `passthrough`: the profile identifies a company the platform resells Claude access to.

  - `"application"`

    The user profile represents an individual end-user of a product that the platform builds on the API. New profiles get this value by default.

  - `"passthrough"`

    The user profile represents a company that the platform resells Claude access to.

- `external_user_details: optional BetaUserProfileExternalUserDetailsParams`

  Details about the entity this profile represents, as the platform states them. Every field is optional. Not accepted under the legacy `user-profiles-2026-03-24` and `user-profiles-2026-08-18` beta headers, which take the top-level `external_id` (and, under `user-profiles-2026-08-18`, `external_user_onboarded_at`) instead.

  - `account_status: optional "active" or "suspended" or "blocked" or null`

    The status of the entity's account on the platform: `active`, `suspended` or `blocked`.

    - `"active"`

      The platform has neither restricted nor barred the account of the entity that the user profile represents.

    - `"suspended"`

      The platform has restricted the account of the entity that the user profile represents and may restore it.

    - `"blocked"`

      The platform has barred the account of the entity that the user profile represents.

  - `country: optional string or null`

    The country of the entity (not of the platform), as the platform determines it: an ISO 3166-1 alpha-2 code in upper case, for example `US`. Only the form, two uppercase ASCII letters, is checked.

    pattern: ^[A-Z]{2}$

  - `email_hash: optional string or null`

    A hash of the entity's email address, computed by the platform. Anthropic treats it as an opaque string and does not prescribe the hash function. 1 to 255 characters.

    minLength: 1, maxLength: 255

  - `entity_type: optional "individual" or "business" or "non_profit" or "government" or null`

    What kind of entity the profile represents: `individual`, `business`, `non_profit` or `government`.

    - `"individual"`

    - `"business"`

    - `"non_profit"`

    - `"government"`

  - `name_hash: optional string or null`

    A hash of the entity's name, computed by the platform. Anthropic treats it as an opaque string and does not prescribe the hash function. 1 to 255 characters.

    minLength: 1, maxLength: 255

  - `onboarded_at: optional string`

    When the entity opened its account with the platform, in RFC 3339 format: for an `application` profile, when the end-user signed up; for a `passthrough` profile, when the company became the platform's customer. Must be a complete timestamp no more than 1 minute in the future.

    format: date-time

  - `reference_id: optional string or null`

    The platform's own reference for the entity, for example the key of the end-user's row in the platform's database. Not interpreted by Anthropic and not enforced unique. 1 to 255 characters.

    minLength: 1, maxLength: 255

- `metadata: optional map[string]`

  Free-form key-value data to attach to this user profile. Maximum 16 keys, with keys up to 64 characters and values up to 512 characters. Values must be non-empty strings.

- `name: optional string or null`

  Optional for all profiles. Real-world name of the entity this profile represents (company or individual); for a company the platform resells Claude access to (`access_type` `passthrough`), that company's name where known. Maximum 255 characters.

  minLength: 1, maxLength: 255

- `policy_attestations: optional map[BetaUserProfilePolicyAttestationParams]`

  Policy attestations to record on the new profile, keyed by attestation key (for example `efs_edc_20261119`). Each value says how the platform established the attestation. A key sent with `null` records nothing. Keys must be attestation keys that Anthropic has published; any other key is rejected. Needs the `platform-efs-attestation-2026-11-05` beta header, and only platforms that Anthropic has approved for this can send it.

  - `BetaUserProfilePolicyAttestationListMatch object`

    The platform found the end customer in a version of the attestation key's eligibility list.

    - `type: "list"`

    - `eligibility_list_id: string`

      ID of the version of the attestation key's eligibility list in which the platform found the end customer, prefixed `elst_`.

  - `BetaUserProfilePolicyAttestationDefinition object`

    The platform itself applied the definition in the attestation key's policy. Only platforms that Anthropic has approved to apply the definition themselves may use this type. Others use `list`.

    - `type: "policy"`

### Returns

- `BetaUserProfile object`

  A record of an entity that the platform serves through the API, such as an end-user of the platform's product or a company that the platform resells Claude access to.

  A Messages, Message Batches or token counting request can send a profile's `id` in the `anthropic-user-profile-id` header to attribute the request to that entity.

  - `type: "user_profile"`

    Object type. Always `user_profile`.

  - `id: string`

    Unique identifier for this user profile, prefixed `uprof_`.

  - `access_type: "application" or "passthrough"`

    How the platform uses the API for this entity: `application` (default) or `passthrough`. Absent under the legacy `user-profiles-2026-03-24` beta header.

    - `"application"`

      The user profile represents an individual end-user of a product that the platform builds on the API. New profiles get this value by default.

    - `"passthrough"`

      The user profile represents a company that the platform resells Claude access to.

  - `created_at: string`

    When this user profile was created, in RFC 3339 format.

    format: date-time

  - `enforcement_actions: array of BetaUserProfileEnforcementAction`

    The enforcement actions open on this profile; empty when none is open. Absent under the `user-profiles-2026-09-04` and earlier beta headers.

    - `BetaUserProfileEnforcementActionRestriction object`

      Anthropic has limited how it serves the end user until the action is resolved. The end user may still be served in part.

      - `type: "restriction"`

      - `id: string`

        The action's ID (`enac_...`), stable while the action is open.

      - `action: BetaUserProfileEnforcementActionNextStep or null`

        The next step on the action: `verify` or `null`. `verify`: the end user can clear it now by passing an identity check. `null`: there is nothing the end user can do now to clear it, including while Anthropic reviews an identity check the end user submitted.

      - `expires_at: string or null`

        When the action ends on its own, in RFC 3339 format; it stops showing once this time has passed. `null` when it has no end date, and always `null` when `reason` is `account_compromise`.

        format: date-time

      - `opened_at: string`

        When Anthropic opened the action, in RFC 3339 format.

        format: date-time

      - `reason: BetaUserProfileEnforcementActionReason`

        Why Anthropic placed the limit: `unsupported_region`, `fraud_or_abuse`, `high_harm`, `usage_policy_violation`, `account_compromise` or `unspecified`.

        - `"unsupported_region"`

        - `"fraud_or_abuse"`

        - `"high_harm"`

        - `"usage_policy_violation"`

        - `"account_compromise"`

        - `"unspecified"`

    - `BetaUserProfileEnforcementActionBan object`

      Anthropic has stopped serving the end user where the ban applies and does not plan to serve them there again.

      - `type: "ban"`

      - `id: string`

        The action's ID (`enac_...`), stable while the action is open.

      - `action: BetaUserProfileEnforcementActionNextStep or null`

        Always `null`: the end user cannot clear a ban.

      - `expires_at: string or null`

        Always `null`: a ban has no end date.

        format: date-time

      - `opened_at: string`

        When Anthropic opened the action, in RFC 3339 format.

        format: date-time

      - `reason: BetaUserProfileEnforcementActionReason`

        Why Anthropic placed the limit: `unsupported_region`, `fraud_or_abuse`, `high_harm`, `usage_policy_violation`, `account_compromise` or `unspecified`.

  - `enforcement_status: BetaUserProfileEnforcementStatus`

    Anthropic's enforcement status of this profile, from its open enforcement actions and any identity check under review, by the first rule that applies: `banned` while any open action is a `ban`; `pending` while a restriction that an identity check can clear is open, the end user has submitted that check, Anthropic's review of it has not ended, and no open action's `reason` is `account_compromise`; `restricted` while any action is open; `unrestricted` while none is. Absent under the `user-profiles-2026-09-04` and earlier beta headers.

    - `"unrestricted"`

    - `"pending"`

    - `"restricted"`

    - `"banned"`

  - `external_user_details: BetaUserProfileExternalUserDetails`

    Details about the entity this profile represents, as the platform states them; not verified by Anthropic. Every field is present, `null` until the platform supplies a value. Absent under the legacy `user-profiles-2026-03-24` and `user-profiles-2026-08-18` beta headers, which serve `reference_id` as the top-level `external_id` and, under `user-profiles-2026-08-18`, `onboarded_at` as `external_user_onboarded_at`.

    - `account_status: "active" or "suspended" or "blocked" or null`

      The status of the entity's account on the platform: `active`, `suspended` or `blocked`. `null` until the platform supplies one.

      - `"active"`

        The platform has neither restricted nor barred the account of the entity that the user profile represents.

      - `"suspended"`

        The platform has restricted the account of the entity that the user profile represents and may restore it.

      - `"blocked"`

        The platform has barred the account of the entity that the user profile represents.

    - `country: string or null`

      The country the platform associates with the entity, as an ISO 3166-1 alpha-2 code. `null` until the platform supplies one.

    - `email_hash: string or null`

      The platform-computed hash of the entity's email address. `null` until the platform supplies one.

    - `entity_type: "individual" or "business" or "non_profit" or "government" or null`

      What kind of entity the profile represents: `individual`, `business`, `non_profit` or `government`. `null` until the platform supplies one.

      - `"individual"`

      - `"business"`

      - `"non_profit"`

      - `"government"`

    - `name_hash: string or null`

      The platform-computed hash of the entity's name. `null` until the platform supplies one.

    - `onboarded_at: string or null`

      When the entity opened its account with the platform, as stated by the platform, in RFC 3339 format (UTC). `null` until the platform supplies one.

      format: date-time

    - `reference_id: string or null`

      The platform's own reference for the entity. `null` until the platform supplies one.

  - `metadata: map[string]`

    Arbitrary key-value metadata. Maximum 16 pairs, keys up to 64 chars, values up to 512 chars.

  - `name: string or null`

    Real-world name of the entity this profile represents (company or individual). For a company the platform resells Claude access to (`access_type` `passthrough`) this is that company's name. `null` until the platform supplies one.

  - `policy_attestations: map[BetaUserProfilePolicyAttestation]`

    Policy attestations recorded on this profile, keyed by attestation key (for example `efs_edc_20261119`). Each value says how the platform established the attestation. Send the `platform-efs-attestation-2026-11-05` beta header to read these; without that header this can be `{}` whatever the profile holds.

    - `BetaUserProfilePolicyAttestationListMatch object`

      The platform found the end customer in a version of the attestation key's eligibility list.

      - `type: "list"`

      - `eligibility_list_id: string`

        ID of the version of the attestation key's eligibility list in which the platform found the end customer, prefixed `elst_`.

    - `BetaUserProfilePolicyAttestationDefinition object`

      The platform itself applied the definition in the attestation key's policy. Only platforms that Anthropic has approved to apply the definition themselves may use this type. Others use `list`.

      - `type: "policy"`

    - `BetaUserProfilePolicyAttestationUnspecified object`

      The attestation was recorded without saying how it was established.

      - `type: "unspecified"`

  - `programs: BetaUserProfilePrograms`

    The profile's standing in each Anthropic program, such as the Cyber Verification Program. Present when the request sends no user-profiles beta header; absent under the `user-profiles-2026-09-04` and earlier beta headers, which serve `trust_grants` instead.

    - `cyber: BetaUserProfileCyberProgram or null`

      The profile's standing in the Cyber Verification Program. `null` when the profile has no status in it. Only retrieving the profile gives the full answer: a list or update response can show `null`, or a status other than `active`, for a profile that reads `active` when retrieved.

      - `requirements: BetaUserProfileCyberRequirements or null`

        What a request that names the profile must allow to get the relaxed safeguards of every `active` tier. `null` when no tier is `active`, and wherever `tiers` is `{}`.

        - `data_retention: boolean`

          Whether Anthropic must be able to retain the request's inference data.

        - `human_review: boolean`

          Whether Anthropic personnel must be allowed to review the data retained from the request.

      - `status: BetaUserProfileProgramStatus`

        `active` when at least one tier is `active`, or when the profile has the program's access to earlier models. That access is not a tier: a profile that has it alone reads `active` with every tier `inactive`, or with `tiers` `{}` on a response that does not report tiers. When nothing is `active`, `pending` means that an application or enrollment is under review, or that what Anthropic approved does not yet apply to this profile, and `rejected` means that the application or enrollment was declined.

        - `"active"`

          The profile is in the program.

        - `"pending"`

          The profile is not in the program yet, and something is still awaited.

        - `"rejected"`

          The profile is not in the program and nothing is awaited: Anthropic has declined, or has withdrawn an earlier approval.

      - `tiers: map[BetaUserProfileCyberTier]`

        The program's tiers, keyed by tier: `a` (Specialized Access), `b` (Red Team Access) and `c` (Defense Access). A response reports either every tier or none. When it reports them, as retrieving the profile normally does, every tier has a key, whether or not it applies to the profile. When it does not, as in the list of user profiles, `tiers` is `{}`, which does not mean that the tiers are inactive. No tier implies another, so read the tier you need. Anthropic may add tiers; ignore a key you do not recognize.

        - `status: "active" or "inactive"`

          `active` when the tier applies to the profile, otherwise `inactive`. The response does not say why a tier is `inactive`: it can be in review, declined, withdrawn, never applied for, or approved but not applied to this profile.

          - `"active"`

          - `"inactive"`

    - `efs: BetaUserProfileEfsProgram or null`

      The profile's standing in Enterprise Frontier Safeguards. `null` unless the platform's attestation for the program is in place on this profile, or the entity it represents has applied to the program. A list of user profiles does not report this program: there it reads `null` for every profile, so retrieve the profile to read it.

      - `features: map[BetaUserProfileEfsFeature]`

        The program's features, keyed by feature: `data_retention_exemption` (use of models that normally require data retention, without the data being retained), `cmek` (customer-managed encryption keys) and `storage` (customer-owned storage). Every feature that the caller's organization may read has a key, whether or not it is approved; a missing key does not mean that the feature is inactive. Anthropic may add features; ignore a key you do not recognize.

        - `status: "active" or "inactive"`

          `active` when Anthropic has approved the entity the profile represents to use the feature, otherwise `inactive`. `active` does not mean that the feature is set up or switched on, which is a separate step.

          - `"active"`

          - `"inactive"`

      - `status: BetaUserProfileProgramStatus`

        Anthropic's decision on the entity the profile represents: `pending` while it is awaited, `active` once Anthropic has approved the entity for the program, or `rejected` once Anthropic has declined or has removed the entity from the program. `active` does not mean that any one feature is approved: read the feature you need in `features`.

  - `updated_at: string`

    When this user profile was last modified, in RFC 3339 format. It normally also updates shortly after Anthropic gives the profile an approval or withdraws one. Other changes to the statuses that Anthropic reports do not always update it, so read the status itself rather than watching this timestamp.

    format: date-time

### Example

```bash
curl https://api.anthropic.com/v1/user_profiles \
    -H 'Content-Type: application/json' \
    -H 'anthropic-version: 2026-10-21' \
    -H "Authorization: Bearer $ANTHROPIC_API_KEY" \
    -d '{
          "external_user_details": {
            "account_status": "active",
            "country": "US",
            "entity_type": "business",
            "onboarded_at": "2024-11-02T08:15:00Z",
            "reference_id": "user_12345"
          },
          "metadata": {},
          "name": "Example User"
        }'
```

#### Response (200)

```json
{
  "id": "uprof_011CZkZCu8hGbp5mYRQgUmz9",
  "access_type": "application",
  "created_at": "2026-03-15T10:00:00Z",
  "enforcement_actions": [],
  "enforcement_status": "unrestricted",
  "external_user_details": {
    "account_status": "active",
    "country": "US",
    "email_hash": null,
    "entity_type": "business",
    "name_hash": null,
    "onboarded_at": "2024-11-02T08:15:00Z",
    "reference_id": "user_12345"
  },
  "metadata": {},
  "name": "Example User",
  "policy_attestations": {},
  "programs": {
    "cyber": {
      "requirements": null,
      "status": "active",
      "tiers": {
        "a": {
          "status": "inactive"
        },
        "b": {
          "status": "inactive"
        },
        "c": {
          "status": "inactive"
        }
      }
    },
    "efs": null
  },
  "type": "user_profile",
  "updated_at": "2026-03-15T10:00:00Z"
}
```

### Example (Claude Platform on AWS)

```bash
curl https://aws-external-anthropic.$AWS_REGION.api.aws/v1/user_profiles \
    -H 'Content-Type: application/json' \
    -H 'anthropic-version: 2026-10-21' \
    --aws-sigv4 "aws:amz:$AWS_REGION:aws-external-anthropic" \
    --user "$AWS_ACCESS_KEY_ID:$AWS_SECRET_ACCESS_KEY" \
    -H "x-amz-security-token: $AWS_SESSION_TOKEN" \
    -H "anthropic-workspace-id: $ANTHROPIC_AWS_WORKSPACE_ID" \
    -d '{
          "external_user_details": {
            "account_status": "active",
            "country": "US",
            "entity_type": "business",
            "onboarded_at": "2024-11-02T08:15:00Z",
            "reference_id": "user_12345"
          },
          "metadata": {},
          "name": "Example User"
        }'
```

### Example (Google Cloud, Anthropic managed)

```bash
curl https://claude.googleapis.com/v1/projects/$ANTHROPIC_GOOGLE_CLOUD_PROJECT/locations/global/claudeOrganization/invoke/v1/user_profiles \
    -H 'Content-Type: application/json' \
    -H 'anthropic-version: 2026-10-21' \
    -H "Authorization: Bearer $(gcloud auth application-default print-access-token)" \
    -d '{
          "external_user_details": {
            "account_status": "active",
            "country": "US",
            "entity_type": "business",
            "onboarded_at": "2024-11-02T08:15:00Z",
            "reference_id": "user_12345"
          },
          "metadata": {},
          "name": "Example User"
        }'
```

## List User Profiles

**GET** `/v1/user_profiles`

List the user profiles in your organization, newest first by default.

See the [User profiles guide](https://platform.claude.com/docs/en/manage-claude/user-profiles?sdk=http) for how to set up and manage profiles.

### Query parameters

- `"enforcement_status[]": optional array of BetaUserProfileEnforcementStatus`

  Return only the user profiles whose `enforcement_status` is one of these values: `unrestricted`, `pending`, `restricted` or `banned`. Repeat the parameter to match any of several. With it set, a page may hold fewer than `limit` profiles, or none, and still carry a `next_page`: the service examines a bounded number of profiles per request, and only a null `next_page` means the listing is complete. Rejected with `invalid_request_error` under the `user-profiles-2026-09-04` and earlier beta headers. Fails with `overloaded_error` when a profile's enforcement actions cannot be read for the moment.

  - `"unrestricted"`

  - `"pending"`

  - `"restricted"`

  - `"banned"`

- `limit: optional number`

  The maximum number of user profiles to return, from 1 to 100. Defaults to 20.

  format: int32, maximum: 100

- `order: optional "asc" or "desc"`

  The sort direction, applied to the field that `order_by` selects. Defaults to `desc`.

  - `"asc"`

    Oldest first when `order_by` is `created_at`, or names in ascending order when `order_by` is `name`.

  - `"desc"`

    Newest first when `order_by` is `created_at`, or names in descending order when `order_by` is `name`. This is the default.

- `order_by: optional "created_at" or "name"`

  The field to sort user profiles by, in the direction that `order` sets. Defaults to `created_at`.

  - `"created_at"`

    Sort by when each user profile was created. This is the default.

  - `"name"`

    Sort by `name`, ignoring the case of ASCII letters. Profiles without a name come last in either direction.

- `page: optional string`

  The cursor for the page to return, taken from `next_page` in a previous response.

  Leave it out to get the first page.

### Headers

- `"anthropic-version": optional string`

  The version of the Claude API you want to use.

  Read more about versioning and our version history [here](https://platform.claude.com/docs/en/api/versioning?sdk=http).

- `"anthropic-beta": optional array of AnthropicBeta`

  Optional header to specify the beta version(s) you want to use.

  - `string`

  - `"computer-use-2024-10-22"`

  - `"computer-use-2025-01-24"`

  - `"output-128k-2025-02-19"`

  - `"mcp-client-2025-04-04"`

  - `"mcp-client-2025-11-20"`

  - `"dev-full-thinking-2025-05-14"`

  - `"interleaved-thinking-2025-05-14"`

  - `"code-execution-2025-05-22"`

  - `"context-1m-2025-08-07"`

  - `"context-management-2025-06-27"`

  - `"model-context-window-exceeded-2025-08-26"`

  - `"fast-mode-2026-02-01"`

  - `"output-300k-2026-03-24"`

  - `"user-profiles-2026-03-24"`

  - `"user-profiles-2026-08-18"`

  - `"user-profiles-2026-09-04"`

  - `"advisor-tool-2026-03-01"`

  - `"managed-agents-2026-04-01"`

  - `"dreaming-2026-04-21"`

  - `"thinking-token-count-2026-05-13"`

  - `"server-side-fallback-2026-06-01"`

  - `"server-side-fallback-2026-07-01"`

  - `"fallback-credit-2026-06-01"`

  - `"fallback-credit-2026-07-01"`

  - `"agent-memory-2026-07-22"`

  - `"mid-conversation-tool-changes-2026-07-01"`

  - `"compact-2026-01-12"`

  - `"computer-use-2025-11-24"`

  - `"mcp-tunnels-2026-06-22"`

  - `"structured-outputs-2025-11-13"`

  - `"task-budgets-2026-03-13"`

  - `"thinking-display-updates-2026-08-18"`

  - `"mid-conversation-output-config-2026-07-01"`

  - `"thinking-binding-controls-2026-08-01"`

  - `"mid-conversation-system-clear-at-2026-08-21"`

  - `"compact-2026-09-04"`

  - `"inline-tools-2026-09-15"`

  - `"mcp-client-2026-09-15"`

  - `"ce-plugins-2026-09-01"`

  - `"spend-limit-reads-2026-09-26"`

  - `"telemetry-destinations-2026-08-11"`

  - `"webhooks-2026-10-07"`

  - `"admin-user-sign-out-2026-10-08"`

  - `"message-threads-2026-08-12"`

  - `"analytics-usage-cost-2026-08-24"`

  - `"experimental-claude-tag-2026-10-21"`

  - `"admin-ip-allowlist-2026-10-22"`

  - `"ce-claude-code-managed-settings-2026-10-06"`

  - `"ce-connectors-2026-09-16"`

  - `"ce-project-tags-2026-10-09"`

  - `"efs-2026-10-01"`

  - `"google-managed-data-controls-2026-09-01"`

  - `"mcp-client-2026-11-21"`

  - `"platform-efs-attestation-2026-11-05"`

  - `"resumption-2026-10-08"`

  - `"thinking-display-titles-2026-12-01"`

  - `"user-profiles-billing-2026-10-01"`

- `"anthropic-workspace-id": optional string`

  Optional header to select the Workspace for this request. The value is a Workspace ID (for example, `wrkspc_011CZkZaBF1tNoB5wlCeusgy`).

  Only needed for credentials that can act on more than one Workspace. A credential that belongs to a specific Workspace may omit it; if sent, it must match that Workspace.

### Returns

- `data: array of BetaUserProfile`

  User profiles on this page.

  - `type: "user_profile"`

    Object type. Always `user_profile`.

  - `id: string`

    Unique identifier for this user profile, prefixed `uprof_`.

  - `access_type: "application" or "passthrough"`

    How the platform uses the API for this entity: `application` (default) or `passthrough`. Absent under the legacy `user-profiles-2026-03-24` beta header.

    - `"application"`

      The user profile represents an individual end-user of a product that the platform builds on the API. New profiles get this value by default.

    - `"passthrough"`

      The user profile represents a company that the platform resells Claude access to.

  - `created_at: string`

    When this user profile was created, in RFC 3339 format.

    format: date-time

  - `enforcement_actions: array of BetaUserProfileEnforcementAction`

    The enforcement actions open on this profile; empty when none is open. Absent under the `user-profiles-2026-09-04` and earlier beta headers.

    - `BetaUserProfileEnforcementActionRestriction object`

      Anthropic has limited how it serves the end user until the action is resolved. The end user may still be served in part.

      - `type: "restriction"`

      - `id: string`

        The action's ID (`enac_...`), stable while the action is open.

      - `action: BetaUserProfileEnforcementActionNextStep or null`

        The next step on the action: `verify` or `null`. `verify`: the end user can clear it now by passing an identity check. `null`: there is nothing the end user can do now to clear it, including while Anthropic reviews an identity check the end user submitted.

      - `expires_at: string or null`

        When the action ends on its own, in RFC 3339 format; it stops showing once this time has passed. `null` when it has no end date, and always `null` when `reason` is `account_compromise`.

        format: date-time

      - `opened_at: string`

        When Anthropic opened the action, in RFC 3339 format.

        format: date-time

      - `reason: BetaUserProfileEnforcementActionReason`

        Why Anthropic placed the limit: `unsupported_region`, `fraud_or_abuse`, `high_harm`, `usage_policy_violation`, `account_compromise` or `unspecified`.

        - `"unsupported_region"`

        - `"fraud_or_abuse"`

        - `"high_harm"`

        - `"usage_policy_violation"`

        - `"account_compromise"`

        - `"unspecified"`

    - `BetaUserProfileEnforcementActionBan object`

      Anthropic has stopped serving the end user where the ban applies and does not plan to serve them there again.

      - `type: "ban"`

      - `id: string`

        The action's ID (`enac_...`), stable while the action is open.

      - `action: BetaUserProfileEnforcementActionNextStep or null`

        Always `null`: the end user cannot clear a ban.

      - `expires_at: string or null`

        Always `null`: a ban has no end date.

        format: date-time

      - `opened_at: string`

        When Anthropic opened the action, in RFC 3339 format.

        format: date-time

      - `reason: BetaUserProfileEnforcementActionReason`

        Why Anthropic placed the limit: `unsupported_region`, `fraud_or_abuse`, `high_harm`, `usage_policy_violation`, `account_compromise` or `unspecified`.

  - `enforcement_status: BetaUserProfileEnforcementStatus`

    Anthropic's enforcement status of this profile, from its open enforcement actions and any identity check under review, by the first rule that applies: `banned` while any open action is a `ban`; `pending` while a restriction that an identity check can clear is open, the end user has submitted that check, Anthropic's review of it has not ended, and no open action's `reason` is `account_compromise`; `restricted` while any action is open; `unrestricted` while none is. Absent under the `user-profiles-2026-09-04` and earlier beta headers.

    - `"unrestricted"`

    - `"pending"`

    - `"restricted"`

    - `"banned"`

  - `external_user_details: BetaUserProfileExternalUserDetails`

    Details about the entity this profile represents, as the platform states them; not verified by Anthropic. Every field is present, `null` until the platform supplies a value. Absent under the legacy `user-profiles-2026-03-24` and `user-profiles-2026-08-18` beta headers, which serve `reference_id` as the top-level `external_id` and, under `user-profiles-2026-08-18`, `onboarded_at` as `external_user_onboarded_at`.

    - `account_status: "active" or "suspended" or "blocked" or null`

      The status of the entity's account on the platform: `active`, `suspended` or `blocked`. `null` until the platform supplies one.

      - `"active"`

        The platform has neither restricted nor barred the account of the entity that the user profile represents.

      - `"suspended"`

        The platform has restricted the account of the entity that the user profile represents and may restore it.

      - `"blocked"`

        The platform has barred the account of the entity that the user profile represents.

    - `country: string or null`

      The country the platform associates with the entity, as an ISO 3166-1 alpha-2 code. `null` until the platform supplies one.

    - `email_hash: string or null`

      The platform-computed hash of the entity's email address. `null` until the platform supplies one.

    - `entity_type: "individual" or "business" or "non_profit" or "government" or null`

      What kind of entity the profile represents: `individual`, `business`, `non_profit` or `government`. `null` until the platform supplies one.

      - `"individual"`

      - `"business"`

      - `"non_profit"`

      - `"government"`

    - `name_hash: string or null`

      The platform-computed hash of the entity's name. `null` until the platform supplies one.

    - `onboarded_at: string or null`

      When the entity opened its account with the platform, as stated by the platform, in RFC 3339 format (UTC). `null` until the platform supplies one.

      format: date-time

    - `reference_id: string or null`

      The platform's own reference for the entity. `null` until the platform supplies one.

  - `metadata: map[string]`

    Arbitrary key-value metadata. Maximum 16 pairs, keys up to 64 chars, values up to 512 chars.

  - `name: string or null`

    Real-world name of the entity this profile represents (company or individual). For a company the platform resells Claude access to (`access_type` `passthrough`) this is that company's name. `null` until the platform supplies one.

  - `policy_attestations: map[BetaUserProfilePolicyAttestation]`

    Policy attestations recorded on this profile, keyed by attestation key (for example `efs_edc_20261119`). Each value says how the platform established the attestation. Send the `platform-efs-attestation-2026-11-05` beta header to read these; without that header this can be `{}` whatever the profile holds.

    - `BetaUserProfilePolicyAttestationListMatch object`

      The platform found the end customer in a version of the attestation key's eligibility list.

      - `type: "list"`

      - `eligibility_list_id: string`

        ID of the version of the attestation key's eligibility list in which the platform found the end customer, prefixed `elst_`.

    - `BetaUserProfilePolicyAttestationDefinition object`

      The platform itself applied the definition in the attestation key's policy. Only platforms that Anthropic has approved to apply the definition themselves may use this type. Others use `list`.

      - `type: "policy"`

    - `BetaUserProfilePolicyAttestationUnspecified object`

      The attestation was recorded without saying how it was established.

      - `type: "unspecified"`

  - `programs: BetaUserProfilePrograms`

    The profile's standing in each Anthropic program, such as the Cyber Verification Program. Present when the request sends no user-profiles beta header; absent under the `user-profiles-2026-09-04` and earlier beta headers, which serve `trust_grants` instead.

    - `cyber: BetaUserProfileCyberProgram or null`

      The profile's standing in the Cyber Verification Program. `null` when the profile has no status in it. Only retrieving the profile gives the full answer: a list or update response can show `null`, or a status other than `active`, for a profile that reads `active` when retrieved.

      - `requirements: BetaUserProfileCyberRequirements or null`

        What a request that names the profile must allow to get the relaxed safeguards of every `active` tier. `null` when no tier is `active`, and wherever `tiers` is `{}`.

        - `data_retention: boolean`

          Whether Anthropic must be able to retain the request's inference data.

        - `human_review: boolean`

          Whether Anthropic personnel must be allowed to review the data retained from the request.

      - `status: BetaUserProfileProgramStatus`

        `active` when at least one tier is `active`, or when the profile has the program's access to earlier models. That access is not a tier: a profile that has it alone reads `active` with every tier `inactive`, or with `tiers` `{}` on a response that does not report tiers. When nothing is `active`, `pending` means that an application or enrollment is under review, or that what Anthropic approved does not yet apply to this profile, and `rejected` means that the application or enrollment was declined.

        - `"active"`

          The profile is in the program.

        - `"pending"`

          The profile is not in the program yet, and something is still awaited.

        - `"rejected"`

          The profile is not in the program and nothing is awaited: Anthropic has declined, or has withdrawn an earlier approval.

      - `tiers: map[BetaUserProfileCyberTier]`

        The program's tiers, keyed by tier: `a` (Specialized Access), `b` (Red Team Access) and `c` (Defense Access). A response reports either every tier or none. When it reports them, as retrieving the profile normally does, every tier has a key, whether or not it applies to the profile. When it does not, as in the list of user profiles, `tiers` is `{}`, which does not mean that the tiers are inactive. No tier implies another, so read the tier you need. Anthropic may add tiers; ignore a key you do not recognize.

        - `status: "active" or "inactive"`

          `active` when the tier applies to the profile, otherwise `inactive`. The response does not say why a tier is `inactive`: it can be in review, declined, withdrawn, never applied for, or approved but not applied to this profile.

          - `"active"`

          - `"inactive"`

    - `efs: BetaUserProfileEfsProgram or null`

      The profile's standing in Enterprise Frontier Safeguards. `null` unless the platform's attestation for the program is in place on this profile, or the entity it represents has applied to the program. A list of user profiles does not report this program: there it reads `null` for every profile, so retrieve the profile to read it.

      - `features: map[BetaUserProfileEfsFeature]`

        The program's features, keyed by feature: `data_retention_exemption` (use of models that normally require data retention, without the data being retained), `cmek` (customer-managed encryption keys) and `storage` (customer-owned storage). Every feature that the caller's organization may read has a key, whether or not it is approved; a missing key does not mean that the feature is inactive. Anthropic may add features; ignore a key you do not recognize.

        - `status: "active" or "inactive"`

          `active` when Anthropic has approved the entity the profile represents to use the feature, otherwise `inactive`. `active` does not mean that the feature is set up or switched on, which is a separate step.

          - `"active"`

          - `"inactive"`

      - `status: BetaUserProfileProgramStatus`

        Anthropic's decision on the entity the profile represents: `pending` while it is awaited, `active` once Anthropic has approved the entity for the program, or `rejected` once Anthropic has declined or has removed the entity from the program. `active` does not mean that any one feature is approved: read the feature you need in `features`.

  - `updated_at: string`

    When this user profile was last modified, in RFC 3339 format. It normally also updates shortly after Anthropic gives the profile an approval or withdraws one. Other changes to the statuses that Anthropic reports do not always update it, so read the status itself rather than watching this timestamp.

    format: date-time

- `next_page: string or null`

  Cursor for the next page, or `null` when there are no more results.

### Example

```bash
curl https://api.anthropic.com/v1/user_profiles \
    -H 'anthropic-version: 2026-10-21' \
    -H "Authorization: Bearer $ANTHROPIC_API_KEY"
```

#### Response (200)

```json
{
  "data": [
    {
      "id": "uprof_011CZkZCu8hGbp5mYRQgUmz9",
      "access_type": "application",
      "created_at": "2026-03-15T10:00:00Z",
      "enforcement_actions": [],
      "enforcement_status": "unrestricted",
      "external_user_details": {
        "account_status": "active",
        "country": "US",
        "email_hash": null,
        "entity_type": "business",
        "name_hash": null,
        "onboarded_at": "2024-11-02T08:15:00Z",
        "reference_id": "user_12345"
      },
      "metadata": {},
      "name": "Example User",
      "policy_attestations": {},
      "programs": {
        "cyber": {
          "requirements": null,
          "status": "active",
          "tiers": {}
        },
        "efs": null
      },
      "type": "user_profile",
      "updated_at": "2026-03-15T10:00:00Z"
    }
  ],
  "next_page": "page_MjAyNS0wNS0xNFQwMDowMDowMFo="
}
```

### Example (Claude Platform on AWS)

```bash
curl https://aws-external-anthropic.$AWS_REGION.api.aws/v1/user_profiles \
    -H 'anthropic-version: 2026-10-21' \
    --aws-sigv4 "aws:amz:$AWS_REGION:aws-external-anthropic" \
    --user "$AWS_ACCESS_KEY_ID:$AWS_SECRET_ACCESS_KEY" \
    -H "x-amz-security-token: $AWS_SESSION_TOKEN" \
    -H "anthropic-workspace-id: $ANTHROPIC_AWS_WORKSPACE_ID"
```

### Example (Google Cloud, Anthropic managed)

```bash
curl https://claude.googleapis.com/v1/projects/$ANTHROPIC_GOOGLE_CLOUD_PROJECT/locations/global/claudeOrganization/invoke/v1/user_profiles \
    -H 'anthropic-version: 2026-10-21' \
    -H "Authorization: Bearer $(gcloud auth application-default print-access-token)"
```

## Get User Profile

**GET** `/v1/user_profiles/{user_profile_id}`

Get a user profile by ID to check the details stored for it.

See the [User profiles guide](https://platform.claude.com/docs/en/manage-claude/user-profiles?sdk=http) for how to set up and manage profiles.

### Path parameters

- `user_profile_id: string`

  The ID of the user profile to get (`uprof_...`).

### Headers

- `"anthropic-version": optional string`

  The version of the Claude API you want to use.

  Read more about versioning and our version history [here](https://platform.claude.com/docs/en/api/versioning?sdk=http).

- `"anthropic-beta": optional array of AnthropicBeta`

  Optional header to specify the beta version(s) you want to use.

  - `string`

  - `"computer-use-2024-10-22"`

  - `"computer-use-2025-01-24"`

  - `"output-128k-2025-02-19"`

  - `"mcp-client-2025-04-04"`

  - `"mcp-client-2025-11-20"`

  - `"dev-full-thinking-2025-05-14"`

  - `"interleaved-thinking-2025-05-14"`

  - `"code-execution-2025-05-22"`

  - `"context-1m-2025-08-07"`

  - `"context-management-2025-06-27"`

  - `"model-context-window-exceeded-2025-08-26"`

  - `"fast-mode-2026-02-01"`

  - `"output-300k-2026-03-24"`

  - `"user-profiles-2026-03-24"`

  - `"user-profiles-2026-08-18"`

  - `"user-profiles-2026-09-04"`

  - `"advisor-tool-2026-03-01"`

  - `"managed-agents-2026-04-01"`

  - `"dreaming-2026-04-21"`

  - `"thinking-token-count-2026-05-13"`

  - `"server-side-fallback-2026-06-01"`

  - `"server-side-fallback-2026-07-01"`

  - `"fallback-credit-2026-06-01"`

  - `"fallback-credit-2026-07-01"`

  - `"agent-memory-2026-07-22"`

  - `"mid-conversation-tool-changes-2026-07-01"`

  - `"compact-2026-01-12"`

  - `"computer-use-2025-11-24"`

  - `"mcp-tunnels-2026-06-22"`

  - `"structured-outputs-2025-11-13"`

  - `"task-budgets-2026-03-13"`

  - `"thinking-display-updates-2026-08-18"`

  - `"mid-conversation-output-config-2026-07-01"`

  - `"thinking-binding-controls-2026-08-01"`

  - `"mid-conversation-system-clear-at-2026-08-21"`

  - `"compact-2026-09-04"`

  - `"inline-tools-2026-09-15"`

  - `"mcp-client-2026-09-15"`

  - `"ce-plugins-2026-09-01"`

  - `"spend-limit-reads-2026-09-26"`

  - `"telemetry-destinations-2026-08-11"`

  - `"webhooks-2026-10-07"`

  - `"admin-user-sign-out-2026-10-08"`

  - `"message-threads-2026-08-12"`

  - `"analytics-usage-cost-2026-08-24"`

  - `"experimental-claude-tag-2026-10-21"`

  - `"admin-ip-allowlist-2026-10-22"`

  - `"ce-claude-code-managed-settings-2026-10-06"`

  - `"ce-connectors-2026-09-16"`

  - `"ce-project-tags-2026-10-09"`

  - `"efs-2026-10-01"`

  - `"google-managed-data-controls-2026-09-01"`

  - `"mcp-client-2026-11-21"`

  - `"platform-efs-attestation-2026-11-05"`

  - `"resumption-2026-10-08"`

  - `"thinking-display-titles-2026-12-01"`

  - `"user-profiles-billing-2026-10-01"`

- `"anthropic-workspace-id": optional string`

  Optional header to select the Workspace for this request. The value is a Workspace ID (for example, `wrkspc_011CZkZaBF1tNoB5wlCeusgy`).

  Only needed for credentials that can act on more than one Workspace. A credential that belongs to a specific Workspace may omit it; if sent, it must match that Workspace.

### Returns

- `BetaUserProfile object`

  A record of an entity that the platform serves through the API, such as an end-user of the platform's product or a company that the platform resells Claude access to.

  A Messages, Message Batches or token counting request can send a profile's `id` in the `anthropic-user-profile-id` header to attribute the request to that entity.

  - `type: "user_profile"`

    Object type. Always `user_profile`.

  - `id: string`

    Unique identifier for this user profile, prefixed `uprof_`.

  - `access_type: "application" or "passthrough"`

    How the platform uses the API for this entity: `application` (default) or `passthrough`. Absent under the legacy `user-profiles-2026-03-24` beta header.

    - `"application"`

      The user profile represents an individual end-user of a product that the platform builds on the API. New profiles get this value by default.

    - `"passthrough"`

      The user profile represents a company that the platform resells Claude access to.

  - `created_at: string`

    When this user profile was created, in RFC 3339 format.

    format: date-time

  - `enforcement_actions: array of BetaUserProfileEnforcementAction`

    The enforcement actions open on this profile; empty when none is open. Absent under the `user-profiles-2026-09-04` and earlier beta headers.

    - `BetaUserProfileEnforcementActionRestriction object`

      Anthropic has limited how it serves the end user until the action is resolved. The end user may still be served in part.

      - `type: "restriction"`

      - `id: string`

        The action's ID (`enac_...`), stable while the action is open.

      - `action: BetaUserProfileEnforcementActionNextStep or null`

        The next step on the action: `verify` or `null`. `verify`: the end user can clear it now by passing an identity check. `null`: there is nothing the end user can do now to clear it, including while Anthropic reviews an identity check the end user submitted.

      - `expires_at: string or null`

        When the action ends on its own, in RFC 3339 format; it stops showing once this time has passed. `null` when it has no end date, and always `null` when `reason` is `account_compromise`.

        format: date-time

      - `opened_at: string`

        When Anthropic opened the action, in RFC 3339 format.

        format: date-time

      - `reason: BetaUserProfileEnforcementActionReason`

        Why Anthropic placed the limit: `unsupported_region`, `fraud_or_abuse`, `high_harm`, `usage_policy_violation`, `account_compromise` or `unspecified`.

        - `"unsupported_region"`

        - `"fraud_or_abuse"`

        - `"high_harm"`

        - `"usage_policy_violation"`

        - `"account_compromise"`

        - `"unspecified"`

    - `BetaUserProfileEnforcementActionBan object`

      Anthropic has stopped serving the end user where the ban applies and does not plan to serve them there again.

      - `type: "ban"`

      - `id: string`

        The action's ID (`enac_...`), stable while the action is open.

      - `action: BetaUserProfileEnforcementActionNextStep or null`

        Always `null`: the end user cannot clear a ban.

      - `expires_at: string or null`

        Always `null`: a ban has no end date.

        format: date-time

      - `opened_at: string`

        When Anthropic opened the action, in RFC 3339 format.

        format: date-time

      - `reason: BetaUserProfileEnforcementActionReason`

        Why Anthropic placed the limit: `unsupported_region`, `fraud_or_abuse`, `high_harm`, `usage_policy_violation`, `account_compromise` or `unspecified`.

  - `enforcement_status: BetaUserProfileEnforcementStatus`

    Anthropic's enforcement status of this profile, from its open enforcement actions and any identity check under review, by the first rule that applies: `banned` while any open action is a `ban`; `pending` while a restriction that an identity check can clear is open, the end user has submitted that check, Anthropic's review of it has not ended, and no open action's `reason` is `account_compromise`; `restricted` while any action is open; `unrestricted` while none is. Absent under the `user-profiles-2026-09-04` and earlier beta headers.

    - `"unrestricted"`

    - `"pending"`

    - `"restricted"`

    - `"banned"`

  - `external_user_details: BetaUserProfileExternalUserDetails`

    Details about the entity this profile represents, as the platform states them; not verified by Anthropic. Every field is present, `null` until the platform supplies a value. Absent under the legacy `user-profiles-2026-03-24` and `user-profiles-2026-08-18` beta headers, which serve `reference_id` as the top-level `external_id` and, under `user-profiles-2026-08-18`, `onboarded_at` as `external_user_onboarded_at`.

    - `account_status: "active" or "suspended" or "blocked" or null`

      The status of the entity's account on the platform: `active`, `suspended` or `blocked`. `null` until the platform supplies one.

      - `"active"`

        The platform has neither restricted nor barred the account of the entity that the user profile represents.

      - `"suspended"`

        The platform has restricted the account of the entity that the user profile represents and may restore it.

      - `"blocked"`

        The platform has barred the account of the entity that the user profile represents.

    - `country: string or null`

      The country the platform associates with the entity, as an ISO 3166-1 alpha-2 code. `null` until the platform supplies one.

    - `email_hash: string or null`

      The platform-computed hash of the entity's email address. `null` until the platform supplies one.

    - `entity_type: "individual" or "business" or "non_profit" or "government" or null`

      What kind of entity the profile represents: `individual`, `business`, `non_profit` or `government`. `null` until the platform supplies one.

      - `"individual"`

      - `"business"`

      - `"non_profit"`

      - `"government"`

    - `name_hash: string or null`

      The platform-computed hash of the entity's name. `null` until the platform supplies one.

    - `onboarded_at: string or null`

      When the entity opened its account with the platform, as stated by the platform, in RFC 3339 format (UTC). `null` until the platform supplies one.

      format: date-time

    - `reference_id: string or null`

      The platform's own reference for the entity. `null` until the platform supplies one.

  - `metadata: map[string]`

    Arbitrary key-value metadata. Maximum 16 pairs, keys up to 64 chars, values up to 512 chars.

  - `name: string or null`

    Real-world name of the entity this profile represents (company or individual). For a company the platform resells Claude access to (`access_type` `passthrough`) this is that company's name. `null` until the platform supplies one.

  - `policy_attestations: map[BetaUserProfilePolicyAttestation]`

    Policy attestations recorded on this profile, keyed by attestation key (for example `efs_edc_20261119`). Each value says how the platform established the attestation. Send the `platform-efs-attestation-2026-11-05` beta header to read these; without that header this can be `{}` whatever the profile holds.

    - `BetaUserProfilePolicyAttestationListMatch object`

      The platform found the end customer in a version of the attestation key's eligibility list.

      - `type: "list"`

      - `eligibility_list_id: string`

        ID of the version of the attestation key's eligibility list in which the platform found the end customer, prefixed `elst_`.

    - `BetaUserProfilePolicyAttestationDefinition object`

      The platform itself applied the definition in the attestation key's policy. Only platforms that Anthropic has approved to apply the definition themselves may use this type. Others use `list`.

      - `type: "policy"`

    - `BetaUserProfilePolicyAttestationUnspecified object`

      The attestation was recorded without saying how it was established.

      - `type: "unspecified"`

  - `programs: BetaUserProfilePrograms`

    The profile's standing in each Anthropic program, such as the Cyber Verification Program. Present when the request sends no user-profiles beta header; absent under the `user-profiles-2026-09-04` and earlier beta headers, which serve `trust_grants` instead.

    - `cyber: BetaUserProfileCyberProgram or null`

      The profile's standing in the Cyber Verification Program. `null` when the profile has no status in it. Only retrieving the profile gives the full answer: a list or update response can show `null`, or a status other than `active`, for a profile that reads `active` when retrieved.

      - `requirements: BetaUserProfileCyberRequirements or null`

        What a request that names the profile must allow to get the relaxed safeguards of every `active` tier. `null` when no tier is `active`, and wherever `tiers` is `{}`.

        - `data_retention: boolean`

          Whether Anthropic must be able to retain the request's inference data.

        - `human_review: boolean`

          Whether Anthropic personnel must be allowed to review the data retained from the request.

      - `status: BetaUserProfileProgramStatus`

        `active` when at least one tier is `active`, or when the profile has the program's access to earlier models. That access is not a tier: a profile that has it alone reads `active` with every tier `inactive`, or with `tiers` `{}` on a response that does not report tiers. When nothing is `active`, `pending` means that an application or enrollment is under review, or that what Anthropic approved does not yet apply to this profile, and `rejected` means that the application or enrollment was declined.

        - `"active"`

          The profile is in the program.

        - `"pending"`

          The profile is not in the program yet, and something is still awaited.

        - `"rejected"`

          The profile is not in the program and nothing is awaited: Anthropic has declined, or has withdrawn an earlier approval.

      - `tiers: map[BetaUserProfileCyberTier]`

        The program's tiers, keyed by tier: `a` (Specialized Access), `b` (Red Team Access) and `c` (Defense Access). A response reports either every tier or none. When it reports them, as retrieving the profile normally does, every tier has a key, whether or not it applies to the profile. When it does not, as in the list of user profiles, `tiers` is `{}`, which does not mean that the tiers are inactive. No tier implies another, so read the tier you need. Anthropic may add tiers; ignore a key you do not recognize.

        - `status: "active" or "inactive"`

          `active` when the tier applies to the profile, otherwise `inactive`. The response does not say why a tier is `inactive`: it can be in review, declined, withdrawn, never applied for, or approved but not applied to this profile.

          - `"active"`

          - `"inactive"`

    - `efs: BetaUserProfileEfsProgram or null`

      The profile's standing in Enterprise Frontier Safeguards. `null` unless the platform's attestation for the program is in place on this profile, or the entity it represents has applied to the program. A list of user profiles does not report this program: there it reads `null` for every profile, so retrieve the profile to read it.

      - `features: map[BetaUserProfileEfsFeature]`

        The program's features, keyed by feature: `data_retention_exemption` (use of models that normally require data retention, without the data being retained), `cmek` (customer-managed encryption keys) and `storage` (customer-owned storage). Every feature that the caller's organization may read has a key, whether or not it is approved; a missing key does not mean that the feature is inactive. Anthropic may add features; ignore a key you do not recognize.

        - `status: "active" or "inactive"`

          `active` when Anthropic has approved the entity the profile represents to use the feature, otherwise `inactive`. `active` does not mean that the feature is set up or switched on, which is a separate step.

          - `"active"`

          - `"inactive"`

      - `status: BetaUserProfileProgramStatus`

        Anthropic's decision on the entity the profile represents: `pending` while it is awaited, `active` once Anthropic has approved the entity for the program, or `rejected` once Anthropic has declined or has removed the entity from the program. `active` does not mean that any one feature is approved: read the feature you need in `features`.

  - `updated_at: string`

    When this user profile was last modified, in RFC 3339 format. It normally also updates shortly after Anthropic gives the profile an approval or withdraws one. Other changes to the statuses that Anthropic reports do not always update it, so read the status itself rather than watching this timestamp.

    format: date-time

### Example

```bash
curl https://api.anthropic.com/v1/user_profiles/$USER_PROFILE_ID \
    -H 'anthropic-version: 2026-10-21' \
    -H "Authorization: Bearer $ANTHROPIC_API_KEY"
```

#### Response (200)

```json
{
  "id": "uprof_011CZkZCu8hGbp5mYRQgUmz9",
  "access_type": "application",
  "created_at": "2026-03-15T10:00:00Z",
  "enforcement_actions": [],
  "enforcement_status": "unrestricted",
  "external_user_details": {
    "account_status": "active",
    "country": "US",
    "email_hash": null,
    "entity_type": "business",
    "name_hash": null,
    "onboarded_at": "2024-11-02T08:15:00Z",
    "reference_id": "user_12345"
  },
  "metadata": {},
  "name": "Example User",
  "policy_attestations": {},
  "programs": {
    "cyber": {
      "requirements": null,
      "status": "active",
      "tiers": {
        "a": {
          "status": "inactive"
        },
        "b": {
          "status": "inactive"
        },
        "c": {
          "status": "inactive"
        }
      }
    },
    "efs": null
  },
  "type": "user_profile",
  "updated_at": "2026-03-15T10:00:00Z"
}
```

### Example (Claude Platform on AWS)

```bash
curl https://aws-external-anthropic.$AWS_REGION.api.aws/v1/user_profiles/$USER_PROFILE_ID \
    -H 'anthropic-version: 2026-10-21' \
    --aws-sigv4 "aws:amz:$AWS_REGION:aws-external-anthropic" \
    --user "$AWS_ACCESS_KEY_ID:$AWS_SECRET_ACCESS_KEY" \
    -H "x-amz-security-token: $AWS_SESSION_TOKEN" \
    -H "anthropic-workspace-id: $ANTHROPIC_AWS_WORKSPACE_ID"
```

### Example (Google Cloud, Anthropic managed)

```bash
curl https://claude.googleapis.com/v1/projects/$ANTHROPIC_GOOGLE_CLOUD_PROJECT/locations/global/claudeOrganization/invoke/v1/user_profiles/$USER_PROFILE_ID \
    -H 'anthropic-version: 2026-10-21' \
    -H "Authorization: Bearer $(gcloud auth application-default print-access-token)"
```

## Update User Profile

**POST** `/v1/user_profiles/{user_profile_id}`

Change the details of a user profile, leaving the fields that you don't send as they are.

See the [User profiles guide](https://platform.claude.com/docs/en/manage-claude/user-profiles?sdk=http#update-a-profile) for how each field is updated.

### Path parameters

- `user_profile_id: string`

  The ID of the user profile to update (`uprof_...`).

### Headers

- `"anthropic-version": optional string`

  The version of the Claude API you want to use.

  Read more about versioning and our version history [here](https://platform.claude.com/docs/en/api/versioning?sdk=http).

- `"anthropic-beta": optional array of AnthropicBeta`

  Optional header to specify the beta version(s) you want to use.

  - `string`

  - `"computer-use-2024-10-22"`

  - `"computer-use-2025-01-24"`

  - `"output-128k-2025-02-19"`

  - `"mcp-client-2025-04-04"`

  - `"mcp-client-2025-11-20"`

  - `"dev-full-thinking-2025-05-14"`

  - `"interleaved-thinking-2025-05-14"`

  - `"code-execution-2025-05-22"`

  - `"context-1m-2025-08-07"`

  - `"context-management-2025-06-27"`

  - `"model-context-window-exceeded-2025-08-26"`

  - `"fast-mode-2026-02-01"`

  - `"output-300k-2026-03-24"`

  - `"user-profiles-2026-03-24"`

  - `"user-profiles-2026-08-18"`

  - `"user-profiles-2026-09-04"`

  - `"advisor-tool-2026-03-01"`

  - `"managed-agents-2026-04-01"`

  - `"dreaming-2026-04-21"`

  - `"thinking-token-count-2026-05-13"`

  - `"server-side-fallback-2026-06-01"`

  - `"server-side-fallback-2026-07-01"`

  - `"fallback-credit-2026-06-01"`

  - `"fallback-credit-2026-07-01"`

  - `"agent-memory-2026-07-22"`

  - `"mid-conversation-tool-changes-2026-07-01"`

  - `"compact-2026-01-12"`

  - `"computer-use-2025-11-24"`

  - `"mcp-tunnels-2026-06-22"`

  - `"structured-outputs-2025-11-13"`

  - `"task-budgets-2026-03-13"`

  - `"thinking-display-updates-2026-08-18"`

  - `"mid-conversation-output-config-2026-07-01"`

  - `"thinking-binding-controls-2026-08-01"`

  - `"mid-conversation-system-clear-at-2026-08-21"`

  - `"compact-2026-09-04"`

  - `"inline-tools-2026-09-15"`

  - `"mcp-client-2026-09-15"`

  - `"ce-plugins-2026-09-01"`

  - `"spend-limit-reads-2026-09-26"`

  - `"telemetry-destinations-2026-08-11"`

  - `"webhooks-2026-10-07"`

  - `"admin-user-sign-out-2026-10-08"`

  - `"message-threads-2026-08-12"`

  - `"analytics-usage-cost-2026-08-24"`

  - `"experimental-claude-tag-2026-10-21"`

  - `"admin-ip-allowlist-2026-10-22"`

  - `"ce-claude-code-managed-settings-2026-10-06"`

  - `"ce-connectors-2026-09-16"`

  - `"ce-project-tags-2026-10-09"`

  - `"efs-2026-10-01"`

  - `"google-managed-data-controls-2026-09-01"`

  - `"mcp-client-2026-11-21"`

  - `"platform-efs-attestation-2026-11-05"`

  - `"resumption-2026-10-08"`

  - `"thinking-display-titles-2026-12-01"`

  - `"user-profiles-billing-2026-10-01"`

- `"anthropic-workspace-id": optional string`

  Optional header to select the Workspace for this request. The value is a Workspace ID (for example, `wrkspc_011CZkZaBF1tNoB5wlCeusgy`).

  Only needed for credentials that can act on more than one Workspace. A credential that belongs to a specific Workspace may omit it; if sent, it must match that Workspace.

### Body parameters

- `access_type: optional "application" or "passthrough" or null`

  If present, replaces the stored access type. Omit to leave unchanged.

  - `"application"`

    The user profile represents an individual end-user of a product that the platform builds on the API. New profiles get this value by default.

  - `"passthrough"`

    The user profile represents a company that the platform resells Claude access to.

- `external_user_details: optional BetaUserProfileExternalUserDetailsParams`

  Details about the entity this profile represents, as the platform states them. Each field sent replaces the stored value; omit a field to leave it unchanged. Once set, a value cannot be cleared and `null` is rejected. Not accepted under the legacy `user-profiles-2026-03-24` and `user-profiles-2026-08-18` beta headers.

  - `account_status: optional "active" or "suspended" or "blocked" or null`

    The status of the entity's account on the platform: `active`, `suspended` or `blocked`.

    - `"active"`

      The platform has neither restricted nor barred the account of the entity that the user profile represents.

    - `"suspended"`

      The platform has restricted the account of the entity that the user profile represents and may restore it.

    - `"blocked"`

      The platform has barred the account of the entity that the user profile represents.

  - `country: optional string or null`

    The country of the entity (not of the platform), as the platform determines it: an ISO 3166-1 alpha-2 code in upper case, for example `US`. Only the form, two uppercase ASCII letters, is checked.

    pattern: ^[A-Z]{2}$

  - `email_hash: optional string or null`

    A hash of the entity's email address, computed by the platform. Anthropic treats it as an opaque string and does not prescribe the hash function. 1 to 255 characters.

    minLength: 1, maxLength: 255

  - `entity_type: optional "individual" or "business" or "non_profit" or "government" or null`

    What kind of entity the profile represents: `individual`, `business`, `non_profit` or `government`.

    - `"individual"`

    - `"business"`

    - `"non_profit"`

    - `"government"`

  - `name_hash: optional string or null`

    A hash of the entity's name, computed by the platform. Anthropic treats it as an opaque string and does not prescribe the hash function. 1 to 255 characters.

    minLength: 1, maxLength: 255

  - `onboarded_at: optional string`

    When the entity opened its account with the platform, in RFC 3339 format: for an `application` profile, when the end-user signed up; for a `passthrough` profile, when the company became the platform's customer. Must be a complete timestamp no more than 1 minute in the future.

    format: date-time

  - `reference_id: optional string or null`

    The platform's own reference for the entity, for example the key of the end-user's row in the platform's database. Not interpreted by Anthropic and not enforced unique. 1 to 255 characters.

    minLength: 1, maxLength: 255

- `metadata: optional map[string]`

  Key-value pairs to merge into the stored metadata. Keys provided overwrite existing values. To remove a key, set its value to an empty string. Keys not provided are left unchanged. Maximum 16 keys, with keys up to 64 characters and values up to 512 characters.

- `name: optional string or null`

  If present, replaces the stored name. Omit to leave unchanged. Maximum 255 characters.

  minLength: 1, maxLength: 255

- `policy_attestations: optional map[BetaUserProfilePolicyAttestationParams]`

  Policy attestations to merge into the stored set, keyed by attestation key (for example `efs_edc_20261119`). Each value says how the platform established the attestation, and replaces the stored value whole. A key sent with `null` is withdrawn. Keys not provided are left unchanged. Keys must be attestation keys that Anthropic has published; any other key is rejected. Needs the `platform-efs-attestation-2026-11-05` beta header, and only platforms that Anthropic has approved for this can send it.

  - `BetaUserProfilePolicyAttestationListMatch object`

    The platform found the end customer in a version of the attestation key's eligibility list.

    - `type: "list"`

    - `eligibility_list_id: string`

      ID of the version of the attestation key's eligibility list in which the platform found the end customer, prefixed `elst_`.

  - `BetaUserProfilePolicyAttestationDefinition object`

    The platform itself applied the definition in the attestation key's policy. Only platforms that Anthropic has approved to apply the definition themselves may use this type. Others use `list`.

    - `type: "policy"`

### Returns

- `BetaUserProfile object`

  A record of an entity that the platform serves through the API, such as an end-user of the platform's product or a company that the platform resells Claude access to.

  A Messages, Message Batches or token counting request can send a profile's `id` in the `anthropic-user-profile-id` header to attribute the request to that entity.

  - `type: "user_profile"`

    Object type. Always `user_profile`.

  - `id: string`

    Unique identifier for this user profile, prefixed `uprof_`.

  - `access_type: "application" or "passthrough"`

    How the platform uses the API for this entity: `application` (default) or `passthrough`. Absent under the legacy `user-profiles-2026-03-24` beta header.

    - `"application"`

      The user profile represents an individual end-user of a product that the platform builds on the API. New profiles get this value by default.

    - `"passthrough"`

      The user profile represents a company that the platform resells Claude access to.

  - `created_at: string`

    When this user profile was created, in RFC 3339 format.

    format: date-time

  - `enforcement_actions: array of BetaUserProfileEnforcementAction`

    The enforcement actions open on this profile; empty when none is open. Absent under the `user-profiles-2026-09-04` and earlier beta headers.

    - `BetaUserProfileEnforcementActionRestriction object`

      Anthropic has limited how it serves the end user until the action is resolved. The end user may still be served in part.

      - `type: "restriction"`

      - `id: string`

        The action's ID (`enac_...`), stable while the action is open.

      - `action: BetaUserProfileEnforcementActionNextStep or null`

        The next step on the action: `verify` or `null`. `verify`: the end user can clear it now by passing an identity check. `null`: there is nothing the end user can do now to clear it, including while Anthropic reviews an identity check the end user submitted.

      - `expires_at: string or null`

        When the action ends on its own, in RFC 3339 format; it stops showing once this time has passed. `null` when it has no end date, and always `null` when `reason` is `account_compromise`.

        format: date-time

      - `opened_at: string`

        When Anthropic opened the action, in RFC 3339 format.

        format: date-time

      - `reason: BetaUserProfileEnforcementActionReason`

        Why Anthropic placed the limit: `unsupported_region`, `fraud_or_abuse`, `high_harm`, `usage_policy_violation`, `account_compromise` or `unspecified`.

        - `"unsupported_region"`

        - `"fraud_or_abuse"`

        - `"high_harm"`

        - `"usage_policy_violation"`

        - `"account_compromise"`

        - `"unspecified"`

    - `BetaUserProfileEnforcementActionBan object`

      Anthropic has stopped serving the end user where the ban applies and does not plan to serve them there again.

      - `type: "ban"`

      - `id: string`

        The action's ID (`enac_...`), stable while the action is open.

      - `action: BetaUserProfileEnforcementActionNextStep or null`

        Always `null`: the end user cannot clear a ban.

      - `expires_at: string or null`

        Always `null`: a ban has no end date.

        format: date-time

      - `opened_at: string`

        When Anthropic opened the action, in RFC 3339 format.

        format: date-time

      - `reason: BetaUserProfileEnforcementActionReason`

        Why Anthropic placed the limit: `unsupported_region`, `fraud_or_abuse`, `high_harm`, `usage_policy_violation`, `account_compromise` or `unspecified`.

  - `enforcement_status: BetaUserProfileEnforcementStatus`

    Anthropic's enforcement status of this profile, from its open enforcement actions and any identity check under review, by the first rule that applies: `banned` while any open action is a `ban`; `pending` while a restriction that an identity check can clear is open, the end user has submitted that check, Anthropic's review of it has not ended, and no open action's `reason` is `account_compromise`; `restricted` while any action is open; `unrestricted` while none is. Absent under the `user-profiles-2026-09-04` and earlier beta headers.

    - `"unrestricted"`

    - `"pending"`

    - `"restricted"`

    - `"banned"`

  - `external_user_details: BetaUserProfileExternalUserDetails`

    Details about the entity this profile represents, as the platform states them; not verified by Anthropic. Every field is present, `null` until the platform supplies a value. Absent under the legacy `user-profiles-2026-03-24` and `user-profiles-2026-08-18` beta headers, which serve `reference_id` as the top-level `external_id` and, under `user-profiles-2026-08-18`, `onboarded_at` as `external_user_onboarded_at`.

    - `account_status: "active" or "suspended" or "blocked" or null`

      The status of the entity's account on the platform: `active`, `suspended` or `blocked`. `null` until the platform supplies one.

      - `"active"`

        The platform has neither restricted nor barred the account of the entity that the user profile represents.

      - `"suspended"`

        The platform has restricted the account of the entity that the user profile represents and may restore it.

      - `"blocked"`

        The platform has barred the account of the entity that the user profile represents.

    - `country: string or null`

      The country the platform associates with the entity, as an ISO 3166-1 alpha-2 code. `null` until the platform supplies one.

    - `email_hash: string or null`

      The platform-computed hash of the entity's email address. `null` until the platform supplies one.

    - `entity_type: "individual" or "business" or "non_profit" or "government" or null`

      What kind of entity the profile represents: `individual`, `business`, `non_profit` or `government`. `null` until the platform supplies one.

      - `"individual"`

      - `"business"`

      - `"non_profit"`

      - `"government"`

    - `name_hash: string or null`

      The platform-computed hash of the entity's name. `null` until the platform supplies one.

    - `onboarded_at: string or null`

      When the entity opened its account with the platform, as stated by the platform, in RFC 3339 format (UTC). `null` until the platform supplies one.

      format: date-time

    - `reference_id: string or null`

      The platform's own reference for the entity. `null` until the platform supplies one.

  - `metadata: map[string]`

    Arbitrary key-value metadata. Maximum 16 pairs, keys up to 64 chars, values up to 512 chars.

  - `name: string or null`

    Real-world name of the entity this profile represents (company or individual). For a company the platform resells Claude access to (`access_type` `passthrough`) this is that company's name. `null` until the platform supplies one.

  - `policy_attestations: map[BetaUserProfilePolicyAttestation]`

    Policy attestations recorded on this profile, keyed by attestation key (for example `efs_edc_20261119`). Each value says how the platform established the attestation. Send the `platform-efs-attestation-2026-11-05` beta header to read these; without that header this can be `{}` whatever the profile holds.

    - `BetaUserProfilePolicyAttestationListMatch object`

      The platform found the end customer in a version of the attestation key's eligibility list.

      - `type: "list"`

      - `eligibility_list_id: string`

        ID of the version of the attestation key's eligibility list in which the platform found the end customer, prefixed `elst_`.

    - `BetaUserProfilePolicyAttestationDefinition object`

      The platform itself applied the definition in the attestation key's policy. Only platforms that Anthropic has approved to apply the definition themselves may use this type. Others use `list`.

      - `type: "policy"`

    - `BetaUserProfilePolicyAttestationUnspecified object`

      The attestation was recorded without saying how it was established.

      - `type: "unspecified"`

  - `programs: BetaUserProfilePrograms`

    The profile's standing in each Anthropic program, such as the Cyber Verification Program. Present when the request sends no user-profiles beta header; absent under the `user-profiles-2026-09-04` and earlier beta headers, which serve `trust_grants` instead.

    - `cyber: BetaUserProfileCyberProgram or null`

      The profile's standing in the Cyber Verification Program. `null` when the profile has no status in it. Only retrieving the profile gives the full answer: a list or update response can show `null`, or a status other than `active`, for a profile that reads `active` when retrieved.

      - `requirements: BetaUserProfileCyberRequirements or null`

        What a request that names the profile must allow to get the relaxed safeguards of every `active` tier. `null` when no tier is `active`, and wherever `tiers` is `{}`.

        - `data_retention: boolean`

          Whether Anthropic must be able to retain the request's inference data.

        - `human_review: boolean`

          Whether Anthropic personnel must be allowed to review the data retained from the request.

      - `status: BetaUserProfileProgramStatus`

        `active` when at least one tier is `active`, or when the profile has the program's access to earlier models. That access is not a tier: a profile that has it alone reads `active` with every tier `inactive`, or with `tiers` `{}` on a response that does not report tiers. When nothing is `active`, `pending` means that an application or enrollment is under review, or that what Anthropic approved does not yet apply to this profile, and `rejected` means that the application or enrollment was declined.

        - `"active"`

          The profile is in the program.

        - `"pending"`

          The profile is not in the program yet, and something is still awaited.

        - `"rejected"`

          The profile is not in the program and nothing is awaited: Anthropic has declined, or has withdrawn an earlier approval.

      - `tiers: map[BetaUserProfileCyberTier]`

        The program's tiers, keyed by tier: `a` (Specialized Access), `b` (Red Team Access) and `c` (Defense Access). A response reports either every tier or none. When it reports them, as retrieving the profile normally does, every tier has a key, whether or not it applies to the profile. When it does not, as in the list of user profiles, `tiers` is `{}`, which does not mean that the tiers are inactive. No tier implies another, so read the tier you need. Anthropic may add tiers; ignore a key you do not recognize.

        - `status: "active" or "inactive"`

          `active` when the tier applies to the profile, otherwise `inactive`. The response does not say why a tier is `inactive`: it can be in review, declined, withdrawn, never applied for, or approved but not applied to this profile.

          - `"active"`

          - `"inactive"`

    - `efs: BetaUserProfileEfsProgram or null`

      The profile's standing in Enterprise Frontier Safeguards. `null` unless the platform's attestation for the program is in place on this profile, or the entity it represents has applied to the program. A list of user profiles does not report this program: there it reads `null` for every profile, so retrieve the profile to read it.

      - `features: map[BetaUserProfileEfsFeature]`

        The program's features, keyed by feature: `data_retention_exemption` (use of models that normally require data retention, without the data being retained), `cmek` (customer-managed encryption keys) and `storage` (customer-owned storage). Every feature that the caller's organization may read has a key, whether or not it is approved; a missing key does not mean that the feature is inactive. Anthropic may add features; ignore a key you do not recognize.

        - `status: "active" or "inactive"`

          `active` when Anthropic has approved the entity the profile represents to use the feature, otherwise `inactive`. `active` does not mean that the feature is set up or switched on, which is a separate step.

          - `"active"`

          - `"inactive"`

      - `status: BetaUserProfileProgramStatus`

        Anthropic's decision on the entity the profile represents: `pending` while it is awaited, `active` once Anthropic has approved the entity for the program, or `rejected` once Anthropic has declined or has removed the entity from the program. `active` does not mean that any one feature is approved: read the feature you need in `features`.

  - `updated_at: string`

    When this user profile was last modified, in RFC 3339 format. It normally also updates shortly after Anthropic gives the profile an approval or withdraws one. Other changes to the statuses that Anthropic reports do not always update it, so read the status itself rather than watching this timestamp.

    format: date-time

### Example

```bash
curl https://api.anthropic.com/v1/user_profiles/$USER_PROFILE_ID \
    -H 'Content-Type: application/json' \
    -H 'anthropic-version: 2026-10-21' \
    -H "Authorization: Bearer $ANTHROPIC_API_KEY" \
    -d '{
          "external_user_details": {
            "account_status": "suspended"
          }
        }'
```

#### Response (200)

```json
{
  "id": "uprof_011CZkZCu8hGbp5mYRQgUmz9",
  "access_type": "application",
  "created_at": "2026-03-15T10:00:00Z",
  "enforcement_actions": [],
  "enforcement_status": "unrestricted",
  "external_user_details": {
    "account_status": "active",
    "country": "US",
    "email_hash": null,
    "entity_type": "business",
    "name_hash": null,
    "onboarded_at": "2024-11-02T08:15:00Z",
    "reference_id": "user_12345"
  },
  "metadata": {},
  "name": "Example User",
  "policy_attestations": {},
  "programs": {
    "cyber": {
      "requirements": null,
      "status": "active",
      "tiers": {
        "a": {
          "status": "inactive"
        },
        "b": {
          "status": "inactive"
        },
        "c": {
          "status": "inactive"
        }
      }
    },
    "efs": null
  },
  "type": "user_profile",
  "updated_at": "2026-03-15T10:00:00Z"
}
```

### Example (Claude Platform on AWS)

```bash
curl https://aws-external-anthropic.$AWS_REGION.api.aws/v1/user_profiles/$USER_PROFILE_ID \
    -H 'Content-Type: application/json' \
    -H 'anthropic-version: 2026-10-21' \
    --aws-sigv4 "aws:amz:$AWS_REGION:aws-external-anthropic" \
    --user "$AWS_ACCESS_KEY_ID:$AWS_SECRET_ACCESS_KEY" \
    -H "x-amz-security-token: $AWS_SESSION_TOKEN" \
    -H "anthropic-workspace-id: $ANTHROPIC_AWS_WORKSPACE_ID" \
    -d '{
          "external_user_details": {
            "account_status": "suspended"
          }
        }'
```

### Example (Google Cloud, Anthropic managed)

```bash
curl https://claude.googleapis.com/v1/projects/$ANTHROPIC_GOOGLE_CLOUD_PROJECT/locations/global/claudeOrganization/invoke/v1/user_profiles/$USER_PROFILE_ID \
    -H 'Content-Type: application/json' \
    -H 'anthropic-version: 2026-10-21' \
    -H "Authorization: Bearer $(gcloud auth application-default print-access-token)" \
    -d '{
          "external_user_details": {
            "account_status": "suspended"
          }
        }'
```

## Delete User Profile

**DELETE** `/v1/user_profiles/{user_profile_id}`

Delete a user profile, for example when the end customer closes their account.

Stop sending the profile's ID first. See the [User profiles guide](https://platform.claude.com/docs/en/manage-claude/user-profiles?sdk=http#delete-a-profile) for what happens after a delete.

### Path parameters

- `user_profile_id: string`

  The ID of the user profile to delete (`uprof_...`).

### Headers

- `"anthropic-version": optional string`

  The version of the Claude API you want to use.

  Read more about versioning and our version history [here](https://platform.claude.com/docs/en/api/versioning?sdk=http).

- `"anthropic-beta": optional array of AnthropicBeta`

  Optional header to specify the beta version(s) you want to use.

  - `string`

  - `"computer-use-2024-10-22"`

  - `"computer-use-2025-01-24"`

  - `"output-128k-2025-02-19"`

  - `"mcp-client-2025-04-04"`

  - `"mcp-client-2025-11-20"`

  - `"dev-full-thinking-2025-05-14"`

  - `"interleaved-thinking-2025-05-14"`

  - `"code-execution-2025-05-22"`

  - `"context-1m-2025-08-07"`

  - `"context-management-2025-06-27"`

  - `"model-context-window-exceeded-2025-08-26"`

  - `"fast-mode-2026-02-01"`

  - `"output-300k-2026-03-24"`

  - `"user-profiles-2026-03-24"`

  - `"user-profiles-2026-08-18"`

  - `"user-profiles-2026-09-04"`

  - `"advisor-tool-2026-03-01"`

  - `"managed-agents-2026-04-01"`

  - `"dreaming-2026-04-21"`

  - `"thinking-token-count-2026-05-13"`

  - `"server-side-fallback-2026-06-01"`

  - `"server-side-fallback-2026-07-01"`

  - `"fallback-credit-2026-06-01"`

  - `"fallback-credit-2026-07-01"`

  - `"agent-memory-2026-07-22"`

  - `"mid-conversation-tool-changes-2026-07-01"`

  - `"compact-2026-01-12"`

  - `"computer-use-2025-11-24"`

  - `"mcp-tunnels-2026-06-22"`

  - `"structured-outputs-2025-11-13"`

  - `"task-budgets-2026-03-13"`

  - `"thinking-display-updates-2026-08-18"`

  - `"mid-conversation-output-config-2026-07-01"`

  - `"thinking-binding-controls-2026-08-01"`

  - `"mid-conversation-system-clear-at-2026-08-21"`

  - `"compact-2026-09-04"`

  - `"inline-tools-2026-09-15"`

  - `"mcp-client-2026-09-15"`

  - `"ce-plugins-2026-09-01"`

  - `"spend-limit-reads-2026-09-26"`

  - `"telemetry-destinations-2026-08-11"`

  - `"webhooks-2026-10-07"`

  - `"admin-user-sign-out-2026-10-08"`

  - `"message-threads-2026-08-12"`

  - `"analytics-usage-cost-2026-08-24"`

  - `"experimental-claude-tag-2026-10-21"`

  - `"admin-ip-allowlist-2026-10-22"`

  - `"ce-claude-code-managed-settings-2026-10-06"`

  - `"ce-connectors-2026-09-16"`

  - `"ce-project-tags-2026-10-09"`

  - `"efs-2026-10-01"`

  - `"google-managed-data-controls-2026-09-01"`

  - `"mcp-client-2026-11-21"`

  - `"platform-efs-attestation-2026-11-05"`

  - `"resumption-2026-10-08"`

  - `"thinking-display-titles-2026-12-01"`

  - `"user-profiles-billing-2026-10-01"`

- `"anthropic-workspace-id": optional string`

  Optional header to select the Workspace for this request. The value is a Workspace ID (for example, `wrkspc_011CZkZaBF1tNoB5wlCeusgy`).

  Only needed for credentials that can act on more than one Workspace. A credential that belongs to a specific Workspace may omit it; if sent, it must match that Workspace.

### Returns

- `BetaDeletedUserProfile object`

  - `type: "user_profile_deleted"`

    Object type. Always `user_profile_deleted`.

  - `user_profile_id: string`

    Identifier of the deleted user profile, prefixed `uprof_`.

  - `id: string`

    **Deprecated**: Use `user_profile_id` instead; `id` always has the same value.

    Identifier of the deleted user profile, prefixed `uprof_`.

### Example

```bash
curl https://api.anthropic.com/v1/user_profiles/$USER_PROFILE_ID \
    -X DELETE \
    -H 'anthropic-version: 2026-10-21' \
    -H "Authorization: Bearer $ANTHROPIC_API_KEY"
```

#### Response (200)

```json
{
  "id": "uprof_011CZkZCu8hGbp5mYRQgUmz9",
  "type": "user_profile_deleted",
  "user_profile_id": "uprof_011CZkZCu8hGbp5mYRQgUmz9"
}
```

### Example (Claude Platform on AWS)

```bash
curl https://aws-external-anthropic.$AWS_REGION.api.aws/v1/user_profiles/$USER_PROFILE_ID \
    -X DELETE \
    -H 'anthropic-version: 2026-10-21' \
    --aws-sigv4 "aws:amz:$AWS_REGION:aws-external-anthropic" \
    --user "$AWS_ACCESS_KEY_ID:$AWS_SECRET_ACCESS_KEY" \
    -H "x-amz-security-token: $AWS_SESSION_TOKEN" \
    -H "anthropic-workspace-id: $ANTHROPIC_AWS_WORKSPACE_ID"
```

### Example (Google Cloud, Anthropic managed)

```bash
curl https://claude.googleapis.com/v1/projects/$ANTHROPIC_GOOGLE_CLOUD_PROJECT/locations/global/claudeOrganization/invoke/v1/user_profiles/$USER_PROFILE_ID \
    -X DELETE \
    -H 'anthropic-version: 2026-10-21' \
    -H "Authorization: Bearer $(gcloud auth application-default print-access-token)"
```

## Create Enrollment URL

**POST** `/v1/user_profiles/{user_profile_id}/enrollment_url`

Create a link that sends the profile's end customer to the Verification Portal from Claude Platform on AWS.

On the Claude API, create an action URL instead. See [Send an end customer a link to the Verification Portal](https://platform.claude.com/docs/en/manage-claude/user-profiles-verification-portal?sdk=http) for when to create the link and what the end customer sees.

### Path parameters

- `user_profile_id: string`

  The ID of the user profile to create an enrollment URL for (`uprof_...`).

### Headers

- `"anthropic-version": optional string`

  The version of the Claude API you want to use.

  Read more about versioning and our version history [here](https://platform.claude.com/docs/en/api/versioning?sdk=http).

- `"anthropic-beta": optional array of AnthropicBeta`

  Optional header to specify the beta version(s) you want to use.

  - `string`

  - `"computer-use-2024-10-22"`

  - `"computer-use-2025-01-24"`

  - `"output-128k-2025-02-19"`

  - `"mcp-client-2025-04-04"`

  - `"mcp-client-2025-11-20"`

  - `"dev-full-thinking-2025-05-14"`

  - `"interleaved-thinking-2025-05-14"`

  - `"code-execution-2025-05-22"`

  - `"context-1m-2025-08-07"`

  - `"context-management-2025-06-27"`

  - `"model-context-window-exceeded-2025-08-26"`

  - `"fast-mode-2026-02-01"`

  - `"output-300k-2026-03-24"`

  - `"user-profiles-2026-03-24"`

  - `"user-profiles-2026-08-18"`

  - `"user-profiles-2026-09-04"`

  - `"advisor-tool-2026-03-01"`

  - `"managed-agents-2026-04-01"`

  - `"dreaming-2026-04-21"`

  - `"thinking-token-count-2026-05-13"`

  - `"server-side-fallback-2026-06-01"`

  - `"server-side-fallback-2026-07-01"`

  - `"fallback-credit-2026-06-01"`

  - `"fallback-credit-2026-07-01"`

  - `"agent-memory-2026-07-22"`

  - `"mid-conversation-tool-changes-2026-07-01"`

  - `"compact-2026-01-12"`

  - `"computer-use-2025-11-24"`

  - `"mcp-tunnels-2026-06-22"`

  - `"structured-outputs-2025-11-13"`

  - `"task-budgets-2026-03-13"`

  - `"thinking-display-updates-2026-08-18"`

  - `"mid-conversation-output-config-2026-07-01"`

  - `"thinking-binding-controls-2026-08-01"`

  - `"mid-conversation-system-clear-at-2026-08-21"`

  - `"compact-2026-09-04"`

  - `"inline-tools-2026-09-15"`

  - `"mcp-client-2026-09-15"`

  - `"ce-plugins-2026-09-01"`

  - `"spend-limit-reads-2026-09-26"`

  - `"telemetry-destinations-2026-08-11"`

  - `"webhooks-2026-10-07"`

  - `"admin-user-sign-out-2026-10-08"`

  - `"message-threads-2026-08-12"`

  - `"analytics-usage-cost-2026-08-24"`

  - `"experimental-claude-tag-2026-10-21"`

  - `"admin-ip-allowlist-2026-10-22"`

  - `"ce-claude-code-managed-settings-2026-10-06"`

  - `"ce-connectors-2026-09-16"`

  - `"ce-project-tags-2026-10-09"`

  - `"efs-2026-10-01"`

  - `"google-managed-data-controls-2026-09-01"`

  - `"mcp-client-2026-11-21"`

  - `"platform-efs-attestation-2026-11-05"`

  - `"resumption-2026-10-08"`

  - `"thinking-display-titles-2026-12-01"`

  - `"user-profiles-billing-2026-10-01"`

- `"anthropic-workspace-id": optional string`

  Optional header to select the Workspace for this request. The value is a Workspace ID (for example, `wrkspc_011CZkZaBF1tNoB5wlCeusgy`).

  Only needed for credentials that can act on more than one Workspace. A credential that belongs to a specific Workspace may omit it; if sent, it must match that Workspace.

### Returns

- `BetaUserProfileEnrollmentURL object`

  A URL to give to the entity that a user profile represents, so that the entity can enroll in a program.

  - `type: "enrollment_url"`

    Object type. Always `enrollment_url`.

  - `expires_at: string`

    When this enrollment URL expires, in RFC 3339 format.

    format: date-time

  - `url: string`

    Enrollment URL to send to the end user. Valid until `expires_at`.

### Example

```bash
curl https://api.anthropic.com/v1/user_profiles/$USER_PROFILE_ID/enrollment_url \
    -X POST \
    -H 'Content-Length: 0' \
    -H 'anthropic-version: 2026-10-21' \
    -H "Authorization: Bearer $ANTHROPIC_API_KEY"
```

#### Response (200)

```json
{
  "expires_at": "2026-03-15T10:15:00Z",
  "type": "enrollment_url",
  "url": "https://platform.claude.com/user-profiles/enrollment/M3J0bGJxZ2ppMnptbnB1"
}
```

### Example (Claude Platform on AWS)

```bash
curl https://aws-external-anthropic.$AWS_REGION.api.aws/v1/user_profiles/$USER_PROFILE_ID/enrollment_url \
    -X POST \
    -H 'anthropic-version: 2026-10-21' \
    --aws-sigv4 "aws:amz:$AWS_REGION:aws-external-anthropic" \
    --user "$AWS_ACCESS_KEY_ID:$AWS_SECRET_ACCESS_KEY" \
    -H "x-amz-security-token: $AWS_SESSION_TOKEN" \
    -H "anthropic-workspace-id: $ANTHROPIC_AWS_WORKSPACE_ID"
```

### Example (Google Cloud, Anthropic managed)

```bash
curl https://claude.googleapis.com/v1/projects/$ANTHROPIC_GOOGLE_CLOUD_PROJECT/locations/global/claudeOrganization/invoke/v1/user_profiles/$USER_PROFILE_ID/enrollment_url \
    -X POST \
    -H 'Content-Length: 0' \
    -H 'anthropic-version: 2026-10-21' \
    -H "Authorization: Bearer $(gcloud auth application-default print-access-token)"
```

## Domain types

### Beta Deleted User Profile

- `BetaDeletedUserProfile object`

  - `type: "user_profile_deleted"`

    Object type. Always `user_profile_deleted`.

  - `user_profile_id: string`

    Identifier of the deleted user profile, prefixed `uprof_`.

  - `id: string`

    **Deprecated**: Use `user_profile_id` instead; `id` always has the same value.

    Identifier of the deleted user profile, prefixed `uprof_`.

### Beta User Profile

- `BetaUserProfile object`

  A record of an entity that the platform serves through the API, such as an end-user of the platform's product or a company that the platform resells Claude access to.

  A Messages, Message Batches or token counting request can send a profile's `id` in the `anthropic-user-profile-id` header to attribute the request to that entity.

  - `type: "user_profile"`

    Object type. Always `user_profile`.

  - `id: string`

    Unique identifier for this user profile, prefixed `uprof_`.

  - `access_type: "application" or "passthrough"`

    How the platform uses the API for this entity: `application` (default) or `passthrough`. Absent under the legacy `user-profiles-2026-03-24` beta header.

    - `"application"`

      The user profile represents an individual end-user of a product that the platform builds on the API. New profiles get this value by default.

    - `"passthrough"`

      The user profile represents a company that the platform resells Claude access to.

  - `created_at: string`

    When this user profile was created, in RFC 3339 format.

    format: date-time

  - `enforcement_actions: array of BetaUserProfileEnforcementAction`

    The enforcement actions open on this profile; empty when none is open. Absent under the `user-profiles-2026-09-04` and earlier beta headers.

    - `BetaUserProfileEnforcementActionRestriction object`

      Anthropic has limited how it serves the end user until the action is resolved. The end user may still be served in part.

      - `type: "restriction"`

      - `id: string`

        The action's ID (`enac_...`), stable while the action is open.

      - `action: BetaUserProfileEnforcementActionNextStep or null`

        The next step on the action: `verify` or `null`. `verify`: the end user can clear it now by passing an identity check. `null`: there is nothing the end user can do now to clear it, including while Anthropic reviews an identity check the end user submitted.

      - `expires_at: string or null`

        When the action ends on its own, in RFC 3339 format; it stops showing once this time has passed. `null` when it has no end date, and always `null` when `reason` is `account_compromise`.

        format: date-time

      - `opened_at: string`

        When Anthropic opened the action, in RFC 3339 format.

        format: date-time

      - `reason: BetaUserProfileEnforcementActionReason`

        Why Anthropic placed the limit: `unsupported_region`, `fraud_or_abuse`, `high_harm`, `usage_policy_violation`, `account_compromise` or `unspecified`.

        - `"unsupported_region"`

        - `"fraud_or_abuse"`

        - `"high_harm"`

        - `"usage_policy_violation"`

        - `"account_compromise"`

        - `"unspecified"`

    - `BetaUserProfileEnforcementActionBan object`

      Anthropic has stopped serving the end user where the ban applies and does not plan to serve them there again.

      - `type: "ban"`

      - `id: string`

        The action's ID (`enac_...`), stable while the action is open.

      - `action: BetaUserProfileEnforcementActionNextStep or null`

        Always `null`: the end user cannot clear a ban.

      - `expires_at: string or null`

        Always `null`: a ban has no end date.

        format: date-time

      - `opened_at: string`

        When Anthropic opened the action, in RFC 3339 format.

        format: date-time

      - `reason: BetaUserProfileEnforcementActionReason`

        Why Anthropic placed the limit: `unsupported_region`, `fraud_or_abuse`, `high_harm`, `usage_policy_violation`, `account_compromise` or `unspecified`.

  - `enforcement_status: BetaUserProfileEnforcementStatus`

    Anthropic's enforcement status of this profile, from its open enforcement actions and any identity check under review, by the first rule that applies: `banned` while any open action is a `ban`; `pending` while a restriction that an identity check can clear is open, the end user has submitted that check, Anthropic's review of it has not ended, and no open action's `reason` is `account_compromise`; `restricted` while any action is open; `unrestricted` while none is. Absent under the `user-profiles-2026-09-04` and earlier beta headers.

    - `"unrestricted"`

    - `"pending"`

    - `"restricted"`

    - `"banned"`

  - `external_user_details: BetaUserProfileExternalUserDetails`

    Details about the entity this profile represents, as the platform states them; not verified by Anthropic. Every field is present, `null` until the platform supplies a value. Absent under the legacy `user-profiles-2026-03-24` and `user-profiles-2026-08-18` beta headers, which serve `reference_id` as the top-level `external_id` and, under `user-profiles-2026-08-18`, `onboarded_at` as `external_user_onboarded_at`.

    - `account_status: "active" or "suspended" or "blocked" or null`

      The status of the entity's account on the platform: `active`, `suspended` or `blocked`. `null` until the platform supplies one.

      - `"active"`

        The platform has neither restricted nor barred the account of the entity that the user profile represents.

      - `"suspended"`

        The platform has restricted the account of the entity that the user profile represents and may restore it.

      - `"blocked"`

        The platform has barred the account of the entity that the user profile represents.

    - `country: string or null`

      The country the platform associates with the entity, as an ISO 3166-1 alpha-2 code. `null` until the platform supplies one.

    - `email_hash: string or null`

      The platform-computed hash of the entity's email address. `null` until the platform supplies one.

    - `entity_type: "individual" or "business" or "non_profit" or "government" or null`

      What kind of entity the profile represents: `individual`, `business`, `non_profit` or `government`. `null` until the platform supplies one.

      - `"individual"`

      - `"business"`

      - `"non_profit"`

      - `"government"`

    - `name_hash: string or null`

      The platform-computed hash of the entity's name. `null` until the platform supplies one.

    - `onboarded_at: string or null`

      When the entity opened its account with the platform, as stated by the platform, in RFC 3339 format (UTC). `null` until the platform supplies one.

      format: date-time

    - `reference_id: string or null`

      The platform's own reference for the entity. `null` until the platform supplies one.

  - `metadata: map[string]`

    Arbitrary key-value metadata. Maximum 16 pairs, keys up to 64 chars, values up to 512 chars.

  - `name: string or null`

    Real-world name of the entity this profile represents (company or individual). For a company the platform resells Claude access to (`access_type` `passthrough`) this is that company's name. `null` until the platform supplies one.

  - `policy_attestations: map[BetaUserProfilePolicyAttestation]`

    Policy attestations recorded on this profile, keyed by attestation key (for example `efs_edc_20261119`). Each value says how the platform established the attestation. Send the `platform-efs-attestation-2026-11-05` beta header to read these; without that header this can be `{}` whatever the profile holds.

    - `BetaUserProfilePolicyAttestationListMatch object`

      The platform found the end customer in a version of the attestation key's eligibility list.

      - `type: "list"`

      - `eligibility_list_id: string`

        ID of the version of the attestation key's eligibility list in which the platform found the end customer, prefixed `elst_`.

    - `BetaUserProfilePolicyAttestationDefinition object`

      The platform itself applied the definition in the attestation key's policy. Only platforms that Anthropic has approved to apply the definition themselves may use this type. Others use `list`.

      - `type: "policy"`

    - `BetaUserProfilePolicyAttestationUnspecified object`

      The attestation was recorded without saying how it was established.

      - `type: "unspecified"`

  - `programs: BetaUserProfilePrograms`

    The profile's standing in each Anthropic program, such as the Cyber Verification Program. Present when the request sends no user-profiles beta header; absent under the `user-profiles-2026-09-04` and earlier beta headers, which serve `trust_grants` instead.

    - `cyber: BetaUserProfileCyberProgram or null`

      The profile's standing in the Cyber Verification Program. `null` when the profile has no status in it. Only retrieving the profile gives the full answer: a list or update response can show `null`, or a status other than `active`, for a profile that reads `active` when retrieved.

      - `requirements: BetaUserProfileCyberRequirements or null`

        What a request that names the profile must allow to get the relaxed safeguards of every `active` tier. `null` when no tier is `active`, and wherever `tiers` is `{}`.

        - `data_retention: boolean`

          Whether Anthropic must be able to retain the request's inference data.

        - `human_review: boolean`

          Whether Anthropic personnel must be allowed to review the data retained from the request.

      - `status: BetaUserProfileProgramStatus`

        `active` when at least one tier is `active`, or when the profile has the program's access to earlier models. That access is not a tier: a profile that has it alone reads `active` with every tier `inactive`, or with `tiers` `{}` on a response that does not report tiers. When nothing is `active`, `pending` means that an application or enrollment is under review, or that what Anthropic approved does not yet apply to this profile, and `rejected` means that the application or enrollment was declined.

        - `"active"`

          The profile is in the program.

        - `"pending"`

          The profile is not in the program yet, and something is still awaited.

        - `"rejected"`

          The profile is not in the program and nothing is awaited: Anthropic has declined, or has withdrawn an earlier approval.

      - `tiers: map[BetaUserProfileCyberTier]`

        The program's tiers, keyed by tier: `a` (Specialized Access), `b` (Red Team Access) and `c` (Defense Access). A response reports either every tier or none. When it reports them, as retrieving the profile normally does, every tier has a key, whether or not it applies to the profile. When it does not, as in the list of user profiles, `tiers` is `{}`, which does not mean that the tiers are inactive. No tier implies another, so read the tier you need. Anthropic may add tiers; ignore a key you do not recognize.

        - `status: "active" or "inactive"`

          `active` when the tier applies to the profile, otherwise `inactive`. The response does not say why a tier is `inactive`: it can be in review, declined, withdrawn, never applied for, or approved but not applied to this profile.

          - `"active"`

          - `"inactive"`

    - `efs: BetaUserProfileEfsProgram or null`

      The profile's standing in Enterprise Frontier Safeguards. `null` unless the platform's attestation for the program is in place on this profile, or the entity it represents has applied to the program. A list of user profiles does not report this program: there it reads `null` for every profile, so retrieve the profile to read it.

      - `features: map[BetaUserProfileEfsFeature]`

        The program's features, keyed by feature: `data_retention_exemption` (use of models that normally require data retention, without the data being retained), `cmek` (customer-managed encryption keys) and `storage` (customer-owned storage). Every feature that the caller's organization may read has a key, whether or not it is approved; a missing key does not mean that the feature is inactive. Anthropic may add features; ignore a key you do not recognize.

        - `status: "active" or "inactive"`

          `active` when Anthropic has approved the entity the profile represents to use the feature, otherwise `inactive`. `active` does not mean that the feature is set up or switched on, which is a separate step.

          - `"active"`

          - `"inactive"`

      - `status: BetaUserProfileProgramStatus`

        Anthropic's decision on the entity the profile represents: `pending` while it is awaited, `active` once Anthropic has approved the entity for the program, or `rejected` once Anthropic has declined or has removed the entity from the program. `active` does not mean that any one feature is approved: read the feature you need in `features`.

  - `updated_at: string`

    When this user profile was last modified, in RFC 3339 format. It normally also updates shortly after Anthropic gives the profile an approval or withdraws one. Other changes to the statuses that Anthropic reports do not always update it, so read the status itself rather than watching this timestamp.

    format: date-time

### Beta User Profile Cyber Program

- `BetaUserProfileCyberProgram object`

  A user profile's standing in the Cyber Verification Program, which relaxes cyber safeguards for requests that name the profile.

  - `requirements: BetaUserProfileCyberRequirements or null`

    What a request that names the profile must allow to get the relaxed safeguards of every `active` tier. `null` when no tier is `active`, and wherever `tiers` is `{}`.

    - `data_retention: boolean`

      Whether Anthropic must be able to retain the request's inference data.

    - `human_review: boolean`

      Whether Anthropic personnel must be allowed to review the data retained from the request.

  - `status: BetaUserProfileProgramStatus`

    `active` when at least one tier is `active`, or when the profile has the program's access to earlier models. That access is not a tier: a profile that has it alone reads `active` with every tier `inactive`, or with `tiers` `{}` on a response that does not report tiers. When nothing is `active`, `pending` means that an application or enrollment is under review, or that what Anthropic approved does not yet apply to this profile, and `rejected` means that the application or enrollment was declined.

    - `"active"`

      The profile is in the program.

    - `"pending"`

      The profile is not in the program yet, and something is still awaited.

    - `"rejected"`

      The profile is not in the program and nothing is awaited: Anthropic has declined, or has withdrawn an earlier approval.

  - `tiers: map[BetaUserProfileCyberTier]`

    The program's tiers, keyed by tier: `a` (Specialized Access), `b` (Red Team Access) and `c` (Defense Access). A response reports either every tier or none. When it reports them, as retrieving the profile normally does, every tier has a key, whether or not it applies to the profile. When it does not, as in the list of user profiles, `tiers` is `{}`, which does not mean that the tiers are inactive. No tier implies another, so read the tier you need. Anthropic may add tiers; ignore a key you do not recognize.

    - `status: "active" or "inactive"`

      `active` when the tier applies to the profile, otherwise `inactive`. The response does not say why a tier is `inactive`: it can be in review, declined, withdrawn, never applied for, or approved but not applied to this profile.

      - `"active"`

      - `"inactive"`

### Beta User Profile Cyber Requirements

- `BetaUserProfileCyberRequirements object`

  What a request that names the profile must allow to get the relaxed safeguards of the profile's `active` tiers. A field reads `true` when at least one of those tiers has the requirement and Anthropic has not waived it on that tier for the profile. A request that does not meet a requirement is still served, without the relaxed safeguards of the tiers that have it. The values differ between profiles and can change, so read them rather than assuming them.

  - `data_retention: boolean`

    Whether Anthropic must be able to retain the request's inference data.

  - `human_review: boolean`

    Whether Anthropic personnel must be allowed to review the data retained from the request.

### Beta User Profile Cyber Tier

- `BetaUserProfileCyberTier object`

  One tier of the Cyber Verification Program.

  - `status: "active" or "inactive"`

    `active` when the tier applies to the profile, otherwise `inactive`. The response does not say why a tier is `inactive`: it can be in review, declined, withdrawn, never applied for, or approved but not applied to this profile.

    - `"active"`

    - `"inactive"`

### Beta User Profile Efs Feature

- `BetaUserProfileEfsFeature object`

  One feature of Enterprise Frontier Safeguards.

  - `status: "active" or "inactive"`

    `active` when Anthropic has approved the entity the profile represents to use the feature, otherwise `inactive`. `active` does not mean that the feature is set up or switched on, which is a separate step.

    - `"active"`

    - `"inactive"`

### Beta User Profile Efs Program

- `BetaUserProfileEfsProgram object`

  A user profile's standing in Enterprise Frontier Safeguards, a program under which Anthropic approves the entity the profile represents and may approve any of the program's features.

  - `features: map[BetaUserProfileEfsFeature]`

    The program's features, keyed by feature: `data_retention_exemption` (use of models that normally require data retention, without the data being retained), `cmek` (customer-managed encryption keys) and `storage` (customer-owned storage). Every feature that the caller's organization may read has a key, whether or not it is approved; a missing key does not mean that the feature is inactive. Anthropic may add features; ignore a key you do not recognize.

    - `status: "active" or "inactive"`

      `active` when Anthropic has approved the entity the profile represents to use the feature, otherwise `inactive`. `active` does not mean that the feature is set up or switched on, which is a separate step.

      - `"active"`

      - `"inactive"`

  - `status: BetaUserProfileProgramStatus`

    Anthropic's decision on the entity the profile represents: `pending` while it is awaited, `active` once Anthropic has approved the entity for the program, or `rejected` once Anthropic has declined or has removed the entity from the program. `active` does not mean that any one feature is approved: read the feature you need in `features`.

    - `"active"`

      The profile is in the program.

    - `"pending"`

      The profile is not in the program yet, and something is still awaited.

    - `"rejected"`

      The profile is not in the program and nothing is awaited: Anthropic has declined, or has withdrawn an earlier approval.

### Beta User Profile Enforcement Action

- `BetaUserProfileEnforcementAction = BetaUserProfileEnforcementActionRestriction or BetaUserProfileEnforcementActionBan`

  A limit Anthropic has placed on the entity this profile represents and not yet resolved, discriminated by `type`: `restriction` or `ban`. More types may be added; read a `type` you do not recognize as `restriction`.

  - `BetaUserProfileEnforcementActionRestriction object`

    Anthropic has limited how it serves the end user until the action is resolved. The end user may still be served in part.

    - `type: "restriction"`

    - `id: string`

      The action's ID (`enac_...`), stable while the action is open.

    - `action: BetaUserProfileEnforcementActionNextStep or null`

      The next step on the action: `verify` or `null`. `verify`: the end user can clear it now by passing an identity check. `null`: there is nothing the end user can do now to clear it, including while Anthropic reviews an identity check the end user submitted.

    - `expires_at: string or null`

      When the action ends on its own, in RFC 3339 format; it stops showing once this time has passed. `null` when it has no end date, and always `null` when `reason` is `account_compromise`.

      format: date-time

    - `opened_at: string`

      When Anthropic opened the action, in RFC 3339 format.

      format: date-time

    - `reason: BetaUserProfileEnforcementActionReason`

      Why Anthropic placed the limit: `unsupported_region`, `fraud_or_abuse`, `high_harm`, `usage_policy_violation`, `account_compromise` or `unspecified`.

      - `"unsupported_region"`

      - `"fraud_or_abuse"`

      - `"high_harm"`

      - `"usage_policy_violation"`

      - `"account_compromise"`

      - `"unspecified"`

  - `BetaUserProfileEnforcementActionBan object`

    Anthropic has stopped serving the end user where the ban applies and does not plan to serve them there again.

    - `type: "ban"`

    - `id: string`

      The action's ID (`enac_...`), stable while the action is open.

    - `action: BetaUserProfileEnforcementActionNextStep or null`

      Always `null`: the end user cannot clear a ban.

    - `expires_at: string or null`

      Always `null`: a ban has no end date.

      format: date-time

    - `opened_at: string`

      When Anthropic opened the action, in RFC 3339 format.

      format: date-time

    - `reason: BetaUserProfileEnforcementActionReason`

      Why Anthropic placed the limit: `unsupported_region`, `fraud_or_abuse`, `high_harm`, `usage_policy_violation`, `account_compromise` or `unspecified`.

### Beta User Profile Enforcement Action Ban

- `BetaUserProfileEnforcementActionBan object`

  Anthropic has stopped serving the end user where the ban applies and does not plan to serve them there again.

  - `type: "ban"`

  - `id: string`

    The action's ID (`enac_...`), stable while the action is open.

  - `action: BetaUserProfileEnforcementActionNextStep or null`

    Always `null`: the end user cannot clear a ban.

  - `expires_at: string or null`

    Always `null`: a ban has no end date.

    format: date-time

  - `opened_at: string`

    When Anthropic opened the action, in RFC 3339 format.

    format: date-time

  - `reason: BetaUserProfileEnforcementActionReason`

    Why Anthropic placed the limit: `unsupported_region`, `fraud_or_abuse`, `high_harm`, `usage_policy_violation`, `account_compromise` or `unspecified`.

    - `"unsupported_region"`

    - `"fraud_or_abuse"`

    - `"high_harm"`

    - `"usage_policy_violation"`

    - `"account_compromise"`

    - `"unspecified"`

### Beta User Profile Enforcement Action Next Step

- `BetaUserProfileEnforcementActionNextStep = "verify"`

  The next step on this enforcement action: `verify` means the end user can clear the action by passing an identity check. More values may be added; read a value you do not recognize as `null`.

### Beta User Profile Enforcement Action Reason

- `BetaUserProfileEnforcementActionReason = "unsupported_region" or "fraud_or_abuse" or "high_harm" or 3 more`

  Why Anthropic placed this enforcement action: `unsupported_region`, `fraud_or_abuse`, `high_harm`, `usage_policy_violation`, `account_compromise` or `unspecified`. More values may be added; read a value you do not recognize as `unspecified`.

  - `"unsupported_region"`

  - `"fraud_or_abuse"`

  - `"high_harm"`

  - `"usage_policy_violation"`

  - `"account_compromise"`

  - `"unspecified"`

### Beta User Profile Enforcement Action Restriction

- `BetaUserProfileEnforcementActionRestriction object`

  Anthropic has limited how it serves the end user until the action is resolved. The end user may still be served in part.

  - `type: "restriction"`

  - `id: string`

    The action's ID (`enac_...`), stable while the action is open.

  - `action: BetaUserProfileEnforcementActionNextStep or null`

    The next step on the action: `verify` or `null`. `verify`: the end user can clear it now by passing an identity check. `null`: there is nothing the end user can do now to clear it, including while Anthropic reviews an identity check the end user submitted.

  - `expires_at: string or null`

    When the action ends on its own, in RFC 3339 format; it stops showing once this time has passed. `null` when it has no end date, and always `null` when `reason` is `account_compromise`.

    format: date-time

  - `opened_at: string`

    When Anthropic opened the action, in RFC 3339 format.

    format: date-time

  - `reason: BetaUserProfileEnforcementActionReason`

    Why Anthropic placed the limit: `unsupported_region`, `fraud_or_abuse`, `high_harm`, `usage_policy_violation`, `account_compromise` or `unspecified`.

    - `"unsupported_region"`

    - `"fraud_or_abuse"`

    - `"high_harm"`

    - `"usage_policy_violation"`

    - `"account_compromise"`

    - `"unspecified"`

### Beta User Profile Enforcement Status

- `BetaUserProfileEnforcementStatus = "unrestricted" or "pending" or "restricted" or "banned"`

  Anthropic's enforcement status of this profile: `unrestricted`, `pending`, `restricted` or `banned`. More values may be added; read a value you do not recognize as `restricted`.

  - `"unrestricted"`

  - `"pending"`

  - `"restricted"`

  - `"banned"`

### Beta User Profile Enrollment URL

- `BetaUserProfileEnrollmentURL object`

  A URL to give to the entity that a user profile represents, so that the entity can enroll in a program.

  - `type: "enrollment_url"`

    Object type. Always `enrollment_url`.

  - `expires_at: string`

    When this enrollment URL expires, in RFC 3339 format.

    format: date-time

  - `url: string`

    Enrollment URL to send to the end user. Valid until `expires_at`.

### Beta User Profile External User Details

- `BetaUserProfileExternalUserDetails object`

  Details about the entity this profile represents, as the platform states them. Anthropic does not verify them. Every field is present, `null` until the platform supplies a value.

  - `account_status: "active" or "suspended" or "blocked" or null`

    The status of the entity's account on the platform: `active`, `suspended` or `blocked`. `null` until the platform supplies one.

    - `"active"`

      The platform has neither restricted nor barred the account of the entity that the user profile represents.

    - `"suspended"`

      The platform has restricted the account of the entity that the user profile represents and may restore it.

    - `"blocked"`

      The platform has barred the account of the entity that the user profile represents.

  - `country: string or null`

    The country the platform associates with the entity, as an ISO 3166-1 alpha-2 code. `null` until the platform supplies one.

  - `email_hash: string or null`

    The platform-computed hash of the entity's email address. `null` until the platform supplies one.

  - `entity_type: "individual" or "business" or "non_profit" or "government" or null`

    What kind of entity the profile represents: `individual`, `business`, `non_profit` or `government`. `null` until the platform supplies one.

    - `"individual"`

    - `"business"`

    - `"non_profit"`

    - `"government"`

  - `name_hash: string or null`

    The platform-computed hash of the entity's name. `null` until the platform supplies one.

  - `onboarded_at: string or null`

    When the entity opened its account with the platform, as stated by the platform, in RFC 3339 format (UTC). `null` until the platform supplies one.

    format: date-time

  - `reference_id: string or null`

    The platform's own reference for the entity. `null` until the platform supplies one.

### Beta User Profile External User Details Params

- `BetaUserProfileExternalUserDetailsParams object`

  - `account_status: optional "active" or "suspended" or "blocked" or null`

    The status of the entity's account on the platform: `active`, `suspended` or `blocked`.

    - `"active"`

      The platform has neither restricted nor barred the account of the entity that the user profile represents.

    - `"suspended"`

      The platform has restricted the account of the entity that the user profile represents and may restore it.

    - `"blocked"`

      The platform has barred the account of the entity that the user profile represents.

  - `country: optional string or null`

    The country of the entity (not of the platform), as the platform determines it: an ISO 3166-1 alpha-2 code in upper case, for example `US`. Only the form, two uppercase ASCII letters, is checked.

    pattern: ^[A-Z]{2}$

  - `email_hash: optional string or null`

    A hash of the entity's email address, computed by the platform. Anthropic treats it as an opaque string and does not prescribe the hash function. 1 to 255 characters.

    minLength: 1, maxLength: 255

  - `entity_type: optional "individual" or "business" or "non_profit" or "government" or null`

    What kind of entity the profile represents: `individual`, `business`, `non_profit` or `government`.

    - `"individual"`

    - `"business"`

    - `"non_profit"`

    - `"government"`

  - `name_hash: optional string or null`

    A hash of the entity's name, computed by the platform. Anthropic treats it as an opaque string and does not prescribe the hash function. 1 to 255 characters.

    minLength: 1, maxLength: 255

  - `onboarded_at: optional string`

    When the entity opened its account with the platform, in RFC 3339 format: for an `application` profile, when the end-user signed up; for a `passthrough` profile, when the company became the platform's customer. Must be a complete timestamp no more than 1 minute in the future.

    format: date-time

  - `reference_id: optional string or null`

    The platform's own reference for the entity, for example the key of the end-user's row in the platform's database. Not interpreted by Anthropic and not enforced unique. 1 to 255 characters.

    minLength: 1, maxLength: 255

### Beta User Profile Policy Attestation

- `BetaUserProfilePolicyAttestation = BetaUserProfilePolicyAttestationListMatch or BetaUserProfilePolicyAttestationDefinition or BetaUserProfilePolicyAttestationUnspecified`

  A recorded policy attestation and how the platform established it, discriminated by `type`: `list`, `policy` or `unspecified`. Treat a `type` you do not recognize as `unspecified`; more may be added.

  - `BetaUserProfilePolicyAttestationListMatch object`

    The platform found the end customer in a version of the attestation key's eligibility list.

    - `type: "list"`

    - `eligibility_list_id: string`

      ID of the version of the attestation key's eligibility list in which the platform found the end customer, prefixed `elst_`.

  - `BetaUserProfilePolicyAttestationDefinition object`

    The platform itself applied the definition in the attestation key's policy. Only platforms that Anthropic has approved to apply the definition themselves may use this type. Others use `list`.

    - `type: "policy"`

  - `BetaUserProfilePolicyAttestationUnspecified object`

    The attestation was recorded without saying how it was established.

    - `type: "unspecified"`

### Beta User Profile Policy Attestation Definition

- `BetaUserProfilePolicyAttestationDefinition object`

  The platform itself applied the definition in the attestation key's policy. Only platforms that Anthropic has approved to apply the definition themselves may use this type. Others use `list`.

  - `type: "policy"`

### Beta User Profile Policy Attestation List Match

- `BetaUserProfilePolicyAttestationListMatch object`

  The platform found the end customer in a version of the attestation key's eligibility list.

  - `type: "list"`

  - `eligibility_list_id: string`

    ID of the version of the attestation key's eligibility list in which the platform found the end customer, prefixed `elst_`.

### Beta User Profile Policy Attestation Params

- `BetaUserProfilePolicyAttestationParams = BetaUserProfilePolicyAttestationListMatch or BetaUserProfilePolicyAttestationDefinition`

  A policy attestation to record and how the platform established it, discriminated by `type`: `list` or `policy`.

  - `BetaUserProfilePolicyAttestationListMatch object`

    The platform found the end customer in a version of the attestation key's eligibility list.

    - `type: "list"`

    - `eligibility_list_id: string`

      ID of the version of the attestation key's eligibility list in which the platform found the end customer, prefixed `elst_`.

  - `BetaUserProfilePolicyAttestationDefinition object`

    The platform itself applied the definition in the attestation key's policy. Only platforms that Anthropic has approved to apply the definition themselves may use this type. Others use `list`.

    - `type: "policy"`

### Beta User Profile Policy Attestation Unspecified

- `BetaUserProfilePolicyAttestationUnspecified object`

  The attestation was recorded without saying how it was established.

  - `type: "unspecified"`

### Beta User Profile Program Status

- `BetaUserProfileProgramStatus = "active" or "pending" or "rejected"`

  A user profile's status in a program. Each program's `status` field says what the values mean there.

  - `"active"`

    The profile is in the program.

  - `"pending"`

    The profile is not in the program yet, and something is still awaited.

  - `"rejected"`

    The profile is not in the program and nothing is awaited: Anthropic has declined, or has withdrawn an earlier approval.

### Beta User Profile Programs

- `BetaUserProfilePrograms object`

  A user profile's standing in each program. A program is a set of capabilities or exemptions that Anthropic approves for the entity the profile represents. A program reads `null` when the profile has no status in it, when the caller's organization is not entitled to read programs, or when the response does not report that program. Retrieving the profile reports every program. Anthropic may add programs; ignore a key you do not recognize.

  - `cyber: BetaUserProfileCyberProgram or null`

    The profile's standing in the Cyber Verification Program. `null` when the profile has no status in it. Only retrieving the profile gives the full answer: a list or update response can show `null`, or a status other than `active`, for a profile that reads `active` when retrieved.

    - `requirements: BetaUserProfileCyberRequirements or null`

      What a request that names the profile must allow to get the relaxed safeguards of every `active` tier. `null` when no tier is `active`, and wherever `tiers` is `{}`.

      - `data_retention: boolean`

        Whether Anthropic must be able to retain the request's inference data.

      - `human_review: boolean`

        Whether Anthropic personnel must be allowed to review the data retained from the request.

    - `status: BetaUserProfileProgramStatus`

      `active` when at least one tier is `active`, or when the profile has the program's access to earlier models. That access is not a tier: a profile that has it alone reads `active` with every tier `inactive`, or with `tiers` `{}` on a response that does not report tiers. When nothing is `active`, `pending` means that an application or enrollment is under review, or that what Anthropic approved does not yet apply to this profile, and `rejected` means that the application or enrollment was declined.

      - `"active"`

        The profile is in the program.

      - `"pending"`

        The profile is not in the program yet, and something is still awaited.

      - `"rejected"`

        The profile is not in the program and nothing is awaited: Anthropic has declined, or has withdrawn an earlier approval.

    - `tiers: map[BetaUserProfileCyberTier]`

      The program's tiers, keyed by tier: `a` (Specialized Access), `b` (Red Team Access) and `c` (Defense Access). A response reports either every tier or none. When it reports them, as retrieving the profile normally does, every tier has a key, whether or not it applies to the profile. When it does not, as in the list of user profiles, `tiers` is `{}`, which does not mean that the tiers are inactive. No tier implies another, so read the tier you need. Anthropic may add tiers; ignore a key you do not recognize.

      - `status: "active" or "inactive"`

        `active` when the tier applies to the profile, otherwise `inactive`. The response does not say why a tier is `inactive`: it can be in review, declined, withdrawn, never applied for, or approved but not applied to this profile.

        - `"active"`

        - `"inactive"`

  - `efs: BetaUserProfileEfsProgram or null`

    The profile's standing in Enterprise Frontier Safeguards. `null` unless the platform's attestation for the program is in place on this profile, or the entity it represents has applied to the program. A list of user profiles does not report this program: there it reads `null` for every profile, so retrieve the profile to read it.

    - `features: map[BetaUserProfileEfsFeature]`

      The program's features, keyed by feature: `data_retention_exemption` (use of models that normally require data retention, without the data being retained), `cmek` (customer-managed encryption keys) and `storage` (customer-owned storage). Every feature that the caller's organization may read has a key, whether or not it is approved; a missing key does not mean that the feature is inactive. Anthropic may add features; ignore a key you do not recognize.

      - `status: "active" or "inactive"`

        `active` when Anthropic has approved the entity the profile represents to use the feature, otherwise `inactive`. `active` does not mean that the feature is set up or switched on, which is a separate step.

        - `"active"`

        - `"inactive"`

    - `status: BetaUserProfileProgramStatus`

      Anthropic's decision on the entity the profile represents: `pending` while it is awaited, `active` once Anthropic has approved the entity for the program, or `rejected` once Anthropic has declined or has removed the entity from the program. `active` does not mean that any one feature is approved: read the feature you need in `features`.

## User Profiles › Action URLs

### Create Action URL

**POST** `/v1/user_profiles/{user_profile_id}/action_urls`

Create a link that sends the profile's end customer to the Verification Portal.

See [Send an end customer a link to the Verification Portal](https://platform.claude.com/docs/en/manage-claude/user-profiles-verification-portal?sdk=http) for when to create the link and what the end customer sees.

#### Path parameters

- `user_profile_id: string`

  The ID of the user profile the action is for (`uprof_...`).

#### Headers

- `"anthropic-version": optional string`

  The version of the Claude API you want to use.

  Read more about versioning and our version history [here](https://platform.claude.com/docs/en/api/versioning?sdk=http).

- `"anthropic-beta": optional array of AnthropicBeta`

  Optional header to specify the beta version(s) you want to use.

  - `string`

  - `"computer-use-2024-10-22"`

  - `"computer-use-2025-01-24"`

  - `"output-128k-2025-02-19"`

  - `"mcp-client-2025-04-04"`

  - `"mcp-client-2025-11-20"`

  - `"dev-full-thinking-2025-05-14"`

  - `"interleaved-thinking-2025-05-14"`

  - `"code-execution-2025-05-22"`

  - `"context-1m-2025-08-07"`

  - `"context-management-2025-06-27"`

  - `"model-context-window-exceeded-2025-08-26"`

  - `"fast-mode-2026-02-01"`

  - `"output-300k-2026-03-24"`

  - `"user-profiles-2026-03-24"`

  - `"user-profiles-2026-08-18"`

  - `"user-profiles-2026-09-04"`

  - `"advisor-tool-2026-03-01"`

  - `"managed-agents-2026-04-01"`

  - `"dreaming-2026-04-21"`

  - `"thinking-token-count-2026-05-13"`

  - `"server-side-fallback-2026-06-01"`

  - `"server-side-fallback-2026-07-01"`

  - `"fallback-credit-2026-06-01"`

  - `"fallback-credit-2026-07-01"`

  - `"agent-memory-2026-07-22"`

  - `"mid-conversation-tool-changes-2026-07-01"`

  - `"compact-2026-01-12"`

  - `"computer-use-2025-11-24"`

  - `"mcp-tunnels-2026-06-22"`

  - `"structured-outputs-2025-11-13"`

  - `"task-budgets-2026-03-13"`

  - `"thinking-display-updates-2026-08-18"`

  - `"mid-conversation-output-config-2026-07-01"`

  - `"thinking-binding-controls-2026-08-01"`

  - `"mid-conversation-system-clear-at-2026-08-21"`

  - `"compact-2026-09-04"`

  - `"inline-tools-2026-09-15"`

  - `"mcp-client-2026-09-15"`

  - `"ce-plugins-2026-09-01"`

  - `"spend-limit-reads-2026-09-26"`

  - `"telemetry-destinations-2026-08-11"`

  - `"webhooks-2026-10-07"`

  - `"admin-user-sign-out-2026-10-08"`

  - `"message-threads-2026-08-12"`

  - `"analytics-usage-cost-2026-08-24"`

  - `"experimental-claude-tag-2026-10-21"`

  - `"admin-ip-allowlist-2026-10-22"`

  - `"ce-claude-code-managed-settings-2026-10-06"`

  - `"ce-connectors-2026-09-16"`

  - `"ce-project-tags-2026-10-09"`

  - `"efs-2026-10-01"`

  - `"google-managed-data-controls-2026-09-01"`

  - `"mcp-client-2026-11-21"`

  - `"platform-efs-attestation-2026-11-05"`

  - `"resumption-2026-10-08"`

  - `"thinking-display-titles-2026-12-01"`

  - `"user-profiles-billing-2026-10-01"`

- `"anthropic-workspace-id": optional string`

  Optional header to select the Workspace for this request. The value is a Workspace ID (for example, `wrkspc_011CZkZaBF1tNoB5wlCeusgy`).

  Only needed for credentials that can act on more than one Workspace. A credential that belongs to a specific Workspace may omit it; if sent, it must match that Workspace.

#### Body parameters

- `action: BetaUserProfileAction`

  The action that the person who opens the URL takes.

  - `BetaUserProfileEnrollEndUserAction object`

    The end-user that the profile represents enrolls in a program.

    - `type: "enroll_end_user"`

#### Returns

- `BetaUserProfileActionURL object`

  A URL to give to the person who takes the requested action.

  - `type: "user_profile_action_url"`

    Object type. Always `user_profile_action_url`.

  - `expires_at: string`

    When the URL stops working, in RFC 3339 format.

    format: date-time

  - `url: string`

    The URL to give to the person who takes the action. Anyone who holds it can open it until `expires_at`.

#### Example

```bash
curl https://api.anthropic.com/v1/user_profiles/$USER_PROFILE_ID/action_urls \
    -H 'Content-Type: application/json' \
    -H 'anthropic-version: 2026-10-21' \
    -H "Authorization: Bearer $ANTHROPIC_API_KEY" \
    -d '{
          "action": {
            "type": "enroll_end_user"
          }
        }'
```

##### Response (200)

```json
{
  "expires_at": "2026-03-15T10:15:00Z",
  "type": "user_profile_action_url",
  "url": "https://platform.claude.com/user-profiles/enrollment/M3J0bGJxZ2ppMnptbnB1"
}
```

#### Example (Google Cloud, Anthropic managed)

```bash
curl https://claude.googleapis.com/v1/projects/$ANTHROPIC_GOOGLE_CLOUD_PROJECT/locations/global/claudeOrganization/invoke/v1/user_profiles/$USER_PROFILE_ID/action_urls \
    -H 'Content-Type: application/json' \
    -H 'anthropic-version: 2026-10-21' \
    -H "Authorization: Bearer $(gcloud auth application-default print-access-token)" \
    -d '{
          "action": {
            "type": "enroll_end_user"
          }
        }'
```

## User Profiles › Eligibility Lists

### List Eligibility Lists

**GET** `/v1/user_profiles/eligibility_lists`

List the versions of the eligibility list that `policy` names, newest first. To learn whether the newest version has changed from the one you hold, send `limit=1` and compare the `id`. Only platforms that Anthropic has approved for this can call it.

#### Query parameters

- `policy: string`

  The policy attestation key that names the list. A value that names no list returns no versions.

- `limit: optional number`

  The maximum number of versions to return, from 1 to 1000. Defaults to 20.

  format: int32, maximum: 1000

- `page: optional string`

  The cursor for the page to return, taken from `next_page` in a previous response.

  Leave it out to get the first page.

#### Headers

- `"anthropic-version": optional string`

  The version of the Claude API you want to use.

  Read more about versioning and our version history [here](https://platform.claude.com/docs/en/api/versioning?sdk=http).

- `"anthropic-beta": optional array of AnthropicBeta`

  This endpoint is in beta: requests must send `platform-efs-attestation-2026-11-05` in this header.

  - `string`

  - `"computer-use-2024-10-22"`

  - `"computer-use-2025-01-24"`

  - `"output-128k-2025-02-19"`

  - `"mcp-client-2025-04-04"`

  - `"mcp-client-2025-11-20"`

  - `"dev-full-thinking-2025-05-14"`

  - `"interleaved-thinking-2025-05-14"`

  - `"code-execution-2025-05-22"`

  - `"context-1m-2025-08-07"`

  - `"context-management-2025-06-27"`

  - `"model-context-window-exceeded-2025-08-26"`

  - `"fast-mode-2026-02-01"`

  - `"output-300k-2026-03-24"`

  - `"user-profiles-2026-03-24"`

  - `"user-profiles-2026-08-18"`

  - `"user-profiles-2026-09-04"`

  - `"advisor-tool-2026-03-01"`

  - `"managed-agents-2026-04-01"`

  - `"dreaming-2026-04-21"`

  - `"thinking-token-count-2026-05-13"`

  - `"server-side-fallback-2026-06-01"`

  - `"server-side-fallback-2026-07-01"`

  - `"fallback-credit-2026-06-01"`

  - `"fallback-credit-2026-07-01"`

  - `"agent-memory-2026-07-22"`

  - `"mid-conversation-tool-changes-2026-07-01"`

  - `"compact-2026-01-12"`

  - `"computer-use-2025-11-24"`

  - `"mcp-tunnels-2026-06-22"`

  - `"structured-outputs-2025-11-13"`

  - `"task-budgets-2026-03-13"`

  - `"thinking-display-updates-2026-08-18"`

  - `"mid-conversation-output-config-2026-07-01"`

  - `"thinking-binding-controls-2026-08-01"`

  - `"mid-conversation-system-clear-at-2026-08-21"`

  - `"compact-2026-09-04"`

  - `"inline-tools-2026-09-15"`

  - `"mcp-client-2026-09-15"`

  - `"ce-plugins-2026-09-01"`

  - `"spend-limit-reads-2026-09-26"`

  - `"telemetry-destinations-2026-08-11"`

  - `"webhooks-2026-10-07"`

  - `"admin-user-sign-out-2026-10-08"`

  - `"message-threads-2026-08-12"`

  - `"analytics-usage-cost-2026-08-24"`

  - `"experimental-claude-tag-2026-10-21"`

  - `"admin-ip-allowlist-2026-10-22"`

  - `"ce-claude-code-managed-settings-2026-10-06"`

  - `"ce-connectors-2026-09-16"`

  - `"ce-project-tags-2026-10-09"`

  - `"efs-2026-10-01"`

  - `"google-managed-data-controls-2026-09-01"`

  - `"mcp-client-2026-11-21"`

  - `"platform-efs-attestation-2026-11-05"`

  - `"resumption-2026-10-08"`

  - `"thinking-display-titles-2026-12-01"`

  - `"user-profiles-billing-2026-10-01"`

- `"anthropic-workspace-id": optional string`

  Optional header to select the Workspace for this request. The value is a Workspace ID (for example, `wrkspc_011CZkZaBF1tNoB5wlCeusgy`).

  Only needed for credentials that can act on more than one Workspace. A credential that belongs to a specific Workspace may omit it; if sent, it must match that Workspace.

#### Returns

- `data: array of BetaEligibilityList`

  Versions on this page.

  - `type: "eligibility_list"`

    Object type. Always `eligibility_list`.

  - `id: string`

    Unique identifier for this version, prefixed `elst_`. Each version of a list has a new one.

  - `created_at: string`

    When Anthropic published this version, in RFC 3339 format.

    format: date-time

  - `file: BetaEligibilityListFile`

    The length and hash of this version's file, for checking a downloaded copy.

    - `sha256: string`

      The SHA-256 of the file's bytes, as 64 lowercase hexadecimal characters.

    - `size_bytes: number`

      The file's length in bytes.

      format: int32

  - `policy: string`

    The policy attestation key that names this version's list.

- `next_page: string or null`

  Cursor for the next page, or `null` when there are no more results.

#### Errors

Any method can also return the general [HTTP errors](https://platform.claude.com/docs/en/api/errors?sdk=http).

Each code below is the value of `error.details.error_code` in the response body.

- `authorization_check_unavailable` (HTTP status 503)

  One of the organization's approvals from Anthropic could not be read right now, so nothing was done. Retry, after the `Retry-After` delay if the response gives one.

#### Example

```bash
curl -G https://api.anthropic.com/v1/user_profiles/eligibility_lists \
    -H 'anthropic-version: 2026-10-21' \
    -H 'anthropic-beta: platform-efs-attestation-2026-11-05' \
    -H "Authorization: Bearer $ANTHROPIC_API_KEY" \
    -d 'policy=policy'
```

##### Response (200)

```json
{
  "data": [
    {
      "id": "elst_011CZkZEw1jJdr7oATSiWoB2",
      "created_at": "2026-11-20T17:00:00Z",
      "file": {
        "sha256": "9f86d081884c7d659a2feaa0c55ad015a3bf4f1b2b0b822cd15d6c15b0f00a08",
        "size_bytes": 5641440
      },
      "policy": "efs_edc_20261119",
      "type": "eligibility_list"
    }
  ],
  "next_page": "next_page"
}
```

#### Example (Claude Platform on AWS)

```bash
curl -G https://aws-external-anthropic.$AWS_REGION.api.aws/v1/user_profiles/eligibility_lists \
    -H 'anthropic-version: 2026-10-21' \
    -H 'anthropic-beta: platform-efs-attestation-2026-11-05' \
    --aws-sigv4 "aws:amz:$AWS_REGION:aws-external-anthropic" \
    --user "$AWS_ACCESS_KEY_ID:$AWS_SECRET_ACCESS_KEY" \
    -H "x-amz-security-token: $AWS_SESSION_TOKEN" \
    -H "anthropic-workspace-id: $ANTHROPIC_AWS_WORKSPACE_ID" \
    -d 'policy=policy'
```

#### Example (Google Cloud, Anthropic managed)

```bash
curl -G https://claude.googleapis.com/v1/projects/$ANTHROPIC_GOOGLE_CLOUD_PROJECT/locations/global/claudeOrganization/invoke/v1/user_profiles/eligibility_lists \
    -H 'anthropic-version: 2026-10-21' \
    -H 'anthropic-beta: platform-efs-attestation-2026-11-05' \
    -H "Authorization: Bearer $(gcloud auth application-default print-access-token)" \
    -d 'policy=policy'
```

### Get Eligibility List

**GET** `/v1/user_profiles/eligibility_lists/{eligibility_list_id}`

Read one version of an eligibility list. Only platforms that Anthropic has approved for this can call it.

#### Path parameters

- `eligibility_list_id: string`

  The ID of the version to read (`elst_...`).

#### Headers

- `"anthropic-version": optional string`

  The version of the Claude API you want to use.

  Read more about versioning and our version history [here](https://platform.claude.com/docs/en/api/versioning?sdk=http).

- `"anthropic-beta": optional array of AnthropicBeta`

  This endpoint is in beta: requests must send `platform-efs-attestation-2026-11-05` in this header.

  - `string`

  - `"computer-use-2024-10-22"`

  - `"computer-use-2025-01-24"`

  - `"output-128k-2025-02-19"`

  - `"mcp-client-2025-04-04"`

  - `"mcp-client-2025-11-20"`

  - `"dev-full-thinking-2025-05-14"`

  - `"interleaved-thinking-2025-05-14"`

  - `"code-execution-2025-05-22"`

  - `"context-1m-2025-08-07"`

  - `"context-management-2025-06-27"`

  - `"model-context-window-exceeded-2025-08-26"`

  - `"fast-mode-2026-02-01"`

  - `"output-300k-2026-03-24"`

  - `"user-profiles-2026-03-24"`

  - `"user-profiles-2026-08-18"`

  - `"user-profiles-2026-09-04"`

  - `"advisor-tool-2026-03-01"`

  - `"managed-agents-2026-04-01"`

  - `"dreaming-2026-04-21"`

  - `"thinking-token-count-2026-05-13"`

  - `"server-side-fallback-2026-06-01"`

  - `"server-side-fallback-2026-07-01"`

  - `"fallback-credit-2026-06-01"`

  - `"fallback-credit-2026-07-01"`

  - `"agent-memory-2026-07-22"`

  - `"mid-conversation-tool-changes-2026-07-01"`

  - `"compact-2026-01-12"`

  - `"computer-use-2025-11-24"`

  - `"mcp-tunnels-2026-06-22"`

  - `"structured-outputs-2025-11-13"`

  - `"task-budgets-2026-03-13"`

  - `"thinking-display-updates-2026-08-18"`

  - `"mid-conversation-output-config-2026-07-01"`

  - `"thinking-binding-controls-2026-08-01"`

  - `"mid-conversation-system-clear-at-2026-08-21"`

  - `"compact-2026-09-04"`

  - `"inline-tools-2026-09-15"`

  - `"mcp-client-2026-09-15"`

  - `"ce-plugins-2026-09-01"`

  - `"spend-limit-reads-2026-09-26"`

  - `"telemetry-destinations-2026-08-11"`

  - `"webhooks-2026-10-07"`

  - `"admin-user-sign-out-2026-10-08"`

  - `"message-threads-2026-08-12"`

  - `"analytics-usage-cost-2026-08-24"`

  - `"experimental-claude-tag-2026-10-21"`

  - `"admin-ip-allowlist-2026-10-22"`

  - `"ce-claude-code-managed-settings-2026-10-06"`

  - `"ce-connectors-2026-09-16"`

  - `"ce-project-tags-2026-10-09"`

  - `"efs-2026-10-01"`

  - `"google-managed-data-controls-2026-09-01"`

  - `"mcp-client-2026-11-21"`

  - `"platform-efs-attestation-2026-11-05"`

  - `"resumption-2026-10-08"`

  - `"thinking-display-titles-2026-12-01"`

  - `"user-profiles-billing-2026-10-01"`

- `"anthropic-workspace-id": optional string`

  Optional header to select the Workspace for this request. The value is a Workspace ID (for example, `wrkspc_011CZkZaBF1tNoB5wlCeusgy`).

  Only needed for credentials that can act on more than one Workspace. A credential that belongs to a specific Workspace may omit it; if sent, it must match that Workspace.

#### Returns

- `BetaEligibilityList object`

  One version of an eligibility list: the organizations that Anthropic has determined meet the definition in one of its policies. Each version is complete, is one file, and never changes.

  - `type: "eligibility_list"`

    Object type. Always `eligibility_list`.

  - `id: string`

    Unique identifier for this version, prefixed `elst_`. Each version of a list has a new one.

  - `created_at: string`

    When Anthropic published this version, in RFC 3339 format.

    format: date-time

  - `file: BetaEligibilityListFile`

    The length and hash of this version's file, for checking a downloaded copy.

    - `sha256: string`

      The SHA-256 of the file's bytes, as 64 lowercase hexadecimal characters.

    - `size_bytes: number`

      The file's length in bytes.

      format: int32

  - `policy: string`

    The policy attestation key that names this version's list.

#### Errors

Any method can also return the general [HTTP errors](https://platform.claude.com/docs/en/api/errors?sdk=http).

Each code below is the value of `error.details.error_code` in the response body.

- `eligibility_list_not_found` (HTTP status 404)

  No version of an eligibility list that the organization can read has this ID.

- `authorization_check_unavailable` (HTTP status 503)

  One of the organization's approvals from Anthropic could not be read right now, so nothing was done. Retry, after the `Retry-After` delay if the response gives one.

#### Example

```bash
curl https://api.anthropic.com/v1/user_profiles/eligibility_lists/$ELIGIBILITY_LIST_ID \
    -H 'anthropic-version: 2026-10-21' \
    -H 'anthropic-beta: platform-efs-attestation-2026-11-05' \
    -H "Authorization: Bearer $ANTHROPIC_API_KEY"
```

##### Response (200)

```json
{
  "id": "elst_011CZkZEw1jJdr7oATSiWoB2",
  "created_at": "2026-11-20T17:00:00Z",
  "file": {
    "sha256": "9f86d081884c7d659a2feaa0c55ad015a3bf4f1b2b0b822cd15d6c15b0f00a08",
    "size_bytes": 5641440
  },
  "policy": "efs_edc_20261119",
  "type": "eligibility_list"
}
```

#### Example (Claude Platform on AWS)

```bash
curl https://aws-external-anthropic.$AWS_REGION.api.aws/v1/user_profiles/eligibility_lists/$ELIGIBILITY_LIST_ID \
    -H 'anthropic-version: 2026-10-21' \
    -H 'anthropic-beta: platform-efs-attestation-2026-11-05' \
    --aws-sigv4 "aws:amz:$AWS_REGION:aws-external-anthropic" \
    --user "$AWS_ACCESS_KEY_ID:$AWS_SECRET_ACCESS_KEY" \
    -H "x-amz-security-token: $AWS_SESSION_TOKEN" \
    -H "anthropic-workspace-id: $ANTHROPIC_AWS_WORKSPACE_ID"
```

#### Example (Google Cloud, Anthropic managed)

```bash
curl https://claude.googleapis.com/v1/projects/$ANTHROPIC_GOOGLE_CLOUD_PROJECT/locations/global/claudeOrganization/invoke/v1/user_profiles/eligibility_lists/$ELIGIBILITY_LIST_ID \
    -H 'anthropic-version: 2026-10-21' \
    -H 'anthropic-beta: platform-efs-attestation-2026-11-05' \
    -H "Authorization: Bearer $(gcloud auth application-default print-access-token)"
```

### Download Eligibility List

**GET** `/v1/user_profiles/eligibility_lists/{eligibility_list_id}/content`

Download the file of one version of an eligibility list. Compare the copy's length and SHA-256 with the version's `file.size_bytes` and `file.sha256`, and download again if either differs. Only platforms that Anthropic has approved for this can call it.

#### Path parameters

- `eligibility_list_id: string`

  The ID of the version whose file to download (`elst_...`).

#### Headers

- `"anthropic-version": optional string`

  The version of the Claude API you want to use.

  Read more about versioning and our version history [here](https://platform.claude.com/docs/en/api/versioning?sdk=http).

- `"anthropic-beta": optional array of AnthropicBeta`

  This endpoint is in beta: requests must send `platform-efs-attestation-2026-11-05` in this header.

  - `string`

  - `"computer-use-2024-10-22"`

  - `"computer-use-2025-01-24"`

  - `"output-128k-2025-02-19"`

  - `"mcp-client-2025-04-04"`

  - `"mcp-client-2025-11-20"`

  - `"dev-full-thinking-2025-05-14"`

  - `"interleaved-thinking-2025-05-14"`

  - `"code-execution-2025-05-22"`

  - `"context-1m-2025-08-07"`

  - `"context-management-2025-06-27"`

  - `"model-context-window-exceeded-2025-08-26"`

  - `"fast-mode-2026-02-01"`

  - `"output-300k-2026-03-24"`

  - `"user-profiles-2026-03-24"`

  - `"user-profiles-2026-08-18"`

  - `"user-profiles-2026-09-04"`

  - `"advisor-tool-2026-03-01"`

  - `"managed-agents-2026-04-01"`

  - `"dreaming-2026-04-21"`

  - `"thinking-token-count-2026-05-13"`

  - `"server-side-fallback-2026-06-01"`

  - `"server-side-fallback-2026-07-01"`

  - `"fallback-credit-2026-06-01"`

  - `"fallback-credit-2026-07-01"`

  - `"agent-memory-2026-07-22"`

  - `"mid-conversation-tool-changes-2026-07-01"`

  - `"compact-2026-01-12"`

  - `"computer-use-2025-11-24"`

  - `"mcp-tunnels-2026-06-22"`

  - `"structured-outputs-2025-11-13"`

  - `"task-budgets-2026-03-13"`

  - `"thinking-display-updates-2026-08-18"`

  - `"mid-conversation-output-config-2026-07-01"`

  - `"thinking-binding-controls-2026-08-01"`

  - `"mid-conversation-system-clear-at-2026-08-21"`

  - `"compact-2026-09-04"`

  - `"inline-tools-2026-09-15"`

  - `"mcp-client-2026-09-15"`

  - `"ce-plugins-2026-09-01"`

  - `"spend-limit-reads-2026-09-26"`

  - `"telemetry-destinations-2026-08-11"`

  - `"webhooks-2026-10-07"`

  - `"admin-user-sign-out-2026-10-08"`

  - `"message-threads-2026-08-12"`

  - `"analytics-usage-cost-2026-08-24"`

  - `"experimental-claude-tag-2026-10-21"`

  - `"admin-ip-allowlist-2026-10-22"`

  - `"ce-claude-code-managed-settings-2026-10-06"`

  - `"ce-connectors-2026-09-16"`

  - `"ce-project-tags-2026-10-09"`

  - `"efs-2026-10-01"`

  - `"google-managed-data-controls-2026-09-01"`

  - `"mcp-client-2026-11-21"`

  - `"platform-efs-attestation-2026-11-05"`

  - `"resumption-2026-10-08"`

  - `"thinking-display-titles-2026-12-01"`

  - `"user-profiles-billing-2026-10-01"`

- `"anthropic-workspace-id": optional string`

  Optional header to select the Workspace for this request. The value is a Workspace ID (for example, `wrkspc_011CZkZaBF1tNoB5wlCeusgy`).

  Only needed for credentials that can act on more than one Workspace. A credential that belongs to a specific Workspace may omit it; if sent, it must match that Workspace.

#### Errors

Any method can also return the general [HTTP errors](https://platform.claude.com/docs/en/api/errors?sdk=http).

Each code below is the value of `error.details.error_code` in the response body.

- `eligibility_list_file_retired` (HTTP status 404)

  The version's file has been retired. List the versions again and download the newest.

- `eligibility_list_not_found` (HTTP status 404)

  No version of an eligibility list that the organization can read has this ID.

- `authorization_check_unavailable` (HTTP status 503)

  One of the organization's approvals from Anthropic could not be read right now, so nothing was done. Retry, after the `Retry-After` delay if the response gives one.

#### Example

```bash
curl https://api.anthropic.com/v1/user_profiles/eligibility_lists/$ELIGIBILITY_LIST_ID/content \
    -H 'anthropic-version: 2026-10-21' \
    -H 'anthropic-beta: platform-efs-attestation-2026-11-05' \
    -H "Authorization: Bearer $ANTHROPIC_API_KEY"
```

#### Example (Claude Platform on AWS)

```bash
curl https://aws-external-anthropic.$AWS_REGION.api.aws/v1/user_profiles/eligibility_lists/$ELIGIBILITY_LIST_ID/content \
    -H 'anthropic-version: 2026-10-21' \
    -H 'anthropic-beta: platform-efs-attestation-2026-11-05' \
    --aws-sigv4 "aws:amz:$AWS_REGION:aws-external-anthropic" \
    --user "$AWS_ACCESS_KEY_ID:$AWS_SECRET_ACCESS_KEY" \
    -H "x-amz-security-token: $AWS_SESSION_TOKEN" \
    -H "anthropic-workspace-id: $ANTHROPIC_AWS_WORKSPACE_ID"
```

#### Example (Google Cloud, Anthropic managed)

```bash
curl https://claude.googleapis.com/v1/projects/$ANTHROPIC_GOOGLE_CLOUD_PROJECT/locations/global/claudeOrganization/invoke/v1/user_profiles/eligibility_lists/$ELIGIBILITY_LIST_ID/content \
    -H 'anthropic-version: 2026-10-21' \
    -H 'anthropic-beta: platform-efs-attestation-2026-11-05' \
    -H "Authorization: Bearer $(gcloud auth application-default print-access-token)"
```

## User Profiles › Providers › Google › Data Controls

### Get Google-Managed Data Controls

**GET** `/v1/user_profiles/{user_profile_id}/providers/google/data_controls`

Get the profile's encryption keys and storage buckets for Claude on Google Cloud's Agent Platform, with each region's status.

#### Path parameters

- `user_profile_id: string`

  The ID of the user profile whose Google-managed data controls to retrieve (`uprof_...`).

#### Headers

- `"anthropic-version": optional string`

  The version of the Claude API you want to use.

  Read more about versioning and our version history [here](https://platform.claude.com/docs/en/api/versioning?sdk=http).

- `"anthropic-beta": optional array of AnthropicBeta`

  This endpoint is in beta: requests must send `google-managed-data-controls-2026-09-01` in this header.

  - `string`

  - `"computer-use-2024-10-22"`

  - `"computer-use-2025-01-24"`

  - `"output-128k-2025-02-19"`

  - `"mcp-client-2025-04-04"`

  - `"mcp-client-2025-11-20"`

  - `"dev-full-thinking-2025-05-14"`

  - `"interleaved-thinking-2025-05-14"`

  - `"code-execution-2025-05-22"`

  - `"context-1m-2025-08-07"`

  - `"context-management-2025-06-27"`

  - `"model-context-window-exceeded-2025-08-26"`

  - `"fast-mode-2026-02-01"`

  - `"output-300k-2026-03-24"`

  - `"user-profiles-2026-03-24"`

  - `"user-profiles-2026-08-18"`

  - `"user-profiles-2026-09-04"`

  - `"advisor-tool-2026-03-01"`

  - `"managed-agents-2026-04-01"`

  - `"dreaming-2026-04-21"`

  - `"thinking-token-count-2026-05-13"`

  - `"server-side-fallback-2026-06-01"`

  - `"server-side-fallback-2026-07-01"`

  - `"fallback-credit-2026-06-01"`

  - `"fallback-credit-2026-07-01"`

  - `"agent-memory-2026-07-22"`

  - `"mid-conversation-tool-changes-2026-07-01"`

  - `"compact-2026-01-12"`

  - `"computer-use-2025-11-24"`

  - `"mcp-tunnels-2026-06-22"`

  - `"structured-outputs-2025-11-13"`

  - `"task-budgets-2026-03-13"`

  - `"thinking-display-updates-2026-08-18"`

  - `"mid-conversation-output-config-2026-07-01"`

  - `"thinking-binding-controls-2026-08-01"`

  - `"mid-conversation-system-clear-at-2026-08-21"`

  - `"compact-2026-09-04"`

  - `"inline-tools-2026-09-15"`

  - `"mcp-client-2026-09-15"`

  - `"ce-plugins-2026-09-01"`

  - `"spend-limit-reads-2026-09-26"`

  - `"telemetry-destinations-2026-08-11"`

  - `"webhooks-2026-10-07"`

  - `"admin-user-sign-out-2026-10-08"`

  - `"message-threads-2026-08-12"`

  - `"analytics-usage-cost-2026-08-24"`

  - `"experimental-claude-tag-2026-10-21"`

  - `"admin-ip-allowlist-2026-10-22"`

  - `"ce-claude-code-managed-settings-2026-10-06"`

  - `"ce-connectors-2026-09-16"`

  - `"ce-project-tags-2026-10-09"`

  - `"efs-2026-10-01"`

  - `"google-managed-data-controls-2026-09-01"`

  - `"mcp-client-2026-11-21"`

  - `"platform-efs-attestation-2026-11-05"`

  - `"resumption-2026-10-08"`

  - `"thinking-display-titles-2026-12-01"`

  - `"user-profiles-billing-2026-10-01"`

- `"anthropic-workspace-id": optional string`

  Optional header to select the Workspace for this request. The value is a Workspace ID (for example, `wrkspc_011CZkZaBF1tNoB5wlCeusgy`).

  Only needed for credentials that can act on more than one Workspace. A credential that belongs to a specific Workspace may omit it; if sent, it must match that Workspace.

#### Returns

- `BetaGoogleManagedDataControls object`

  A user profile's encryption key and storage bucket settings for Claude on Google Cloud's Agent Platform. Every user profile has one of these objects. You can read and update it, but not create or delete it. Keys and buckets are set for each region. A request's region depends on the Google endpoint it is sent to: `us` is the US multi-region endpoint and the regional endpoint of every location whose name starts with `us-`, `eu` is the EU multi-region endpoint and the regional endpoint of every location whose name starts with `europe-`, `sg` is the `asia-southeast1` regional endpoint, and `global` is the global endpoint, wherever Google serves the request. Anthropic may add regions.

  - `type: "google_managed_data_controls"`

    Object type. Always `google_managed_data_controls`.

  - `bucket_label_value: string`

    The label value that every bucket set up for this profile must have. It never changes.

  - `cmek: BetaGoogleManagedCMEKControl`

    The customer-managed encryption key control: the key in the end customer's Google Cloud KMS that is set for each region.

    - `BetaGoogleManagedCMEKDisabled object`

      The control is off and has no keys.

      - `type: "disabled"`

      - `retired_keys: array of BetaGoogleManagedRetiredKey`

        Keys that a region has retired, earliest `expires_at` first.

        - `expires_at: string`

          When this entry is removed, in RFC 3339 format.

          format: date-time

        - `external_key_id: string`

          The ID of the retired External Key (`ekey_...`).

        - `region: string`

          The code of the region that retired the key.

    - `BetaGoogleManagedCMEKEnabled object`

      The control is on and has a key for at least one region.

      - `type: "enabled"`

      - `external_key_ids: map[string]`

        The ID of the External Key configured for each region (`ekey_...`), keyed by region code. A region with no key is left out.

      - `retired_keys: array of BetaGoogleManagedRetiredKey`

        Keys that a region has retired, earliest `expires_at` first.

        - `expires_at: string`

          When this entry is removed, in RFC 3339 format.

          format: date-time

        - `external_key_id: string`

          The ID of the retired External Key (`ekey_...`).

        - `region: string`

          The code of the region that retired the key.

      - `status: map[BetaGoogleManagedCMEKRegionStatus]`

        Each region's status for the control, keyed by region code. A region that your organization is not offered may have no entry, and Anthropic may add regions.

        - `BetaGoogleManagedCMEKRegionNotConfigured object`

          No key is set for this region.

          - `type: "not_configured"`

          - `effective_external_key_id: string or null`

            The ID of the External Key that the region applies now (`ekey_...`). While a replacement key is `pending` or `failed`, this is the previous key. `null` when the region applies no key.

        - `BetaGoogleManagedCMEKRegionPending object`

          The region is validating the configured key, or the key has passed validation and the region has not started to apply it.

          - `type: "pending"`

          - `effective_external_key_id: string or null`

            The ID of the External Key that the region applies now (`ekey_...`). While a replacement key is `pending` or `failed`, this is the previous key. `null` when the region applies no key.

          - `error: string or null`

            Why the latest validation attempt failed. `null` when no attempt has failed.

        - `BetaGoogleManagedCMEKRegionActive object`

          The configured key passed validation, and the region applies it.

          - `type: "active"`

          - `effective_external_key_id: string or null`

            The ID of the External Key that the region applies now (`ekey_...`). While a replacement key is `pending` or `failed`, this is the previous key. `null` when the region applies no key.

          - `error: string or null`

            Why Google Cloud KMS refused the region's latest use of the key. `null` when the region has no refusal to report. A `null` does not mean that the key works.

          - `last_checked_at: string or null`

            When the region last got a successful answer from Google Cloud KMS for the key, in RFC 3339 format. `null` when it has none to report.

            format: date-time

          - `validated_at: string`

            When the status last became `active`, in RFC 3339 format.

            format: date-time

        - `BetaGoogleManagedCMEKRegionFailed object`

          The region stopped retrying validation before the configured key passed. To restart validation, send the region a key again. It can be the same key.

          - `type: "failed"`

          - `effective_external_key_id: string or null`

            The ID of the External Key that the region applies now (`ekey_...`). While a replacement key is `pending` or `failed`, this is the previous key. `null` when the region applies no key.

          - `error: string`

            Why the region cannot use the configured key.

        - `BetaGoogleManagedCMEKRegionSuspended object`

          Anthropic has withdrawn or paused its approval of customer-managed keys for this profile, so the region does not apply the control.

          - `type: "suspended"`

          - `effective_external_key_id: string or null`

            The ID of the External Key that the region applies now (`ekey_...`). While a replacement key is `pending` or `failed`, this is the previous key. `null` when the region applies no key.

  - `storage: BetaGoogleManagedStorageControl`

    The customer-owned storage control: the end customer's Cloud Storage bucket that is set for each region.

    - `BetaGoogleManagedStorageDisabled object`

      The control is off and has no buckets.

      - `type: "disabled"`

      - `retired_buckets: array of BetaGoogleManagedRetiredBucket`

        Buckets that a region has retired, earliest `expires_at` first.

        - `bucket_name: string`

          The bucket's Cloud Storage name.

        - `expires_at: string`

          When this entry is removed, in RFC 3339 format.

          format: date-time

        - `project_number: string`

          The number of the Google Cloud project that holds the bucket, in decimal.

        - `region: string`

          The code of the region that retired the bucket.

    - `BetaGoogleManagedStorageEnabled object`

      The control is on and has a bucket for at least one region.

      - `type: "enabled"`

      - `buckets: map[BetaGoogleManagedStorageBucket]`

        The bucket configured for each region, keyed by region code. A region with no bucket is left out.

        - `bucket_name: string`

          The bucket's Cloud Storage name.

        - `kms_key_name: string or null`

          The resource name of the Cloud KMS key that the bucket encrypts objects under by default. `null` until the region has confirmed the bucket, and when the bucket has no default key.

        - `location: string or null`

          The bucket's location, as Cloud Storage reports it. `null` until the region has confirmed the bucket.

        - `project_id: string or null`

          The ID of the project that holds the bucket. `null` until the region has confirmed the bucket.

        - `project_number: string`

          The number of the Google Cloud project that holds the bucket, in decimal.

      - `retired_buckets: array of BetaGoogleManagedRetiredBucket`

        Buckets that a region has retired, earliest `expires_at` first.

        - `bucket_name: string`

          The bucket's Cloud Storage name.

        - `expires_at: string`

          When this entry is removed, in RFC 3339 format.

          format: date-time

        - `project_number: string`

          The number of the Google Cloud project that holds the bucket, in decimal.

        - `region: string`

          The code of the region that retired the bucket.

      - `status: map[BetaGoogleManagedStorageRegionStatus]`

        Each region's status for the control, keyed by region code. A region that your organization is not offered may have no entry, and Anthropic may add regions.

        - `BetaGoogleManagedStorageRegionNotConfigured object`

          No bucket is set for this region.

          - `type: "not_configured"`

          - `effective_bucket: BetaGoogleManagedBucketReference or null`

            The bucket that the region applies now. While a replacement bucket is `pending` or `failed`, this is the previous bucket. `null` when the region applies no bucket.

            - `bucket_name: string`

              The bucket's Cloud Storage name.

            - `project_number: string`

              The number of the Google Cloud project that holds the bucket, in decimal.

        - `BetaGoogleManagedStorageRegionPending object`

          The region is verifying the configured bucket.

          - `type: "pending"`

          - `effective_bucket: BetaGoogleManagedBucketReference or null`

            The bucket that the region applies now. While a replacement bucket is `pending` or `failed`, this is the previous bucket. `null` when the region applies no bucket.

          - `failed_checks: array of BetaGoogleManagedStorageFailedCheck`

            The checks that the latest reported verification attempt failed. Empty when none has failed.

            - `check: "label_mismatch" or "location_mismatch" or "encryption" or 8 more`

              Which check failed, such as `label_mismatch` or `grant_mismatch`. Anthropic may add values.

              - `"label_mismatch"`

              - `"location_mismatch"`

              - `"encryption"`

              - `"versioning"`

              - `"bucket_settings"`

              - `"lifecycle_rules"`

              - `"deletion_policy"`

              - `"grant_mismatch"`

              - `"kms_key_refused"`

              - `"probe_failed"`

              - `"project_not_verified"`

            - `message: string`

              What failed and, where the end customer can fix it, what to change.

            - `role: "ingest" or "read" or "maintenance" or 2 more or null`

              On a check about one of the accounts that Anthropic uses to reach the bucket, that account's kind of access, such as `ingest`. `null` on any other check. Anthropic may add values.

              - `"ingest"`

              - `"read"`

              - `"maintenance"`

              - `"media_erasure"`

              - `"verify"`

        - `BetaGoogleManagedStorageRegionActive object`

          The configured bucket passed verification, and the region applies it.

          - `type: "active"`

          - `effective_bucket: BetaGoogleManagedBucketReference or null`

            The bucket that the region applies now. While a replacement bucket is `pending` or `failed`, this is the previous bucket. `null` when the region applies no bucket.

          - `failed_checks: array of BetaGoogleManagedStorageFailedCheck`

            The checks that the latest reported daily verification failed. Empty when it passed.

            - `check: "label_mismatch" or "location_mismatch" or "encryption" or 8 more`

              Which check failed, such as `label_mismatch` or `grant_mismatch`. Anthropic may add values.

            - `message: string`

              What failed and, where the end customer can fix it, what to change.

            - `role: "ingest" or "read" or "maintenance" or 2 more or null`

              On a check about one of the accounts that Anthropic uses to reach the bucket, that account's kind of access, such as `ingest`. `null` on any other check. Anthropic may add values.

          - `validated_at: string`

            When the status last became `active`, in RFC 3339 format.

            format: date-time

        - `BetaGoogleManagedStorageRegionFailed object`

          The region stopped retrying verification before the configured bucket passed. To restart verification, send the region a bucket again. It can be the same bucket.

          - `type: "failed"`

          - `effective_bucket: BetaGoogleManagedBucketReference or null`

            The bucket that the region applies now. While a replacement bucket is `pending` or `failed`, this is the previous bucket. `null` when the region applies no bucket.

          - `failed_checks: array of BetaGoogleManagedStorageFailedCheck`

            The checks that the last reported verification attempt failed.

            - `check: "label_mismatch" or "location_mismatch" or "encryption" or 8 more`

              Which check failed, such as `label_mismatch` or `grant_mismatch`. Anthropic may add values.

            - `message: string`

              What failed and, where the end customer can fix it, what to change.

            - `role: "ingest" or "read" or "maintenance" or 2 more or null`

              On a check about one of the accounts that Anthropic uses to reach the bucket, that account's kind of access, such as `ingest`. `null` on any other check. Anthropic may add values.

        - `BetaGoogleManagedStorageRegionSuspended object`

          Anthropic has withdrawn or paused its approval of customer-owned storage for this profile, so the region does not apply the control.

          - `type: "suspended"`

          - `effective_bucket: BetaGoogleManagedBucketReference or null`

            The bucket that the region applies now. While a replacement bucket is `pending` or `failed`, this is the previous bucket. `null` when the region applies no bucket.

  - `updated_at: string`

    When an update last changed a control, or a region's status last changed, in RFC 3339 format. A region that starts or stops reading `suspended`, a change to `last_checked_at` alone, and the removal of a retired entry do not count.

    format: date-time

  - `user_profile_id: string`

    The ID of the user profile that these controls belong to (`uprof_...`).

#### Example

```bash
curl https://api.anthropic.com/v1/user_profiles/$USER_PROFILE_ID/providers/google/data_controls \
    -H 'anthropic-version: 2026-10-21' \
    -H 'anthropic-beta: user-profiles-2026-09-04,google-managed-data-controls-2026-09-01' \
    -H "Authorization: Bearer $ANTHROPIC_API_KEY"
```

##### Response (200)

```json
{
  "bucket_label_value": "2f6d8c3a-91b4-4e57-8a0c-d5e1f7b3a924",
  "cmek": {
    "retired_keys": [
      {
        "expires_at": "2026-09-29T09:14:03Z",
        "external_key_id": "ekey_01SDCCSbTxrXDpWc1phhtcfK",
        "region": "us"
      }
    ],
    "type": "disabled"
  },
  "storage": {
    "retired_buckets": [],
    "type": "disabled"
  },
  "type": "google_managed_data_controls",
  "updated_at": "2026-08-30T09:14:03Z",
  "user_profile_id": "uprof_011CZkZCu8hGbp5mYRQgUmz9"
}
```

### Update Google-Managed Data Controls

**POST** `/v1/user_profiles/{user_profile_id}/providers/google/data_controls`

Turn a control on or off, or change the key or bucket set for a region. Controls and regions that you leave out stay as they are.

#### Path parameters

- `user_profile_id: string`

  The ID of the user profile whose Google-managed data controls to update (`uprof_...`).

#### Headers

- `"anthropic-version": optional string`

  The version of the Claude API you want to use.

  Read more about versioning and our version history [here](https://platform.claude.com/docs/en/api/versioning?sdk=http).

- `"anthropic-beta": optional array of AnthropicBeta`

  This endpoint is in beta: requests must send `google-managed-data-controls-2026-09-01` in this header.

  - `string`

  - `"computer-use-2024-10-22"`

  - `"computer-use-2025-01-24"`

  - `"output-128k-2025-02-19"`

  - `"mcp-client-2025-04-04"`

  - `"mcp-client-2025-11-20"`

  - `"dev-full-thinking-2025-05-14"`

  - `"interleaved-thinking-2025-05-14"`

  - `"code-execution-2025-05-22"`

  - `"context-1m-2025-08-07"`

  - `"context-management-2025-06-27"`

  - `"model-context-window-exceeded-2025-08-26"`

  - `"fast-mode-2026-02-01"`

  - `"output-300k-2026-03-24"`

  - `"user-profiles-2026-03-24"`

  - `"user-profiles-2026-08-18"`

  - `"user-profiles-2026-09-04"`

  - `"advisor-tool-2026-03-01"`

  - `"managed-agents-2026-04-01"`

  - `"dreaming-2026-04-21"`

  - `"thinking-token-count-2026-05-13"`

  - `"server-side-fallback-2026-06-01"`

  - `"server-side-fallback-2026-07-01"`

  - `"fallback-credit-2026-06-01"`

  - `"fallback-credit-2026-07-01"`

  - `"agent-memory-2026-07-22"`

  - `"mid-conversation-tool-changes-2026-07-01"`

  - `"compact-2026-01-12"`

  - `"computer-use-2025-11-24"`

  - `"mcp-tunnels-2026-06-22"`

  - `"structured-outputs-2025-11-13"`

  - `"task-budgets-2026-03-13"`

  - `"thinking-display-updates-2026-08-18"`

  - `"mid-conversation-output-config-2026-07-01"`

  - `"thinking-binding-controls-2026-08-01"`

  - `"mid-conversation-system-clear-at-2026-08-21"`

  - `"compact-2026-09-04"`

  - `"inline-tools-2026-09-15"`

  - `"mcp-client-2026-09-15"`

  - `"ce-plugins-2026-09-01"`

  - `"spend-limit-reads-2026-09-26"`

  - `"telemetry-destinations-2026-08-11"`

  - `"webhooks-2026-10-07"`

  - `"admin-user-sign-out-2026-10-08"`

  - `"message-threads-2026-08-12"`

  - `"analytics-usage-cost-2026-08-24"`

  - `"experimental-claude-tag-2026-10-21"`

  - `"admin-ip-allowlist-2026-10-22"`

  - `"ce-claude-code-managed-settings-2026-10-06"`

  - `"ce-connectors-2026-09-16"`

  - `"ce-project-tags-2026-10-09"`

  - `"efs-2026-10-01"`

  - `"google-managed-data-controls-2026-09-01"`

  - `"mcp-client-2026-11-21"`

  - `"platform-efs-attestation-2026-11-05"`

  - `"resumption-2026-10-08"`

  - `"thinking-display-titles-2026-12-01"`

  - `"user-profiles-billing-2026-10-01"`

- `"anthropic-workspace-id": optional string`

  Optional header to select the Workspace for this request. The value is a Workspace ID (for example, `wrkspc_011CZkZaBF1tNoB5wlCeusgy`).

  Only needed for credentials that can act on more than one Workspace. A credential that belongs to a specific Workspace may omit it; if sent, it must match that Workspace.

#### Body parameters

- `cmek: optional BetaGoogleManagedCMEKControlParams`

  The customer-managed encryption key control. Leave it out to keep the control as it is. Send `cmek`, `storage`, or both.

  - `BetaGoogleManagedCMEKDisabledParams object`

    Turns the control off and removes every region's key.

    - `type: "disabled"`

  - `BetaGoogleManagedCMEKEnabledParams object`

    Turns the control on, or changes its keys while it is on.

    - `type: "enabled"`

    - `external_key_ids: optional map[string] or null`

      The External Key to use in each region, keyed by region code, such as `us` or `eu`. An External Key ID (`ekey_...`) sets that region's key, `null` removes it, and a region you leave out keeps its key. While the control is on, at least one region must have a key.

- `storage: optional BetaGoogleManagedStorageControlParams`

  The customer-owned storage control. Leave it out to keep the control as it is. Send `cmek`, `storage`, or both.

  - `BetaGoogleManagedStorageDisabledParams object`

    Turns the control off and removes every region's bucket.

    - `type: "disabled"`

  - `BetaGoogleManagedStorageEnabledParams object`

    Turns the control on, or changes its buckets while it is on.

    - `type: "enabled"`

    - `buckets: optional map[BetaGoogleManagedBucketReference]`

      The bucket to use in each region, keyed by region code, such as `us` or `eu`. An object with `project_number` and `bucket_name` sets that region's bucket, `null` removes it, and a region you leave out keeps its bucket. A bucket can serve only one region. While the control is on, at least one region must have a bucket.

      - `bucket_name: string`

        The bucket's Cloud Storage name.

      - `project_number: string`

        The number of the Google Cloud project that holds the bucket, in decimal.

#### Returns

- `BetaGoogleManagedDataControls object`

  A user profile's encryption key and storage bucket settings for Claude on Google Cloud's Agent Platform. Every user profile has one of these objects. You can read and update it, but not create or delete it. Keys and buckets are set for each region. A request's region depends on the Google endpoint it is sent to: `us` is the US multi-region endpoint and the regional endpoint of every location whose name starts with `us-`, `eu` is the EU multi-region endpoint and the regional endpoint of every location whose name starts with `europe-`, `sg` is the `asia-southeast1` regional endpoint, and `global` is the global endpoint, wherever Google serves the request. Anthropic may add regions.

  - `type: "google_managed_data_controls"`

    Object type. Always `google_managed_data_controls`.

  - `bucket_label_value: string`

    The label value that every bucket set up for this profile must have. It never changes.

  - `cmek: BetaGoogleManagedCMEKControl`

    The customer-managed encryption key control: the key in the end customer's Google Cloud KMS that is set for each region.

    - `BetaGoogleManagedCMEKDisabled object`

      The control is off and has no keys.

      - `type: "disabled"`

      - `retired_keys: array of BetaGoogleManagedRetiredKey`

        Keys that a region has retired, earliest `expires_at` first.

        - `expires_at: string`

          When this entry is removed, in RFC 3339 format.

          format: date-time

        - `external_key_id: string`

          The ID of the retired External Key (`ekey_...`).

        - `region: string`

          The code of the region that retired the key.

    - `BetaGoogleManagedCMEKEnabled object`

      The control is on and has a key for at least one region.

      - `type: "enabled"`

      - `external_key_ids: map[string]`

        The ID of the External Key configured for each region (`ekey_...`), keyed by region code. A region with no key is left out.

      - `retired_keys: array of BetaGoogleManagedRetiredKey`

        Keys that a region has retired, earliest `expires_at` first.

        - `expires_at: string`

          When this entry is removed, in RFC 3339 format.

          format: date-time

        - `external_key_id: string`

          The ID of the retired External Key (`ekey_...`).

        - `region: string`

          The code of the region that retired the key.

      - `status: map[BetaGoogleManagedCMEKRegionStatus]`

        Each region's status for the control, keyed by region code. A region that your organization is not offered may have no entry, and Anthropic may add regions.

        - `BetaGoogleManagedCMEKRegionNotConfigured object`

          No key is set for this region.

          - `type: "not_configured"`

          - `effective_external_key_id: string or null`

            The ID of the External Key that the region applies now (`ekey_...`). While a replacement key is `pending` or `failed`, this is the previous key. `null` when the region applies no key.

        - `BetaGoogleManagedCMEKRegionPending object`

          The region is validating the configured key, or the key has passed validation and the region has not started to apply it.

          - `type: "pending"`

          - `effective_external_key_id: string or null`

            The ID of the External Key that the region applies now (`ekey_...`). While a replacement key is `pending` or `failed`, this is the previous key. `null` when the region applies no key.

          - `error: string or null`

            Why the latest validation attempt failed. `null` when no attempt has failed.

        - `BetaGoogleManagedCMEKRegionActive object`

          The configured key passed validation, and the region applies it.

          - `type: "active"`

          - `effective_external_key_id: string or null`

            The ID of the External Key that the region applies now (`ekey_...`). While a replacement key is `pending` or `failed`, this is the previous key. `null` when the region applies no key.

          - `error: string or null`

            Why Google Cloud KMS refused the region's latest use of the key. `null` when the region has no refusal to report. A `null` does not mean that the key works.

          - `last_checked_at: string or null`

            When the region last got a successful answer from Google Cloud KMS for the key, in RFC 3339 format. `null` when it has none to report.

            format: date-time

          - `validated_at: string`

            When the status last became `active`, in RFC 3339 format.

            format: date-time

        - `BetaGoogleManagedCMEKRegionFailed object`

          The region stopped retrying validation before the configured key passed. To restart validation, send the region a key again. It can be the same key.

          - `type: "failed"`

          - `effective_external_key_id: string or null`

            The ID of the External Key that the region applies now (`ekey_...`). While a replacement key is `pending` or `failed`, this is the previous key. `null` when the region applies no key.

          - `error: string`

            Why the region cannot use the configured key.

        - `BetaGoogleManagedCMEKRegionSuspended object`

          Anthropic has withdrawn or paused its approval of customer-managed keys for this profile, so the region does not apply the control.

          - `type: "suspended"`

          - `effective_external_key_id: string or null`

            The ID of the External Key that the region applies now (`ekey_...`). While a replacement key is `pending` or `failed`, this is the previous key. `null` when the region applies no key.

  - `storage: BetaGoogleManagedStorageControl`

    The customer-owned storage control: the end customer's Cloud Storage bucket that is set for each region.

    - `BetaGoogleManagedStorageDisabled object`

      The control is off and has no buckets.

      - `type: "disabled"`

      - `retired_buckets: array of BetaGoogleManagedRetiredBucket`

        Buckets that a region has retired, earliest `expires_at` first.

        - `bucket_name: string`

          The bucket's Cloud Storage name.

        - `expires_at: string`

          When this entry is removed, in RFC 3339 format.

          format: date-time

        - `project_number: string`

          The number of the Google Cloud project that holds the bucket, in decimal.

        - `region: string`

          The code of the region that retired the bucket.

    - `BetaGoogleManagedStorageEnabled object`

      The control is on and has a bucket for at least one region.

      - `type: "enabled"`

      - `buckets: map[BetaGoogleManagedStorageBucket]`

        The bucket configured for each region, keyed by region code. A region with no bucket is left out.

        - `bucket_name: string`

          The bucket's Cloud Storage name.

        - `kms_key_name: string or null`

          The resource name of the Cloud KMS key that the bucket encrypts objects under by default. `null` until the region has confirmed the bucket, and when the bucket has no default key.

        - `location: string or null`

          The bucket's location, as Cloud Storage reports it. `null` until the region has confirmed the bucket.

        - `project_id: string or null`

          The ID of the project that holds the bucket. `null` until the region has confirmed the bucket.

        - `project_number: string`

          The number of the Google Cloud project that holds the bucket, in decimal.

      - `retired_buckets: array of BetaGoogleManagedRetiredBucket`

        Buckets that a region has retired, earliest `expires_at` first.

        - `bucket_name: string`

          The bucket's Cloud Storage name.

        - `expires_at: string`

          When this entry is removed, in RFC 3339 format.

          format: date-time

        - `project_number: string`

          The number of the Google Cloud project that holds the bucket, in decimal.

        - `region: string`

          The code of the region that retired the bucket.

      - `status: map[BetaGoogleManagedStorageRegionStatus]`

        Each region's status for the control, keyed by region code. A region that your organization is not offered may have no entry, and Anthropic may add regions.

        - `BetaGoogleManagedStorageRegionNotConfigured object`

          No bucket is set for this region.

          - `type: "not_configured"`

          - `effective_bucket: BetaGoogleManagedBucketReference or null`

            The bucket that the region applies now. While a replacement bucket is `pending` or `failed`, this is the previous bucket. `null` when the region applies no bucket.

            - `bucket_name: string`

              The bucket's Cloud Storage name.

            - `project_number: string`

              The number of the Google Cloud project that holds the bucket, in decimal.

        - `BetaGoogleManagedStorageRegionPending object`

          The region is verifying the configured bucket.

          - `type: "pending"`

          - `effective_bucket: BetaGoogleManagedBucketReference or null`

            The bucket that the region applies now. While a replacement bucket is `pending` or `failed`, this is the previous bucket. `null` when the region applies no bucket.

          - `failed_checks: array of BetaGoogleManagedStorageFailedCheck`

            The checks that the latest reported verification attempt failed. Empty when none has failed.

            - `check: "label_mismatch" or "location_mismatch" or "encryption" or 8 more`

              Which check failed, such as `label_mismatch` or `grant_mismatch`. Anthropic may add values.

              - `"label_mismatch"`

              - `"location_mismatch"`

              - `"encryption"`

              - `"versioning"`

              - `"bucket_settings"`

              - `"lifecycle_rules"`

              - `"deletion_policy"`

              - `"grant_mismatch"`

              - `"kms_key_refused"`

              - `"probe_failed"`

              - `"project_not_verified"`

            - `message: string`

              What failed and, where the end customer can fix it, what to change.

            - `role: "ingest" or "read" or "maintenance" or 2 more or null`

              On a check about one of the accounts that Anthropic uses to reach the bucket, that account's kind of access, such as `ingest`. `null` on any other check. Anthropic may add values.

              - `"ingest"`

              - `"read"`

              - `"maintenance"`

              - `"media_erasure"`

              - `"verify"`

        - `BetaGoogleManagedStorageRegionActive object`

          The configured bucket passed verification, and the region applies it.

          - `type: "active"`

          - `effective_bucket: BetaGoogleManagedBucketReference or null`

            The bucket that the region applies now. While a replacement bucket is `pending` or `failed`, this is the previous bucket. `null` when the region applies no bucket.

          - `failed_checks: array of BetaGoogleManagedStorageFailedCheck`

            The checks that the latest reported daily verification failed. Empty when it passed.

            - `check: "label_mismatch" or "location_mismatch" or "encryption" or 8 more`

              Which check failed, such as `label_mismatch` or `grant_mismatch`. Anthropic may add values.

            - `message: string`

              What failed and, where the end customer can fix it, what to change.

            - `role: "ingest" or "read" or "maintenance" or 2 more or null`

              On a check about one of the accounts that Anthropic uses to reach the bucket, that account's kind of access, such as `ingest`. `null` on any other check. Anthropic may add values.

          - `validated_at: string`

            When the status last became `active`, in RFC 3339 format.

            format: date-time

        - `BetaGoogleManagedStorageRegionFailed object`

          The region stopped retrying verification before the configured bucket passed. To restart verification, send the region a bucket again. It can be the same bucket.

          - `type: "failed"`

          - `effective_bucket: BetaGoogleManagedBucketReference or null`

            The bucket that the region applies now. While a replacement bucket is `pending` or `failed`, this is the previous bucket. `null` when the region applies no bucket.

          - `failed_checks: array of BetaGoogleManagedStorageFailedCheck`

            The checks that the last reported verification attempt failed.

            - `check: "label_mismatch" or "location_mismatch" or "encryption" or 8 more`

              Which check failed, such as `label_mismatch` or `grant_mismatch`. Anthropic may add values.

            - `message: string`

              What failed and, where the end customer can fix it, what to change.

            - `role: "ingest" or "read" or "maintenance" or 2 more or null`

              On a check about one of the accounts that Anthropic uses to reach the bucket, that account's kind of access, such as `ingest`. `null` on any other check. Anthropic may add values.

        - `BetaGoogleManagedStorageRegionSuspended object`

          Anthropic has withdrawn or paused its approval of customer-owned storage for this profile, so the region does not apply the control.

          - `type: "suspended"`

          - `effective_bucket: BetaGoogleManagedBucketReference or null`

            The bucket that the region applies now. While a replacement bucket is `pending` or `failed`, this is the previous bucket. `null` when the region applies no bucket.

  - `updated_at: string`

    When an update last changed a control, or a region's status last changed, in RFC 3339 format. A region that starts or stops reading `suspended`, a change to `last_checked_at` alone, and the removal of a retired entry do not count.

    format: date-time

  - `user_profile_id: string`

    The ID of the user profile that these controls belong to (`uprof_...`).

#### Example

```bash
curl https://api.anthropic.com/v1/user_profiles/$USER_PROFILE_ID/providers/google/data_controls \
    -H 'Content-Type: application/json' \
    -H 'anthropic-version: 2026-10-21' \
    -H 'anthropic-beta: user-profiles-2026-09-04,google-managed-data-controls-2026-09-01' \
    -H "Authorization: Bearer $ANTHROPIC_API_KEY" \
    -d '{
          "cmek": {
            "type": "enabled",
            "external_key_ids": {
              "us": "ekey_01SDCCSbTxrXDpWc1phhtcfK"
            }
          }
        }'
```

##### Response (200)

```json
{
  "bucket_label_value": "2f6d8c3a-91b4-4e57-8a0c-d5e1f7b3a924",
  "cmek": {
    "retired_keys": [
      {
        "expires_at": "2026-09-29T09:14:03Z",
        "external_key_id": "ekey_01SDCCSbTxrXDpWc1phhtcfK",
        "region": "us"
      }
    ],
    "type": "disabled"
  },
  "storage": {
    "retired_buckets": [],
    "type": "disabled"
  },
  "type": "google_managed_data_controls",
  "updated_at": "2026-08-30T09:14:03Z",
  "user_profile_id": "uprof_011CZkZCu8hGbp5mYRQgUmz9"
}
```