---
title: User Usage Report
url: https://platform.claude.com/docs/en/api/beta/organization/analytics/user_usage_report
---

# User Usage Report

## Get Per-User Token Usage

**GET** `/v1/organizations/analytics/user_usage_report`

[Legacy] Get per-user token usage across a date range.

Returns usage per user, ranked by the chosen token metric; `group_by[]` or `bucket_width` splits a user across several rows. Use this to see which users consume the most tokens. Only usage attributed to a user account is included, so usage with no user account, such as Code Review usage and Claude Tag usage in Slack channels, is left out. Claude Tag one-to-one direct messages are included, with product `claude-tag`, only for members who have connected a Claude account. To see all usage by product, call `GET /v1/organizations/analytics/usage_report` with `group_by[]=product`. Available to organizations on a Claude Enterprise plan. Requires an API key with the `read:analytics` scope.

This endpoint is one of the legacy Claude Enterprise usage and cost reports. For new integrations, use [`GET /v1/organizations/analytics/usage`](https://platform.claude.com/docs/en/api/beta/organization/analytics/usage/list?sdk=http) in the Usage and Cost Analytics API instead. To move an existing integration, see [Migrate from the Claude Enterprise usage and cost reports](https://platform.claude.com/docs/en/manage-claude/usage-cost-analytics-api?sdk=http#migrate-from-enterprise-analytics-reports).

### Query parameters

- `starting_at: string`

  Start of range, inclusive. RFC 3339 tz-aware. Must be no earlier than 2026-01-01T00:00:00Z and, on the first page, on a UTC day no more than 456 days before the current UTC day.

  format: date-time

- `bucket_width: optional "1d" or "1h" or "1m"`

  Time-bucket granularity. When set, each row's `starting_at` and `ending_at` are populated and one actor may span several rows (one per time bucket with usage). The time bucket counts toward `limit`, so one page can return multiple rows for the same actor. `ending_at` is required when `bucket_width` is set, and with `bucket_width="1m"` the range may span at most 24 hours. When omitted, each row aggregates the requested range with `starting_at` and `ending_at` each rounded down to the hour.

  - `"1d"`

  - `"1h"`

  - `"1m"`

- `"claude_tag_categories[]": optional array of BetaAnalyticsClaudeTagCategory`

  Filter to Claude Tag (Claude in Slack) usage in specific spend categories. Usage with no category never matches. Use `group_by[]=claude_tag_category` to break out per-category values.

  maxItems: 100

  - `"dm"`

  - `"engaged"`

  - `"monitoring"`

  - `"proactive"`

  - `"scheduled"`

- `"claude_tag_user_ids[]": optional array of string`

  Filter to Claude Tag (Claude in Slack) usage attributed to specific Slack users, by Slack user ID (for example `U0123ABCDEF`), not claude.ai user ID. Usage that is not Claude Tag, and Claude Tag usage not attributed to a single user, never matches. Use `group_by[]=claude_tag_user_id` to break out per-user values.

  maxItems: 100

- `"context_windows[]": optional array of BetaAnalyticsContextWindow`

  Filter to specific context-window pricing tiers. Use `group_by[]=context_window` to break out per-tier values.

  maxItems: 100

  - `"0-200k"`

  - `"200k-1M"`

- `ending_at: optional string`

  End of range, exclusive. When omitted, defaults to the earlier of now and `starting_at` + 31 days. The range may span at most 31 days. A `starting_at` or `ending_at` in the last second of a minute, such as 23:59:59, counts as the start of the next minute.

  format: date-time

- `exclude_deleted_users: optional boolean`

  If true, omit rows for users who are deleted (`deleted: true`). A page may contain fewer than `limit` rows; use `has_more` and `next_page` to paginate as usual.

  default: false

- `"group_by[]": optional array of "claude_tag_category" or "claude_tag_user_id" or "context_window" or 6 more`

  Break each actor's row out by the given dimensions. Accepts the same values as the bucketed `/usage_report` endpoint. `limit` bounds (actor × time bucket × dimension) rows — with dimensions or `bucket_width` present, one actor may span several rows.

  maxItems: 100

  - `"claude_tag_category"`

  - `"claude_tag_user_id"`

  - `"context_window"`

  - `"inference_geo"`

  - `"model"`

  - `"product"`

  - `"rbac_group_id"`

  - `"slack_channel_id"`

  - `"speed"`

- `"inference_geos[]": optional array of BetaAnalyticsInferenceGeoFilter`

  Filter to specific inference regions. `not_available` matches rows where the region is unset. Use `group_by[]=inference_geo` to break out per-region values.

  maxItems: 100

  - `"global"`

  - `"not_available"`

  - `"us"`

- `limit: optional number`

  Number of rows per page (1-1000, default 20). One row per actor unless `group_by[]` or `bucket_width` splits an actor across rows; `cost_type`/`token_type` fan-out rows (cost endpoint only) are the exception — they do not count toward this limit, so `data` can exceed it.

  default: 20, minimum: 1, maximum: 1000

- `"models[]": optional array of string`

  Models to include. Defaults to all models. Use `group_by[]=model` to break out per-model values.

  maxItems: 100

- `order: optional "asc" or "desc"`

  Sort direction. Defaults to `desc`.

  default: desc

  - `"asc"`

  - `"desc"`

- `order_by: optional "output_tokens" or "requests" or "total_tokens" or "uncached_input_tokens"`

  Metric to rank actors by. Defaults to `total_tokens`.

  default: total_tokens

  - `"output_tokens"`

  - `"requests"`

  - `"total_tokens"`

  - `"uncached_input_tokens"`

- `page: optional string`

  Opaque cursor from a previous response's `next_page` field.

- `"products[]": optional array of BetaAnalyticsProductFilter`

  Product surfaces to include. Defaults to all products.

  maxItems: 100

  - `"chat"`

  - `"chat_cowork_unified"`

  - `"claude-tag"`

  - `"claude_code"`

  - `"claude_design"`

  - `"claude_in_chrome"`

  - `"claude_meetings"`

  - `"cowork"`

  - `"office_agent"`

  - `"science"`

- `"rbac_group_ids[]": optional array of string`

  Filter to usage attributed to specific RBAC groups. Accepts tagged RBAC group IDs (`rbac_group_...`) or bare group UUIDs. A row matches when the user belonged to any of the listed groups on the (UTC) day the usage occurred; usage with no group attribution never matches.

  maxItems: 100

- `"slack_channel_ids[]": optional array of string`

  Filter to usage originating from specific Slack channels. Use `group_by[]=slack_channel_id` to break out per-channel values.

  maxItems: 100

- `"speeds[]": optional array of "fast" or "standard"`

  Filter to fast or standard inference mode. Use `group_by[]=speed` to break out per-mode values.

  maxItems: 100

  - `"fast"`

  - `"standard"`

- `"user_ids[]": optional array of string`

  Filter to specific users by tagged user ID.

  maxItems: 100

### Headers

- `"anthropic-version": optional string`

  The version of the Claude API you want to use.

  Read more about versioning and our version history [here](https://platform.claude.com/docs/en/api/versioning?sdk=http).

### Returns

- `data: array of BetaAnalyticsUsageUsersItem`

  Rows for this page, ranked by `order_by` in the `order` direction. One row per user, or several per user when `group_by[]` or `bucket_width` breaks that user's usage or cost out across rows. Rows split out by `cost_type` or `token_type` (cost endpoint only) stay adjacent and are ranked as one unit.

  - `actor: BetaAnalyticsUserActor`

    The user this row's usage or cost is attributed to. Always a `user_actor`.

    - `BetaAnalyticsUserActor object`

      - `type: "user_actor"`

        Actor type. Always `"user_actor"`.

      - `deleted: boolean`

        True when the account has been deleted, or when the user is no longer a member of the organization or its associated organizations (for example, their membership was removed or they were deprovisioned via your identity provider). `email_address` and `name` follow the rules described on those fields. The `user_id` is still populated for reconciliation.

      - `email_address: string or null`

        The user's email address, including for most users who are no longer members of the organization or its associated organizations. Null when the account has been deleted and for system-minted service accounts, which have no person's mailbox behind them (check `name`). Can also be withheld (null) for a user who is no longer a member.

      - `name: string or null`

        The user's full name. Null when the user has not set a name. Returns `"Deleted User"` when the account itself has been deleted, or when the user is no longer a member of the organization or its associated organizations and the organization has chosen to hide the names of removed users. Otherwise, the name stays populated for removed users, unless `email_address` is withheld. The name is then null too. Rows for system-minted service accounts render the service name (for example, `"Claude Security"`) or null.

      - `user_id: string`

        Tagged user ID.

  - `cache_creation: BetaCacheCreation`

    The number of input tokens for cache creation.

    - `ephemeral_1h_input_tokens: number`

      The number of input tokens used to create the 1 hour cache entry.

      default: 0, minimum: 0

    - `ephemeral_5m_input_tokens: number`

      The number of input tokens used to create the 5 minute cache entry.

      default: 0, minimum: 0

  - `cache_read_input_tokens: number`

    The number of input tokens read from the cache.

  - `claude_tag_category: BetaAnalyticsClaudeTagCategory or null`

    Claude Tag (Claude in Slack) spend category: `engaged` (a person addressed Claude in a channel or thread), `proactive` (Claude responded without being addressed), `scheduled` (a scheduled routine ran), `monitoring` (Claude watching a channel it was asked to monitor), or `dm` (direct messages with Claude). Populated only when `claude_tag_category` is in `group_by[]`; null for usage that is not Claude Tag. New categories may be added over time.

    - `"dm"`

    - `"engaged"`

    - `"monitoring"`

    - `"proactive"`

    - `"scheduled"`

  - `claude_tag_user_id: string or null`

    Slack user ID (for example `U0123ABCDEF`) of the member the Claude Tag (Claude in Slack) usage is attributed to, not a claude.ai user ID. Populated only when `claude_tag_user_id` is in `group_by[]`; null for usage that is not Claude Tag and for Claude Tag usage that is not attributed to a single user (for example `monitoring`, and `proactive` usage Claude initiated), so per-user rows can sum to less than the Claude Tag total. Cannot be combined with `group_by[]=rbac_group_id` or the `rbac_group_ids[]` filter.

  - `context_window: BetaAnalyticsContextWindow or null`

    Context-window pricing tier of the usage or cost. Null unless `context_window` is in `group_by[]`; it can also be null on grouped rows with no context-window tier, such as code execution.

    - `"0-200k"`

    - `"200k-1M"`

  - `ending_at: string or null`

    End of the row's UTC time bucket (exclusive), as an RFC 3339 timestamp; equal to `starting_at` plus one `bucket_width`. Null unless `bucket_width` is set.

    format: date-time

  - `inference_geo: "global" or "us" or null`

    Inference region of the usage or cost. Null unless `inference_geo` is in `group_by[]`; it can also be null on grouped rows where the region is not set (the rows that `inference_geos[]=not_available` matches).

    - `"global"`

    - `"us"`

  - `model: string or null`

    Model that produced the usage or cost, as a model name in the form the `models[]` filter accepts (for example, `claude-opus-5-5`). Null unless `model` is in `group_by[]`; it can also be null on grouped rows whose usage or cost is not attributed to a specific model, such as code execution or some flat fees.

  - `output_tokens: number`

    The number of output tokens generated.

  - `product: string or null`

    Product surface that produced the usage or cost. Null unless product is in `group_by[]`; it can also be null on grouped rows whose usage cannot be attributed to a known surface. Values include `chat`, `claude_code`, `cowork`, `office_agent`, `claude_in_chrome`, `claude_design`, `claude-tag`, `chat_cowork_unified`, `claude_meetings`, and `science`. `claude-tag` is Claude Tag, the Claude product in Slack. `chat_cowork_unified` is Chat and Cowork unified, Cowork's features inside claude.ai chat: chat and Cowork usage by a member who has it turned on is reported under this value instead of `chat` or `cowork`. It is accepted as a filter only where Chat and Cowork unified is available. `claude_meetings` is work that Claude Meetings runs for the organization rather than for a user account. Some of that work is reported under `claude_code` instead, including work from before the organization's reports began to show `claude_meetings`. Other Claude Meetings usage, such as Claude using a member's connectors in a meeting, is reported as a member's own usage and not under `claude_meetings`. `science` is Claude Science. Use of the Claude Science plugin in chat and Cowork can be reported under `chat`, `cowork`, or `chat_cowork_unified` instead. `cc_security_autopatch` is work that Claude Security runs for the organization. Some unattributed usage is reported as "other".

  - `rbac_group_id: string or null`

    RBAC group (team) the usage is attributed to, in the public tagged `rbac_group_...` spelling — the same spelling the activity resources use for this key, so the same team has one id across resources and it round-trips as an `rbac_group_ids[]` filter value. Populated only when `rbac_group_id` is in `group_by[]`. Any-membership semantics: a user in several groups contributes their full usage to each of those groups' rows, so the named-group rows overlap and their sum can exceed the org total. A null value is the single unassigned row: users in no group on that (UTC) day. For the true org total, run the same query without `group_by[]`.

  - `requests: number or null`

    Number of API requests in this row's scope. For sandbox / code-execution events, this counts execution spans rather than HTTP requests (these rows surface with `product: null`).

  - `server_tool_use: BetaAnalyticsServerToolUse`

    Server-side tool usage metrics.

    - `web_search_requests: number`

      The number of web search requests made.

  - `slack_channel_id: string or null`

    Slack channel the usage originated from. Populated only when `slack_channel_id` is in `group_by[]`; null for usage outside Slack, for some Claude Tag usage that has no channel recorded, and for usage recorded before channel attribution was enabled.

  - `speed: "fast" or "standard" or null`

    Inference speed mode of the usage or cost: `fast` or `standard`. Null unless `speed` is in `group_by[]`.

    - `"fast"`

    - `"standard"`

  - `starting_at: string or null`

    Start of the row's UTC time bucket (inclusive), as an RFC 3339 timestamp. Null unless `bucket_width` is set; without `bucket_width`, each row aggregates the requested range with `starting_at` and `ending_at` each rounded down to the hour.

    format: date-time

  - `total_tokens: number`

    Total token count across all token types. This is the value the default `order_by` (`total_tokens`) sorts on.

  - `uncached_input_tokens: number`

    The number of uncached input tokens processed.

- `data_refreshed_at: string or null`

  RFC 3339 timestamp of the export this response was served from. Null when no export yet covers any part of the requested range, in which case `data` is empty. Data beyond this watermark is incomplete; for stable results, set `ending_at` to this value or earlier. Data is typically refreshed every 4 hours. Values can be revised as late events arrive and reconciliation runs, until about 7 days after the end of the calendar month the usage falls in; for example, values for October 1 can change until about November 7.

  format: date-time

- `has_more: boolean`

  Whether another page is available. When true, pass `next_page` as the `page` parameter to fetch it.

- `next_page: string or null`

  Opaque cursor for the next page, or null when `has_more` is false. Pass it as the `page` parameter, keeping the other parameters unchanged. A cursor can expire after the underlying data refreshes; the request then returns HTTP 410 and pagination must restart from the first page.

- `organization_id: string`

  ID of the Organization.

### Example

```bash
curl -G https://api.anthropic.com/v1/organizations/analytics/user_usage_report \
    -H 'anthropic-version: 2026-10-21' \
    -H "Authorization: Bearer $ANTHROPIC_API_KEY" \
    -d 'starting_at=2026-09-01T00:00:00Z'
```

#### Response (200)

```json
{
  "data": [
    {
      "actor": {
        "deleted": true,
        "email_address": "jane@example.com",
        "name": "Jane Smith",
        "type": "user_actor",
        "user_id": "user_01AbCdEfGhIjKlMnOpQrSt"
      },
      "cache_creation": {
        "ephemeral_1h_input_tokens": 0,
        "ephemeral_5m_input_tokens": 0
      },
      "cache_read_input_tokens": 3200000,
      "claude_tag_category": "dm",
      "claude_tag_user_id": "U0123ABCDEF",
      "context_window": "0-200k",
      "ending_at": "2019-12-27T18:11:19.117Z",
      "inference_geo": "global",
      "model": "claude-opus-5-5",
      "output_tokens": 891000,
      "product": "chat",
      "rbac_group_id": "rbac_group_012rppKaSVsmTo6NqRDXQXNF",
      "requests": 128,
      "server_tool_use": {
        "web_search_requests": 10
      },
      "slack_channel_id": "C0123ABCDEF",
      "speed": "fast",
      "starting_at": "2019-12-27T18:11:19.117Z",
      "total_tokens": 5377000,
      "uncached_input_tokens": 1284500
    }
  ],
  "data_refreshed_at": "2019-12-27T18:11:19.117Z",
  "has_more": true,
  "next_page": "next_page",
  "organization_id": "org_013FP9SaFPBg7Kw7fetjn6cF"
}
```