---
title: Users
url: https://platform.claude.com/docs/en/api/beta/organization/users
---

# Users

## List Users

**GET** `/v1/organizations/users`

List the organization's members.

### Query parameters

- `after_id: optional string`

  ID of the object to use as a cursor for pagination. When provided, returns the page of results immediately after this object.

- `before_id: optional string`

  ID of the object to use as a cursor for pagination. When provided, returns the page of results immediately before this object.

- `email: optional string`

  Filter by user email.

  format: email

- `limit: optional number`

  Number of items to return per page.

  Defaults to `20`. Ranges from `1` to `1000`.

  default: 20, minimum: 1, maximum: 1000

- `"roles[]": optional array of string`

  Filter to items whose `role` equals one of the supplied values. Repeatable; values are OR'ed together.

  Accepted values depend on the organization type: Console and API organizations accept `user`, `developer`, `billing`, `admin`, and `claude_code_user`; Claude Enterprise organizations accept `user`, `owner`, `primary_owner`, `membership_admin`, and `managed`.

### Headers

- `"anthropic-version": optional string`

  The version of the Claude API you want to use.

  Read more about versioning and our version history [here](https://platform.claude.com/docs/en/api/versioning?sdk=http).

### Returns

- `data: array of BetaOrganizationUser`

  - `type: "user"`

    Object type.

    For Users, this is always `"user"`.

    default: user

  - `id: string`

    ID of the User.

  - `added_at: string`

    RFC 3339 datetime string indicating when the User joined the Organization.

    format: date-time

  - `email: string`

    Email of the User.

  - `name: string`

    Name of the User.

  - `role: BetaOrganizationRole`

    Organization role of the User.

    - `"admin"`

    - `"billing"`

    - `"claude_code_user"`

    - `"developer"`

    - `"managed"`

    - `"membership_admin"`

    - `"owner"`

    - `"primary_owner"`

    - `"user"`

- `first_id: string or null`

  First ID in the `data` list. Can be used as the `before_id` for the previous page.

- `has_more: boolean`

  Indicates if there are more results in the requested page direction.

- `last_id: string or null`

  Last ID in the `data` list. Can be used as the `after_id` for the next page.

### Example

```bash
curl https://api.anthropic.com/v1/organizations/users \
    -H 'anthropic-version: 2026-10-21' \
    -H "Authorization: Bearer $ANTHROPIC_API_KEY"
```

#### Response (200)

```json
{
  "data": [
    {
      "id": "user_01WxYzAbCdEfGhJkMnPqRsTu",
      "added_at": "2024-10-30T23:58:27.427722Z",
      "email": "user@example.com",
      "name": "Jane Doe",
      "role": "admin",
      "type": "user"
    }
  ],
  "first_id": "first_id",
  "has_more": true,
  "last_id": "last_id"
}
```

## Get User

**GET** `/v1/organizations/users/{user_id}`

Retrieve a member of the organization by user ID.

### Path parameters

- `user_id: string`

  ID of the User.

### Headers

- `"anthropic-version": optional string`

  The version of the Claude API you want to use.

  Read more about versioning and our version history [here](https://platform.claude.com/docs/en/api/versioning?sdk=http).

### Returns

- `BetaOrganizationUser object`

  - `type: "user"`

    Object type.

    For Users, this is always `"user"`.

    default: user

  - `id: string`

    ID of the User.

  - `added_at: string`

    RFC 3339 datetime string indicating when the User joined the Organization.

    format: date-time

  - `email: string`

    Email of the User.

  - `name: string`

    Name of the User.

  - `role: BetaOrganizationRole`

    Organization role of the User.

    - `"admin"`

    - `"billing"`

    - `"claude_code_user"`

    - `"developer"`

    - `"managed"`

    - `"membership_admin"`

    - `"owner"`

    - `"primary_owner"`

    - `"user"`

### Example

```bash
curl https://api.anthropic.com/v1/organizations/users/$USER_ID \
    -H 'anthropic-version: 2026-10-21' \
    -H "Authorization: Bearer $ANTHROPIC_API_KEY"
```

#### Response (200)

```json
{
  "id": "user_01WxYzAbCdEfGhJkMnPqRsTu",
  "added_at": "2024-10-30T23:58:27.427722Z",
  "email": "user@example.com",
  "name": "Jane Doe",
  "role": "admin",
  "type": "user"
}
```

## Update User

**POST** `/v1/organizations/users/{user_id}`

Update a member's organization role.

### Path parameters

- `user_id: string`

  ID of the User.

### Headers

- `"anthropic-version": optional string`

  The version of the Claude API you want to use.

  Read more about versioning and our version history [here](https://platform.claude.com/docs/en/api/versioning?sdk=http).

### Body parameters

- `role: "billing" or "claude_code_user" or "developer" or 2 more`

  New role for the User.

  The accepted values depend on the organization type. Console and API organizations accept `user`, `developer`, `billing`, and `claude_code_user`; `admin` cannot be assigned through the API. Claude Enterprise organizations accept `user` and `managed`; changing a User's role to `managed` requires the `write:rbac_groups` scope in addition to `write:members`.

  - `"billing"`

  - `"claude_code_user"`

  - `"developer"`

  - `"managed"`

  - `"user"`

### Returns

- `BetaOrganizationUser object`

  - `type: "user"`

    Object type.

    For Users, this is always `"user"`.

    default: user

  - `id: string`

    ID of the User.

  - `added_at: string`

    RFC 3339 datetime string indicating when the User joined the Organization.

    format: date-time

  - `email: string`

    Email of the User.

  - `name: string`

    Name of the User.

  - `role: BetaOrganizationRole`

    Organization role of the User.

    - `"admin"`

    - `"billing"`

    - `"claude_code_user"`

    - `"developer"`

    - `"managed"`

    - `"membership_admin"`

    - `"owner"`

    - `"primary_owner"`

    - `"user"`

### Errors

Any method can also return the general [HTTP errors](https://platform.claude.com/docs/en/api/errors?sdk=http).

Each code below is the value of `error.details.error_code` in the response body.

- `sandbox_egress_restricted` (HTTP status 403)

  The request came from a Claude sandbox with restricted network access, which is not allowed to make this request. Send it from outside the sandbox, or from a sandbox with unrestricted network access.

### Example

```bash
curl https://api.anthropic.com/v1/organizations/users/$USER_ID \
    -H 'Content-Type: application/json' \
    -H 'anthropic-version: 2026-10-21' \
    -H "Authorization: Bearer $ANTHROPIC_API_KEY" \
    -d '{
          "role": "user"
        }'
```

#### Response (200)

```json
{
  "id": "user_01WxYzAbCdEfGhJkMnPqRsTu",
  "added_at": "2024-10-30T23:58:27.427722Z",
  "email": "user@example.com",
  "name": "Jane Doe",
  "role": "admin",
  "type": "user"
}
```

## Remove User

**DELETE** `/v1/organizations/users/{user_id}`

Remove a member from the organization.

### Path parameters

- `user_id: string`

  ID of the User.

### Headers

- `"anthropic-version": optional string`

  The version of the Claude API you want to use.

  Read more about versioning and our version history [here](https://platform.claude.com/docs/en/api/versioning?sdk=http).

### Returns

- `type: "user_deleted"`

  Deleted object type.

  For Users, this is always `"user_deleted"`.

  default: user_deleted

- `user_id: string`

  ID of the User.

- `id: string`

  **Deprecated**: Use `user_id` instead; `id` always has the same value.

  ID of the User.

### Errors

Any method can also return the general [HTTP errors](https://platform.claude.com/docs/en/api/errors?sdk=http).

Each code below is the value of `error.details.error_code` in the response body.

- `cannot_remove_last_member` (HTTP status 400)

  The user is the organization's only member. Add another member before removing this one.

- `api_key_requester_unconfirmed` (HTTP status 403)

  The API could not confirm that this request came from your organization, so it refused a change to an API key. If you were updating an API key, the key did not change. If you were archiving a service account, it is archived, but some of its API keys are not. If you were removing a user, they are still a member, but they may be signed out and some of their API keys may be turned off. It is safe to send the same request again. If the error continues, contact Anthropic support and give them the `request_id` from this response.

- `sandbox_egress_restricted` (HTTP status 403)

  The request came from a Claude sandbox with restricted network access, which is not allowed to make this request. Send it from outside the sandbox, or from a sandbox with unrestricted network access.

- `concurrent_membership_change` (HTTP status 409)

  Another change to the organization's members is in progress. Retry the request once it completes.

### Example

```bash
curl https://api.anthropic.com/v1/organizations/users/$USER_ID \
    -X DELETE \
    -H 'anthropic-version: 2026-10-21' \
    -H "Authorization: Bearer $ANTHROPIC_API_KEY"
```

#### Response (200)

```json
{
  "id": "user_01WxYzAbCdEfGhJkMnPqRsTu",
  "type": "user_deleted",
  "user_id": "user_01WxYzAbCdEfGhJkMnPqRsTu"
}
```

## Sign Out User

**POST** `/v1/organizations/users/{user_id}/sign_out`

Sign a member out of Claude everywhere, without removing them from the organization. This ends their sign-in sessions and removes their trusted devices wherever they use Claude, including other organizations and individual plans. It also ends the OAuth tokens issued to them for this organization, so apps such as Claude Code must sign in again.

A token can take up to an hour to stop working, though it almost always stops at once. The member keeps their role and can sign in again right away. To keep them out, remove them from the organization or, if your organization uses single sign-on, block them in your identity provider. Signing out does not end API keys, OAuth tokens that were not issued for this organization, or the member's Claude Code cloud sessions and routines.

You cannot sign out the organization's primary owner or the person your API key or token acts for, and a request to sign out another owner, a member with owner permissions, or a membership admin may be refused. A refused request returns a `400` or `403` error that says why. If the request returns `503`, send it again to finish; anything already ended stays ended.

Every request must include the beta header `anthropic-beta: admin-user-sign-out-2026-10-08`. A request without it returns `400`. Sign-out is in beta for Claude Enterprise organizations. In an organization where it is not enabled, a request returns `400` with `error_code` `organization_not_enrolled_in_beta`. In a Claude Enterprise organization, an API key needs the `write:members` scope; a key without it gets `403`.

### Path parameters

- `user_id: string`

  ID of the User.

### Headers

- `"anthropic-version": optional string`

  The version of the Claude API you want to use.

  Read more about versioning and our version history [here](https://platform.claude.com/docs/en/api/versioning?sdk=http).

- `"anthropic-beta": array of AnthropicBeta`

  This endpoint is in beta: requests must send `admin-user-sign-out-2026-10-08` in this header.

  - `string`

  - `"computer-use-2024-10-22"`

  - `"computer-use-2025-01-24"`

  - `"output-128k-2025-02-19"`

  - `"mcp-client-2025-04-04"`

  - `"mcp-client-2025-11-20"`

  - `"dev-full-thinking-2025-05-14"`

  - `"interleaved-thinking-2025-05-14"`

  - `"code-execution-2025-05-22"`

  - `"context-1m-2025-08-07"`

  - `"context-management-2025-06-27"`

  - `"model-context-window-exceeded-2025-08-26"`

  - `"fast-mode-2026-02-01"`

  - `"output-300k-2026-03-24"`

  - `"user-profiles-2026-03-24"`

  - `"user-profiles-2026-08-18"`

  - `"user-profiles-2026-09-04"`

  - `"advisor-tool-2026-03-01"`

  - `"managed-agents-2026-04-01"`

  - `"dreaming-2026-04-21"`

  - `"thinking-token-count-2026-05-13"`

  - `"server-side-fallback-2026-06-01"`

  - `"server-side-fallback-2026-07-01"`

  - `"fallback-credit-2026-06-01"`

  - `"fallback-credit-2026-07-01"`

  - `"agent-memory-2026-07-22"`

  - `"mid-conversation-tool-changes-2026-07-01"`

  - `"compact-2026-01-12"`

  - `"computer-use-2025-11-24"`

  - `"mcp-tunnels-2026-06-22"`

  - `"structured-outputs-2025-11-13"`

  - `"task-budgets-2026-03-13"`

  - `"thinking-display-updates-2026-08-18"`

  - `"mid-conversation-output-config-2026-07-01"`

  - `"thinking-binding-controls-2026-08-01"`

  - `"mid-conversation-system-clear-at-2026-08-21"`

  - `"compact-2026-09-04"`

  - `"inline-tools-2026-09-15"`

  - `"mcp-client-2026-09-15"`

  - `"ce-plugins-2026-09-01"`

  - `"spend-limit-reads-2026-09-26"`

  - `"telemetry-destinations-2026-08-11"`

  - `"webhooks-2026-10-07"`

  - `"admin-user-sign-out-2026-10-08"`

  - `"message-threads-2026-08-12"`

  - `"analytics-usage-cost-2026-08-24"`

  - `"experimental-claude-tag-2026-10-21"`

  - `"admin-ip-allowlist-2026-10-22"`

  - `"ce-claude-code-managed-settings-2026-10-06"`

  - `"ce-connectors-2026-09-16"`

  - `"ce-project-tags-2026-10-09"`

  - `"efs-2026-10-01"`

  - `"google-managed-data-controls-2026-09-01"`

  - `"mcp-client-2026-11-21"`

  - `"platform-efs-attestation-2026-11-05"`

  - `"resumption-2026-10-08"`

  - `"thinking-display-titles-2026-12-01"`

  - `"user-profiles-billing-2026-10-01"`

### Returns

- `BetaOrganizationUser object`

  - `type: "user"`

    Object type.

    For Users, this is always `"user"`.

    default: user

  - `id: string`

    ID of the User.

  - `added_at: string`

    RFC 3339 datetime string indicating when the User joined the Organization.

    format: date-time

  - `email: string`

    Email of the User.

  - `name: string`

    Name of the User.

  - `role: BetaOrganizationRole`

    Organization role of the User.

    - `"admin"`

    - `"billing"`

    - `"claude_code_user"`

    - `"developer"`

    - `"managed"`

    - `"membership_admin"`

    - `"owner"`

    - `"primary_owner"`

    - `"user"`

### Errors

Any method can also return the general [HTTP errors](https://platform.claude.com/docs/en/api/errors?sdk=http).

Each code below is the value of `error.details.error_code` in the response body.

- `cannot_sign_out_primary_owner` (HTTP status 400)

  The member is the organization's primary owner, whom no API key or token can sign out.

- `cannot_sign_out_self` (HTTP status 400)

  The member is the user the API key or token belongs to.

- `organization_not_enrolled_in_beta` (HTTP status 400)

  The beta that the endpoint requires is not enabled for the organization. The message names the beta value.

- `cannot_sign_out_managed_member` (HTTP status 403)

  The member has the `managed` role, and this API key or token cannot sign them out. The error message says which keys and tokens can.

- `cannot_sign_out_membership_admin` (HTTP status 403)

  The member is a membership admin, and the person the API key or token belongs to is not allowed to sign out membership admins.

- `cannot_sign_out_owner` (HTTP status 403)

  The member is an owner or has owner permissions, and this API key or token cannot sign them out. In a Claude Enterprise organization, an API key with the `write:members` scope can.

- `cannot_sign_out_privileged_member` (HTTP status 403)

  This OAuth token cannot sign out a membership admin or a member whose roles grant owner, user management, or identity and access management.

- `sandbox_egress_restricted` (HTTP status 403)

  The request came from a Claude sandbox with restricted network access, which is not allowed to make this request. Send it from outside the sandbox, or from a sandbox with unrestricted network access.

### Example

```bash
curl https://api.anthropic.com/v1/organizations/users/$USER_ID/sign_out \
    -X POST \
    -H 'Content-Length: 0' \
    -H 'anthropic-version: 2026-10-21' \
    -H 'anthropic-beta: admin-user-sign-out-2026-10-08' \
    -H "Authorization: Bearer $ANTHROPIC_API_KEY"
```

#### Response (200)

```json
{
  "id": "user_01WxYzAbCdEfGhJkMnPqRsTu",
  "added_at": "2024-10-30T23:58:27.427722Z",
  "email": "user@example.com",
  "name": "Jane Doe",
  "role": "admin",
  "type": "user"
}
```

## Domain types

### Beta Cannot Sign Out Managed Member Error Details

- `BetaCannotSignOutManagedMemberErrorDetails object`

  - `error_code: "cannot_sign_out_managed_member"`

### Beta Cannot Sign Out Membership Admin Error Details

- `BetaCannotSignOutMembershipAdminErrorDetails object`

  - `error_code: "cannot_sign_out_membership_admin"`

### Beta Cannot Sign Out Owner Error Details

- `BetaCannotSignOutOwnerErrorDetails object`

  - `error_code: "cannot_sign_out_owner"`

### Beta Cannot Sign Out Primary Owner Error Details

- `BetaCannotSignOutPrimaryOwnerErrorDetails object`

  - `error_code: "cannot_sign_out_primary_owner"`

### Beta Cannot Sign Out Privileged Member Error Details

- `BetaCannotSignOutPrivilegedMemberErrorDetails object`

  - `error_code: "cannot_sign_out_privileged_member"`

### Beta Cannot Sign Out Self Error Details

- `BetaCannotSignOutSelfErrorDetails object`

  - `error_code: "cannot_sign_out_self"`

### Beta Organization User

- `BetaOrganizationUser object`

  - `type: "user"`

    Object type.

    For Users, this is always `"user"`.

    default: user

  - `id: string`

    ID of the User.

  - `added_at: string`

    RFC 3339 datetime string indicating when the User joined the Organization.

    format: date-time

  - `email: string`

    Email of the User.

  - `name: string`

    Name of the User.

  - `role: BetaOrganizationRole`

    Organization role of the User.

    - `"admin"`

    - `"billing"`

    - `"claude_code_user"`

    - `"developer"`

    - `"managed"`

    - `"membership_admin"`

    - `"owner"`

    - `"primary_owner"`

    - `"user"`

### User Remove Response

- `UserRemoveResponse object`

  - `type: "user_deleted"`

    Deleted object type.

    For Users, this is always `"user_deleted"`.

    default: user_deleted

  - `user_id: string`

    ID of the User.

  - `id: string`

    **Deprecated**: Use `user_id` instead; `id` always has the same value.

    ID of the User.

## Errors

### cannot_sign_out_primary_owner

HTTP status 400

- `error_code: "cannot_sign_out_primary_owner"`

  The member is the organization's primary owner, whom no API key or token can sign out.

  - `details: BetaCannotSignOutPrimaryOwnerErrorDetails`

    - `error_code: "cannot_sign_out_primary_owner"`

### cannot_sign_out_self

HTTP status 400

- `error_code: "cannot_sign_out_self"`

  The member is the user the API key or token belongs to.

  - `details: BetaCannotSignOutSelfErrorDetails`

    - `error_code: "cannot_sign_out_self"`

### cannot_sign_out_managed_member

HTTP status 403

- `error_code: "cannot_sign_out_managed_member"`

  The member has the `managed` role, and this API key or token cannot sign them out. The error message says which keys and tokens can.

  - `details: BetaCannotSignOutManagedMemberErrorDetails`

    - `error_code: "cannot_sign_out_managed_member"`

### cannot_sign_out_membership_admin

HTTP status 403

- `error_code: "cannot_sign_out_membership_admin"`

  The member is a membership admin, and the person the API key or token belongs to is not allowed to sign out membership admins.

  - `details: BetaCannotSignOutMembershipAdminErrorDetails`

    - `error_code: "cannot_sign_out_membership_admin"`

### cannot_sign_out_owner

HTTP status 403

- `error_code: "cannot_sign_out_owner"`

  The member is an owner or has owner permissions, and this API key or token cannot sign them out. In a Claude Enterprise organization, an API key with the `write:members` scope can.

  - `details: BetaCannotSignOutOwnerErrorDetails`

    - `error_code: "cannot_sign_out_owner"`

### cannot_sign_out_privileged_member

HTTP status 403

- `error_code: "cannot_sign_out_privileged_member"`

  This OAuth token cannot sign out a membership admin or a member whose roles grant owner, user management, or identity and access management.

  - `details: BetaCannotSignOutPrivilegedMemberErrorDetails`

    - `error_code: "cannot_sign_out_privileged_member"`