---
title: Users
url: https://platform.claude.com/docs/en/api/beta/organization/analytics/users
---

# Users

## List User Activity

**GET** `/v1/organizations/analytics/users`

Get per-user activity for a given day, with cursor-based pagination.

Returns activity metrics for each user in the organization, sorted by email
address. Use `group_by[]` for per-RBAC-group aggregates, or `filter[]` to
scope results to specific members, groups, or a chat project. Available
to organizations on a Claude Enterprise plan. Requires an API key with
the `read:analytics` scope.

### Query parameters

- `date: optional string`

  UTC date in YYYY-MM-DD format. The day to get user activity for. Data is typically available with a 1-day lag (varies by query; the error for a too-recent date names the latest available day) and may be revised by a few percent over the following days. No earlier than 2026-01-01.

  format: date

- `ending_date: optional string`

  UTC date in YYYY-MM-DD format. End of the date range (exclusive); only valid with `starting_date`. Data is typically available with a 1-day lag (varies by query; the error for a too-recent date names the latest available day), so this can be at most today — which is also the default when omitted, resolved once when the first page is served and reused for the rest of the pagination sequence. At most 366 days after `starting_date`.

  format: date

- `"filter[]": optional array of string`

  Filters as `dimension:value`, e.g. `filter[]=rbac_group_id:{id}`. Repeat the param for OR within a dimension and across dimensions for AND. Supported dimensions on this endpoint: `project_id`, `rbac_group_id`, `user_id`. Value forms: `project_id` takes a tagged project id (`claude_proj_...`); `rbac_group_id` takes the tagged id (`rbac_group_...`, as emitted in responses and by the spend-limits API) or a bare group UUID, and matches users who held the group at any point during each covered UTC day (time-of-usage attribution); `user_id` takes a tagged user id (`user_...`), as emitted in responses. An unsupported dimension returns 400. At most 100 entries. A `project_id` filter limits each member's row to their claude.ai chat activity in that project and cannot be combined with `group_by[]` or an `rbac_group_id` filter. On these rows, every count in `chat_cowork_unified_metrics.sessions` is 0, because sessions are not measured per project. On any day a member sent a chat message in Chat and Cowork unified, all of that member's project activity for the day is counted in `chat_cowork_unified_metrics.chat` instead of `chat_metrics`.

  maxItems: 100

- `"group_by[]": optional array of BetaAnalyticsUserGroupBy`

  Dimensions to break results out by (e.g. `group_by[]=rbac_group_id`). Supported on this endpoint: `rbac_group_id`. Rows are already per-member, so the one supported grouping aggregates them per RBAC group instead. Grouped rows carry the requested dimension values as additional fields and paginate like ungrouped responses via `next_page`; an unsupported dimension returns 400. `rbac_group_id` attributes a user to every group they held at any point during each covered UTC day, so grouped rows are not an exclusive partition and can sum above org-level totals. At most 100 entries.

  maxItems: 100

- `limit: optional number`

  Number of results per page (1-1000, default 100).

  minimum: 1, maximum: 1000

- `order: optional BetaAnalyticsOrder`

  Sort direction: `asc` or `desc`. Defaults to `asc` for the endpoint's sort column and to `desc` when `order_by` names a metric (a top-N ranking). Applies to `order_by`, or to the endpoint's default sort field when `order_by` is omitted.

  - `"asc"`

  - `"desc"`

- `order_by: optional string`

  Sort field. Supported on this endpoint: `email_address`, `chat_cowork_unified_metrics.chat.message_count`, `chat_cowork_unified_metrics.sessions.action_count`, `chat_cowork_unified_metrics.sessions.artifacts_created_count`, `chat_cowork_unified_metrics.sessions.file_edit_count`, `chat_cowork_unified_metrics.sessions.message_count`, `chat_metrics.distinct_skills_used_count`, `chat_metrics.message_count`, `claude_code_metrics.core_metrics.artifacts_created_count`, `claude_code_metrics.core_metrics.commit_count`, `claude_code_metrics.core_metrics.distinct_session_count`, `claude_code_metrics.core_metrics.lines_of_code.added_count`, `claude_code_metrics.core_metrics.lines_of_code.removed_count`, `claude_code_metrics.core_metrics.pull_request_count`, `cowork_metrics.action_count`, `cowork_metrics.artifacts_created_count`, `cowork_metrics.distinct_connectors_used_count`, `cowork_metrics.distinct_plugins_used_count`, `cowork_metrics.distinct_session_count`, `cowork_metrics.file_edit_count`, `cowork_metrics.message_count`, `design_metrics.distinct_projects_used_count`, `design_metrics.distinct_session_count`, `design_metrics.message_count`, `last_activity_date`, `office_metrics.excel.distinct_session_count`, `office_metrics.excel.message_count`, `office_metrics.outlook.distinct_session_count`, `office_metrics.outlook.message_count`, `office_metrics.powerpoint.distinct_session_count`, `office_metrics.powerpoint.message_count`, `office_metrics.word.distinct_session_count`, `office_metrics.word.message_count`, `web_search_count`. An unsupported value returns 400. The default is `email_address`. Sending it, or `order` without `order_by`, returns 400 if the request also has `group_by[]`. `last_activity_date` can be used only with `starting_date`. The `chat_cowork_unified_metrics` values can be used only where Chat and Cowork unified is available. With a `project_id` filter, the only metrics supported are `chat_metrics.message_count`, `chat_cowork_unified_metrics.chat.message_count`, and `last_activity_date`.

- `page: optional string`

  Opaque cursor from a previous response's `next_page` field.

- `starting_date: optional string`

  UTC date in YYYY-MM-DD format. Start of a date range (inclusive). Enables rollup mode: one row per entity aggregated over the whole range — addable counters are summed across days, and a distinct count is never summed where summing could double-count (a field's range value is recomputed exactly over the window, approximate with typical error under 2%, null, or — for the creation-event counts, whose per-day values cannot overlap — a per-day sum that is itself exact; each field's own description says which). Use either `date` or `starting_date`, not both. Data is typically available with a 1-day lag (varies by query; the error for a too-recent date names the latest available day) and may be revised by a few percent over the following days. No earlier than 2026-01-01.

  format: date

### Headers

- `"anthropic-version": optional string`

  The version of the Claude API you want to use.

  Read more about versioning and our version history [here](https://platform.claude.com/docs/en/api/versioning?sdk=http).

### Returns

- `data: array of BetaAnalyticsUserActivity`

  - `chat_metrics: BetaAnalyticsChatMetrics`

    Claude.ai activity metrics for a single user on a given day.

    - `connectors_used_count: number`

      Number of MCP connector invocations.

    - `distinct_artifacts_created_count: number`

      Number of distinct artifacts created. Exact in date-range mode: a creation belongs to exactly one day, so the per-day counts never overlap and their sum over the window is the exact count of distinct creations in it.

    - `distinct_connectors_used_count: number or null`

      Distinct claude.ai connectors this user used. Excludes calls whose connector could not be identified and all calls from organizations with zero data retention. Approximate (typical error <2%) in date-range mode. Null on aggregated rows where a distinct count cannot be computed.

    - `distinct_conversation_count: number or null`

      Number of distinct conversations the user participated in. Approximate (typical error <2%) in date-range mode. Null on aggregated rows where a distinct count cannot be computed.

    - `distinct_files_uploaded_count: number or null`

      Number of distinct files linked to the user. This includes files they upload and images Claude's tools return while it works, but usually not files Claude delivers to them in Chat. An image or PDF uploaded to a chat while code execution and file creation is on often counts as two files. Long text pasted into Chat usually counts as one file. Approximate (typical error <2%) in date-range mode. Null on aggregated rows where a distinct count cannot be computed.

    - `distinct_projects_created_count: number`

      Number of distinct projects created. Exact in date-range mode: a creation belongs to exactly one day, so the per-day counts never overlap and their sum over the window is the exact count of distinct creations in it.

    - `distinct_projects_used_count: number or null`

      Number of distinct projects used. Approximate (typical error <2%) in date-range mode. Null on aggregated rows where a distinct count cannot be computed.

    - `distinct_shared_artifacts_viewed_count: number or null`

      Number of distinct shared artifacts the user viewed. Approximate (typical error <2%) in date-range mode. Null on aggregated rows where a distinct count cannot be computed.

    - `distinct_skills_used_count: number or null`

      Number of distinct skills used. Approximate (typical error <2%) in date-range mode. Null on aggregated rows where a distinct count cannot be computed.

    - `message_count: number`

      Number of messages sent

    - `shared_conversations_viewed_count: number`

      Number of times the user opened a shared conversation in a project

    - `thinking_message_count: number`

      Number of messages that used extended thinking

  - `claude_apps_tagged_request_count: number or null`

    Number of the user's requests to Claude models that ran under a tag, across all products. A request in a project counts if the project has a tag. Any other request counts if its chat or session has one. A recent day's count can still grow. Null if tags aren't available to the organization, the date range is over 31 days, rows are grouped, the request filters by `rbac_group_id` or `project_id`, or the counts can't be read.

  - `claude_code_metrics: BetaAnalyticsClaudeCodeMetrics`

    Claude Code activity metrics for a single user on a given day.

    - `core_metrics: BetaAnalyticsCoreCodeMetrics`

      Core Claude Code activity metrics for a single user on a given day.

      - `artifacts_created_count: number`

        Number of artifacts created in Claude Code sessions: an artifact counts once, on the day a session first saves it. Counted from 2026-08-17; 0 on earlier days. Exact in date-range mode: a creation belongs to exactly one day, so the per-day counts never overlap and their sum over the window is the exact count of distinct creations in it.

      - `commit_count: number`

        Number of commits made via Claude Code

      - `distinct_session_count: number or null`

        Number of distinct Claude Code sessions. On aggregated rows and in date-range mode: summed per-day distinct counts. A session essentially never spans a UTC day, so the sum is in practice the true distinct count.

      - `lines_of_code: BetaAnalyticsLinesOfCode`

        Lines of code added and removed via Claude Code.

        - `added_count: number`

          Lines of code added

        - `removed_count: number`

          Lines of code removed

      - `pull_request_count: number`

        Number of pull requests created via Claude Code

    - `tool_actions: BetaAnalyticsToolActions`

      Per-tool accepted/rejected counts for Claude Code file modification tools.

      - `edit_tool: BetaAnalyticsToolActionCounts`

        Accepted/rejected counts for a single Claude Code tool type.

        - `accepted_count: number`

          Number of tool proposals accepted

        - `rejected_count: number`

          Number of tool proposals rejected

      - `multi_edit_tool: BetaAnalyticsToolActionCounts`

        Accepted/rejected counts for a single Claude Code tool type.

      - `notebook_edit_tool: BetaAnalyticsToolActionCounts`

        Accepted/rejected counts for a single Claude Code tool type.

      - `write_tool: BetaAnalyticsToolActionCounts`

        Accepted/rejected counts for a single Claude Code tool type.

  - `connector_file_download_count: number or null`

    Number of completed connector file downloads by the user, into any product. File content that a connector takes or returns inside a tool call does not count, which leaves out the Google Drive, Gmail and Microsoft 365 connectors. A transfer on a day when the user had no other activity is not reported. Null if the organization has a customer-managed encryption key, on a row filtered by project, when no covered day was measured, and when the value cannot be read for the request. Counted from 2026-12-14; a date range that starts earlier covers only the days since.

  - `connector_file_upload_count: number or null`

    Number of completed connector file uploads by the user, from any product. File content that a connector takes or returns inside a tool call does not count, which leaves out the Google Drive, Gmail and Microsoft 365 connectors. A transfer on a day when the user had no other activity is not reported. Null if the organization has a customer-managed encryption key, on a row filtered by project, when no covered day was measured, and when the value cannot be read for the request. Counted from 2026-12-14; a date range that starts earlier covers only the days since.

  - `cowork_metrics: BetaAnalyticsCoworkMetrics`

    Cowork activity metrics for a single user on a given day.

    - `action_count: number`

      Number of tool actions completed in Cowork sessions

    - `artifacts_created_count: number`

      Number of artifacts created in Cowork sessions: an artifact counts once, on the day a session first saves it. Counted from 2026-08-17; 0 on earlier days. Exact in date-range mode: a creation belongs to exactly one day, so the per-day counts never overlap and their sum over the window is the exact count of distinct creations in it.

    - `connectors_used_count: number`

      Total number of connector invocations in Cowork sessions

    - `dispatch_turn_count: number`

      Number of Dispatch (background agent) turns completed

    - `distinct_connectors_used_count: number or null`

      Number of distinct connectors used in Cowork sessions. Approximate (typical error <2%) in date-range mode. Null on aggregated rows where a distinct count cannot be computed.

    - `distinct_plugins_used_count: number or null`

      Number of distinct plugins used in Cowork sessions. Null while Cowork plugin-use metrics are not enabled for this organization. Approximate (typical error <2%) in date-range mode. Null on aggregated rows where a distinct count cannot be computed.

    - `distinct_session_count: number or null`

      Number of distinct Cowork sessions. Approximate (typical error <2%) in date-range mode. Null on aggregated rows where a distinct count cannot be computed.

    - `distinct_skills_used_count: number or null`

      Number of distinct skills used in Cowork sessions. Approximate (typical error <2%) in date-range mode. Null on aggregated rows where a distinct count cannot be computed.

    - `edit_tool_count: number or null`

      Number of successful Edit tool calls in Cowork sessions. Null while the file-edit metrics are not enabled for this organization.

    - `file_edit_count: number or null`

      Number of successful file-edit tool calls (Edit, MultiEdit, Write, NotebookEdit) in Cowork sessions. Null, never 0, while the file-edit metrics are not enabled for this organization.

    - `message_count: number`

      Number of messages sent in Cowork sessions

    - `multi_edit_tool_count: number or null`

      Number of successful MultiEdit tool calls in Cowork sessions. Null while the file-edit metrics are not enabled for this organization.

    - `notebook_edit_tool_count: number or null`

      Number of successful NotebookEdit tool calls in Cowork sessions. Null while the file-edit metrics are not enabled for this organization.

    - `plugins_used_count: number or null`

      Total number of plugin invocations in Cowork sessions. Null while Cowork plugin-use metrics are not enabled for this organization.

    - `sessions_with_file_edits_count: number or null`

      Number of distinct Cowork sessions with at least one successful file-edit tool call. Null while the file-edit metrics are not enabled for this organization. Approximate (typical error <2%) in date-range mode. Null on aggregated rows where a distinct count cannot be computed.

    - `skills_used_count: number`

      Total number of skill invocations in Cowork sessions

    - `write_tool_count: number or null`

      Number of successful Write tool calls in Cowork sessions. Null while the file-edit metrics are not enabled for this organization.

  - `design_metrics: BetaAnalyticsDesignMetrics`

    Claude Design activity metrics for a single user on a given day.

    - `distinct_projects_created_count: number`

      Number of distinct Claude Design projects created. Exact in date-range mode: a creation belongs to exactly one day, so the per-day counts never overlap and their sum over the window is the exact count of distinct creations in it.

    - `distinct_projects_used_count: number or null`

      Number of distinct Claude Design projects the user worked in. Approximate (typical error <2%) in date-range mode. Null on aggregated rows where a distinct count cannot be computed.

    - `distinct_session_count: number or null`

      Number of distinct Claude Design sessions. Approximate (typical error <2%) in date-range mode. Null on aggregated rows where a distinct count cannot be computed.

    - `message_count: number`

      Number of messages sent in Claude Design sessions

  - `distinct_user_count: number or null`

    Number of distinct active users represented by this row. Only set for grouped rollups (`group_by[]`); null for per-user rows. In date-range mode, recomputed as an exact distinct count of the group's active members over the requested window, never a sum of per-day values.

  - `office_metrics: BetaAnalyticsOfficeMetrics`

    Office Agent activity metrics for a single user on a given day, broken out by Office product.

    - `excel: BetaAnalyticsOfficeProductMetrics`

      Office Agent activity metrics for a single user on a given day within one Office product.

      - `connectors_used_count: number`

        Number of MCP connector invocations

      - `distinct_connectors_used_count: number or null`

        Number of distinct MCP connectors used. Approximate (typical error <2%) in date-range mode. Null on aggregated rows where a distinct count cannot be computed.

      - `distinct_session_count: number or null`

        Number of distinct Office Agent sessions. Approximate (typical error <2%) in date-range mode. Null on aggregated rows where a distinct count cannot be computed.

      - `distinct_skills_used_count: number or null`

        Number of distinct skills used. Approximate (typical error <2%) in date-range mode. Null on aggregated rows where a distinct count cannot be computed.

      - `message_count: number`

        Number of messages sent

      - `skills_used_count: number`

        Number of skill invocations

    - `outlook: BetaAnalyticsOfficeProductMetrics`

      Office Agent activity metrics for a single user on a given day within one Office product.

    - `powerpoint: BetaAnalyticsOfficeProductMetrics`

      Office Agent activity metrics for a single user on a given day within one Office product.

    - `word: BetaAnalyticsOfficeProductMetrics`

      Office Agent activity metrics for a single user on a given day within one Office product.

  - `science_metrics: BetaAnalyticsScienceMetrics`

    Claude Science activity metrics for a single user on a given day.

    - `delegation_count: number`

      Number of delegations (handoffs to a specialized agent) in Claude Science sessions

    - `distinct_session_count: number or null`

      Number of distinct Claude Science sessions. Approximate (typical error <2%) in date-range mode. Null on aggregated rows where a distinct count cannot be computed.

    - `message_count: number`

      Number of messages sent in Claude Science sessions

    - `remote_compute_job_count: number`

      Number of remote compute jobs launched from Claude Science sessions

    - `skills_used_count: number`

      Total number of skill invocations in Claude Science sessions

  - `user: BetaAnalyticsUser or null`

    The user this row describes. Null on rows aggregated across users.

    - `type: "user"`

      Object type. Always `user`.

      default: user

    - `id: string`

      Tagged user identifier (e.g. `user_...`)

    - `email_address: string`

      Email address of the user

  - `web_search_count: number`

    Number of web searches performed

  - `chat_cowork_unified_metrics: optional BetaAnalyticsChatCoworkUnifiedMetrics or null`

    Activity recorded while the member had Chat and Cowork unified (Cowork's features inside claude.ai chat) turned on, split into `chat` (chat activity) and `sessions` (Cowork activity). Omitted from the response where Chat and Cowork unified is not available.

    - `chat: BetaAnalyticsChatCoworkUnifiedChatMetrics`

      Chat activity recorded while members had Chat and Cowork unified turned
      on.

      - `connectors_used_count: number`

        Same measure as `chat_metrics.connectors_used_count`, for activity recorded while members had Chat and Cowork unified turned on.

      - `distinct_artifacts_created_count: number`

        Same measure as `chat_metrics.distinct_artifacts_created_count`, for activity recorded while members had Chat and Cowork unified turned on. Exact in date-range mode: a creation belongs to exactly one day, so the per-day counts never overlap and their sum over the window is the exact count of distinct creations in it.

      - `distinct_connectors_used_count: number or null`

        Same measure as `chat_metrics.distinct_connectors_used_count`, for activity recorded while members had Chat and Cowork unified turned on. Approximate (typical error <2%) in date-range mode. Null on aggregated rows where a distinct count cannot be computed.

      - `distinct_conversation_count: number or null`

        Number of distinct chat conversations the user participated in while they had Chat and Cowork unified turned on. A chat can be left out on a day when all its messages count in `sessions.message_count`. Approximate (typical error <2%) in date-range mode. Null on aggregated rows where a distinct count cannot be computed.

      - `distinct_files_uploaded_count: number or null`

        Number of distinct files linked to the user while they had Chat and Cowork unified turned on, such as files they upload and images Claude's tools return while it works. Unlike `chat_metrics.distinct_files_uploaded_count`, it often includes files Claude delivers to them in Chat. Long text pasted into Chat usually counts as one file. Approximate (typical error <2%) in date-range mode. Null on aggregated rows where a distinct count cannot be computed.

      - `distinct_projects_created_count: number`

        Same measure as `chat_metrics.distinct_projects_created_count`, for activity recorded while members had Chat and Cowork unified turned on. Exact in date-range mode: a creation belongs to exactly one day, so the per-day counts never overlap and their sum over the window is the exact count of distinct creations in it.

      - `distinct_projects_used_count: number or null`

        Same measure as `chat_metrics.distinct_projects_used_count`, for activity recorded while members had Chat and Cowork unified turned on. Approximate (typical error <2%) in date-range mode. Null on aggregated rows where a distinct count cannot be computed.

      - `distinct_shared_artifacts_viewed_count: number or null`

        Always null: shared-artifact views are not currently measured.

      - `distinct_skills_used_count: number or null`

        Same measure as `chat_metrics.distinct_skills_used_count`, for activity recorded while members had Chat and Cowork unified turned on. Approximate (typical error <2%) in date-range mode. Null on aggregated rows where a distinct count cannot be computed.

      - `message_count: number`

        Number of chat messages sent while members had Chat and Cowork unified
        turned on. A chat can start counting as a Cowork session, for example when
        Claude runs code or edits a file in it. Later messages in that chat can then
        count in `sessions.message_count` instead of here. So don't compare this
        count directly with `chat_metrics.message_count`.

      - `shared_conversations_viewed_count: number`

        Same measure as `chat_metrics.shared_conversations_viewed_count`, for activity recorded while members had Chat and Cowork unified turned on.

      - `thinking_message_count: number`

        Number of chat messages that used extended thinking while members had
        Chat and Cowork unified turned on. It leaves out messages that count in
        `sessions.message_count`, and `sessions` has no thinking count.

    - `sessions: BetaAnalyticsChatCoworkUnifiedSessionsMetrics`

      Cowork session activity recorded while members had Chat and Cowork
      unified turned on.

      - `action_count: number`

        Same measure as `cowork_metrics.action_count`, for activity recorded while members had Chat and Cowork unified turned on.

      - `artifacts_created_count: number`

        Same measure as `cowork_metrics.artifacts_created_count`, for activity recorded while members had Chat and Cowork unified turned on. Exact in date-range mode: a creation belongs to exactly one day, so the per-day counts never overlap and their sum over the window is the exact count of distinct creations in it.

      - `connectors_used_count: number`

        Same measure as `cowork_metrics.connectors_used_count`, for activity recorded while members had Chat and Cowork unified turned on.

      - `dispatch_turn_count: number`

        Same measure as `cowork_metrics.dispatch_turn_count`, for activity recorded while members had Chat and Cowork unified turned on.

      - `distinct_connectors_used_count: number or null`

        Same measure as `cowork_metrics.distinct_connectors_used_count`, for activity recorded while members had Chat and Cowork unified turned on. Approximate (typical error <2%) in date-range mode. Null on aggregated rows where a distinct count cannot be computed.

      - `distinct_plugins_used_count: number or null`

        Same measure as `cowork_metrics.distinct_plugins_used_count`, for activity recorded while members had Chat and Cowork unified turned on. Approximate (typical error <2%) in date-range mode. Null on aggregated rows where a distinct count cannot be computed.

      - `distinct_session_count: number or null`

        Same measure as `cowork_metrics.distinct_session_count`, for activity recorded while members had Chat and Cowork unified turned on. Approximate (typical error <2%) in date-range mode. Null on aggregated rows where a distinct count cannot be computed.

      - `distinct_skills_used_count: number or null`

        Same measure as `cowork_metrics.distinct_skills_used_count`, for activity recorded while members had Chat and Cowork unified turned on. Approximate (typical error <2%) in date-range mode. Null on aggregated rows where a distinct count cannot be computed.

      - `edit_tool_count: number or null`

        Same measure as `cowork_metrics.edit_tool_count`, for activity recorded while members had Chat and Cowork unified turned on.

      - `file_edit_count: number or null`

        Same measure as `cowork_metrics.file_edit_count`, for activity recorded while members had Chat and Cowork unified turned on.

      - `message_count: number`

        Same measure as `cowork_metrics.message_count`, for activity recorded while members had Chat and Cowork unified turned on.

      - `multi_edit_tool_count: number or null`

        Same measure as `cowork_metrics.multi_edit_tool_count`, for activity recorded while members had Chat and Cowork unified turned on. Claude no longer has a multi-edit tool, so expect 0 when not null; each edit is now a separate Edit tool call, counted in `edit_tool_count` and `file_edit_count`.

      - `notebook_edit_tool_count: number or null`

        Same measure as `cowork_metrics.notebook_edit_tool_count`, for activity recorded while members had Chat and Cowork unified turned on.

      - `plugins_used_count: number or null`

        Same measure as `cowork_metrics.plugins_used_count`, for activity recorded while members had Chat and Cowork unified turned on.

      - `sessions_with_file_edits_count: number or null`

        Same measure as `cowork_metrics.sessions_with_file_edits_count`, for activity recorded while members had Chat and Cowork unified turned on. Approximate (typical error <2%) in date-range mode. Null on aggregated rows where a distinct count cannot be computed.

      - `skills_used_count: number`

        Same measure as `cowork_metrics.skills_used_count`, for activity recorded while members had Chat and Cowork unified turned on.

      - `write_tool_count: number or null`

        Same measure as `cowork_metrics.write_tool_count`, for activity recorded while members had Chat and Cowork unified turned on.

  - `claude_tag_metrics: optional BetaAnalyticsClaudeTagMetrics or null`

    Claude Tag activity in Slack by a user who has linked a Claude account. Activity by Slack users who have not linked an account appears only in the `/summaries` Claude Tag counts, so these rows do not add up to those counts. Omitted from the response on deployments that do not offer Claude Tag reporting.

    - `active_day_count: number or null`

      1 on a day the user was active in Claude Tag in Slack, otherwise 0. Summed over the window in date-range mode, so it is the number of active days; on grouped rows, the total of each member's active days. Null when Claude Tag data cannot be read for the request. Otherwise, 0 on a row filtered by project, and null on any other row when no covered day was measured.

    - `active_message_count: number or null`

      Number of the user's Slack messages that made them active: @-mentions, direct messages, group direct message asks, and thread posts Claude answered. Other messages are not counted. Null when Claude Tag data cannot be read for the request. Otherwise, 0 on a row filtered by project, and null on any other row when no covered day was measured.

  - `last_activity_date: optional string or null`

    Most recent UTC day (YYYY-MM-DD) on which the user had any counted activity, within the requested window: equal to the requested `date` in single-day mode, and to the latest active day from `starting_date` (inclusive) to `ending_date` (exclusive) in date-range rollup mode — never a day earlier than the window start. On filtered requests (`filter[]`) only days matching the filter count: with `filter[]=rbac_group_id:{id}` it is the last day the user was active while a member of that group, consistent with the row's other metrics. On grouped (`group_by[]`) rows it is the latest day any member of the group was active (the requested `date` in single-day mode). Omitted from the response while last-activity reporting is not enabled for this organization.

    format: date

  - `rbac_group_id: optional string or null`

    Tagged RBAC group identifier (`rbac_group_...`), matching the spend-limits API spelling. Present only when the request grouped by `rbac_group_id`.

  - `rbac_group_name: optional string or null`

    Resolved RBAC group display name, alongside `rbac_group_id` when name resolution is available. Null if the group has been deleted or its name could not be resolved; `rbac_group_id` remains the stable key.

- `next_page: string or null`

  Opaque cursor for the next page, or null if no more results

### Example

```bash
curl https://api.anthropic.com/v1/organizations/analytics/users \
    -H 'anthropic-version: 2026-10-21' \
    -H "Authorization: Bearer $ANTHROPIC_API_KEY"
```

#### Response (200)

```json
{
  "data": [
    {
      "chat_metrics": {
        "connectors_used_count": 0,
        "distinct_artifacts_created_count": 0,
        "distinct_connectors_used_count": 0,
        "distinct_conversation_count": 0,
        "distinct_files_uploaded_count": 0,
        "distinct_projects_created_count": 0,
        "distinct_projects_used_count": 0,
        "distinct_shared_artifacts_viewed_count": 0,
        "distinct_skills_used_count": 0,
        "message_count": 0,
        "shared_conversations_viewed_count": 0,
        "thinking_message_count": 0
      },
      "claude_apps_tagged_request_count": 0,
      "claude_code_metrics": {
        "core_metrics": {
          "artifacts_created_count": 0,
          "commit_count": 0,
          "distinct_session_count": 0,
          "lines_of_code": {
            "added_count": 0,
            "removed_count": 0
          },
          "pull_request_count": 0
        },
        "tool_actions": {
          "edit_tool": {
            "accepted_count": 0,
            "rejected_count": 0
          },
          "multi_edit_tool": {
            "accepted_count": 0,
            "rejected_count": 0
          },
          "notebook_edit_tool": {
            "accepted_count": 0,
            "rejected_count": 0
          },
          "write_tool": {
            "accepted_count": 0,
            "rejected_count": 0
          }
        }
      },
      "connector_file_download_count": 0,
      "connector_file_upload_count": 0,
      "cowork_metrics": {
        "action_count": 0,
        "artifacts_created_count": 0,
        "connectors_used_count": 0,
        "dispatch_turn_count": 0,
        "distinct_connectors_used_count": 0,
        "distinct_plugins_used_count": 0,
        "distinct_session_count": 0,
        "distinct_skills_used_count": 0,
        "edit_tool_count": 0,
        "file_edit_count": 0,
        "message_count": 0,
        "multi_edit_tool_count": 0,
        "notebook_edit_tool_count": 0,
        "plugins_used_count": 0,
        "sessions_with_file_edits_count": 0,
        "skills_used_count": 0,
        "write_tool_count": 0
      },
      "design_metrics": {
        "distinct_projects_created_count": 0,
        "distinct_projects_used_count": 0,
        "distinct_session_count": 0,
        "message_count": 0
      },
      "distinct_user_count": 0,
      "office_metrics": {
        "excel": {
          "connectors_used_count": 0,
          "distinct_connectors_used_count": 0,
          "distinct_session_count": 0,
          "distinct_skills_used_count": 0,
          "message_count": 0,
          "skills_used_count": 0
        },
        "outlook": {
          "connectors_used_count": 0,
          "distinct_connectors_used_count": 0,
          "distinct_session_count": 0,
          "distinct_skills_used_count": 0,
          "message_count": 0,
          "skills_used_count": 0
        },
        "powerpoint": {
          "connectors_used_count": 0,
          "distinct_connectors_used_count": 0,
          "distinct_session_count": 0,
          "distinct_skills_used_count": 0,
          "message_count": 0,
          "skills_used_count": 0
        },
        "word": {
          "connectors_used_count": 0,
          "distinct_connectors_used_count": 0,
          "distinct_session_count": 0,
          "distinct_skills_used_count": 0,
          "message_count": 0,
          "skills_used_count": 0
        }
      },
      "science_metrics": {
        "delegation_count": 0,
        "distinct_session_count": 0,
        "message_count": 0,
        "remote_compute_job_count": 0,
        "skills_used_count": 0
      },
      "user": {
        "id": "id",
        "email_address": "email_address",
        "type": "user"
      },
      "web_search_count": 0,
      "chat_cowork_unified_metrics": {
        "chat": {
          "connectors_used_count": 0,
          "distinct_artifacts_created_count": 0,
          "distinct_connectors_used_count": 0,
          "distinct_conversation_count": 0,
          "distinct_files_uploaded_count": 0,
          "distinct_projects_created_count": 0,
          "distinct_projects_used_count": 0,
          "distinct_shared_artifacts_viewed_count": 0,
          "distinct_skills_used_count": 0,
          "message_count": 0,
          "shared_conversations_viewed_count": 0,
          "thinking_message_count": 0
        },
        "sessions": {
          "action_count": 0,
          "artifacts_created_count": 0,
          "connectors_used_count": 0,
          "dispatch_turn_count": 0,
          "distinct_connectors_used_count": 0,
          "distinct_plugins_used_count": 0,
          "distinct_session_count": 0,
          "distinct_skills_used_count": 0,
          "edit_tool_count": 0,
          "file_edit_count": 0,
          "message_count": 0,
          "multi_edit_tool_count": 0,
          "notebook_edit_tool_count": 0,
          "plugins_used_count": 0,
          "sessions_with_file_edits_count": 0,
          "skills_used_count": 0,
          "write_tool_count": 0
        }
      },
      "claude_tag_metrics": {
        "active_day_count": 0,
        "active_message_count": 0
      },
      "last_activity_date": "2019-12-27",
      "rbac_group_id": "rbac_group_id",
      "rbac_group_name": "rbac_group_name"
    }
  ],
  "next_page": "next_page"
}
```