---
title: Validate an MCP OAuth Credential
url: https://platform.claude.com/docs/en/api/beta/vaults/credentials/mcp_oauth_validate
---

# Validate an MCP OAuth Credential

**POST** `/v1/vaults/{vault_id}/credentials/{credential_id}/mcp_oauth_validate`

Validate an MCP OAuth Credential

## Path parameters

- `vault_id: string`

  Identifier of the vault containing the credential.

- `credential_id: string`

  Unique identifier of the credential to validate.

## Headers

- `"anthropic-version": optional string`

  The version of the Claude API you want to use.

  Read more about versioning and our version history [here](https://platform.claude.com/docs/en/api/versioning?sdk=http).

- `"anthropic-beta": optional array of AnthropicBeta`

  This endpoint is in beta: requests must send `managed-agents-2026-04-01` in this header.

  - `string`

  - `"computer-use-2024-10-22"`

  - `"computer-use-2025-01-24"`

  - `"output-128k-2025-02-19"`

  - `"mcp-client-2025-04-04"`

  - `"mcp-client-2025-11-20"`

  - `"dev-full-thinking-2025-05-14"`

  - `"interleaved-thinking-2025-05-14"`

  - `"code-execution-2025-05-22"`

  - `"context-1m-2025-08-07"`

  - `"context-management-2025-06-27"`

  - `"model-context-window-exceeded-2025-08-26"`

  - `"fast-mode-2026-02-01"`

  - `"output-300k-2026-03-24"`

  - `"user-profiles-2026-03-24"`

  - `"user-profiles-2026-08-18"`

  - `"user-profiles-2026-09-04"`

  - `"advisor-tool-2026-03-01"`

  - `"managed-agents-2026-04-01"`

  - `"dreaming-2026-04-21"`

  - `"thinking-token-count-2026-05-13"`

  - `"server-side-fallback-2026-06-01"`

  - `"server-side-fallback-2026-07-01"`

  - `"fallback-credit-2026-06-01"`

  - `"fallback-credit-2026-07-01"`

  - `"agent-memory-2026-07-22"`

  - `"mid-conversation-tool-changes-2026-07-01"`

  - `"compact-2026-01-12"`

  - `"computer-use-2025-11-24"`

  - `"mcp-tunnels-2026-06-22"`

  - `"structured-outputs-2025-11-13"`

  - `"task-budgets-2026-03-13"`

  - `"thinking-display-updates-2026-08-18"`

  - `"mid-conversation-output-config-2026-07-01"`

  - `"thinking-binding-controls-2026-08-01"`

  - `"mid-conversation-system-clear-at-2026-08-21"`

  - `"compact-2026-09-04"`

  - `"inline-tools-2026-09-15"`

  - `"mcp-client-2026-09-15"`

  - `"ce-plugins-2026-09-01"`

  - `"spend-limit-reads-2026-09-26"`

  - `"telemetry-destinations-2026-08-11"`

  - `"webhooks-2026-10-07"`

  - `"admin-user-sign-out-2026-10-08"`

  - `"message-threads-2026-08-12"`

  - `"analytics-usage-cost-2026-08-24"`

  - `"experimental-claude-tag-2026-10-21"`

  - `"admin-ip-allowlist-2026-10-22"`

  - `"ce-claude-code-managed-settings-2026-10-06"`

  - `"ce-connectors-2026-09-16"`

  - `"ce-project-tags-2026-10-09"`

  - `"efs-2026-10-01"`

  - `"google-managed-data-controls-2026-09-01"`

  - `"mcp-client-2026-11-21"`

  - `"platform-efs-attestation-2026-11-05"`

  - `"resumption-2026-10-08"`

  - `"thinking-display-titles-2026-12-01"`

  - `"user-profiles-billing-2026-10-01"`

- `"anthropic-workspace-id": optional string`

  Optional header to select the Workspace for this request. The value is a Workspace ID (for example, `wrkspc_011CZkZaBF1tNoB5wlCeusgy`).

  Only needed for credentials that can act on more than one Workspace. A credential that belongs to a specific Workspace may omit it; if sent, it must match that Workspace.

## Returns

- `BetaManagedAgentsCredentialValidation object`

  Result of live-probing a credential against its configured MCP server.

  - `type: "vault_credential_validation"`

  - `credential_id: string`

    Unique identifier of the credential that was validated.

  - `has_refresh_token: boolean`

    Whether the credential has a refresh token configured.

  - `mcp_probe: BetaManagedAgentsMCPProbe or null`

    Details of the MCP probe step that failed, or `null` if the probe succeeded or there was no access token to test.

    - `http_response: BetaManagedAgentsRefreshHTTPResponse or null`

      The HTTP error response from the MCP server, or `null` if the MCP server didn't return one for the failing step, for example after a timeout or a DNS or TLS failure.

      - `body: string`

        Response body. May be truncated and has sensitive values scrubbed.

      - `body_truncated: boolean`

        Whether `body` was truncated.

      - `content_type: string`

        Value of the `Content-Type` response header.

      - `status_code: number`

        HTTP status code.

        format: int32

    - `method: string`

      The MCP method that failed (for example `initialize` or `tools/list`).

  - `refresh: BetaManagedAgentsRefreshObject or null`

    Details of the refresh-token exchange attempted on a 401. Null when no refresh was attempted.

    - `http_response: BetaManagedAgentsRefreshHTTPResponse or null`

      The captured HTTP error response from the token endpoint. Populated only when `status` is `failed`.

    - `status: "succeeded" or "failed" or "connect_error" or "no_refresh_token"`

      Outcome of the refresh attempt.

      - `"succeeded"`

        The token endpoint returned a new access token.

      - `"failed"`

        The token endpoint returned an error response. See `http_response` for detail.

      - `"connect_error"`

        The token endpoint could not be reached (DNS, TLS, or connection error).

      - `"no_refresh_token"`

        No refresh token is stored for the credential, so no exchange was attempted.

  - `status: BetaManagedAgentsCredentialValidationStatus`

    Overall verdict of the validation probe.

    - `"valid"`

      The credential successfully authenticated against its MCP server.

    - `"invalid"`

      The probe reached the MCP server and the server rejected the credential, or no access token is stored. A refresh, if one was tried, didn't recover it. Usually the end user needs to authorize again.

    - `"unknown"`

      The probe couldn't tell whether the credential works, for example because of a network error or because a refresh succeeded but the new access token wasn't tested. Validate the credential again to find out.

  - `validated_at: string`

    When the validation probe was performed.

    format: date-time

  - `vault_id: string`

    Identifier of the vault containing the credential.

## Example

```bash
curl https://api.anthropic.com/v1/vaults/$VAULT_ID/credentials/$CREDENTIAL_ID/mcp_oauth_validate \
    -X POST \
    -H 'Content-Length: 0' \
    -H 'anthropic-version: 2026-10-21' \
    -H 'anthropic-beta: managed-agents-2026-04-01' \
    -H "Authorization: Bearer $ANTHROPIC_API_KEY"
```

### Response (200)

```json
{
  "credential_id": "vcrd_011CZkZEMt8gZan2iYPQfSkw",
  "has_refresh_token": true,
  "mcp_probe": null,
  "refresh": null,
  "status": "valid",
  "type": "vault_credential_validation",
  "validated_at": "2026-03-15T10:00:00Z",
  "vault_id": "vlt_011CZkZDLs7fYzm1hXNPeRjv"
}
```

## Example (Claude Platform on AWS)

```bash
curl https://aws-external-anthropic.$AWS_REGION.api.aws/v1/vaults/$VAULT_ID/credentials/$CREDENTIAL_ID/mcp_oauth_validate \
    -X POST \
    -H 'anthropic-version: 2026-10-21' \
    -H 'anthropic-beta: managed-agents-2026-04-01' \
    --aws-sigv4 "aws:amz:$AWS_REGION:aws-external-anthropic" \
    --user "$AWS_ACCESS_KEY_ID:$AWS_SECRET_ACCESS_KEY" \
    -H "x-amz-security-token: $AWS_SESSION_TOKEN" \
    -H "anthropic-workspace-id: $ANTHROPIC_AWS_WORKSPACE_ID"
```

## Example (Google Cloud, Anthropic managed)

```bash
curl https://claude.googleapis.com/v1/projects/$ANTHROPIC_GOOGLE_CLOUD_PROJECT/locations/global/workspaces/$ANTHROPIC_GOOGLE_CLOUD_WORKSPACE_ID/invoke/v1/vaults/$VAULT_ID/credentials/$CREDENTIAL_ID/mcp_oauth_validate \
    -X POST \
    -H 'Content-Length: 0' \
    -H 'anthropic-version: 2026-10-21' \
    -H 'anthropic-beta: managed-agents-2026-04-01' \
    -H "Authorization: Bearer $(gcloud auth application-default print-access-token)"
```