---
title: Validate External Key
url: https://platform.claude.com/docs/en/api/beta/organization/external_keys/validate
---

# Validate External Key

**POST** `/v1/organizations/external_keys/{external_key_id}/validate`

Validate an external key config against the customer's KMS.

Anthropic performs an encrypt/decrypt roundtrip against the configured
KMS key and waits up to 30 seconds for the result. The response status is
`success` if the roundtrip succeeded, or `failure` with an error
message if it failed or timed out.

## Path parameters

- `external_key_id: string`

  ID of the External Key.

  maxLength: 2048

## Headers

- `"anthropic-version": optional string`

  The version of the Claude API you want to use.

  Read more about versioning and our version history [here](https://platform.claude.com/docs/en/api/versioning?sdk=http).

## Returns

- `type: "external_key_validation"`

  default: external_key_validation

- `error: string or null`

  Error message when status is `failure`. Null otherwise.

- `status: "failure" or "success"`

  `success` — encrypt/decrypt roundtrip succeeded. `failure` — the roundtrip failed or timed out; see `error`.

  - `"failure"`

  - `"success"`

## Errors

Any method can also return the general [HTTP errors](https://platform.claude.com/docs/en/api/errors?sdk=http).

Each code below is the value of `error.details.error_code` in the response body.

- `sandbox_egress_restricted` (HTTP status 403)

  The request came from a Claude sandbox with restricted network access, which is not allowed to make this request. Send it from outside the sandbox, or from a sandbox with unrestricted network access.

## Example

```bash
curl https://api.anthropic.com/v1/organizations/external_keys/$EXTERNAL_KEY_ID/validate \
    -X POST \
    -H 'Content-Length: 0' \
    -H 'anthropic-version: 2026-10-21' \
    -H "Authorization: Bearer $ANTHROPIC_API_KEY"
```

### Response (200)

```json
{
  "error": "error",
  "status": "failure",
  "type": "external_key_validation"
}
```

## Example (Google Cloud, Anthropic managed)

```bash
curl https://claude.googleapis.com/v1/projects/$ANTHROPIC_GOOGLE_CLOUD_PROJECT/locations/global/claudeOrganization/invoke/v1/organizations/external_keys/$EXTERNAL_KEY_ID/validate \
    -X POST \
    -H 'Content-Length: 0' \
    -H 'anthropic-version: 2026-10-21' \
    -H "Authorization: Bearer $(gcloud auth application-default print-access-token)"
```