---
title: Validate Plugin Marketplace Archive
url: https://platform.claude.com/docs/en/api/beta/organization/plugin_marketplaces/validate_archive
---

# Validate Plugin Marketplace Archive

**POST** `/v1/organizations/plugin_marketplaces/validate_archive`

Check whether a plugin marketplace, uploaded as a `.zip` of the marketplace
directory, would synchronize into claude.ai, without connecting or storing it.

To check a public GitHub repository instead, use Validate Plugin Marketplace Repository.

The report says whether `marketplace.json` is well-formed, which plugins a
synchronization would skip and why, and which plugins have warnings. An archive that cannot be read as a marketplace is reported, not refused: the response is a report with `valid: false`.
Plugin sources outside the marketplace
are fetched anonymously from GitHub, so a private one is reported as not found or as
needing a GitHub sign-in; a source on any other host is not fetched here, and the
report notes that it will be checked when the marketplace actually synchronizes.

Nothing is recorded on the Compliance API activity feed.

For a worked example, see [Validate marketplace content](https://platform.claude.com/docs/en/manage-claude/plugins-api?sdk=http#validate-marketplace-content)
in the Plugins API guide.

**Accepted credentials:** an Admin API key with the `read:plugins` or `write:plugins` scope; `read:org_audit` and `read:compliance_org_data` do not grant it.

**Rate limit:** 10 requests per minute per organization, shared by both validation endpoints. Each request also counts toward the 300 per minute that Plugins API `GET` requests share.

The `anthropic-beta: ce-plugins-2026-09-01` header is accepted but not required. A request without it must send `anthropic-version`. The Plugins API is available to Claude Enterprise organizations only. It is not available to Claude Platform (Claude Console) organizations, or to organizations with HIPAA readiness enabled.

## Headers

- `"anthropic-version": optional string`

  The version of the Claude API you want to use.

  Read more about versioning and our version history [here](https://platform.claude.com/docs/en/api/versioning?sdk=http).

- `"anthropic-beta": optional array of AnthropicBeta`

  Optional header to specify the beta version(s) you want to use.

  - `string`

  - `"computer-use-2024-10-22"`

  - `"computer-use-2025-01-24"`

  - `"output-128k-2025-02-19"`

  - `"mcp-client-2025-04-04"`

  - `"mcp-client-2025-11-20"`

  - `"dev-full-thinking-2025-05-14"`

  - `"interleaved-thinking-2025-05-14"`

  - `"code-execution-2025-05-22"`

  - `"context-1m-2025-08-07"`

  - `"context-management-2025-06-27"`

  - `"model-context-window-exceeded-2025-08-26"`

  - `"fast-mode-2026-02-01"`

  - `"output-300k-2026-03-24"`

  - `"user-profiles-2026-03-24"`

  - `"user-profiles-2026-08-18"`

  - `"user-profiles-2026-09-04"`

  - `"advisor-tool-2026-03-01"`

  - `"managed-agents-2026-04-01"`

  - `"dreaming-2026-04-21"`

  - `"thinking-token-count-2026-05-13"`

  - `"server-side-fallback-2026-06-01"`

  - `"server-side-fallback-2026-07-01"`

  - `"fallback-credit-2026-06-01"`

  - `"fallback-credit-2026-07-01"`

  - `"agent-memory-2026-07-22"`

  - `"mid-conversation-tool-changes-2026-07-01"`

  - `"compact-2026-01-12"`

  - `"computer-use-2025-11-24"`

  - `"mcp-tunnels-2026-06-22"`

  - `"structured-outputs-2025-11-13"`

  - `"task-budgets-2026-03-13"`

  - `"thinking-display-updates-2026-08-18"`

  - `"mid-conversation-output-config-2026-07-01"`

  - `"thinking-binding-controls-2026-08-01"`

  - `"mid-conversation-system-clear-at-2026-08-21"`

  - `"compact-2026-09-04"`

  - `"inline-tools-2026-09-15"`

  - `"mcp-client-2026-09-15"`

  - `"ce-plugins-2026-09-01"`

  - `"spend-limit-reads-2026-09-26"`

  - `"telemetry-destinations-2026-08-11"`

  - `"webhooks-2026-10-07"`

  - `"admin-user-sign-out-2026-10-08"`

  - `"message-threads-2026-08-12"`

  - `"analytics-usage-cost-2026-08-24"`

  - `"experimental-claude-tag-2026-10-21"`

  - `"admin-ip-allowlist-2026-10-22"`

  - `"ce-claude-code-managed-settings-2026-10-06"`

  - `"ce-connectors-2026-09-16"`

  - `"ce-project-tags-2026-10-09"`

  - `"efs-2026-10-01"`

  - `"google-managed-data-controls-2026-09-01"`

  - `"mcp-client-2026-11-21"`

  - `"platform-efs-attestation-2026-11-05"`

  - `"resumption-2026-10-08"`

  - `"thinking-display-titles-2026-12-01"`

  - `"user-profiles-billing-2026-10-01"`

## Body parameters (form-data)

- `archive: file`

  A .zip of the marketplace directory (its contents at the root, or wrapped in one folder as a Git host's download produces), sent as a file part with a filename; DEFLATE- or STORE-compressed, at most 32 MB. A part sent without a filename, a second archive part, or any other form field is a 400; a larger archive is a 413.

  format: binary

## Returns

- `BetaPluginMarketplaceValidationReport object`

  The outcome of validating plugin marketplace content: a report, not a
  stored object, so nothing in it can be retrieved afterwards.

  - `type: "plugin_marketplace_validation_report"`

    Always `plugin_marketplace_validation_report`.

    default: plugin_marketplace_validation_report

  - `commit_sha: string or null`

    The full SHA of the commit that was validated: for a repository, the commit that was read; for an uploaded archive, the commit recorded in the archive's comment (as a Git host's download writes it; not verified), else null.

  - `manifest_error: string or null`

    Set when nothing could be validated: the repository or archive could not be read, or marketplace.json is missing, malformed or over a limit. Null otherwise.

  - `manifest_error_code: string or null`

    A stable identifier for `manifest_error`; null when that is. For these codes, try the same request again later: `marketplace_host_rate_limited`, `marketplace_host_server_error`, `marketplace_host_timeout`, `marketplace_host_unreachable`, `marketplace_repo_access_denied`, `marketplace_validate_deadline_exceeded`, `marketplace_validate_network_error`. Any other code usually means something to fix, which `manifest_error` describes. More codes may be added. `marketplace_validate_deadline_exceeded` can recur when plugin sources outside the marketplace are too many or too large.

  - `plugin_errors: array of BetaPluginMarketplaceValidationPluginErrorObject`

    One entry per plugin a synchronization would skip entirely, keyed by the plugin's name in marketplace.json.

    - `error: string`

      Why the plugin would be skipped by a synchronization.

    - `error_code: string`

      A stable identifier for the reason — the value to branch on. For these codes, try the same request again later: `marketplace_host_rate_limited`, `marketplace_host_server_error`, `marketplace_host_timeout`, `marketplace_host_unreachable`, `marketplace_repo_access_denied`, `marketplace_sync_transient_fetch_budget_exhausted`. Any other code usually means something to fix, which `error` describes. More codes may be added.

    - `name: string`

      The plugin's name, as its entry in marketplace.json declares it.

  - `plugin_warnings: array of BetaPluginMarketplaceValidationPluginWarnings`

    One entry per plugin that has warnings, keyed by the plugin's name in marketplace.json.

    - `name: string`

      The plugin's name, as its entry in marketplace.json declares it.

    - `warnings: array of BetaPluginMarketplaceValidationPluginWarning`

      The plugin's warnings.

      - `error_code: string`

        A stable identifier for the kind of warning. `message` says what to do, if anything. More codes may be added.

      - `message: string`

        What the warning is about, such as what would be left out and why.

  - `ref: string or null`

    For a repository, the branch that was read by name: the one requested, or else the branch a synchronization of this repository is set to read. Null when no branch is named or set and the repository's default branch was read, for a request by commit SHA, and for an uploaded archive.

  - `total_plugin_count: number`

    How many plugins marketplace.json declares; 0 when it could not be read.

  - `valid: boolean`

    True when marketplace.json is well-formed and no plugin would be skipped; warnings never make it false.

## Errors

Any method can also return the general [HTTP errors](https://platform.claude.com/docs/en/api/errors?sdk=http).

Each code below is the value of `error.details.error_code` in the response body.

- `unsupported_charset` (HTTP status 400)

  The request's `Content-Type` header names a charset other than UTF-8, ISO-8859-1 or US-ASCII. Send the request with no charset, or with one of these.

- `sandbox_egress_restricted` (HTTP status 403)

  The request came from a Claude sandbox with restricted network access, which is not allowed to make this request. Send it from outside the sandbox, or from a sandbox with unrestricted network access.

## Example

```bash
curl https://api.anthropic.com/v1/organizations/plugin_marketplaces/validate_archive \
    -H 'Content-Type: multipart/form-data' \
    -H 'anthropic-version: 2026-10-21' \
    -H "Authorization: Bearer $ANTHROPIC_API_KEY" \
    -F 'archive=@/path/to/archive'
```

### Response (200)

```json
{
  "commit_sha": "9fceb02d0ae598e95dc970b74767f19372d61af8",
  "manifest_error": "manifest_error",
  "manifest_error_code": "marketplace_sync_manifest_not_found",
  "plugin_errors": [
    {
      "error": "error",
      "error_code": "marketplace_sync_plugin_missing_manifest",
      "name": "name"
    }
  ],
  "plugin_warnings": [
    {
      "name": "name",
      "warnings": [
        {
          "error_code": "marketplace_sync_zipball_symlink_dangling",
          "message": "message"
        }
      ]
    }
  ],
  "ref": "main",
  "total_plugin_count": 0,
  "type": "plugin_marketplace_validation_report",
  "valid": false
}
```