---
title: Validate Plugin Marketplace Repository
url: https://platform.claude.com/docs/en/api/beta/organization/plugin_marketplaces/validate_repository
---

# Validate Plugin Marketplace Repository

**POST** `/v1/organizations/plugin_marketplaces/validate_repository`

Check whether a plugin marketplace held in a public GitHub repository would
synchronize into claude.ai, without connecting or storing it.

To check a `.zip` of the marketplace directory instead, use Validate Plugin Marketplace Archive.

The report says whether `marketplace.json` is well-formed, which plugins a
synchronization would skip and why, and which plugins have warnings. A repository that is missing, private, or has no such branch or commit is reported, not refused: the response is a report with `valid: false`.
Plugin sources outside the marketplace
are fetched anonymously from GitHub, so a private one is reported as not found or as
needing a GitHub sign-in; a source on any other host is not fetched here, and the
report notes that it will be checked when the marketplace actually synchronizes.

Nothing is recorded on the Compliance API activity feed.

For a worked example, see [Validate marketplace content](https://platform.claude.com/docs/en/manage-claude/plugins-api?sdk=http#validate-marketplace-content)
in the Plugins API guide.

**Accepted credentials:** an Admin API key with the `read:plugins` or `write:plugins` scope; `read:org_audit` and `read:compliance_org_data` do not grant it.

**Rate limit:** 10 requests per minute per organization, shared by both validation endpoints. Each request also counts toward the 300 per minute that Plugins API `GET` requests share.

The `anthropic-beta: ce-plugins-2026-09-01` header is accepted but not required. A request without it must send `anthropic-version`. The Plugins API is available to Claude Enterprise organizations only. It is not available to Claude Platform (Claude Console) organizations, or to organizations with HIPAA readiness enabled.

## Headers

- `"anthropic-version": optional string`

  The version of the Claude API you want to use.

  Read more about versioning and our version history [here](https://platform.claude.com/docs/en/api/versioning?sdk=http).

- `"anthropic-beta": optional array of AnthropicBeta`

  Optional header to specify the beta version(s) you want to use.

  - `string`

  - `"computer-use-2024-10-22"`

  - `"computer-use-2025-01-24"`

  - `"output-128k-2025-02-19"`

  - `"mcp-client-2025-04-04"`

  - `"mcp-client-2025-11-20"`

  - `"dev-full-thinking-2025-05-14"`

  - `"interleaved-thinking-2025-05-14"`

  - `"code-execution-2025-05-22"`

  - `"context-1m-2025-08-07"`

  - `"context-management-2025-06-27"`

  - `"model-context-window-exceeded-2025-08-26"`

  - `"fast-mode-2026-02-01"`

  - `"output-300k-2026-03-24"`

  - `"user-profiles-2026-03-24"`

  - `"user-profiles-2026-08-18"`

  - `"user-profiles-2026-09-04"`

  - `"advisor-tool-2026-03-01"`

  - `"managed-agents-2026-04-01"`

  - `"dreaming-2026-04-21"`

  - `"thinking-token-count-2026-05-13"`

  - `"server-side-fallback-2026-06-01"`

  - `"server-side-fallback-2026-07-01"`

  - `"fallback-credit-2026-06-01"`

  - `"fallback-credit-2026-07-01"`

  - `"agent-memory-2026-07-22"`

  - `"mid-conversation-tool-changes-2026-07-01"`

  - `"compact-2026-01-12"`

  - `"computer-use-2025-11-24"`

  - `"mcp-tunnels-2026-06-22"`

  - `"structured-outputs-2025-11-13"`

  - `"task-budgets-2026-03-13"`

  - `"thinking-display-updates-2026-08-18"`

  - `"mid-conversation-output-config-2026-07-01"`

  - `"thinking-binding-controls-2026-08-01"`

  - `"mid-conversation-system-clear-at-2026-08-21"`

  - `"compact-2026-09-04"`

  - `"inline-tools-2026-09-15"`

  - `"mcp-client-2026-09-15"`

  - `"ce-plugins-2026-09-01"`

  - `"spend-limit-reads-2026-09-26"`

  - `"telemetry-destinations-2026-08-11"`

  - `"webhooks-2026-10-07"`

  - `"admin-user-sign-out-2026-10-08"`

  - `"message-threads-2026-08-12"`

  - `"analytics-usage-cost-2026-08-24"`

  - `"experimental-claude-tag-2026-10-21"`

  - `"admin-ip-allowlist-2026-10-22"`

  - `"ce-claude-code-managed-settings-2026-10-06"`

  - `"ce-connectors-2026-09-16"`

  - `"ce-project-tags-2026-10-09"`

  - `"efs-2026-10-01"`

  - `"google-managed-data-controls-2026-09-01"`

  - `"mcp-client-2026-11-21"`

  - `"platform-efs-attestation-2026-11-05"`

  - `"resumption-2026-10-08"`

  - `"thinking-display-titles-2026-12-01"`

  - `"user-profiles-billing-2026-10-01"`

## Body parameters

- `repository_url: string`

  The `https://` URL of a public repository on github.com that holds the marketplace. A URL longer than 2,048 characters, on any other host or scheme, with a port other than 443 or 80, with credentials in it, or that does not name exactly `owner/repo` (a trailing `.git` or `/` is accepted) is a 400. A private or missing repository is reported in the response, not refused.

  minLength: 1

- `ref: optional string or null`

  The branch to validate the tip of, or the full 40-character SHA of the commit to validate. When omitted, the branch a synchronization would read (usually the repository's default branch); if that is not the default branch, the report's `ref` says which branch was read. An empty string, a value longer than 255 characters, or one that contains `..` or a character other than ASCII letters, digits, `.`, `_`, `-`, `+`, and `/`, is a 400. Any other value that is not a 40-character SHA is read as a branch name; if the repository has no such branch, the response is a report with `valid: false`, not a 400.

  minLength: 1

## Returns

- `BetaPluginMarketplaceValidationReport object`

  The outcome of validating plugin marketplace content: a report, not a
  stored object, so nothing in it can be retrieved afterwards.

  - `type: "plugin_marketplace_validation_report"`

    Always `plugin_marketplace_validation_report`.

    default: plugin_marketplace_validation_report

  - `commit_sha: string or null`

    The full SHA of the commit that was validated: for a repository, the commit that was read; for an uploaded archive, the commit recorded in the archive's comment (as a Git host's download writes it; not verified), else null.

  - `manifest_error: string or null`

    Set when nothing could be validated: the repository or archive could not be read, or marketplace.json is missing, malformed or over a limit. Null otherwise.

  - `manifest_error_code: string or null`

    A stable identifier for `manifest_error`; null when that is. For these codes, try the same request again later: `marketplace_host_rate_limited`, `marketplace_host_server_error`, `marketplace_host_timeout`, `marketplace_host_unreachable`, `marketplace_repo_access_denied`, `marketplace_validate_deadline_exceeded`, `marketplace_validate_network_error`. Any other code usually means something to fix, which `manifest_error` describes. More codes may be added. `marketplace_validate_deadline_exceeded` can recur when plugin sources outside the marketplace are too many or too large.

  - `plugin_errors: array of BetaPluginMarketplaceValidationPluginErrorObject`

    One entry per plugin a synchronization would skip entirely, keyed by the plugin's name in marketplace.json.

    - `error: string`

      Why the plugin would be skipped by a synchronization.

    - `error_code: string`

      A stable identifier for the reason — the value to branch on. For these codes, try the same request again later: `marketplace_host_rate_limited`, `marketplace_host_server_error`, `marketplace_host_timeout`, `marketplace_host_unreachable`, `marketplace_repo_access_denied`, `marketplace_sync_transient_fetch_budget_exhausted`. Any other code usually means something to fix, which `error` describes. More codes may be added.

    - `name: string`

      The plugin's name, as its entry in marketplace.json declares it.

  - `plugin_warnings: array of BetaPluginMarketplaceValidationPluginWarnings`

    One entry per plugin that has warnings, keyed by the plugin's name in marketplace.json.

    - `name: string`

      The plugin's name, as its entry in marketplace.json declares it.

    - `warnings: array of BetaPluginMarketplaceValidationPluginWarning`

      The plugin's warnings.

      - `error_code: string`

        A stable identifier for the kind of warning. `message` says what to do, if anything. More codes may be added.

      - `message: string`

        What the warning is about, such as what would be left out and why.

  - `ref: string or null`

    For a repository, the branch that was read by name: the one requested, or else the branch a synchronization of this repository is set to read. Null when no branch is named or set and the repository's default branch was read, for a request by commit SHA, and for an uploaded archive.

  - `total_plugin_count: number`

    How many plugins marketplace.json declares; 0 when it could not be read.

  - `valid: boolean`

    True when marketplace.json is well-formed and no plugin would be skipped; warnings never make it false.

## Errors

Any method can also return the general [HTTP errors](https://platform.claude.com/docs/en/api/errors?sdk=http).

Each code below is the value of `error.details.error_code` in the response body.

- `sandbox_egress_restricted` (HTTP status 403)

  The request came from a Claude sandbox with restricted network access, which is not allowed to make this request. Send it from outside the sandbox, or from a sandbox with unrestricted network access.

## Example

```bash
curl https://api.anthropic.com/v1/organizations/plugin_marketplaces/validate_repository \
    -H 'Content-Type: application/json' \
    -H 'anthropic-version: 2026-10-21' \
    -H "Authorization: Bearer $ANTHROPIC_API_KEY" \
    -d '{
          "repository_url": "https://github.com/example-org/example-marketplace",
          "ref": "main"
        }'
```

### Response (200)

```json
{
  "commit_sha": "9fceb02d0ae598e95dc970b74767f19372d61af8",
  "manifest_error": "manifest_error",
  "manifest_error_code": "marketplace_sync_manifest_not_found",
  "plugin_errors": [
    {
      "error": "error",
      "error_code": "marketplace_sync_plugin_missing_manifest",
      "name": "name"
    }
  ],
  "plugin_warnings": [
    {
      "name": "name",
      "warnings": [
        {
          "error_code": "marketplace_sync_zipball_symlink_dangling",
          "message": "message"
        }
      ]
    }
  ],
  "ref": "main",
  "total_plugin_count": 0,
  "type": "plugin_marketplace_validation_report",
  "valid": false
}
```