---
title: Values
url: https://platform.claude.com/docs/en/api/beta/organization/apps/project_tag_keys/values
---

# Values

## List Project Tag Values

**GET** `/v1/organizations/apps/project_tag_keys/{project_tag_key_id}/values`

List the values on a tag key's list, ordered by their lower-case form.

If the key's `allow_any_value` is `true`, the request returns a `400` with error code `tag_key_not_list`, even if the key still has a list from before it was switched to allow any value.

**Accepted credentials:** an organization-level Admin API key with the `read:project_tags` scope.

Every request must include the beta header `anthropic-beta: ce-project-tags-2026-10-09`. The SDKs and the `ant` CLI send it for you. A request without it, or from an organization that doesn't have access to project tags, returns `404`. The Admin API for project tags is in beta for eligible Claude Enterprise organizations. See [Before you begin](https://platform.claude.com/docs/en/manage-claude/project-tags?sdk=http#before-you-begin).

### Path parameters

- `project_tag_key_id: string`

  ID of the tag key (prefixed `tkey_`).

### Query parameters

- `include_archived: optional boolean`

  Whether to include archived values. Defaults to `false`.

  default: false

- `limit: optional number`

  Number of items to return per page.

  Defaults to `20`. Ranges from `1` to `100`.

  default: 20, minimum: 1, maximum: 100

- `page: optional string`

  Cursor from the previous response's `next_page`. Send it with the same `include_archived` and `prefix` as that request. Otherwise, the request returns `400`.

  maxLength: 48000

- `prefix: optional string`

  Only return values that begin with this text, ignoring letter case. Must be 1 to 256 characters.

  minLength: 1, maxLength: 256

### Headers

- `"anthropic-version": optional string`

  The version of the Claude API you want to use.

  Read more about versioning and our version history [here](https://platform.claude.com/docs/en/api/versioning?sdk=http).

- `"anthropic-beta": array of AnthropicBeta`

  This endpoint is in beta: requests must send `ce-project-tags-2026-10-09` in this header.

  - `string`

  - `"computer-use-2024-10-22"`

  - `"computer-use-2025-01-24"`

  - `"output-128k-2025-02-19"`

  - `"mcp-client-2025-04-04"`

  - `"mcp-client-2025-11-20"`

  - `"dev-full-thinking-2025-05-14"`

  - `"interleaved-thinking-2025-05-14"`

  - `"code-execution-2025-05-22"`

  - `"context-1m-2025-08-07"`

  - `"context-management-2025-06-27"`

  - `"model-context-window-exceeded-2025-08-26"`

  - `"fast-mode-2026-02-01"`

  - `"output-300k-2026-03-24"`

  - `"user-profiles-2026-03-24"`

  - `"user-profiles-2026-08-18"`

  - `"user-profiles-2026-09-04"`

  - `"advisor-tool-2026-03-01"`

  - `"managed-agents-2026-04-01"`

  - `"dreaming-2026-04-21"`

  - `"thinking-token-count-2026-05-13"`

  - `"server-side-fallback-2026-06-01"`

  - `"server-side-fallback-2026-07-01"`

  - `"fallback-credit-2026-06-01"`

  - `"fallback-credit-2026-07-01"`

  - `"agent-memory-2026-07-22"`

  - `"mid-conversation-tool-changes-2026-07-01"`

  - `"compact-2026-01-12"`

  - `"computer-use-2025-11-24"`

  - `"mcp-tunnels-2026-06-22"`

  - `"structured-outputs-2025-11-13"`

  - `"task-budgets-2026-03-13"`

  - `"thinking-display-updates-2026-08-18"`

  - `"mid-conversation-output-config-2026-07-01"`

  - `"thinking-binding-controls-2026-08-01"`

  - `"mid-conversation-system-clear-at-2026-08-21"`

  - `"compact-2026-09-04"`

  - `"inline-tools-2026-09-15"`

  - `"mcp-client-2026-09-15"`

  - `"ce-plugins-2026-09-01"`

  - `"spend-limit-reads-2026-09-26"`

  - `"telemetry-destinations-2026-08-11"`

  - `"webhooks-2026-10-07"`

  - `"admin-user-sign-out-2026-10-08"`

  - `"message-threads-2026-08-12"`

  - `"analytics-usage-cost-2026-08-24"`

  - `"experimental-claude-tag-2026-10-21"`

  - `"admin-ip-allowlist-2026-10-22"`

  - `"ce-claude-code-managed-settings-2026-10-06"`

  - `"ce-connectors-2026-09-16"`

  - `"ce-project-tags-2026-10-09"`

  - `"efs-2026-10-01"`

  - `"google-managed-data-controls-2026-09-01"`

  - `"mcp-client-2026-11-21"`

  - `"platform-efs-attestation-2026-11-05"`

  - `"resumption-2026-10-08"`

  - `"thinking-display-titles-2026-12-01"`

  - `"user-profiles-billing-2026-10-01"`

### Returns

- `data: array of BetaProjectTagValue`

  Listed values on this page, ordered by their lower-case form.

  - `type: "project_tag_value"`

    Object type. Always `project_tag_value`.

    default: project_tag_value

  - `archived_at: string or null`

    RFC 3339 datetime at which the value was archived, or `null` while it is active.

    format: date-time

  - `created_at: string`

    RFC 3339 datetime at which the tag key first had this value, whether it was added to the list or set on a project.

    format: date-time

  - `project_tag_key_id: string`

    ID of the tag key the value belongs to (prefixed `tkey_`).

  - `value: string`

    The value's text. Unique within its tag key and matched exactly, including letter case.

- `next_page: string or null`

  Opaque cursor for the next page, or `null` if there are no more results. Pass it as `page`.

### Errors

Any method can also return the general [HTTP errors](https://platform.claude.com/docs/en/api/errors?sdk=http).

Each code below is the value of `error.details.error_code` in the response body.

- `cmek_key_disabled` (HTTP status 400)

  The workspace's customer-managed encryption key is disabled or revoked. Re-enable the key, then retry.

- `tag_key_not_list` (HTTP status 400)

  The tag key accepts any value, so this API does not list its values or add values to it. An owner can switch it to a list in claude.ai's settings.

- `sandbox_egress_restricted` (HTTP status 403)

  The request came from a Claude sandbox with restricted network access, which is not allowed to make this request. Send it from outside the sandbox, or from a sandbox with unrestricted network access.

### Example

```bash
curl https://api.anthropic.com/v1/organizations/apps/project_tag_keys/$PROJECT_TAG_KEY_ID/values \
    -H 'anthropic-version: 2026-10-21' \
    -H 'anthropic-beta: ce-project-tags-2026-10-09' \
    -H "Authorization: Bearer $ANTHROPIC_API_KEY"
```

#### Response (200)

```json
{
  "data": [
    {
      "archived_at": "2019-12-27T18:11:19.117Z",
      "created_at": "2019-12-27T18:11:19.117Z",
      "project_tag_key_id": "project_tag_key_id",
      "type": "project_tag_value",
      "value": "value"
    }
  ],
  "next_page": "next_page"
}
```

## Add Project Tag Value

**POST** `/v1/organizations/apps/project_tag_keys/{project_tag_key_id}/values`

Add a value to a tag key's list. A value that's already on the list is returned unchanged. If it's archived, it stays archived, so check `archived_at` in the response.

If the key's `allow_any_value` is `true`, the request returns a `400` with error code `tag_key_not_list`. If the key is archived, it returns a `400` with error code `tag_key_archived`.

**Accepted credentials:** an organization-level Admin API key with the `write:project_tags` scope.

Every request must include the beta header `anthropic-beta: ce-project-tags-2026-10-09`. The SDKs and the `ant` CLI send it for you. A request without it, or from an organization that doesn't have access to project tags, returns `404`. The Admin API for project tags is in beta for eligible Claude Enterprise organizations. See [Before you begin](https://platform.claude.com/docs/en/manage-claude/project-tags?sdk=http#before-you-begin).

A write that returns `503` may have applied. Retrying it is safe.

### Path parameters

- `project_tag_key_id: string`

  ID of the tag key (prefixed `tkey_`).

### Headers

- `"anthropic-version": optional string`

  The version of the Claude API you want to use.

  Read more about versioning and our version history [here](https://platform.claude.com/docs/en/api/versioning?sdk=http).

- `"anthropic-beta": array of AnthropicBeta`

  This endpoint is in beta: requests must send `ce-project-tags-2026-10-09` in this header.

  - `string`

  - `"computer-use-2024-10-22"`

  - `"computer-use-2025-01-24"`

  - `"output-128k-2025-02-19"`

  - `"mcp-client-2025-04-04"`

  - `"mcp-client-2025-11-20"`

  - `"dev-full-thinking-2025-05-14"`

  - `"interleaved-thinking-2025-05-14"`

  - `"code-execution-2025-05-22"`

  - `"context-1m-2025-08-07"`

  - `"context-management-2025-06-27"`

  - `"model-context-window-exceeded-2025-08-26"`

  - `"fast-mode-2026-02-01"`

  - `"output-300k-2026-03-24"`

  - `"user-profiles-2026-03-24"`

  - `"user-profiles-2026-08-18"`

  - `"user-profiles-2026-09-04"`

  - `"advisor-tool-2026-03-01"`

  - `"managed-agents-2026-04-01"`

  - `"dreaming-2026-04-21"`

  - `"thinking-token-count-2026-05-13"`

  - `"server-side-fallback-2026-06-01"`

  - `"server-side-fallback-2026-07-01"`

  - `"fallback-credit-2026-06-01"`

  - `"fallback-credit-2026-07-01"`

  - `"agent-memory-2026-07-22"`

  - `"mid-conversation-tool-changes-2026-07-01"`

  - `"compact-2026-01-12"`

  - `"computer-use-2025-11-24"`

  - `"mcp-tunnels-2026-06-22"`

  - `"structured-outputs-2025-11-13"`

  - `"task-budgets-2026-03-13"`

  - `"thinking-display-updates-2026-08-18"`

  - `"mid-conversation-output-config-2026-07-01"`

  - `"thinking-binding-controls-2026-08-01"`

  - `"mid-conversation-system-clear-at-2026-08-21"`

  - `"compact-2026-09-04"`

  - `"inline-tools-2026-09-15"`

  - `"mcp-client-2026-09-15"`

  - `"ce-plugins-2026-09-01"`

  - `"spend-limit-reads-2026-09-26"`

  - `"telemetry-destinations-2026-08-11"`

  - `"webhooks-2026-10-07"`

  - `"admin-user-sign-out-2026-10-08"`

  - `"message-threads-2026-08-12"`

  - `"analytics-usage-cost-2026-08-24"`

  - `"experimental-claude-tag-2026-10-21"`

  - `"admin-ip-allowlist-2026-10-22"`

  - `"ce-claude-code-managed-settings-2026-10-06"`

  - `"ce-connectors-2026-09-16"`

  - `"ce-project-tags-2026-10-09"`

  - `"efs-2026-10-01"`

  - `"google-managed-data-controls-2026-09-01"`

  - `"mcp-client-2026-11-21"`

  - `"platform-efs-attestation-2026-11-05"`

  - `"resumption-2026-10-08"`

  - `"thinking-display-titles-2026-12-01"`

  - `"user-profiles-billing-2026-10-01"`

### Body parameters

- `value: string`

  The value to add, 1 to 256 characters. A value that's already on the list, compared exactly and case-sensitively, is returned unchanged. If it's archived, it stays archived, so check `archived_at` in the response.

  minLength: 1, maxLength: 256

### Returns

- `BetaProjectTagValue object`

  One of a tag key's listed values.

  - `type: "project_tag_value"`

    Object type. Always `project_tag_value`.

    default: project_tag_value

  - `archived_at: string or null`

    RFC 3339 datetime at which the value was archived, or `null` while it is active.

    format: date-time

  - `created_at: string`

    RFC 3339 datetime at which the tag key first had this value, whether it was added to the list or set on a project.

    format: date-time

  - `project_tag_key_id: string`

    ID of the tag key the value belongs to (prefixed `tkey_`).

  - `value: string`

    The value's text. Unique within its tag key and matched exactly, including letter case.

### Errors

Any method can also return the general [HTTP errors](https://platform.claude.com/docs/en/api/errors?sdk=http).

Each code below is the value of `error.details.error_code` in the response body.

- `cmek_key_disabled` (HTTP status 400)

  The workspace's customer-managed encryption key is disabled or revoked. Re-enable the key, then retry.

- `invalid_tag_value` (HTTP status 400)

  A tag value is not a string of 1 to 256 characters with no leading or trailing whitespace, no `anthropic:` prefix in any letter case, and no control, line-break, invisible or blank-looking characters. A project's tags also take `null`, which removes a key's value.

- `tag_key_archived` (HTTP status 400)

  The tag key is archived. Values cannot be added to it, and a project's value for it can only be removed or sent back unchanged.

- `tag_key_not_list` (HTTP status 400)

  The tag key accepts any value, so this API does not list its values or add values to it. An owner can switch it to a list in claude.ai's settings.

- `too_many_listed_tag_values` (HTTP status 400)

  The tag key already has the maximum number of active values on its list. Archive values in claude.ai's settings first.

- `sandbox_egress_restricted` (HTTP status 403)

  The request came from a Claude sandbox with restricted network access, which is not allowed to make this request. Send it from outside the sandbox, or from a sandbox with unrestricted network access.

### Example

```bash
curl https://api.anthropic.com/v1/organizations/apps/project_tag_keys/$PROJECT_TAG_KEY_ID/values \
    -H 'Content-Type: application/json' \
    -H 'anthropic-version: 2026-10-21' \
    -H 'anthropic-beta: ce-project-tags-2026-10-09' \
    -H "Authorization: Bearer $ANTHROPIC_API_KEY" \
    -d '{
          "value": "x"
        }'
```

#### Response (200)

```json
{
  "archived_at": "2019-12-27T18:11:19.117Z",
  "created_at": "2019-12-27T18:11:19.117Z",
  "project_tag_key_id": "project_tag_key_id",
  "type": "project_tag_value",
  "value": "value"
}
```

## Domain types

### Beta Project Tag Value

- `BetaProjectTagValue object`

  One of a tag key's listed values.

  - `type: "project_tag_value"`

    Object type. Always `project_tag_value`.

    default: project_tag_value

  - `archived_at: string or null`

    RFC 3339 datetime at which the value was archived, or `null` while it is active.

    format: date-time

  - `created_at: string`

    RFC 3339 datetime at which the tag key first had this value, whether it was added to the list or set on a project.

    format: date-time

  - `project_tag_key_id: string`

    ID of the tag key the value belongs to (prefixed `tkey_`).

  - `value: string`

    The value's text. Unique within its tag key and matched exactly, including letter case.