---
title: Vaults
url: https://platform.claude.com/docs/en/api/beta/vaults
---

# Vaults

## Create a Vault

**POST** `/v1/vaults`

Create a Vault

### Headers

- `"anthropic-version": optional string`

  The version of the Claude API you want to use.

  Read more about versioning and our version history [here](https://platform.claude.com/docs/en/api/versioning?sdk=http).

- `"anthropic-beta": optional array of AnthropicBeta`

  This endpoint is in beta: requests must send `managed-agents-2026-04-01` in this header.

  - `string`

  - `"computer-use-2024-10-22"`

  - `"computer-use-2025-01-24"`

  - `"output-128k-2025-02-19"`

  - `"mcp-client-2025-04-04"`

  - `"mcp-client-2025-11-20"`

  - `"dev-full-thinking-2025-05-14"`

  - `"interleaved-thinking-2025-05-14"`

  - `"code-execution-2025-05-22"`

  - `"context-1m-2025-08-07"`

  - `"context-management-2025-06-27"`

  - `"model-context-window-exceeded-2025-08-26"`

  - `"fast-mode-2026-02-01"`

  - `"output-300k-2026-03-24"`

  - `"user-profiles-2026-03-24"`

  - `"user-profiles-2026-08-18"`

  - `"user-profiles-2026-09-04"`

  - `"advisor-tool-2026-03-01"`

  - `"managed-agents-2026-04-01"`

  - `"dreaming-2026-04-21"`

  - `"thinking-token-count-2026-05-13"`

  - `"server-side-fallback-2026-06-01"`

  - `"server-side-fallback-2026-07-01"`

  - `"fallback-credit-2026-06-01"`

  - `"fallback-credit-2026-07-01"`

  - `"agent-memory-2026-07-22"`

  - `"mid-conversation-tool-changes-2026-07-01"`

  - `"compact-2026-01-12"`

  - `"computer-use-2025-11-24"`

  - `"mcp-tunnels-2026-06-22"`

  - `"structured-outputs-2025-11-13"`

  - `"task-budgets-2026-03-13"`

  - `"thinking-display-updates-2026-08-18"`

  - `"mid-conversation-output-config-2026-07-01"`

  - `"thinking-binding-controls-2026-08-01"`

  - `"mid-conversation-system-clear-at-2026-08-21"`

  - `"compact-2026-09-04"`

  - `"inline-tools-2026-09-15"`

  - `"mcp-client-2026-09-15"`

  - `"ce-plugins-2026-09-01"`

  - `"spend-limit-reads-2026-09-26"`

  - `"telemetry-destinations-2026-08-11"`

  - `"webhooks-2026-10-07"`

  - `"admin-user-sign-out-2026-10-08"`

  - `"message-threads-2026-08-12"`

  - `"analytics-usage-cost-2026-08-24"`

  - `"experimental-claude-tag-2026-10-21"`

  - `"admin-ip-allowlist-2026-10-22"`

  - `"ce-claude-code-managed-settings-2026-10-06"`

  - `"ce-connectors-2026-09-16"`

  - `"ce-project-tags-2026-10-09"`

  - `"efs-2026-10-01"`

  - `"google-managed-data-controls-2026-09-01"`

  - `"mcp-client-2026-11-21"`

  - `"platform-efs-attestation-2026-11-05"`

  - `"resumption-2026-10-08"`

  - `"thinking-display-titles-2026-12-01"`

  - `"user-profiles-billing-2026-10-01"`

- `"anthropic-workspace-id": optional string`

  Optional header to select the Workspace for this request. The value is a Workspace ID (for example, `wrkspc_011CZkZaBF1tNoB5wlCeusgy`).

  Only needed for credentials that can act on more than one Workspace. A credential that belongs to a specific Workspace may omit it; if sent, it must match that Workspace.

### Body parameters

- `display_name: string`

  Human-readable name for the vault. 1-255 characters.

  minLength: 1, maxLength: 255

- `metadata: optional map[string]`

  Arbitrary key-value metadata to attach to the vault. Maximum 16 pairs, keys up to 64 chars, values up to 512 chars.

### Returns

- `BetaManagedAgentsVault object`

  A vault that stores credentials for use by agents during sessions.

  - `type: "vault"`

  - `id: string`

    The unique ID of the vault (`vlt_...`).

  - `archived_at: string or null`

    When the vault was archived. Null if not archived.

    format: date-time

  - `created_at: string`

    A timestamp in RFC 3339 format

    format: date-time

  - `display_name: string`

    Human-readable name for the vault.

  - `metadata: map[string]`

    Arbitrary key-value metadata attached to the vault.

  - `updated_at: string`

    A timestamp in RFC 3339 format

    format: date-time

### Example

```bash
curl https://api.anthropic.com/v1/vaults \
    -H 'Content-Type: application/json' \
    -H 'anthropic-version: 2026-10-21' \
    -H 'anthropic-beta: managed-agents-2026-04-01' \
    -H "Authorization: Bearer $ANTHROPIC_API_KEY" \
    -d '{
          "display_name": "Example vault",
          "metadata": {
            "environment": "production"
          }
        }'
```

#### Response (200)

```json
{
  "id": "vlt_011CZkZDLs7fYzm1hXNPeRjv",
  "archived_at": null,
  "created_at": "2026-03-15T10:00:00Z",
  "display_name": "Example vault",
  "metadata": {
    "environment": "production"
  },
  "type": "vault",
  "updated_at": "2026-03-15T10:00:00Z"
}
```

### Example (Claude Platform on AWS)

```bash
curl https://aws-external-anthropic.$AWS_REGION.api.aws/v1/vaults \
    -H 'Content-Type: application/json' \
    -H 'anthropic-version: 2026-10-21' \
    -H 'anthropic-beta: managed-agents-2026-04-01' \
    --aws-sigv4 "aws:amz:$AWS_REGION:aws-external-anthropic" \
    --user "$AWS_ACCESS_KEY_ID:$AWS_SECRET_ACCESS_KEY" \
    -H "x-amz-security-token: $AWS_SESSION_TOKEN" \
    -H "anthropic-workspace-id: $ANTHROPIC_AWS_WORKSPACE_ID" \
    -d '{
          "display_name": "Example vault",
          "metadata": {
            "environment": "production"
          }
        }'
```

### Example (Google Cloud, Anthropic managed)

```bash
curl https://claude.googleapis.com/v1/projects/$ANTHROPIC_GOOGLE_CLOUD_PROJECT/locations/global/workspaces/$ANTHROPIC_GOOGLE_CLOUD_WORKSPACE_ID/invoke/v1/vaults \
    -H 'Content-Type: application/json' \
    -H 'anthropic-version: 2026-10-21' \
    -H 'anthropic-beta: managed-agents-2026-04-01' \
    -H "Authorization: Bearer $(gcloud auth application-default print-access-token)" \
    -d '{
          "display_name": "Example vault",
          "metadata": {
            "environment": "production"
          }
        }'
```

## List Vaults

**GET** `/v1/vaults`

List Vaults

### Query parameters

- `include_archived: optional boolean`

  Whether to include archived vaults in the results. Defaults to `false`.

- `limit: optional number`

  Maximum number of vaults to return per page. Defaults to 20, maximum 100.

  format: int32, maximum: 100

- `page: optional string`

  The `next_page` value from a previous [List Vaults](https://platform.claude.com/docs/en/api/beta/vaults/list?sdk=http) response, to get the next page. Leave it out to get the first page.

### Headers

- `"anthropic-version": optional string`

  The version of the Claude API you want to use.

  Read more about versioning and our version history [here](https://platform.claude.com/docs/en/api/versioning?sdk=http).

- `"anthropic-beta": optional array of AnthropicBeta`

  This endpoint is in beta: requests must send `managed-agents-2026-04-01` in this header.

  - `string`

  - `"computer-use-2024-10-22"`

  - `"computer-use-2025-01-24"`

  - `"output-128k-2025-02-19"`

  - `"mcp-client-2025-04-04"`

  - `"mcp-client-2025-11-20"`

  - `"dev-full-thinking-2025-05-14"`

  - `"interleaved-thinking-2025-05-14"`

  - `"code-execution-2025-05-22"`

  - `"context-1m-2025-08-07"`

  - `"context-management-2025-06-27"`

  - `"model-context-window-exceeded-2025-08-26"`

  - `"fast-mode-2026-02-01"`

  - `"output-300k-2026-03-24"`

  - `"user-profiles-2026-03-24"`

  - `"user-profiles-2026-08-18"`

  - `"user-profiles-2026-09-04"`

  - `"advisor-tool-2026-03-01"`

  - `"managed-agents-2026-04-01"`

  - `"dreaming-2026-04-21"`

  - `"thinking-token-count-2026-05-13"`

  - `"server-side-fallback-2026-06-01"`

  - `"server-side-fallback-2026-07-01"`

  - `"fallback-credit-2026-06-01"`

  - `"fallback-credit-2026-07-01"`

  - `"agent-memory-2026-07-22"`

  - `"mid-conversation-tool-changes-2026-07-01"`

  - `"compact-2026-01-12"`

  - `"computer-use-2025-11-24"`

  - `"mcp-tunnels-2026-06-22"`

  - `"structured-outputs-2025-11-13"`

  - `"task-budgets-2026-03-13"`

  - `"thinking-display-updates-2026-08-18"`

  - `"mid-conversation-output-config-2026-07-01"`

  - `"thinking-binding-controls-2026-08-01"`

  - `"mid-conversation-system-clear-at-2026-08-21"`

  - `"compact-2026-09-04"`

  - `"inline-tools-2026-09-15"`

  - `"mcp-client-2026-09-15"`

  - `"ce-plugins-2026-09-01"`

  - `"spend-limit-reads-2026-09-26"`

  - `"telemetry-destinations-2026-08-11"`

  - `"webhooks-2026-10-07"`

  - `"admin-user-sign-out-2026-10-08"`

  - `"message-threads-2026-08-12"`

  - `"analytics-usage-cost-2026-08-24"`

  - `"experimental-claude-tag-2026-10-21"`

  - `"admin-ip-allowlist-2026-10-22"`

  - `"ce-claude-code-managed-settings-2026-10-06"`

  - `"ce-connectors-2026-09-16"`

  - `"ce-project-tags-2026-10-09"`

  - `"efs-2026-10-01"`

  - `"google-managed-data-controls-2026-09-01"`

  - `"mcp-client-2026-11-21"`

  - `"platform-efs-attestation-2026-11-05"`

  - `"resumption-2026-10-08"`

  - `"thinking-display-titles-2026-12-01"`

  - `"user-profiles-billing-2026-10-01"`

- `"anthropic-workspace-id": optional string`

  Optional header to select the Workspace for this request. The value is a Workspace ID (for example, `wrkspc_011CZkZaBF1tNoB5wlCeusgy`).

  Only needed for credentials that can act on more than one Workspace. A credential that belongs to a specific Workspace may omit it; if sent, it must match that Workspace.

### Returns

- `data: optional array of BetaManagedAgentsVault`

  The vaults on this page, newest first.

  - `type: "vault"`

  - `id: string`

    The unique ID of the vault (`vlt_...`).

  - `archived_at: string or null`

    When the vault was archived. Null if not archived.

    format: date-time

  - `created_at: string`

    A timestamp in RFC 3339 format

    format: date-time

  - `display_name: string`

    Human-readable name for the vault.

  - `metadata: map[string]`

    Arbitrary key-value metadata attached to the vault.

  - `updated_at: string`

    A timestamp in RFC 3339 format

    format: date-time

- `next_page: optional string or null`

  Pagination token for the next page, or null if no more results.

### Example

```bash
curl https://api.anthropic.com/v1/vaults \
    -H 'anthropic-version: 2026-10-21' \
    -H 'anthropic-beta: managed-agents-2026-04-01' \
    -H "Authorization: Bearer $ANTHROPIC_API_KEY"
```

#### Response (200)

```json
{
  "data": [
    {
      "id": "vlt_011CZkZDLs7fYzm1hXNPeRjv",
      "archived_at": null,
      "created_at": "2026-03-15T10:00:00Z",
      "display_name": "Example vault",
      "metadata": {
        "environment": "production"
      },
      "type": "vault",
      "updated_at": "2026-03-15T10:00:00Z"
    }
  ],
  "next_page": "page_MjAyNS0wNS0xNFQwMDowMDowMFo="
}
```

### Example (Claude Platform on AWS)

```bash
curl https://aws-external-anthropic.$AWS_REGION.api.aws/v1/vaults \
    -H 'anthropic-version: 2026-10-21' \
    -H 'anthropic-beta: managed-agents-2026-04-01' \
    --aws-sigv4 "aws:amz:$AWS_REGION:aws-external-anthropic" \
    --user "$AWS_ACCESS_KEY_ID:$AWS_SECRET_ACCESS_KEY" \
    -H "x-amz-security-token: $AWS_SESSION_TOKEN" \
    -H "anthropic-workspace-id: $ANTHROPIC_AWS_WORKSPACE_ID"
```

### Example (Google Cloud, Anthropic managed)

```bash
curl https://claude.googleapis.com/v1/projects/$ANTHROPIC_GOOGLE_CLOUD_PROJECT/locations/global/workspaces/$ANTHROPIC_GOOGLE_CLOUD_WORKSPACE_ID/invoke/v1/vaults \
    -H 'anthropic-version: 2026-10-21' \
    -H 'anthropic-beta: managed-agents-2026-04-01' \
    -H "Authorization: Bearer $(gcloud auth application-default print-access-token)"
```

## Retrieve a Vault

**GET** `/v1/vaults/{vault_id}`

Retrieve a Vault

### Path parameters

- `vault_id: string`

  Unique identifier of the vault to retrieve.

### Headers

- `"anthropic-version": optional string`

  The version of the Claude API you want to use.

  Read more about versioning and our version history [here](https://platform.claude.com/docs/en/api/versioning?sdk=http).

- `"anthropic-beta": optional array of AnthropicBeta`

  This endpoint is in beta: requests must send `managed-agents-2026-04-01` in this header.

  - `string`

  - `"computer-use-2024-10-22"`

  - `"computer-use-2025-01-24"`

  - `"output-128k-2025-02-19"`

  - `"mcp-client-2025-04-04"`

  - `"mcp-client-2025-11-20"`

  - `"dev-full-thinking-2025-05-14"`

  - `"interleaved-thinking-2025-05-14"`

  - `"code-execution-2025-05-22"`

  - `"context-1m-2025-08-07"`

  - `"context-management-2025-06-27"`

  - `"model-context-window-exceeded-2025-08-26"`

  - `"fast-mode-2026-02-01"`

  - `"output-300k-2026-03-24"`

  - `"user-profiles-2026-03-24"`

  - `"user-profiles-2026-08-18"`

  - `"user-profiles-2026-09-04"`

  - `"advisor-tool-2026-03-01"`

  - `"managed-agents-2026-04-01"`

  - `"dreaming-2026-04-21"`

  - `"thinking-token-count-2026-05-13"`

  - `"server-side-fallback-2026-06-01"`

  - `"server-side-fallback-2026-07-01"`

  - `"fallback-credit-2026-06-01"`

  - `"fallback-credit-2026-07-01"`

  - `"agent-memory-2026-07-22"`

  - `"mid-conversation-tool-changes-2026-07-01"`

  - `"compact-2026-01-12"`

  - `"computer-use-2025-11-24"`

  - `"mcp-tunnels-2026-06-22"`

  - `"structured-outputs-2025-11-13"`

  - `"task-budgets-2026-03-13"`

  - `"thinking-display-updates-2026-08-18"`

  - `"mid-conversation-output-config-2026-07-01"`

  - `"thinking-binding-controls-2026-08-01"`

  - `"mid-conversation-system-clear-at-2026-08-21"`

  - `"compact-2026-09-04"`

  - `"inline-tools-2026-09-15"`

  - `"mcp-client-2026-09-15"`

  - `"ce-plugins-2026-09-01"`

  - `"spend-limit-reads-2026-09-26"`

  - `"telemetry-destinations-2026-08-11"`

  - `"webhooks-2026-10-07"`

  - `"admin-user-sign-out-2026-10-08"`

  - `"message-threads-2026-08-12"`

  - `"analytics-usage-cost-2026-08-24"`

  - `"experimental-claude-tag-2026-10-21"`

  - `"admin-ip-allowlist-2026-10-22"`

  - `"ce-claude-code-managed-settings-2026-10-06"`

  - `"ce-connectors-2026-09-16"`

  - `"ce-project-tags-2026-10-09"`

  - `"efs-2026-10-01"`

  - `"google-managed-data-controls-2026-09-01"`

  - `"mcp-client-2026-11-21"`

  - `"platform-efs-attestation-2026-11-05"`

  - `"resumption-2026-10-08"`

  - `"thinking-display-titles-2026-12-01"`

  - `"user-profiles-billing-2026-10-01"`

- `"anthropic-workspace-id": optional string`

  Optional header to select the Workspace for this request. The value is a Workspace ID (for example, `wrkspc_011CZkZaBF1tNoB5wlCeusgy`).

  Only needed for credentials that can act on more than one Workspace. A credential that belongs to a specific Workspace may omit it; if sent, it must match that Workspace.

### Returns

- `BetaManagedAgentsVault object`

  A vault that stores credentials for use by agents during sessions.

  - `type: "vault"`

  - `id: string`

    The unique ID of the vault (`vlt_...`).

  - `archived_at: string or null`

    When the vault was archived. Null if not archived.

    format: date-time

  - `created_at: string`

    A timestamp in RFC 3339 format

    format: date-time

  - `display_name: string`

    Human-readable name for the vault.

  - `metadata: map[string]`

    Arbitrary key-value metadata attached to the vault.

  - `updated_at: string`

    A timestamp in RFC 3339 format

    format: date-time

### Example

```bash
curl https://api.anthropic.com/v1/vaults/$VAULT_ID \
    -H 'anthropic-version: 2026-10-21' \
    -H 'anthropic-beta: managed-agents-2026-04-01' \
    -H "Authorization: Bearer $ANTHROPIC_API_KEY"
```

#### Response (200)

```json
{
  "id": "vlt_011CZkZDLs7fYzm1hXNPeRjv",
  "archived_at": null,
  "created_at": "2026-03-15T10:00:00Z",
  "display_name": "Example vault",
  "metadata": {
    "environment": "production"
  },
  "type": "vault",
  "updated_at": "2026-03-15T10:00:00Z"
}
```

### Example (Claude Platform on AWS)

```bash
curl https://aws-external-anthropic.$AWS_REGION.api.aws/v1/vaults/$VAULT_ID \
    -H 'anthropic-version: 2026-10-21' \
    -H 'anthropic-beta: managed-agents-2026-04-01' \
    --aws-sigv4 "aws:amz:$AWS_REGION:aws-external-anthropic" \
    --user "$AWS_ACCESS_KEY_ID:$AWS_SECRET_ACCESS_KEY" \
    -H "x-amz-security-token: $AWS_SESSION_TOKEN" \
    -H "anthropic-workspace-id: $ANTHROPIC_AWS_WORKSPACE_ID"
```

### Example (Google Cloud, Anthropic managed)

```bash
curl https://claude.googleapis.com/v1/projects/$ANTHROPIC_GOOGLE_CLOUD_PROJECT/locations/global/workspaces/$ANTHROPIC_GOOGLE_CLOUD_WORKSPACE_ID/invoke/v1/vaults/$VAULT_ID \
    -H 'anthropic-version: 2026-10-21' \
    -H 'anthropic-beta: managed-agents-2026-04-01' \
    -H "Authorization: Bearer $(gcloud auth application-default print-access-token)"
```

## Update a Vault

**POST** `/v1/vaults/{vault_id}`

Update a Vault

### Path parameters

- `vault_id: string`

  Unique identifier of the vault to update.

### Headers

- `"anthropic-version": optional string`

  The version of the Claude API you want to use.

  Read more about versioning and our version history [here](https://platform.claude.com/docs/en/api/versioning?sdk=http).

- `"anthropic-beta": optional array of AnthropicBeta`

  This endpoint is in beta: requests must send `managed-agents-2026-04-01` in this header.

  - `string`

  - `"computer-use-2024-10-22"`

  - `"computer-use-2025-01-24"`

  - `"output-128k-2025-02-19"`

  - `"mcp-client-2025-04-04"`

  - `"mcp-client-2025-11-20"`

  - `"dev-full-thinking-2025-05-14"`

  - `"interleaved-thinking-2025-05-14"`

  - `"code-execution-2025-05-22"`

  - `"context-1m-2025-08-07"`

  - `"context-management-2025-06-27"`

  - `"model-context-window-exceeded-2025-08-26"`

  - `"fast-mode-2026-02-01"`

  - `"output-300k-2026-03-24"`

  - `"user-profiles-2026-03-24"`

  - `"user-profiles-2026-08-18"`

  - `"user-profiles-2026-09-04"`

  - `"advisor-tool-2026-03-01"`

  - `"managed-agents-2026-04-01"`

  - `"dreaming-2026-04-21"`

  - `"thinking-token-count-2026-05-13"`

  - `"server-side-fallback-2026-06-01"`

  - `"server-side-fallback-2026-07-01"`

  - `"fallback-credit-2026-06-01"`

  - `"fallback-credit-2026-07-01"`

  - `"agent-memory-2026-07-22"`

  - `"mid-conversation-tool-changes-2026-07-01"`

  - `"compact-2026-01-12"`

  - `"computer-use-2025-11-24"`

  - `"mcp-tunnels-2026-06-22"`

  - `"structured-outputs-2025-11-13"`

  - `"task-budgets-2026-03-13"`

  - `"thinking-display-updates-2026-08-18"`

  - `"mid-conversation-output-config-2026-07-01"`

  - `"thinking-binding-controls-2026-08-01"`

  - `"mid-conversation-system-clear-at-2026-08-21"`

  - `"compact-2026-09-04"`

  - `"inline-tools-2026-09-15"`

  - `"mcp-client-2026-09-15"`

  - `"ce-plugins-2026-09-01"`

  - `"spend-limit-reads-2026-09-26"`

  - `"telemetry-destinations-2026-08-11"`

  - `"webhooks-2026-10-07"`

  - `"admin-user-sign-out-2026-10-08"`

  - `"message-threads-2026-08-12"`

  - `"analytics-usage-cost-2026-08-24"`

  - `"experimental-claude-tag-2026-10-21"`

  - `"admin-ip-allowlist-2026-10-22"`

  - `"ce-claude-code-managed-settings-2026-10-06"`

  - `"ce-connectors-2026-09-16"`

  - `"ce-project-tags-2026-10-09"`

  - `"efs-2026-10-01"`

  - `"google-managed-data-controls-2026-09-01"`

  - `"mcp-client-2026-11-21"`

  - `"platform-efs-attestation-2026-11-05"`

  - `"resumption-2026-10-08"`

  - `"thinking-display-titles-2026-12-01"`

  - `"user-profiles-billing-2026-10-01"`

- `"anthropic-workspace-id": optional string`

  Optional header to select the Workspace for this request. The value is a Workspace ID (for example, `wrkspc_011CZkZaBF1tNoB5wlCeusgy`).

  Only needed for credentials that can act on more than one Workspace. A credential that belongs to a specific Workspace may omit it; if sent, it must match that Workspace.

### Body parameters

- `display_name: optional string or null`

  Updated human-readable name for the vault. 1-255 characters.

  minLength: 1, maxLength: 255

- `metadata: optional map[string] or null`

  Metadata patch. Set a key to a string to upsert it, or to null to delete it. Omitted keys are preserved.

### Returns

- `BetaManagedAgentsVault object`

  A vault that stores credentials for use by agents during sessions.

  - `type: "vault"`

  - `id: string`

    The unique ID of the vault (`vlt_...`).

  - `archived_at: string or null`

    When the vault was archived. Null if not archived.

    format: date-time

  - `created_at: string`

    A timestamp in RFC 3339 format

    format: date-time

  - `display_name: string`

    Human-readable name for the vault.

  - `metadata: map[string]`

    Arbitrary key-value metadata attached to the vault.

  - `updated_at: string`

    A timestamp in RFC 3339 format

    format: date-time

### Example

```bash
curl https://api.anthropic.com/v1/vaults/$VAULT_ID \
    -H 'Content-Type: application/json' \
    -H 'anthropic-version: 2026-10-21' \
    -H 'anthropic-beta: managed-agents-2026-04-01' \
    -H "Authorization: Bearer $ANTHROPIC_API_KEY" \
    -d '{
          "display_name": "Example vault",
          "metadata": {
            "environment": "production"
          }
        }'
```

#### Response (200)

```json
{
  "id": "vlt_011CZkZDLs7fYzm1hXNPeRjv",
  "archived_at": null,
  "created_at": "2026-03-15T10:00:00Z",
  "display_name": "Example vault",
  "metadata": {
    "environment": "production"
  },
  "type": "vault",
  "updated_at": "2026-03-15T10:00:00Z"
}
```

### Example (Claude Platform on AWS)

```bash
curl https://aws-external-anthropic.$AWS_REGION.api.aws/v1/vaults/$VAULT_ID \
    -H 'Content-Type: application/json' \
    -H 'anthropic-version: 2026-10-21' \
    -H 'anthropic-beta: managed-agents-2026-04-01' \
    --aws-sigv4 "aws:amz:$AWS_REGION:aws-external-anthropic" \
    --user "$AWS_ACCESS_KEY_ID:$AWS_SECRET_ACCESS_KEY" \
    -H "x-amz-security-token: $AWS_SESSION_TOKEN" \
    -H "anthropic-workspace-id: $ANTHROPIC_AWS_WORKSPACE_ID" \
    -d '{
          "display_name": "Example vault",
          "metadata": {
            "environment": "production"
          }
        }'
```

### Example (Google Cloud, Anthropic managed)

```bash
curl https://claude.googleapis.com/v1/projects/$ANTHROPIC_GOOGLE_CLOUD_PROJECT/locations/global/workspaces/$ANTHROPIC_GOOGLE_CLOUD_WORKSPACE_ID/invoke/v1/vaults/$VAULT_ID \
    -H 'Content-Type: application/json' \
    -H 'anthropic-version: 2026-10-21' \
    -H 'anthropic-beta: managed-agents-2026-04-01' \
    -H "Authorization: Bearer $(gcloud auth application-default print-access-token)" \
    -d '{
          "display_name": "Example vault",
          "metadata": {
            "environment": "production"
          }
        }'
```

## Delete a Vault

**DELETE** `/v1/vaults/{vault_id}`

Delete a Vault

### Path parameters

- `vault_id: string`

  Unique identifier of the vault to delete.

### Headers

- `"anthropic-version": optional string`

  The version of the Claude API you want to use.

  Read more about versioning and our version history [here](https://platform.claude.com/docs/en/api/versioning?sdk=http).

- `"anthropic-beta": optional array of AnthropicBeta`

  This endpoint is in beta: requests must send `managed-agents-2026-04-01` in this header.

  - `string`

  - `"computer-use-2024-10-22"`

  - `"computer-use-2025-01-24"`

  - `"output-128k-2025-02-19"`

  - `"mcp-client-2025-04-04"`

  - `"mcp-client-2025-11-20"`

  - `"dev-full-thinking-2025-05-14"`

  - `"interleaved-thinking-2025-05-14"`

  - `"code-execution-2025-05-22"`

  - `"context-1m-2025-08-07"`

  - `"context-management-2025-06-27"`

  - `"model-context-window-exceeded-2025-08-26"`

  - `"fast-mode-2026-02-01"`

  - `"output-300k-2026-03-24"`

  - `"user-profiles-2026-03-24"`

  - `"user-profiles-2026-08-18"`

  - `"user-profiles-2026-09-04"`

  - `"advisor-tool-2026-03-01"`

  - `"managed-agents-2026-04-01"`

  - `"dreaming-2026-04-21"`

  - `"thinking-token-count-2026-05-13"`

  - `"server-side-fallback-2026-06-01"`

  - `"server-side-fallback-2026-07-01"`

  - `"fallback-credit-2026-06-01"`

  - `"fallback-credit-2026-07-01"`

  - `"agent-memory-2026-07-22"`

  - `"mid-conversation-tool-changes-2026-07-01"`

  - `"compact-2026-01-12"`

  - `"computer-use-2025-11-24"`

  - `"mcp-tunnels-2026-06-22"`

  - `"structured-outputs-2025-11-13"`

  - `"task-budgets-2026-03-13"`

  - `"thinking-display-updates-2026-08-18"`

  - `"mid-conversation-output-config-2026-07-01"`

  - `"thinking-binding-controls-2026-08-01"`

  - `"mid-conversation-system-clear-at-2026-08-21"`

  - `"compact-2026-09-04"`

  - `"inline-tools-2026-09-15"`

  - `"mcp-client-2026-09-15"`

  - `"ce-plugins-2026-09-01"`

  - `"spend-limit-reads-2026-09-26"`

  - `"telemetry-destinations-2026-08-11"`

  - `"webhooks-2026-10-07"`

  - `"admin-user-sign-out-2026-10-08"`

  - `"message-threads-2026-08-12"`

  - `"analytics-usage-cost-2026-08-24"`

  - `"experimental-claude-tag-2026-10-21"`

  - `"admin-ip-allowlist-2026-10-22"`

  - `"ce-claude-code-managed-settings-2026-10-06"`

  - `"ce-connectors-2026-09-16"`

  - `"ce-project-tags-2026-10-09"`

  - `"efs-2026-10-01"`

  - `"google-managed-data-controls-2026-09-01"`

  - `"mcp-client-2026-11-21"`

  - `"platform-efs-attestation-2026-11-05"`

  - `"resumption-2026-10-08"`

  - `"thinking-display-titles-2026-12-01"`

  - `"user-profiles-billing-2026-10-01"`

- `"anthropic-workspace-id": optional string`

  Optional header to select the Workspace for this request. The value is a Workspace ID (for example, `wrkspc_011CZkZaBF1tNoB5wlCeusgy`).

  Only needed for credentials that can act on more than one Workspace. A credential that belongs to a specific Workspace may omit it; if sent, it must match that Workspace.

### Returns

- `BetaManagedAgentsDeletedVault object`

  Confirmation of a deleted vault.

  - `type: "vault_deleted"`

  - `vault_id: string`

    The unique ID of the deleted vault (`vlt_...`).

  - `id: string`

    **Deprecated**: Use `vault_id` instead; `id` always has the same value.

    The unique ID of the deleted vault (`vlt_...`).

### Example

```bash
curl https://api.anthropic.com/v1/vaults/$VAULT_ID \
    -X DELETE \
    -H 'anthropic-version: 2026-10-21' \
    -H 'anthropic-beta: managed-agents-2026-04-01' \
    -H "Authorization: Bearer $ANTHROPIC_API_KEY"
```

#### Response (200)

```json
{
  "id": "vlt_011CZkZDLs7fYzm1hXNPeRjv",
  "type": "vault_deleted",
  "vault_id": "vlt_011CZkZDLs7fYzm1hXNPeRjv"
}
```

### Example (Claude Platform on AWS)

```bash
curl https://aws-external-anthropic.$AWS_REGION.api.aws/v1/vaults/$VAULT_ID \
    -X DELETE \
    -H 'anthropic-version: 2026-10-21' \
    -H 'anthropic-beta: managed-agents-2026-04-01' \
    --aws-sigv4 "aws:amz:$AWS_REGION:aws-external-anthropic" \
    --user "$AWS_ACCESS_KEY_ID:$AWS_SECRET_ACCESS_KEY" \
    -H "x-amz-security-token: $AWS_SESSION_TOKEN" \
    -H "anthropic-workspace-id: $ANTHROPIC_AWS_WORKSPACE_ID"
```

### Example (Google Cloud, Anthropic managed)

```bash
curl https://claude.googleapis.com/v1/projects/$ANTHROPIC_GOOGLE_CLOUD_PROJECT/locations/global/workspaces/$ANTHROPIC_GOOGLE_CLOUD_WORKSPACE_ID/invoke/v1/vaults/$VAULT_ID \
    -X DELETE \
    -H 'anthropic-version: 2026-10-21' \
    -H 'anthropic-beta: managed-agents-2026-04-01' \
    -H "Authorization: Bearer $(gcloud auth application-default print-access-token)"
```

## Archive a Vault

**POST** `/v1/vaults/{vault_id}/archive`

Archive a Vault

### Path parameters

- `vault_id: string`

  Unique identifier of the vault to archive.

### Headers

- `"anthropic-version": optional string`

  The version of the Claude API you want to use.

  Read more about versioning and our version history [here](https://platform.claude.com/docs/en/api/versioning?sdk=http).

- `"anthropic-beta": optional array of AnthropicBeta`

  This endpoint is in beta: requests must send `managed-agents-2026-04-01` in this header.

  - `string`

  - `"computer-use-2024-10-22"`

  - `"computer-use-2025-01-24"`

  - `"output-128k-2025-02-19"`

  - `"mcp-client-2025-04-04"`

  - `"mcp-client-2025-11-20"`

  - `"dev-full-thinking-2025-05-14"`

  - `"interleaved-thinking-2025-05-14"`

  - `"code-execution-2025-05-22"`

  - `"context-1m-2025-08-07"`

  - `"context-management-2025-06-27"`

  - `"model-context-window-exceeded-2025-08-26"`

  - `"fast-mode-2026-02-01"`

  - `"output-300k-2026-03-24"`

  - `"user-profiles-2026-03-24"`

  - `"user-profiles-2026-08-18"`

  - `"user-profiles-2026-09-04"`

  - `"advisor-tool-2026-03-01"`

  - `"managed-agents-2026-04-01"`

  - `"dreaming-2026-04-21"`

  - `"thinking-token-count-2026-05-13"`

  - `"server-side-fallback-2026-06-01"`

  - `"server-side-fallback-2026-07-01"`

  - `"fallback-credit-2026-06-01"`

  - `"fallback-credit-2026-07-01"`

  - `"agent-memory-2026-07-22"`

  - `"mid-conversation-tool-changes-2026-07-01"`

  - `"compact-2026-01-12"`

  - `"computer-use-2025-11-24"`

  - `"mcp-tunnels-2026-06-22"`

  - `"structured-outputs-2025-11-13"`

  - `"task-budgets-2026-03-13"`

  - `"thinking-display-updates-2026-08-18"`

  - `"mid-conversation-output-config-2026-07-01"`

  - `"thinking-binding-controls-2026-08-01"`

  - `"mid-conversation-system-clear-at-2026-08-21"`

  - `"compact-2026-09-04"`

  - `"inline-tools-2026-09-15"`

  - `"mcp-client-2026-09-15"`

  - `"ce-plugins-2026-09-01"`

  - `"spend-limit-reads-2026-09-26"`

  - `"telemetry-destinations-2026-08-11"`

  - `"webhooks-2026-10-07"`

  - `"admin-user-sign-out-2026-10-08"`

  - `"message-threads-2026-08-12"`

  - `"analytics-usage-cost-2026-08-24"`

  - `"experimental-claude-tag-2026-10-21"`

  - `"admin-ip-allowlist-2026-10-22"`

  - `"ce-claude-code-managed-settings-2026-10-06"`

  - `"ce-connectors-2026-09-16"`

  - `"ce-project-tags-2026-10-09"`

  - `"efs-2026-10-01"`

  - `"google-managed-data-controls-2026-09-01"`

  - `"mcp-client-2026-11-21"`

  - `"platform-efs-attestation-2026-11-05"`

  - `"resumption-2026-10-08"`

  - `"thinking-display-titles-2026-12-01"`

  - `"user-profiles-billing-2026-10-01"`

- `"anthropic-workspace-id": optional string`

  Optional header to select the Workspace for this request. The value is a Workspace ID (for example, `wrkspc_011CZkZaBF1tNoB5wlCeusgy`).

  Only needed for credentials that can act on more than one Workspace. A credential that belongs to a specific Workspace may omit it; if sent, it must match that Workspace.

### Returns

- `BetaManagedAgentsVault object`

  A vault that stores credentials for use by agents during sessions.

  - `type: "vault"`

  - `id: string`

    The unique ID of the vault (`vlt_...`).

  - `archived_at: string or null`

    When the vault was archived. Null if not archived.

    format: date-time

  - `created_at: string`

    A timestamp in RFC 3339 format

    format: date-time

  - `display_name: string`

    Human-readable name for the vault.

  - `metadata: map[string]`

    Arbitrary key-value metadata attached to the vault.

  - `updated_at: string`

    A timestamp in RFC 3339 format

    format: date-time

### Example

```bash
curl https://api.anthropic.com/v1/vaults/$VAULT_ID/archive \
    -X POST \
    -H 'Content-Length: 0' \
    -H 'anthropic-version: 2026-10-21' \
    -H 'anthropic-beta: managed-agents-2026-04-01' \
    -H "Authorization: Bearer $ANTHROPIC_API_KEY"
```

#### Response (200)

```json
{
  "id": "vlt_011CZkZDLs7fYzm1hXNPeRjv",
  "archived_at": null,
  "created_at": "2026-03-15T10:00:00Z",
  "display_name": "Example vault",
  "metadata": {
    "environment": "production"
  },
  "type": "vault",
  "updated_at": "2026-03-15T10:00:00Z"
}
```

### Example (Claude Platform on AWS)

```bash
curl https://aws-external-anthropic.$AWS_REGION.api.aws/v1/vaults/$VAULT_ID/archive \
    -X POST \
    -H 'anthropic-version: 2026-10-21' \
    -H 'anthropic-beta: managed-agents-2026-04-01' \
    --aws-sigv4 "aws:amz:$AWS_REGION:aws-external-anthropic" \
    --user "$AWS_ACCESS_KEY_ID:$AWS_SECRET_ACCESS_KEY" \
    -H "x-amz-security-token: $AWS_SESSION_TOKEN" \
    -H "anthropic-workspace-id: $ANTHROPIC_AWS_WORKSPACE_ID"
```

### Example (Google Cloud, Anthropic managed)

```bash
curl https://claude.googleapis.com/v1/projects/$ANTHROPIC_GOOGLE_CLOUD_PROJECT/locations/global/workspaces/$ANTHROPIC_GOOGLE_CLOUD_WORKSPACE_ID/invoke/v1/vaults/$VAULT_ID/archive \
    -X POST \
    -H 'Content-Length: 0' \
    -H 'anthropic-version: 2026-10-21' \
    -H 'anthropic-beta: managed-agents-2026-04-01' \
    -H "Authorization: Bearer $(gcloud auth application-default print-access-token)"
```

## Domain types

### Beta Managed Agents Deleted Vault

- `BetaManagedAgentsDeletedVault object`

  Confirmation of a deleted vault.

  - `type: "vault_deleted"`

  - `vault_id: string`

    The unique ID of the deleted vault (`vlt_...`).

  - `id: string`

    **Deprecated**: Use `vault_id` instead; `id` always has the same value.

    The unique ID of the deleted vault (`vlt_...`).

### Beta Managed Agents Vault

- `BetaManagedAgentsVault object`

  A vault that stores credentials for use by agents during sessions.

  - `type: "vault"`

  - `id: string`

    The unique ID of the vault (`vlt_...`).

  - `archived_at: string or null`

    When the vault was archived. Null if not archived.

    format: date-time

  - `created_at: string`

    A timestamp in RFC 3339 format

    format: date-time

  - `display_name: string`

    Human-readable name for the vault.

  - `metadata: map[string]`

    Arbitrary key-value metadata attached to the vault.

  - `updated_at: string`

    A timestamp in RFC 3339 format

    format: date-time

## Vaults › Credentials

### Create a Credential

**POST** `/v1/vaults/{vault_id}/credentials`

Create a Credential

#### Path parameters

- `vault_id: string`

  Identifier of the vault to create the credential in.

#### Headers

- `"anthropic-version": optional string`

  The version of the Claude API you want to use.

  Read more about versioning and our version history [here](https://platform.claude.com/docs/en/api/versioning?sdk=http).

- `"anthropic-beta": optional array of AnthropicBeta`

  This endpoint is in beta: requests must send `managed-agents-2026-04-01` in this header.

  - `string`

  - `"computer-use-2024-10-22"`

  - `"computer-use-2025-01-24"`

  - `"output-128k-2025-02-19"`

  - `"mcp-client-2025-04-04"`

  - `"mcp-client-2025-11-20"`

  - `"dev-full-thinking-2025-05-14"`

  - `"interleaved-thinking-2025-05-14"`

  - `"code-execution-2025-05-22"`

  - `"context-1m-2025-08-07"`

  - `"context-management-2025-06-27"`

  - `"model-context-window-exceeded-2025-08-26"`

  - `"fast-mode-2026-02-01"`

  - `"output-300k-2026-03-24"`

  - `"user-profiles-2026-03-24"`

  - `"user-profiles-2026-08-18"`

  - `"user-profiles-2026-09-04"`

  - `"advisor-tool-2026-03-01"`

  - `"managed-agents-2026-04-01"`

  - `"dreaming-2026-04-21"`

  - `"thinking-token-count-2026-05-13"`

  - `"server-side-fallback-2026-06-01"`

  - `"server-side-fallback-2026-07-01"`

  - `"fallback-credit-2026-06-01"`

  - `"fallback-credit-2026-07-01"`

  - `"agent-memory-2026-07-22"`

  - `"mid-conversation-tool-changes-2026-07-01"`

  - `"compact-2026-01-12"`

  - `"computer-use-2025-11-24"`

  - `"mcp-tunnels-2026-06-22"`

  - `"structured-outputs-2025-11-13"`

  - `"task-budgets-2026-03-13"`

  - `"thinking-display-updates-2026-08-18"`

  - `"mid-conversation-output-config-2026-07-01"`

  - `"thinking-binding-controls-2026-08-01"`

  - `"mid-conversation-system-clear-at-2026-08-21"`

  - `"compact-2026-09-04"`

  - `"inline-tools-2026-09-15"`

  - `"mcp-client-2026-09-15"`

  - `"ce-plugins-2026-09-01"`

  - `"spend-limit-reads-2026-09-26"`

  - `"telemetry-destinations-2026-08-11"`

  - `"webhooks-2026-10-07"`

  - `"admin-user-sign-out-2026-10-08"`

  - `"message-threads-2026-08-12"`

  - `"analytics-usage-cost-2026-08-24"`

  - `"experimental-claude-tag-2026-10-21"`

  - `"admin-ip-allowlist-2026-10-22"`

  - `"ce-claude-code-managed-settings-2026-10-06"`

  - `"ce-connectors-2026-09-16"`

  - `"ce-project-tags-2026-10-09"`

  - `"efs-2026-10-01"`

  - `"google-managed-data-controls-2026-09-01"`

  - `"mcp-client-2026-11-21"`

  - `"platform-efs-attestation-2026-11-05"`

  - `"resumption-2026-10-08"`

  - `"thinking-display-titles-2026-12-01"`

  - `"user-profiles-billing-2026-10-01"`

- `"anthropic-workspace-id": optional string`

  Optional header to select the Workspace for this request. The value is a Workspace ID (for example, `wrkspc_011CZkZaBF1tNoB5wlCeusgy`).

  Only needed for credentials that can act on more than one Workspace. A credential that belongs to a specific Workspace may omit it; if sent, it must match that Workspace.

#### Body parameters

- `auth: BetaManagedAgentsMCPOAuthCreateParams or BetaManagedAgentsStaticBearerCreateParams or BetaManagedAgentsEnvironmentVariableCreateParams`

  Authentication configuration for the credential.

  - `BetaManagedAgentsMCPOAuthCreateParams object`

    Parameters for creating an MCP OAuth credential.

    - `type: "mcp_oauth"`

    - `access_token: string`

      The OAuth access token to send to the MCP server.

      minLength: 1, maxLength: 8192, pattern: ^[^\x00-\x1f\x7f]*$

    - `mcp_server_url: string`

      URL of the MCP server this credential authenticates against.

      minLength: 1, maxLength: 2047

    - `expires_at: optional string or null`

      When `access_token` expires, in RFC 3339.

      Must be in the future.

      format: date-time

    - `refresh: optional BetaManagedAgentsMCPOAuthRefreshParams or null`

      Refresh token configuration, if the credential supports token refresh.

      - `client_id: string`

        The OAuth client ID to use when refreshing the access token. It can't be changed after the credential is created.

        minLength: 1, maxLength: 1024

      - `refresh_token: string`

        The OAuth refresh token that the API uses to get a new access token when the current one expires.

        minLength: 1, maxLength: 8192

      - `token_endpoint: string`

        Token endpoint URL used to refresh the access token.

        minLength: 1, maxLength: 2047

      - `token_endpoint_auth: BetaManagedAgentsTokenEndpointAuthNoneParam or BetaManagedAgentsTokenEndpointAuthBasicParam or BetaManagedAgentsTokenEndpointAuthPostParam`

        - `BetaManagedAgentsTokenEndpointAuthNoneParam object`

          Token endpoint requires no client authentication.

          - `type: "none"`

        - `BetaManagedAgentsTokenEndpointAuthBasicParam object`

          Token endpoint uses HTTP Basic authentication with client credentials.

          - `type: "client_secret_basic"`

          - `client_secret: string`

            The OAuth client secret, sent to `token_endpoint` with HTTP Basic authentication.

            minLength: 1, maxLength: 512

        - `BetaManagedAgentsTokenEndpointAuthPostParam object`

          Token endpoint uses POST body authentication with client credentials.

          - `type: "client_secret_post"`

          - `client_secret: string`

            The OAuth client secret, sent to `token_endpoint` in the POST body.

            minLength: 1, maxLength: 512

      - `resource: optional string or null`

        OAuth resource indicator.

        minLength: 1, maxLength: 2047

      - `scope: optional string or null`

        OAuth scope for the refresh request.

        minLength: 1, maxLength: 8192

  - `BetaManagedAgentsStaticBearerCreateParams object`

    Parameters for creating a static bearer token credential.

    - `type: "static_bearer"`

    - `token: string`

      The static bearer token to send to the MCP server, such as an API key or personal access token.

      minLength: 1, maxLength: 8192, pattern: ^[^\x00-\x1f\x7f]*$

    - `mcp_server_url: string`

      URL of the MCP server this credential authenticates against.

      minLength: 1, maxLength: 2047

  - `BetaManagedAgentsEnvironmentVariableCreateParams object`

    Parameters for creating an environment variable credential.

    - `type: "environment_variable"`

    - `networking: BetaManagedAgentsCredentialNetworkingParams`

      Outbound hosts the secret value is substituted on.

      - `BetaManagedAgentsUnrestrictedCredentialNetworkingParams object`

        Substitute the secret on any host the session's Environment network policy permits egress to. The Environment's network policy is the only boundary on where the secret can reach.

        - `type: "unrestricted"`

      - `BetaManagedAgentsLimitedCredentialNetworkingParams object`

        Substitute the secret only on requests to the listed hosts.

        - `type: "limited"`

        - `allowed_hosts: array of string`

          The destination hosts of the outbound requests that the credential's secret is substituted into.

          Each entry is a bare hostname (`api.example.com`), an IPv4 address (`192.0.2.1`), or a `*.` wildcard (`*.example.com`). URLs, ports, paths, and IPv6 addresses aren't accepted. The list can have up to 16 entries.

    - `secret_name: string`

      Name of the environment variable. Immutable after create.

      minLength: 1, maxLength: 255, pattern: ^[A-Z_][A-Z0-9_]*$

    - `secret_value: string`

      The secret to substitute into the agent's outbound requests. It's write-only and never returned in responses.

      minLength: 1, maxLength: 4096, pattern: ^[^\x00-\x1f\x7f]*$

    - `injection_location: optional BetaManagedAgentsInjectionLocationParams`

      Where in the outbound request the secret value may be substituted.

      - `body: optional boolean`

        Substitute when the placeholder appears in the request body.

      - `header: optional boolean`

        Substitute when the placeholder appears in a request header value.

- `display_name: optional string or null`

  Human-readable name for the credential. Up to 255 characters.

  maxLength: 255

- `metadata: optional map[string]`

  Arbitrary key-value metadata to attach to the credential. Maximum 16 pairs, keys up to 64 chars, values up to 512 chars.

#### Returns

- `BetaManagedAgentsCredential object`

  A credential stored in a vault. Sensitive fields are never returned in responses.

  - `type: "vault_credential"`

  - `id: string`

    The unique ID of the credential (`vcrd_...`).

  - `archived_at: string or null`

    When the credential was archived. Null if not archived.

    format: date-time

  - `auth: BetaManagedAgentsMCPOAuthAuthResponse or BetaManagedAgentsStaticBearerAuthResponse or BetaManagedAgentsEnvironmentVariableAuthResponse`

    Authentication configuration for this credential.

    - `BetaManagedAgentsMCPOAuthAuthResponse object`

      OAuth credential details for an MCP server.

      - `type: "mcp_oauth"`

      - `mcp_server_url: string`

        URL of the MCP server this credential authenticates against.

      - `expires_at: optional string or null`

        When the credential's access token expires, in RFC 3339. Absent if the expiry isn't known.

        format: date-time

      - `refresh: optional BetaManagedAgentsMCPOAuthRefreshResponse or null`

        Refresh token configuration, if the credential supports token refresh.

        - `client_id: string`

          The OAuth client ID used when refreshing the access token.

        - `token_endpoint: string`

          Token endpoint URL used to refresh the access token.

        - `token_endpoint_auth: BetaManagedAgentsTokenEndpointAuthNoneResponse or BetaManagedAgentsTokenEndpointAuthBasicResponse or BetaManagedAgentsTokenEndpointAuthPostResponse`

          - `BetaManagedAgentsTokenEndpointAuthNoneResponse object`

            Token endpoint requires no client authentication.

            - `type: "none"`

          - `BetaManagedAgentsTokenEndpointAuthBasicResponse object`

            Token endpoint uses HTTP Basic authentication with client credentials.

            - `type: "client_secret_basic"`

          - `BetaManagedAgentsTokenEndpointAuthPostResponse object`

            Token endpoint uses POST body authentication with client credentials.

            - `type: "client_secret_post"`

        - `resource: optional string or null`

          OAuth resource indicator.

        - `scope: optional string or null`

          OAuth scope for the refresh request.

    - `BetaManagedAgentsStaticBearerAuthResponse object`

      Static bearer token credential details for an MCP server.

      - `type: "static_bearer"`

      - `mcp_server_url: string`

        URL of the MCP server this credential authenticates against.

    - `BetaManagedAgentsEnvironmentVariableAuthResponse object`

      Environment variable credential details. The secret value is never returned.

      - `type: "environment_variable"`

      - `injection_location: BetaManagedAgentsInjectionLocationResponse`

        Where in the outbound request the secret value is substituted.

        - `body: boolean`

          Whether the placeholder is substituted in the request body.

        - `header: boolean`

          Whether the placeholder is substituted in request header values.

      - `networking: BetaManagedAgentsUnrestrictedCredentialNetworkingResponse or BetaManagedAgentsLimitedCredentialNetworkingResponse`

        Outbound hosts the secret value is substituted on.

        - `BetaManagedAgentsUnrestrictedCredentialNetworkingResponse object`

          The secret is substituted on any host the session's Environment network policy permits egress to.

          - `type: "unrestricted"`

        - `BetaManagedAgentsLimitedCredentialNetworkingResponse object`

          The secret is substituted only on requests to the listed hosts.

          - `type: "limited"`

          - `allowed_hosts: array of string`

            The destination hosts of the outbound requests that the credential's secret is substituted into.

            An entry matches the request host exactly. An entry such as `*.example.com` matches any subdomain of `example.com` but not `example.com` itself.

      - `secret_name: string`

        Name of the environment variable.

  - `created_at: string`

    A timestamp in RFC 3339 format

    format: date-time

  - `metadata: map[string]`

    Arbitrary key-value metadata attached to the credential.

  - `updated_at: string`

    A timestamp in RFC 3339 format

    format: date-time

  - `vault_id: string`

    Identifier of the vault this credential belongs to.

  - `display_name: optional string or null`

    Human-readable name for the credential.

#### Example

```bash
curl https://api.anthropic.com/v1/vaults/$VAULT_ID/credentials \
    -H 'Content-Type: application/json' \
    -H 'anthropic-version: 2026-10-21' \
    -H 'anthropic-beta: managed-agents-2026-04-01' \
    -H "Authorization: Bearer $ANTHROPIC_API_KEY" \
    -d '{
          "auth": {
            "token": "bearer_exampletoken",
            "mcp_server_url": "https://example-server.modelcontextprotocol.io/sse",
            "type": "static_bearer"
          },
          "display_name": "Example credential",
          "metadata": {
            "environment": "production"
          }
        }'
```

##### Response (200)

```json
{
  "id": "vcrd_011CZkZEMt8gZan2iYPQfSkw",
  "archived_at": null,
  "auth": {
    "mcp_server_url": "https://example-server.modelcontextprotocol.io/sse",
    "type": "static_bearer"
  },
  "created_at": "2026-03-15T10:00:00Z",
  "metadata": {
    "environment": "production"
  },
  "type": "vault_credential",
  "updated_at": "2026-03-15T10:00:00Z",
  "vault_id": "vlt_011CZkZDLs7fYzm1hXNPeRjv",
  "display_name": "Example credential"
}
```

#### Example (Claude Platform on AWS)

```bash
curl https://aws-external-anthropic.$AWS_REGION.api.aws/v1/vaults/$VAULT_ID/credentials \
    -H 'Content-Type: application/json' \
    -H 'anthropic-version: 2026-10-21' \
    -H 'anthropic-beta: managed-agents-2026-04-01' \
    --aws-sigv4 "aws:amz:$AWS_REGION:aws-external-anthropic" \
    --user "$AWS_ACCESS_KEY_ID:$AWS_SECRET_ACCESS_KEY" \
    -H "x-amz-security-token: $AWS_SESSION_TOKEN" \
    -H "anthropic-workspace-id: $ANTHROPIC_AWS_WORKSPACE_ID" \
    -d '{
          "auth": {
            "token": "bearer_exampletoken",
            "mcp_server_url": "https://example-server.modelcontextprotocol.io/sse",
            "type": "static_bearer"
          },
          "display_name": "Example credential",
          "metadata": {
            "environment": "production"
          }
        }'
```

#### Example (Google Cloud, Anthropic managed)

```bash
curl https://claude.googleapis.com/v1/projects/$ANTHROPIC_GOOGLE_CLOUD_PROJECT/locations/global/workspaces/$ANTHROPIC_GOOGLE_CLOUD_WORKSPACE_ID/invoke/v1/vaults/$VAULT_ID/credentials \
    -H 'Content-Type: application/json' \
    -H 'anthropic-version: 2026-10-21' \
    -H 'anthropic-beta: managed-agents-2026-04-01' \
    -H "Authorization: Bearer $(gcloud auth application-default print-access-token)" \
    -d '{
          "auth": {
            "token": "bearer_exampletoken",
            "mcp_server_url": "https://example-server.modelcontextprotocol.io/sse",
            "type": "static_bearer"
          },
          "display_name": "Example credential",
          "metadata": {
            "environment": "production"
          }
        }'
```

### List Credentials

**GET** `/v1/vaults/{vault_id}/credentials`

List Credentials

#### Path parameters

- `vault_id: string`

  Identifier of the vault to list credentials for.

#### Query parameters

- `include_archived: optional boolean`

  Whether to include archived credentials in the results. Defaults to `false`.

- `limit: optional number`

  Maximum number of credentials to return per page. Defaults to 20, maximum 100.

  format: int32, maximum: 100

- `page: optional string`

  The `next_page` value from a previous [List Credentials](https://platform.claude.com/docs/en/api/beta/vaults/credentials/list?sdk=http) response, to get the next page. Leave it out to get the first page.

#### Headers

- `"anthropic-version": optional string`

  The version of the Claude API you want to use.

  Read more about versioning and our version history [here](https://platform.claude.com/docs/en/api/versioning?sdk=http).

- `"anthropic-beta": optional array of AnthropicBeta`

  This endpoint is in beta: requests must send `managed-agents-2026-04-01` in this header.

  - `string`

  - `"computer-use-2024-10-22"`

  - `"computer-use-2025-01-24"`

  - `"output-128k-2025-02-19"`

  - `"mcp-client-2025-04-04"`

  - `"mcp-client-2025-11-20"`

  - `"dev-full-thinking-2025-05-14"`

  - `"interleaved-thinking-2025-05-14"`

  - `"code-execution-2025-05-22"`

  - `"context-1m-2025-08-07"`

  - `"context-management-2025-06-27"`

  - `"model-context-window-exceeded-2025-08-26"`

  - `"fast-mode-2026-02-01"`

  - `"output-300k-2026-03-24"`

  - `"user-profiles-2026-03-24"`

  - `"user-profiles-2026-08-18"`

  - `"user-profiles-2026-09-04"`

  - `"advisor-tool-2026-03-01"`

  - `"managed-agents-2026-04-01"`

  - `"dreaming-2026-04-21"`

  - `"thinking-token-count-2026-05-13"`

  - `"server-side-fallback-2026-06-01"`

  - `"server-side-fallback-2026-07-01"`

  - `"fallback-credit-2026-06-01"`

  - `"fallback-credit-2026-07-01"`

  - `"agent-memory-2026-07-22"`

  - `"mid-conversation-tool-changes-2026-07-01"`

  - `"compact-2026-01-12"`

  - `"computer-use-2025-11-24"`

  - `"mcp-tunnels-2026-06-22"`

  - `"structured-outputs-2025-11-13"`

  - `"task-budgets-2026-03-13"`

  - `"thinking-display-updates-2026-08-18"`

  - `"mid-conversation-output-config-2026-07-01"`

  - `"thinking-binding-controls-2026-08-01"`

  - `"mid-conversation-system-clear-at-2026-08-21"`

  - `"compact-2026-09-04"`

  - `"inline-tools-2026-09-15"`

  - `"mcp-client-2026-09-15"`

  - `"ce-plugins-2026-09-01"`

  - `"spend-limit-reads-2026-09-26"`

  - `"telemetry-destinations-2026-08-11"`

  - `"webhooks-2026-10-07"`

  - `"admin-user-sign-out-2026-10-08"`

  - `"message-threads-2026-08-12"`

  - `"analytics-usage-cost-2026-08-24"`

  - `"experimental-claude-tag-2026-10-21"`

  - `"admin-ip-allowlist-2026-10-22"`

  - `"ce-claude-code-managed-settings-2026-10-06"`

  - `"ce-connectors-2026-09-16"`

  - `"ce-project-tags-2026-10-09"`

  - `"efs-2026-10-01"`

  - `"google-managed-data-controls-2026-09-01"`

  - `"mcp-client-2026-11-21"`

  - `"platform-efs-attestation-2026-11-05"`

  - `"resumption-2026-10-08"`

  - `"thinking-display-titles-2026-12-01"`

  - `"user-profiles-billing-2026-10-01"`

- `"anthropic-workspace-id": optional string`

  Optional header to select the Workspace for this request. The value is a Workspace ID (for example, `wrkspc_011CZkZaBF1tNoB5wlCeusgy`).

  Only needed for credentials that can act on more than one Workspace. A credential that belongs to a specific Workspace may omit it; if sent, it must match that Workspace.

#### Returns

- `data: optional array of BetaManagedAgentsCredential`

  The credentials on this page, newest first.

  - `type: "vault_credential"`

  - `id: string`

    The unique ID of the credential (`vcrd_...`).

  - `archived_at: string or null`

    When the credential was archived. Null if not archived.

    format: date-time

  - `auth: BetaManagedAgentsMCPOAuthAuthResponse or BetaManagedAgentsStaticBearerAuthResponse or BetaManagedAgentsEnvironmentVariableAuthResponse`

    Authentication configuration for this credential.

    - `BetaManagedAgentsMCPOAuthAuthResponse object`

      OAuth credential details for an MCP server.

      - `type: "mcp_oauth"`

      - `mcp_server_url: string`

        URL of the MCP server this credential authenticates against.

      - `expires_at: optional string or null`

        When the credential's access token expires, in RFC 3339. Absent if the expiry isn't known.

        format: date-time

      - `refresh: optional BetaManagedAgentsMCPOAuthRefreshResponse or null`

        Refresh token configuration, if the credential supports token refresh.

        - `client_id: string`

          The OAuth client ID used when refreshing the access token.

        - `token_endpoint: string`

          Token endpoint URL used to refresh the access token.

        - `token_endpoint_auth: BetaManagedAgentsTokenEndpointAuthNoneResponse or BetaManagedAgentsTokenEndpointAuthBasicResponse or BetaManagedAgentsTokenEndpointAuthPostResponse`

          - `BetaManagedAgentsTokenEndpointAuthNoneResponse object`

            Token endpoint requires no client authentication.

            - `type: "none"`

          - `BetaManagedAgentsTokenEndpointAuthBasicResponse object`

            Token endpoint uses HTTP Basic authentication with client credentials.

            - `type: "client_secret_basic"`

          - `BetaManagedAgentsTokenEndpointAuthPostResponse object`

            Token endpoint uses POST body authentication with client credentials.

            - `type: "client_secret_post"`

        - `resource: optional string or null`

          OAuth resource indicator.

        - `scope: optional string or null`

          OAuth scope for the refresh request.

    - `BetaManagedAgentsStaticBearerAuthResponse object`

      Static bearer token credential details for an MCP server.

      - `type: "static_bearer"`

      - `mcp_server_url: string`

        URL of the MCP server this credential authenticates against.

    - `BetaManagedAgentsEnvironmentVariableAuthResponse object`

      Environment variable credential details. The secret value is never returned.

      - `type: "environment_variable"`

      - `injection_location: BetaManagedAgentsInjectionLocationResponse`

        Where in the outbound request the secret value is substituted.

        - `body: boolean`

          Whether the placeholder is substituted in the request body.

        - `header: boolean`

          Whether the placeholder is substituted in request header values.

      - `networking: BetaManagedAgentsUnrestrictedCredentialNetworkingResponse or BetaManagedAgentsLimitedCredentialNetworkingResponse`

        Outbound hosts the secret value is substituted on.

        - `BetaManagedAgentsUnrestrictedCredentialNetworkingResponse object`

          The secret is substituted on any host the session's Environment network policy permits egress to.

          - `type: "unrestricted"`

        - `BetaManagedAgentsLimitedCredentialNetworkingResponse object`

          The secret is substituted only on requests to the listed hosts.

          - `type: "limited"`

          - `allowed_hosts: array of string`

            The destination hosts of the outbound requests that the credential's secret is substituted into.

            An entry matches the request host exactly. An entry such as `*.example.com` matches any subdomain of `example.com` but not `example.com` itself.

      - `secret_name: string`

        Name of the environment variable.

  - `created_at: string`

    A timestamp in RFC 3339 format

    format: date-time

  - `metadata: map[string]`

    Arbitrary key-value metadata attached to the credential.

  - `updated_at: string`

    A timestamp in RFC 3339 format

    format: date-time

  - `vault_id: string`

    Identifier of the vault this credential belongs to.

  - `display_name: optional string or null`

    Human-readable name for the credential.

- `next_page: optional string or null`

  Pagination token for the next page, or null if no more results.

#### Example

```bash
curl https://api.anthropic.com/v1/vaults/$VAULT_ID/credentials \
    -H 'anthropic-version: 2026-10-21' \
    -H 'anthropic-beta: managed-agents-2026-04-01' \
    -H "Authorization: Bearer $ANTHROPIC_API_KEY"
```

##### Response (200)

```json
{
  "data": [
    {
      "id": "vcrd_011CZkZEMt8gZan2iYPQfSkw",
      "archived_at": null,
      "auth": {
        "mcp_server_url": "https://example-server.modelcontextprotocol.io/sse",
        "type": "static_bearer"
      },
      "created_at": "2026-03-15T10:00:00Z",
      "metadata": {
        "environment": "production"
      },
      "type": "vault_credential",
      "updated_at": "2026-03-15T10:00:00Z",
      "vault_id": "vlt_011CZkZDLs7fYzm1hXNPeRjv",
      "display_name": "Example credential"
    }
  ],
  "next_page": "page_MjAyNS0wNS0xNFQwMDowMDowMFo="
}
```

#### Example (Claude Platform on AWS)

```bash
curl https://aws-external-anthropic.$AWS_REGION.api.aws/v1/vaults/$VAULT_ID/credentials \
    -H 'anthropic-version: 2026-10-21' \
    -H 'anthropic-beta: managed-agents-2026-04-01' \
    --aws-sigv4 "aws:amz:$AWS_REGION:aws-external-anthropic" \
    --user "$AWS_ACCESS_KEY_ID:$AWS_SECRET_ACCESS_KEY" \
    -H "x-amz-security-token: $AWS_SESSION_TOKEN" \
    -H "anthropic-workspace-id: $ANTHROPIC_AWS_WORKSPACE_ID"
```

#### Example (Google Cloud, Anthropic managed)

```bash
curl https://claude.googleapis.com/v1/projects/$ANTHROPIC_GOOGLE_CLOUD_PROJECT/locations/global/workspaces/$ANTHROPIC_GOOGLE_CLOUD_WORKSPACE_ID/invoke/v1/vaults/$VAULT_ID/credentials \
    -H 'anthropic-version: 2026-10-21' \
    -H 'anthropic-beta: managed-agents-2026-04-01' \
    -H "Authorization: Bearer $(gcloud auth application-default print-access-token)"
```

### Retrieve a Credential

**GET** `/v1/vaults/{vault_id}/credentials/{credential_id}`

Retrieve a Credential

#### Path parameters

- `vault_id: string`

  Identifier of the vault containing the credential.

- `credential_id: string`

  Unique identifier of the credential to retrieve.

#### Headers

- `"anthropic-version": optional string`

  The version of the Claude API you want to use.

  Read more about versioning and our version history [here](https://platform.claude.com/docs/en/api/versioning?sdk=http).

- `"anthropic-beta": optional array of AnthropicBeta`

  This endpoint is in beta: requests must send `managed-agents-2026-04-01` in this header.

  - `string`

  - `"computer-use-2024-10-22"`

  - `"computer-use-2025-01-24"`

  - `"output-128k-2025-02-19"`

  - `"mcp-client-2025-04-04"`

  - `"mcp-client-2025-11-20"`

  - `"dev-full-thinking-2025-05-14"`

  - `"interleaved-thinking-2025-05-14"`

  - `"code-execution-2025-05-22"`

  - `"context-1m-2025-08-07"`

  - `"context-management-2025-06-27"`

  - `"model-context-window-exceeded-2025-08-26"`

  - `"fast-mode-2026-02-01"`

  - `"output-300k-2026-03-24"`

  - `"user-profiles-2026-03-24"`

  - `"user-profiles-2026-08-18"`

  - `"user-profiles-2026-09-04"`

  - `"advisor-tool-2026-03-01"`

  - `"managed-agents-2026-04-01"`

  - `"dreaming-2026-04-21"`

  - `"thinking-token-count-2026-05-13"`

  - `"server-side-fallback-2026-06-01"`

  - `"server-side-fallback-2026-07-01"`

  - `"fallback-credit-2026-06-01"`

  - `"fallback-credit-2026-07-01"`

  - `"agent-memory-2026-07-22"`

  - `"mid-conversation-tool-changes-2026-07-01"`

  - `"compact-2026-01-12"`

  - `"computer-use-2025-11-24"`

  - `"mcp-tunnels-2026-06-22"`

  - `"structured-outputs-2025-11-13"`

  - `"task-budgets-2026-03-13"`

  - `"thinking-display-updates-2026-08-18"`

  - `"mid-conversation-output-config-2026-07-01"`

  - `"thinking-binding-controls-2026-08-01"`

  - `"mid-conversation-system-clear-at-2026-08-21"`

  - `"compact-2026-09-04"`

  - `"inline-tools-2026-09-15"`

  - `"mcp-client-2026-09-15"`

  - `"ce-plugins-2026-09-01"`

  - `"spend-limit-reads-2026-09-26"`

  - `"telemetry-destinations-2026-08-11"`

  - `"webhooks-2026-10-07"`

  - `"admin-user-sign-out-2026-10-08"`

  - `"message-threads-2026-08-12"`

  - `"analytics-usage-cost-2026-08-24"`

  - `"experimental-claude-tag-2026-10-21"`

  - `"admin-ip-allowlist-2026-10-22"`

  - `"ce-claude-code-managed-settings-2026-10-06"`

  - `"ce-connectors-2026-09-16"`

  - `"ce-project-tags-2026-10-09"`

  - `"efs-2026-10-01"`

  - `"google-managed-data-controls-2026-09-01"`

  - `"mcp-client-2026-11-21"`

  - `"platform-efs-attestation-2026-11-05"`

  - `"resumption-2026-10-08"`

  - `"thinking-display-titles-2026-12-01"`

  - `"user-profiles-billing-2026-10-01"`

- `"anthropic-workspace-id": optional string`

  Optional header to select the Workspace for this request. The value is a Workspace ID (for example, `wrkspc_011CZkZaBF1tNoB5wlCeusgy`).

  Only needed for credentials that can act on more than one Workspace. A credential that belongs to a specific Workspace may omit it; if sent, it must match that Workspace.

#### Returns

- `BetaManagedAgentsCredential object`

  A credential stored in a vault. Sensitive fields are never returned in responses.

  - `type: "vault_credential"`

  - `id: string`

    The unique ID of the credential (`vcrd_...`).

  - `archived_at: string or null`

    When the credential was archived. Null if not archived.

    format: date-time

  - `auth: BetaManagedAgentsMCPOAuthAuthResponse or BetaManagedAgentsStaticBearerAuthResponse or BetaManagedAgentsEnvironmentVariableAuthResponse`

    Authentication configuration for this credential.

    - `BetaManagedAgentsMCPOAuthAuthResponse object`

      OAuth credential details for an MCP server.

      - `type: "mcp_oauth"`

      - `mcp_server_url: string`

        URL of the MCP server this credential authenticates against.

      - `expires_at: optional string or null`

        When the credential's access token expires, in RFC 3339. Absent if the expiry isn't known.

        format: date-time

      - `refresh: optional BetaManagedAgentsMCPOAuthRefreshResponse or null`

        Refresh token configuration, if the credential supports token refresh.

        - `client_id: string`

          The OAuth client ID used when refreshing the access token.

        - `token_endpoint: string`

          Token endpoint URL used to refresh the access token.

        - `token_endpoint_auth: BetaManagedAgentsTokenEndpointAuthNoneResponse or BetaManagedAgentsTokenEndpointAuthBasicResponse or BetaManagedAgentsTokenEndpointAuthPostResponse`

          - `BetaManagedAgentsTokenEndpointAuthNoneResponse object`

            Token endpoint requires no client authentication.

            - `type: "none"`

          - `BetaManagedAgentsTokenEndpointAuthBasicResponse object`

            Token endpoint uses HTTP Basic authentication with client credentials.

            - `type: "client_secret_basic"`

          - `BetaManagedAgentsTokenEndpointAuthPostResponse object`

            Token endpoint uses POST body authentication with client credentials.

            - `type: "client_secret_post"`

        - `resource: optional string or null`

          OAuth resource indicator.

        - `scope: optional string or null`

          OAuth scope for the refresh request.

    - `BetaManagedAgentsStaticBearerAuthResponse object`

      Static bearer token credential details for an MCP server.

      - `type: "static_bearer"`

      - `mcp_server_url: string`

        URL of the MCP server this credential authenticates against.

    - `BetaManagedAgentsEnvironmentVariableAuthResponse object`

      Environment variable credential details. The secret value is never returned.

      - `type: "environment_variable"`

      - `injection_location: BetaManagedAgentsInjectionLocationResponse`

        Where in the outbound request the secret value is substituted.

        - `body: boolean`

          Whether the placeholder is substituted in the request body.

        - `header: boolean`

          Whether the placeholder is substituted in request header values.

      - `networking: BetaManagedAgentsUnrestrictedCredentialNetworkingResponse or BetaManagedAgentsLimitedCredentialNetworkingResponse`

        Outbound hosts the secret value is substituted on.

        - `BetaManagedAgentsUnrestrictedCredentialNetworkingResponse object`

          The secret is substituted on any host the session's Environment network policy permits egress to.

          - `type: "unrestricted"`

        - `BetaManagedAgentsLimitedCredentialNetworkingResponse object`

          The secret is substituted only on requests to the listed hosts.

          - `type: "limited"`

          - `allowed_hosts: array of string`

            The destination hosts of the outbound requests that the credential's secret is substituted into.

            An entry matches the request host exactly. An entry such as `*.example.com` matches any subdomain of `example.com` but not `example.com` itself.

      - `secret_name: string`

        Name of the environment variable.

  - `created_at: string`

    A timestamp in RFC 3339 format

    format: date-time

  - `metadata: map[string]`

    Arbitrary key-value metadata attached to the credential.

  - `updated_at: string`

    A timestamp in RFC 3339 format

    format: date-time

  - `vault_id: string`

    Identifier of the vault this credential belongs to.

  - `display_name: optional string or null`

    Human-readable name for the credential.

#### Example

```bash
curl https://api.anthropic.com/v1/vaults/$VAULT_ID/credentials/$CREDENTIAL_ID \
    -H 'anthropic-version: 2026-10-21' \
    -H 'anthropic-beta: managed-agents-2026-04-01' \
    -H "Authorization: Bearer $ANTHROPIC_API_KEY"
```

##### Response (200)

```json
{
  "id": "vcrd_011CZkZEMt8gZan2iYPQfSkw",
  "archived_at": null,
  "auth": {
    "mcp_server_url": "https://example-server.modelcontextprotocol.io/sse",
    "type": "static_bearer"
  },
  "created_at": "2026-03-15T10:00:00Z",
  "metadata": {
    "environment": "production"
  },
  "type": "vault_credential",
  "updated_at": "2026-03-15T10:00:00Z",
  "vault_id": "vlt_011CZkZDLs7fYzm1hXNPeRjv",
  "display_name": "Example credential"
}
```

#### Example (Claude Platform on AWS)

```bash
curl https://aws-external-anthropic.$AWS_REGION.api.aws/v1/vaults/$VAULT_ID/credentials/$CREDENTIAL_ID \
    -H 'anthropic-version: 2026-10-21' \
    -H 'anthropic-beta: managed-agents-2026-04-01' \
    --aws-sigv4 "aws:amz:$AWS_REGION:aws-external-anthropic" \
    --user "$AWS_ACCESS_KEY_ID:$AWS_SECRET_ACCESS_KEY" \
    -H "x-amz-security-token: $AWS_SESSION_TOKEN" \
    -H "anthropic-workspace-id: $ANTHROPIC_AWS_WORKSPACE_ID"
```

#### Example (Google Cloud, Anthropic managed)

```bash
curl https://claude.googleapis.com/v1/projects/$ANTHROPIC_GOOGLE_CLOUD_PROJECT/locations/global/workspaces/$ANTHROPIC_GOOGLE_CLOUD_WORKSPACE_ID/invoke/v1/vaults/$VAULT_ID/credentials/$CREDENTIAL_ID \
    -H 'anthropic-version: 2026-10-21' \
    -H 'anthropic-beta: managed-agents-2026-04-01' \
    -H "Authorization: Bearer $(gcloud auth application-default print-access-token)"
```

### Update a Credential

**POST** `/v1/vaults/{vault_id}/credentials/{credential_id}`

Update a Credential

#### Path parameters

- `vault_id: string`

  Identifier of the vault containing the credential.

- `credential_id: string`

  Unique identifier of the credential to update.

#### Headers

- `"anthropic-version": optional string`

  The version of the Claude API you want to use.

  Read more about versioning and our version history [here](https://platform.claude.com/docs/en/api/versioning?sdk=http).

- `"anthropic-beta": optional array of AnthropicBeta`

  This endpoint is in beta: requests must send `managed-agents-2026-04-01` in this header.

  - `string`

  - `"computer-use-2024-10-22"`

  - `"computer-use-2025-01-24"`

  - `"output-128k-2025-02-19"`

  - `"mcp-client-2025-04-04"`

  - `"mcp-client-2025-11-20"`

  - `"dev-full-thinking-2025-05-14"`

  - `"interleaved-thinking-2025-05-14"`

  - `"code-execution-2025-05-22"`

  - `"context-1m-2025-08-07"`

  - `"context-management-2025-06-27"`

  - `"model-context-window-exceeded-2025-08-26"`

  - `"fast-mode-2026-02-01"`

  - `"output-300k-2026-03-24"`

  - `"user-profiles-2026-03-24"`

  - `"user-profiles-2026-08-18"`

  - `"user-profiles-2026-09-04"`

  - `"advisor-tool-2026-03-01"`

  - `"managed-agents-2026-04-01"`

  - `"dreaming-2026-04-21"`

  - `"thinking-token-count-2026-05-13"`

  - `"server-side-fallback-2026-06-01"`

  - `"server-side-fallback-2026-07-01"`

  - `"fallback-credit-2026-06-01"`

  - `"fallback-credit-2026-07-01"`

  - `"agent-memory-2026-07-22"`

  - `"mid-conversation-tool-changes-2026-07-01"`

  - `"compact-2026-01-12"`

  - `"computer-use-2025-11-24"`

  - `"mcp-tunnels-2026-06-22"`

  - `"structured-outputs-2025-11-13"`

  - `"task-budgets-2026-03-13"`

  - `"thinking-display-updates-2026-08-18"`

  - `"mid-conversation-output-config-2026-07-01"`

  - `"thinking-binding-controls-2026-08-01"`

  - `"mid-conversation-system-clear-at-2026-08-21"`

  - `"compact-2026-09-04"`

  - `"inline-tools-2026-09-15"`

  - `"mcp-client-2026-09-15"`

  - `"ce-plugins-2026-09-01"`

  - `"spend-limit-reads-2026-09-26"`

  - `"telemetry-destinations-2026-08-11"`

  - `"webhooks-2026-10-07"`

  - `"admin-user-sign-out-2026-10-08"`

  - `"message-threads-2026-08-12"`

  - `"analytics-usage-cost-2026-08-24"`

  - `"experimental-claude-tag-2026-10-21"`

  - `"admin-ip-allowlist-2026-10-22"`

  - `"ce-claude-code-managed-settings-2026-10-06"`

  - `"ce-connectors-2026-09-16"`

  - `"ce-project-tags-2026-10-09"`

  - `"efs-2026-10-01"`

  - `"google-managed-data-controls-2026-09-01"`

  - `"mcp-client-2026-11-21"`

  - `"platform-efs-attestation-2026-11-05"`

  - `"resumption-2026-10-08"`

  - `"thinking-display-titles-2026-12-01"`

  - `"user-profiles-billing-2026-10-01"`

- `"anthropic-workspace-id": optional string`

  Optional header to select the Workspace for this request. The value is a Workspace ID (for example, `wrkspc_011CZkZaBF1tNoB5wlCeusgy`).

  Only needed for credentials that can act on more than one Workspace. A credential that belongs to a specific Workspace may omit it; if sent, it must match that Workspace.

#### Body parameters

- `auth: optional BetaManagedAgentsMCPOAuthUpdateParams or BetaManagedAgentsStaticBearerUpdateParams or BetaManagedAgentsEnvironmentVariableUpdateParams`

  New authentication settings for the credential. The `type` must match the credential's current type, which can't be changed.

  - `BetaManagedAgentsMCPOAuthUpdateParams object`

    Parameters for updating an MCP OAuth credential. The `mcp_server_url` is immutable.

    - `type: "mcp_oauth"`

    - `access_token: optional string or null`

      The new OAuth access token to replace the stored one.

      minLength: 1, maxLength: 8192, pattern: ^[^\x00-\x1f\x7f]*$

    - `expires_at: optional string or null`

      When the credential's access token expires, in RFC 3339. Leave it out to keep the stored expiry.

      If you send a new `access_token`, send its `expires_at` too, or the new token keeps the old expiry.

      Must be in the future.

      format: date-time

    - `refresh: optional BetaManagedAgentsMCPOAuthRefreshUpdateParams or null`

      Updated refresh token configuration.

      - `refresh_token: optional string or null`

        The new OAuth refresh token to replace the stored one.

        minLength: 1, maxLength: 8192

      - `scope: optional string or null`

        The new OAuth scope for refresh requests. Send an empty string to clear the stored scope.

        maxLength: 8192

      - `token_endpoint_auth: optional BetaManagedAgentsTokenEndpointAuthBasicUpdateParam or BetaManagedAgentsTokenEndpointAuthPostUpdateParam`

        - `BetaManagedAgentsTokenEndpointAuthBasicUpdateParam object`

          Updated HTTP Basic authentication parameters for the token endpoint.

          - `type: "client_secret_basic"`

          - `client_secret: optional string or null`

            A new OAuth client secret to replace the stored one.

            The credential must already use `client_secret_basic` or `client_secret_post`. It keeps its current `token_endpoint_auth` type, even if the `type` sent with this secret is the other one.

            minLength: 1, maxLength: 512

        - `BetaManagedAgentsTokenEndpointAuthPostUpdateParam object`

          Updated POST body authentication parameters for the token endpoint.

          - `type: "client_secret_post"`

          - `client_secret: optional string or null`

            A new OAuth client secret to replace the stored one.

            The credential must already use `client_secret_basic` or `client_secret_post`. It keeps its current `token_endpoint_auth` type, even if the `type` sent with this secret is the other one.

            minLength: 1, maxLength: 512

  - `BetaManagedAgentsStaticBearerUpdateParams object`

    Parameters for updating a static bearer token credential. The `mcp_server_url` is immutable.

    - `type: "static_bearer"`

    - `token: optional string or null`

      The new static bearer token to replace the stored one.

      minLength: 1, maxLength: 8192, pattern: ^[^\x00-\x1f\x7f]*$

  - `BetaManagedAgentsEnvironmentVariableUpdateParams object`

    Parameters for updating an environment variable credential. `secret_name` is immutable.

    - `type: "environment_variable"`

    - `injection_location: optional BetaManagedAgentsInjectionLocationUpdateParams`

      Updated injection location.

      - `body: optional boolean`

        Substitute when the placeholder appears in the request body.

      - `header: optional boolean`

        Substitute when the placeholder appears in a request header value.

    - `networking: optional BetaManagedAgentsCredentialNetworkingParams or null`

      The new networking scope, which replaces the stored one as a whole.

      - `BetaManagedAgentsUnrestrictedCredentialNetworkingParams object`

        Substitute the secret on any host the session's Environment network policy permits egress to. The Environment's network policy is the only boundary on where the secret can reach.

        - `type: "unrestricted"`

      - `BetaManagedAgentsLimitedCredentialNetworkingParams object`

        Substitute the secret only on requests to the listed hosts.

        - `type: "limited"`

        - `allowed_hosts: array of string`

          The destination hosts of the outbound requests that the credential's secret is substituted into.

          Each entry is a bare hostname (`api.example.com`), an IPv4 address (`192.0.2.1`), or a `*.` wildcard (`*.example.com`). URLs, ports, paths, and IPv6 addresses aren't accepted. The list can have up to 16 entries.

    - `secret_value: optional string or null`

      The new secret value to replace the stored one.

      minLength: 1, maxLength: 4096, pattern: ^[^\x00-\x1f\x7f]*$

- `display_name: optional string or null`

  Updated human-readable name for the credential. 1-255 characters.

  minLength: 1, maxLength: 255

- `metadata: optional map[string] or null`

  Metadata patch. Set a key to a string to upsert it, or to null to delete it. Omitted keys are preserved.

#### Returns

- `BetaManagedAgentsCredential object`

  A credential stored in a vault. Sensitive fields are never returned in responses.

  - `type: "vault_credential"`

  - `id: string`

    The unique ID of the credential (`vcrd_...`).

  - `archived_at: string or null`

    When the credential was archived. Null if not archived.

    format: date-time

  - `auth: BetaManagedAgentsMCPOAuthAuthResponse or BetaManagedAgentsStaticBearerAuthResponse or BetaManagedAgentsEnvironmentVariableAuthResponse`

    Authentication configuration for this credential.

    - `BetaManagedAgentsMCPOAuthAuthResponse object`

      OAuth credential details for an MCP server.

      - `type: "mcp_oauth"`

      - `mcp_server_url: string`

        URL of the MCP server this credential authenticates against.

      - `expires_at: optional string or null`

        When the credential's access token expires, in RFC 3339. Absent if the expiry isn't known.

        format: date-time

      - `refresh: optional BetaManagedAgentsMCPOAuthRefreshResponse or null`

        Refresh token configuration, if the credential supports token refresh.

        - `client_id: string`

          The OAuth client ID used when refreshing the access token.

        - `token_endpoint: string`

          Token endpoint URL used to refresh the access token.

        - `token_endpoint_auth: BetaManagedAgentsTokenEndpointAuthNoneResponse or BetaManagedAgentsTokenEndpointAuthBasicResponse or BetaManagedAgentsTokenEndpointAuthPostResponse`

          - `BetaManagedAgentsTokenEndpointAuthNoneResponse object`

            Token endpoint requires no client authentication.

            - `type: "none"`

          - `BetaManagedAgentsTokenEndpointAuthBasicResponse object`

            Token endpoint uses HTTP Basic authentication with client credentials.

            - `type: "client_secret_basic"`

          - `BetaManagedAgentsTokenEndpointAuthPostResponse object`

            Token endpoint uses POST body authentication with client credentials.

            - `type: "client_secret_post"`

        - `resource: optional string or null`

          OAuth resource indicator.

        - `scope: optional string or null`

          OAuth scope for the refresh request.

    - `BetaManagedAgentsStaticBearerAuthResponse object`

      Static bearer token credential details for an MCP server.

      - `type: "static_bearer"`

      - `mcp_server_url: string`

        URL of the MCP server this credential authenticates against.

    - `BetaManagedAgentsEnvironmentVariableAuthResponse object`

      Environment variable credential details. The secret value is never returned.

      - `type: "environment_variable"`

      - `injection_location: BetaManagedAgentsInjectionLocationResponse`

        Where in the outbound request the secret value is substituted.

        - `body: boolean`

          Whether the placeholder is substituted in the request body.

        - `header: boolean`

          Whether the placeholder is substituted in request header values.

      - `networking: BetaManagedAgentsUnrestrictedCredentialNetworkingResponse or BetaManagedAgentsLimitedCredentialNetworkingResponse`

        Outbound hosts the secret value is substituted on.

        - `BetaManagedAgentsUnrestrictedCredentialNetworkingResponse object`

          The secret is substituted on any host the session's Environment network policy permits egress to.

          - `type: "unrestricted"`

        - `BetaManagedAgentsLimitedCredentialNetworkingResponse object`

          The secret is substituted only on requests to the listed hosts.

          - `type: "limited"`

          - `allowed_hosts: array of string`

            The destination hosts of the outbound requests that the credential's secret is substituted into.

            An entry matches the request host exactly. An entry such as `*.example.com` matches any subdomain of `example.com` but not `example.com` itself.

      - `secret_name: string`

        Name of the environment variable.

  - `created_at: string`

    A timestamp in RFC 3339 format

    format: date-time

  - `metadata: map[string]`

    Arbitrary key-value metadata attached to the credential.

  - `updated_at: string`

    A timestamp in RFC 3339 format

    format: date-time

  - `vault_id: string`

    Identifier of the vault this credential belongs to.

  - `display_name: optional string or null`

    Human-readable name for the credential.

#### Example

```bash
curl https://api.anthropic.com/v1/vaults/$VAULT_ID/credentials/$CREDENTIAL_ID \
    -H 'Content-Type: application/json' \
    -H 'anthropic-version: 2026-10-21' \
    -H 'anthropic-beta: managed-agents-2026-04-01' \
    -H "Authorization: Bearer $ANTHROPIC_API_KEY" \
    -d '{
          "display_name": "Example credential",
          "metadata": {
            "environment": "production"
          }
        }'
```

##### Response (200)

```json
{
  "id": "vcrd_011CZkZEMt8gZan2iYPQfSkw",
  "archived_at": null,
  "auth": {
    "mcp_server_url": "https://example-server.modelcontextprotocol.io/sse",
    "type": "static_bearer"
  },
  "created_at": "2026-03-15T10:00:00Z",
  "metadata": {
    "environment": "production"
  },
  "type": "vault_credential",
  "updated_at": "2026-03-15T10:00:00Z",
  "vault_id": "vlt_011CZkZDLs7fYzm1hXNPeRjv",
  "display_name": "Example credential"
}
```

#### Example (Claude Platform on AWS)

```bash
curl https://aws-external-anthropic.$AWS_REGION.api.aws/v1/vaults/$VAULT_ID/credentials/$CREDENTIAL_ID \
    -H 'Content-Type: application/json' \
    -H 'anthropic-version: 2026-10-21' \
    -H 'anthropic-beta: managed-agents-2026-04-01' \
    --aws-sigv4 "aws:amz:$AWS_REGION:aws-external-anthropic" \
    --user "$AWS_ACCESS_KEY_ID:$AWS_SECRET_ACCESS_KEY" \
    -H "x-amz-security-token: $AWS_SESSION_TOKEN" \
    -H "anthropic-workspace-id: $ANTHROPIC_AWS_WORKSPACE_ID" \
    -d '{
          "display_name": "Example credential",
          "metadata": {
            "environment": "production"
          }
        }'
```

#### Example (Google Cloud, Anthropic managed)

```bash
curl https://claude.googleapis.com/v1/projects/$ANTHROPIC_GOOGLE_CLOUD_PROJECT/locations/global/workspaces/$ANTHROPIC_GOOGLE_CLOUD_WORKSPACE_ID/invoke/v1/vaults/$VAULT_ID/credentials/$CREDENTIAL_ID \
    -H 'Content-Type: application/json' \
    -H 'anthropic-version: 2026-10-21' \
    -H 'anthropic-beta: managed-agents-2026-04-01' \
    -H "Authorization: Bearer $(gcloud auth application-default print-access-token)" \
    -d '{
          "display_name": "Example credential",
          "metadata": {
            "environment": "production"
          }
        }'
```

### Delete a Credential

**DELETE** `/v1/vaults/{vault_id}/credentials/{credential_id}`

Delete a Credential

#### Path parameters

- `vault_id: string`

  Identifier of the vault containing the credential.

- `credential_id: string`

  Unique identifier of the credential to delete.

#### Headers

- `"anthropic-version": optional string`

  The version of the Claude API you want to use.

  Read more about versioning and our version history [here](https://platform.claude.com/docs/en/api/versioning?sdk=http).

- `"anthropic-beta": optional array of AnthropicBeta`

  This endpoint is in beta: requests must send `managed-agents-2026-04-01` in this header.

  - `string`

  - `"computer-use-2024-10-22"`

  - `"computer-use-2025-01-24"`

  - `"output-128k-2025-02-19"`

  - `"mcp-client-2025-04-04"`

  - `"mcp-client-2025-11-20"`

  - `"dev-full-thinking-2025-05-14"`

  - `"interleaved-thinking-2025-05-14"`

  - `"code-execution-2025-05-22"`

  - `"context-1m-2025-08-07"`

  - `"context-management-2025-06-27"`

  - `"model-context-window-exceeded-2025-08-26"`

  - `"fast-mode-2026-02-01"`

  - `"output-300k-2026-03-24"`

  - `"user-profiles-2026-03-24"`

  - `"user-profiles-2026-08-18"`

  - `"user-profiles-2026-09-04"`

  - `"advisor-tool-2026-03-01"`

  - `"managed-agents-2026-04-01"`

  - `"dreaming-2026-04-21"`

  - `"thinking-token-count-2026-05-13"`

  - `"server-side-fallback-2026-06-01"`

  - `"server-side-fallback-2026-07-01"`

  - `"fallback-credit-2026-06-01"`

  - `"fallback-credit-2026-07-01"`

  - `"agent-memory-2026-07-22"`

  - `"mid-conversation-tool-changes-2026-07-01"`

  - `"compact-2026-01-12"`

  - `"computer-use-2025-11-24"`

  - `"mcp-tunnels-2026-06-22"`

  - `"structured-outputs-2025-11-13"`

  - `"task-budgets-2026-03-13"`

  - `"thinking-display-updates-2026-08-18"`

  - `"mid-conversation-output-config-2026-07-01"`

  - `"thinking-binding-controls-2026-08-01"`

  - `"mid-conversation-system-clear-at-2026-08-21"`

  - `"compact-2026-09-04"`

  - `"inline-tools-2026-09-15"`

  - `"mcp-client-2026-09-15"`

  - `"ce-plugins-2026-09-01"`

  - `"spend-limit-reads-2026-09-26"`

  - `"telemetry-destinations-2026-08-11"`

  - `"webhooks-2026-10-07"`

  - `"admin-user-sign-out-2026-10-08"`

  - `"message-threads-2026-08-12"`

  - `"analytics-usage-cost-2026-08-24"`

  - `"experimental-claude-tag-2026-10-21"`

  - `"admin-ip-allowlist-2026-10-22"`

  - `"ce-claude-code-managed-settings-2026-10-06"`

  - `"ce-connectors-2026-09-16"`

  - `"ce-project-tags-2026-10-09"`

  - `"efs-2026-10-01"`

  - `"google-managed-data-controls-2026-09-01"`

  - `"mcp-client-2026-11-21"`

  - `"platform-efs-attestation-2026-11-05"`

  - `"resumption-2026-10-08"`

  - `"thinking-display-titles-2026-12-01"`

  - `"user-profiles-billing-2026-10-01"`

- `"anthropic-workspace-id": optional string`

  Optional header to select the Workspace for this request. The value is a Workspace ID (for example, `wrkspc_011CZkZaBF1tNoB5wlCeusgy`).

  Only needed for credentials that can act on more than one Workspace. A credential that belongs to a specific Workspace may omit it; if sent, it must match that Workspace.

#### Returns

- `BetaManagedAgentsDeletedCredential object`

  Confirmation of a deleted credential.

  - `type: "vault_credential_deleted"`

  - `vault_credential_id: string`

    The unique ID of the deleted credential (`vcrd_...`).

  - `id: string`

    **Deprecated**: Use `vault_credential_id` instead; `id` always has the same value.

    The unique ID of the deleted credential (`vcrd_...`).

#### Example

```bash
curl https://api.anthropic.com/v1/vaults/$VAULT_ID/credentials/$CREDENTIAL_ID \
    -X DELETE \
    -H 'anthropic-version: 2026-10-21' \
    -H 'anthropic-beta: managed-agents-2026-04-01' \
    -H "Authorization: Bearer $ANTHROPIC_API_KEY"
```

##### Response (200)

```json
{
  "id": "vcrd_011CZkZEMt8gZan2iYPQfSkw",
  "type": "vault_credential_deleted",
  "vault_credential_id": "vcrd_011CZkZEMt8gZan2iYPQfSkw"
}
```

#### Example (Claude Platform on AWS)

```bash
curl https://aws-external-anthropic.$AWS_REGION.api.aws/v1/vaults/$VAULT_ID/credentials/$CREDENTIAL_ID \
    -X DELETE \
    -H 'anthropic-version: 2026-10-21' \
    -H 'anthropic-beta: managed-agents-2026-04-01' \
    --aws-sigv4 "aws:amz:$AWS_REGION:aws-external-anthropic" \
    --user "$AWS_ACCESS_KEY_ID:$AWS_SECRET_ACCESS_KEY" \
    -H "x-amz-security-token: $AWS_SESSION_TOKEN" \
    -H "anthropic-workspace-id: $ANTHROPIC_AWS_WORKSPACE_ID"
```

#### Example (Google Cloud, Anthropic managed)

```bash
curl https://claude.googleapis.com/v1/projects/$ANTHROPIC_GOOGLE_CLOUD_PROJECT/locations/global/workspaces/$ANTHROPIC_GOOGLE_CLOUD_WORKSPACE_ID/invoke/v1/vaults/$VAULT_ID/credentials/$CREDENTIAL_ID \
    -X DELETE \
    -H 'anthropic-version: 2026-10-21' \
    -H 'anthropic-beta: managed-agents-2026-04-01' \
    -H "Authorization: Bearer $(gcloud auth application-default print-access-token)"
```

### Archive a Credential

**POST** `/v1/vaults/{vault_id}/credentials/{credential_id}/archive`

Archive a Credential

#### Path parameters

- `vault_id: string`

  Identifier of the vault containing the credential.

- `credential_id: string`

  Unique identifier of the credential to archive.

#### Headers

- `"anthropic-version": optional string`

  The version of the Claude API you want to use.

  Read more about versioning and our version history [here](https://platform.claude.com/docs/en/api/versioning?sdk=http).

- `"anthropic-beta": optional array of AnthropicBeta`

  This endpoint is in beta: requests must send `managed-agents-2026-04-01` in this header.

  - `string`

  - `"computer-use-2024-10-22"`

  - `"computer-use-2025-01-24"`

  - `"output-128k-2025-02-19"`

  - `"mcp-client-2025-04-04"`

  - `"mcp-client-2025-11-20"`

  - `"dev-full-thinking-2025-05-14"`

  - `"interleaved-thinking-2025-05-14"`

  - `"code-execution-2025-05-22"`

  - `"context-1m-2025-08-07"`

  - `"context-management-2025-06-27"`

  - `"model-context-window-exceeded-2025-08-26"`

  - `"fast-mode-2026-02-01"`

  - `"output-300k-2026-03-24"`

  - `"user-profiles-2026-03-24"`

  - `"user-profiles-2026-08-18"`

  - `"user-profiles-2026-09-04"`

  - `"advisor-tool-2026-03-01"`

  - `"managed-agents-2026-04-01"`

  - `"dreaming-2026-04-21"`

  - `"thinking-token-count-2026-05-13"`

  - `"server-side-fallback-2026-06-01"`

  - `"server-side-fallback-2026-07-01"`

  - `"fallback-credit-2026-06-01"`

  - `"fallback-credit-2026-07-01"`

  - `"agent-memory-2026-07-22"`

  - `"mid-conversation-tool-changes-2026-07-01"`

  - `"compact-2026-01-12"`

  - `"computer-use-2025-11-24"`

  - `"mcp-tunnels-2026-06-22"`

  - `"structured-outputs-2025-11-13"`

  - `"task-budgets-2026-03-13"`

  - `"thinking-display-updates-2026-08-18"`

  - `"mid-conversation-output-config-2026-07-01"`

  - `"thinking-binding-controls-2026-08-01"`

  - `"mid-conversation-system-clear-at-2026-08-21"`

  - `"compact-2026-09-04"`

  - `"inline-tools-2026-09-15"`

  - `"mcp-client-2026-09-15"`

  - `"ce-plugins-2026-09-01"`

  - `"spend-limit-reads-2026-09-26"`

  - `"telemetry-destinations-2026-08-11"`

  - `"webhooks-2026-10-07"`

  - `"admin-user-sign-out-2026-10-08"`

  - `"message-threads-2026-08-12"`

  - `"analytics-usage-cost-2026-08-24"`

  - `"experimental-claude-tag-2026-10-21"`

  - `"admin-ip-allowlist-2026-10-22"`

  - `"ce-claude-code-managed-settings-2026-10-06"`

  - `"ce-connectors-2026-09-16"`

  - `"ce-project-tags-2026-10-09"`

  - `"efs-2026-10-01"`

  - `"google-managed-data-controls-2026-09-01"`

  - `"mcp-client-2026-11-21"`

  - `"platform-efs-attestation-2026-11-05"`

  - `"resumption-2026-10-08"`

  - `"thinking-display-titles-2026-12-01"`

  - `"user-profiles-billing-2026-10-01"`

- `"anthropic-workspace-id": optional string`

  Optional header to select the Workspace for this request. The value is a Workspace ID (for example, `wrkspc_011CZkZaBF1tNoB5wlCeusgy`).

  Only needed for credentials that can act on more than one Workspace. A credential that belongs to a specific Workspace may omit it; if sent, it must match that Workspace.

#### Returns

- `BetaManagedAgentsCredential object`

  A credential stored in a vault. Sensitive fields are never returned in responses.

  - `type: "vault_credential"`

  - `id: string`

    The unique ID of the credential (`vcrd_...`).

  - `archived_at: string or null`

    When the credential was archived. Null if not archived.

    format: date-time

  - `auth: BetaManagedAgentsMCPOAuthAuthResponse or BetaManagedAgentsStaticBearerAuthResponse or BetaManagedAgentsEnvironmentVariableAuthResponse`

    Authentication configuration for this credential.

    - `BetaManagedAgentsMCPOAuthAuthResponse object`

      OAuth credential details for an MCP server.

      - `type: "mcp_oauth"`

      - `mcp_server_url: string`

        URL of the MCP server this credential authenticates against.

      - `expires_at: optional string or null`

        When the credential's access token expires, in RFC 3339. Absent if the expiry isn't known.

        format: date-time

      - `refresh: optional BetaManagedAgentsMCPOAuthRefreshResponse or null`

        Refresh token configuration, if the credential supports token refresh.

        - `client_id: string`

          The OAuth client ID used when refreshing the access token.

        - `token_endpoint: string`

          Token endpoint URL used to refresh the access token.

        - `token_endpoint_auth: BetaManagedAgentsTokenEndpointAuthNoneResponse or BetaManagedAgentsTokenEndpointAuthBasicResponse or BetaManagedAgentsTokenEndpointAuthPostResponse`

          - `BetaManagedAgentsTokenEndpointAuthNoneResponse object`

            Token endpoint requires no client authentication.

            - `type: "none"`

          - `BetaManagedAgentsTokenEndpointAuthBasicResponse object`

            Token endpoint uses HTTP Basic authentication with client credentials.

            - `type: "client_secret_basic"`

          - `BetaManagedAgentsTokenEndpointAuthPostResponse object`

            Token endpoint uses POST body authentication with client credentials.

            - `type: "client_secret_post"`

        - `resource: optional string or null`

          OAuth resource indicator.

        - `scope: optional string or null`

          OAuth scope for the refresh request.

    - `BetaManagedAgentsStaticBearerAuthResponse object`

      Static bearer token credential details for an MCP server.

      - `type: "static_bearer"`

      - `mcp_server_url: string`

        URL of the MCP server this credential authenticates against.

    - `BetaManagedAgentsEnvironmentVariableAuthResponse object`

      Environment variable credential details. The secret value is never returned.

      - `type: "environment_variable"`

      - `injection_location: BetaManagedAgentsInjectionLocationResponse`

        Where in the outbound request the secret value is substituted.

        - `body: boolean`

          Whether the placeholder is substituted in the request body.

        - `header: boolean`

          Whether the placeholder is substituted in request header values.

      - `networking: BetaManagedAgentsUnrestrictedCredentialNetworkingResponse or BetaManagedAgentsLimitedCredentialNetworkingResponse`

        Outbound hosts the secret value is substituted on.

        - `BetaManagedAgentsUnrestrictedCredentialNetworkingResponse object`

          The secret is substituted on any host the session's Environment network policy permits egress to.

          - `type: "unrestricted"`

        - `BetaManagedAgentsLimitedCredentialNetworkingResponse object`

          The secret is substituted only on requests to the listed hosts.

          - `type: "limited"`

          - `allowed_hosts: array of string`

            The destination hosts of the outbound requests that the credential's secret is substituted into.

            An entry matches the request host exactly. An entry such as `*.example.com` matches any subdomain of `example.com` but not `example.com` itself.

      - `secret_name: string`

        Name of the environment variable.

  - `created_at: string`

    A timestamp in RFC 3339 format

    format: date-time

  - `metadata: map[string]`

    Arbitrary key-value metadata attached to the credential.

  - `updated_at: string`

    A timestamp in RFC 3339 format

    format: date-time

  - `vault_id: string`

    Identifier of the vault this credential belongs to.

  - `display_name: optional string or null`

    Human-readable name for the credential.

#### Example

```bash
curl https://api.anthropic.com/v1/vaults/$VAULT_ID/credentials/$CREDENTIAL_ID/archive \
    -X POST \
    -H 'Content-Length: 0' \
    -H 'anthropic-version: 2026-10-21' \
    -H 'anthropic-beta: managed-agents-2026-04-01' \
    -H "Authorization: Bearer $ANTHROPIC_API_KEY"
```

##### Response (200)

```json
{
  "id": "vcrd_011CZkZEMt8gZan2iYPQfSkw",
  "archived_at": null,
  "auth": {
    "mcp_server_url": "https://example-server.modelcontextprotocol.io/sse",
    "type": "static_bearer"
  },
  "created_at": "2026-03-15T10:00:00Z",
  "metadata": {
    "environment": "production"
  },
  "type": "vault_credential",
  "updated_at": "2026-03-15T10:00:00Z",
  "vault_id": "vlt_011CZkZDLs7fYzm1hXNPeRjv",
  "display_name": "Example credential"
}
```

#### Example (Claude Platform on AWS)

```bash
curl https://aws-external-anthropic.$AWS_REGION.api.aws/v1/vaults/$VAULT_ID/credentials/$CREDENTIAL_ID/archive \
    -X POST \
    -H 'anthropic-version: 2026-10-21' \
    -H 'anthropic-beta: managed-agents-2026-04-01' \
    --aws-sigv4 "aws:amz:$AWS_REGION:aws-external-anthropic" \
    --user "$AWS_ACCESS_KEY_ID:$AWS_SECRET_ACCESS_KEY" \
    -H "x-amz-security-token: $AWS_SESSION_TOKEN" \
    -H "anthropic-workspace-id: $ANTHROPIC_AWS_WORKSPACE_ID"
```

#### Example (Google Cloud, Anthropic managed)

```bash
curl https://claude.googleapis.com/v1/projects/$ANTHROPIC_GOOGLE_CLOUD_PROJECT/locations/global/workspaces/$ANTHROPIC_GOOGLE_CLOUD_WORKSPACE_ID/invoke/v1/vaults/$VAULT_ID/credentials/$CREDENTIAL_ID/archive \
    -X POST \
    -H 'Content-Length: 0' \
    -H 'anthropic-version: 2026-10-21' \
    -H 'anthropic-beta: managed-agents-2026-04-01' \
    -H "Authorization: Bearer $(gcloud auth application-default print-access-token)"
```

### Validate an MCP OAuth Credential

**POST** `/v1/vaults/{vault_id}/credentials/{credential_id}/mcp_oauth_validate`

Validate an MCP OAuth Credential

#### Path parameters

- `vault_id: string`

  Identifier of the vault containing the credential.

- `credential_id: string`

  Unique identifier of the credential to validate.

#### Headers

- `"anthropic-version": optional string`

  The version of the Claude API you want to use.

  Read more about versioning and our version history [here](https://platform.claude.com/docs/en/api/versioning?sdk=http).

- `"anthropic-beta": optional array of AnthropicBeta`

  This endpoint is in beta: requests must send `managed-agents-2026-04-01` in this header.

  - `string`

  - `"computer-use-2024-10-22"`

  - `"computer-use-2025-01-24"`

  - `"output-128k-2025-02-19"`

  - `"mcp-client-2025-04-04"`

  - `"mcp-client-2025-11-20"`

  - `"dev-full-thinking-2025-05-14"`

  - `"interleaved-thinking-2025-05-14"`

  - `"code-execution-2025-05-22"`

  - `"context-1m-2025-08-07"`

  - `"context-management-2025-06-27"`

  - `"model-context-window-exceeded-2025-08-26"`

  - `"fast-mode-2026-02-01"`

  - `"output-300k-2026-03-24"`

  - `"user-profiles-2026-03-24"`

  - `"user-profiles-2026-08-18"`

  - `"user-profiles-2026-09-04"`

  - `"advisor-tool-2026-03-01"`

  - `"managed-agents-2026-04-01"`

  - `"dreaming-2026-04-21"`

  - `"thinking-token-count-2026-05-13"`

  - `"server-side-fallback-2026-06-01"`

  - `"server-side-fallback-2026-07-01"`

  - `"fallback-credit-2026-06-01"`

  - `"fallback-credit-2026-07-01"`

  - `"agent-memory-2026-07-22"`

  - `"mid-conversation-tool-changes-2026-07-01"`

  - `"compact-2026-01-12"`

  - `"computer-use-2025-11-24"`

  - `"mcp-tunnels-2026-06-22"`

  - `"structured-outputs-2025-11-13"`

  - `"task-budgets-2026-03-13"`

  - `"thinking-display-updates-2026-08-18"`

  - `"mid-conversation-output-config-2026-07-01"`

  - `"thinking-binding-controls-2026-08-01"`

  - `"mid-conversation-system-clear-at-2026-08-21"`

  - `"compact-2026-09-04"`

  - `"inline-tools-2026-09-15"`

  - `"mcp-client-2026-09-15"`

  - `"ce-plugins-2026-09-01"`

  - `"spend-limit-reads-2026-09-26"`

  - `"telemetry-destinations-2026-08-11"`

  - `"webhooks-2026-10-07"`

  - `"admin-user-sign-out-2026-10-08"`

  - `"message-threads-2026-08-12"`

  - `"analytics-usage-cost-2026-08-24"`

  - `"experimental-claude-tag-2026-10-21"`

  - `"admin-ip-allowlist-2026-10-22"`

  - `"ce-claude-code-managed-settings-2026-10-06"`

  - `"ce-connectors-2026-09-16"`

  - `"ce-project-tags-2026-10-09"`

  - `"efs-2026-10-01"`

  - `"google-managed-data-controls-2026-09-01"`

  - `"mcp-client-2026-11-21"`

  - `"platform-efs-attestation-2026-11-05"`

  - `"resumption-2026-10-08"`

  - `"thinking-display-titles-2026-12-01"`

  - `"user-profiles-billing-2026-10-01"`

- `"anthropic-workspace-id": optional string`

  Optional header to select the Workspace for this request. The value is a Workspace ID (for example, `wrkspc_011CZkZaBF1tNoB5wlCeusgy`).

  Only needed for credentials that can act on more than one Workspace. A credential that belongs to a specific Workspace may omit it; if sent, it must match that Workspace.

#### Returns

- `BetaManagedAgentsCredentialValidation object`

  Result of live-probing a credential against its configured MCP server.

  - `type: "vault_credential_validation"`

  - `credential_id: string`

    Unique identifier of the credential that was validated.

  - `has_refresh_token: boolean`

    Whether the credential has a refresh token configured.

  - `mcp_probe: BetaManagedAgentsMCPProbe or null`

    Details of the MCP probe step that failed, or `null` if the probe succeeded or there was no access token to test.

    - `http_response: BetaManagedAgentsRefreshHTTPResponse or null`

      The HTTP error response from the MCP server, or `null` if the MCP server didn't return one for the failing step, for example after a timeout or a DNS or TLS failure.

      - `body: string`

        Response body. May be truncated and has sensitive values scrubbed.

      - `body_truncated: boolean`

        Whether `body` was truncated.

      - `content_type: string`

        Value of the `Content-Type` response header.

      - `status_code: number`

        HTTP status code.

        format: int32

    - `method: string`

      The MCP method that failed (for example `initialize` or `tools/list`).

  - `refresh: BetaManagedAgentsRefreshObject or null`

    Details of the refresh-token exchange attempted on a 401. Null when no refresh was attempted.

    - `http_response: BetaManagedAgentsRefreshHTTPResponse or null`

      The captured HTTP error response from the token endpoint. Populated only when `status` is `failed`.

    - `status: "succeeded" or "failed" or "connect_error" or "no_refresh_token"`

      Outcome of the refresh attempt.

      - `"succeeded"`

        The token endpoint returned a new access token.

      - `"failed"`

        The token endpoint returned an error response. See `http_response` for detail.

      - `"connect_error"`

        The token endpoint could not be reached (DNS, TLS, or connection error).

      - `"no_refresh_token"`

        No refresh token is stored for the credential, so no exchange was attempted.

  - `status: BetaManagedAgentsCredentialValidationStatus`

    Overall verdict of the validation probe.

    - `"valid"`

      The credential successfully authenticated against its MCP server.

    - `"invalid"`

      The probe reached the MCP server and the server rejected the credential, or no access token is stored. A refresh, if one was tried, didn't recover it. Usually the end user needs to authorize again.

    - `"unknown"`

      The probe couldn't tell whether the credential works, for example because of a network error or because a refresh succeeded but the new access token wasn't tested. Validate the credential again to find out.

  - `validated_at: string`

    When the validation probe was performed.

    format: date-time

  - `vault_id: string`

    Identifier of the vault containing the credential.

#### Example

```bash
curl https://api.anthropic.com/v1/vaults/$VAULT_ID/credentials/$CREDENTIAL_ID/mcp_oauth_validate \
    -X POST \
    -H 'Content-Length: 0' \
    -H 'anthropic-version: 2026-10-21' \
    -H 'anthropic-beta: managed-agents-2026-04-01' \
    -H "Authorization: Bearer $ANTHROPIC_API_KEY"
```

##### Response (200)

```json
{
  "credential_id": "vcrd_011CZkZEMt8gZan2iYPQfSkw",
  "has_refresh_token": true,
  "mcp_probe": null,
  "refresh": null,
  "status": "valid",
  "type": "vault_credential_validation",
  "validated_at": "2026-03-15T10:00:00Z",
  "vault_id": "vlt_011CZkZDLs7fYzm1hXNPeRjv"
}
```

#### Example (Claude Platform on AWS)

```bash
curl https://aws-external-anthropic.$AWS_REGION.api.aws/v1/vaults/$VAULT_ID/credentials/$CREDENTIAL_ID/mcp_oauth_validate \
    -X POST \
    -H 'anthropic-version: 2026-10-21' \
    -H 'anthropic-beta: managed-agents-2026-04-01' \
    --aws-sigv4 "aws:amz:$AWS_REGION:aws-external-anthropic" \
    --user "$AWS_ACCESS_KEY_ID:$AWS_SECRET_ACCESS_KEY" \
    -H "x-amz-security-token: $AWS_SESSION_TOKEN" \
    -H "anthropic-workspace-id: $ANTHROPIC_AWS_WORKSPACE_ID"
```

#### Example (Google Cloud, Anthropic managed)

```bash
curl https://claude.googleapis.com/v1/projects/$ANTHROPIC_GOOGLE_CLOUD_PROJECT/locations/global/workspaces/$ANTHROPIC_GOOGLE_CLOUD_WORKSPACE_ID/invoke/v1/vaults/$VAULT_ID/credentials/$CREDENTIAL_ID/mcp_oauth_validate \
    -X POST \
    -H 'Content-Length: 0' \
    -H 'anthropic-version: 2026-10-21' \
    -H 'anthropic-beta: managed-agents-2026-04-01' \
    -H "Authorization: Bearer $(gcloud auth application-default print-access-token)"
```