---
title: Versions (Amazon Bedrock)
url: https://platform.claude.com/docs/en/api/beta/bedrock/agents/versions
---

# Versions (Amazon Bedrock)

## List Agent Versions

**GET** `/anthropic/v1/agents/{agent_id}/versions`

List Agent Versions

### Path parameters

- `agent_id: string`

  Agent ID to list versions for.

### Query parameters

- `limit: optional number`

  Maximum results per page. Default 20, maximum 100.

  format: int32, maximum: 100

- `page: optional string`

  Opaque pagination cursor.

### Headers

- `"anthropic-version": optional string`

  The version of the Claude API you want to use.

  Read more about versioning and our version history [here](https://platform.claude.com/docs/en/api/versioning?sdk=http).

- `"anthropic-beta": optional array of AnthropicBeta`

  This endpoint is in beta: requests must send `managed-agents-2026-04-01` in this header.

  - `string`

  - `"computer-use-2024-10-22"`

  - `"computer-use-2025-01-24"`

  - `"output-128k-2025-02-19"`

  - `"mcp-client-2025-04-04"`

  - `"mcp-client-2025-11-20"`

  - `"dev-full-thinking-2025-05-14"`

  - `"interleaved-thinking-2025-05-14"`

  - `"code-execution-2025-05-22"`

  - `"context-1m-2025-08-07"`

  - `"context-management-2025-06-27"`

  - `"model-context-window-exceeded-2025-08-26"`

  - `"fast-mode-2026-02-01"`

  - `"output-300k-2026-03-24"`

  - `"user-profiles-2026-03-24"`

  - `"user-profiles-2026-08-18"`

  - `"user-profiles-2026-09-04"`

  - `"advisor-tool-2026-03-01"`

  - `"managed-agents-2026-04-01"`

  - `"dreaming-2026-04-21"`

  - `"thinking-token-count-2026-05-13"`

  - `"server-side-fallback-2026-06-01"`

  - `"server-side-fallback-2026-07-01"`

  - `"fallback-credit-2026-06-01"`

  - `"fallback-credit-2026-07-01"`

  - `"agent-memory-2026-07-22"`

  - `"mid-conversation-tool-changes-2026-07-01"`

  - `"compact-2026-01-12"`

  - `"computer-use-2025-11-24"`

  - `"mcp-tunnels-2026-06-22"`

  - `"structured-outputs-2025-11-13"`

  - `"task-budgets-2026-03-13"`

  - `"thinking-display-updates-2026-08-18"`

  - `"mid-conversation-output-config-2026-07-01"`

  - `"thinking-binding-controls-2026-08-01"`

  - `"mid-conversation-system-clear-at-2026-08-21"`

  - `"compact-2026-09-04"`

  - `"inline-tools-2026-09-15"`

  - `"mcp-client-2026-09-15"`

  - `"ce-plugins-2026-09-01"`

  - `"spend-limit-reads-2026-09-26"`

  - `"telemetry-destinations-2026-08-11"`

  - `"webhooks-2026-10-07"`

  - `"admin-user-sign-out-2026-10-08"`

  - `"message-threads-2026-08-12"`

  - `"analytics-usage-cost-2026-08-24"`

  - `"experimental-claude-tag-2026-10-21"`

  - `"admin-ip-allowlist-2026-10-22"`

  - `"ce-claude-code-managed-settings-2026-10-06"`

  - `"ce-connectors-2026-09-16"`

  - `"ce-project-tags-2026-10-09"`

  - `"efs-2026-10-01"`

  - `"google-managed-data-controls-2026-09-01"`

  - `"mcp-client-2026-11-21"`

  - `"platform-efs-attestation-2026-11-05"`

  - `"resumption-2026-10-08"`

  - `"thinking-display-titles-2026-12-01"`

  - `"user-profiles-billing-2026-10-01"`

### Returns

- `data: array of BetaManagedAgentsBedrockAgentListItem`

  Agent versions.

  - `type: "agent"`

  - `id: string`

    Unique identifier of the agent.

    pattern: ^agent_(local_)?01[1-9A-HJ-NP-Za-km-z]{22}$

  - `archived_at: string or null`

    When the agent was archived. Null if not archived.

    format: date-time

  - `created_at: string`

    When version 1 was created. The same on every version.

    format: date-time

  - `model: BetaManagedAgentsBedrockAgentListItemModel`

    Model the agent uses. A list returns only the model's `id`.

    - `id: BetaManagedAgentsModel`

      The model that will power your agent.

      See [models](https://docs.anthropic.com/en/docs/models-overview) for additional details and options.

      - `"claude-opus-5-6"`

        Powerful intelligence for coding, knowledge work, and long-running agents

      - `"claude-sonnet-5-6"`

        Efficient model for coding and agents

      - `"claude-fable-5-2"`

        Built for the most ambitious work in coding, enterprise workflows, and the sciences

      - `"claude-haiku-5-5"`

        Fastest model for high-volume, real-time tasks

      - `"claude-sonnet-5-5"`

        Efficient model for coding and agents

      - `"claude-opus-5-5"`

        Powerful intelligence for coding, knowledge work, and long-running agents

      - `"claude-fable-5-1"`

        Frontier intelligence for ambitious tasks across coding, scientific discovery, and enterprise workflows

      - `"claude-sonnet-5"`

        Efficient model for coding and agents

      - `"claude-fable-5"`

        Next generation of intelligence for the hardest knowledge work and coding problems

      - `"claude-opus-5"`

        Powerful intelligence for long-running agents and coding

      - `"claude-opus-4-8"`

        Powerful intelligence for long-running agents and coding

      - `"claude-opus-4-7"`

        Powerful intelligence for long-running agents and coding

      - `"claude-opus-4-6"`

        Powerful intelligence for long-running agents and coding

      - `"claude-sonnet-4-6"`

        Best combination of speed and intelligence

      - `"claude-haiku-4-5"`

      - `"claude-haiku-4-5-20251001"`

      - `"claude-opus-4-5"`

        **Deprecated**: Will reach end-of-life on January 22, 2027. Please migrate to claude-opus-5-5. Visit https://docs.anthropic.com/en/docs/resources/model-deprecations for more information.

        Powerful intelligence for long-running agents and coding

      - `"claude-opus-4-5-20251101"`

        **Deprecated**: Will reach end-of-life on January 22, 2027. Please migrate to claude-opus-5-5. Visit https://docs.anthropic.com/en/docs/resources/model-deprecations for more information.

        Powerful intelligence for long-running agents and coding

      - `string`

  - `name: string`

    Human-readable name of the agent.

  - `resource_arn: string or null`

    ARN of the agent itself, not of an IAM role. It never changes. Null for an agent that was created without one.

    maxLength: 512

  - `updated_at: string`

    When this version was written.

    format: date-time

  - `version: number`

    The version of the agent that this item shows. In the list of agents, it is the agent's current version. In the list of an agent's versions, each item shows a different version. Starts at 1 and increments when an update changes the agent.

    format: int32

- `next_page: optional string or null`

  Opaque cursor for the next page. Null or omitted when there are no more results.

  pattern: ^page_[A-Za-z0-9_-]+$

### Example

```bash
curl https://bedrock.$AWS_REGION.amazonaws.com/anthropic/v1/agents/$AGENT_ID/versions \
    -H 'anthropic-version: 2026-10-21' \
    -H 'anthropic-beta: managed-agents-2026-04-01' \
    --aws-sigv4 "aws:amz:$AWS_REGION:bedrock" \
    --user "$AWS_ACCESS_KEY_ID:$AWS_SECRET_ACCESS_KEY" \
    -H "x-amz-security-token: $AWS_SESSION_TOKEN"
```

#### Response (200)

```json
{
  "data": [
    {
      "id": "agent_011CZkYpogX7uDKUyvBTophP",
      "archived_at": null,
      "created_at": "2026-03-15T10:00:00Z",
      "model": {
        "id": "us.anthropic.claude-sonnet-5-5"
      },
      "name": "My First Agent",
      "resource_arn": null,
      "type": "agent",
      "updated_at": "2026-03-15T10:00:00Z",
      "version": 1
    }
  ],
  "next_page": "page_N"
}
```