---
title: Versions
url: https://platform.claude.com/docs/en/api/beta/agents/versions
---

# Versions

See the [Amazon Bedrock version](/docs/en/api/http/beta/bedrock/agents/versions.md) of this page.

## List Agent Versions

**GET** `/v1/agents/{agent_id}/versions`

List Agent Versions

### Path parameters

- `agent_id: string`

  Agent ID to list versions for.

### Query parameters

- `limit: optional number`

  Maximum results per page. Default 20, maximum 100.

  format: int32, maximum: 100

- `page: optional string`

  Opaque pagination cursor.

### Headers

- `"anthropic-version": optional string`

  The version of the Claude API you want to use.

  Read more about versioning and our version history [here](https://platform.claude.com/docs/en/api/versioning?sdk=http).

- `"anthropic-beta": optional array of AnthropicBeta`

  This endpoint is in beta: requests must send `managed-agents-2026-04-01` in this header.

  - `string`

  - `"computer-use-2024-10-22"`

  - `"computer-use-2025-01-24"`

  - `"output-128k-2025-02-19"`

  - `"mcp-client-2025-04-04"`

  - `"mcp-client-2025-11-20"`

  - `"dev-full-thinking-2025-05-14"`

  - `"interleaved-thinking-2025-05-14"`

  - `"code-execution-2025-05-22"`

  - `"context-1m-2025-08-07"`

  - `"context-management-2025-06-27"`

  - `"model-context-window-exceeded-2025-08-26"`

  - `"fast-mode-2026-02-01"`

  - `"output-300k-2026-03-24"`

  - `"user-profiles-2026-03-24"`

  - `"user-profiles-2026-08-18"`

  - `"user-profiles-2026-09-04"`

  - `"advisor-tool-2026-03-01"`

  - `"managed-agents-2026-04-01"`

  - `"dreaming-2026-04-21"`

  - `"thinking-token-count-2026-05-13"`

  - `"server-side-fallback-2026-06-01"`

  - `"server-side-fallback-2026-07-01"`

  - `"fallback-credit-2026-06-01"`

  - `"fallback-credit-2026-07-01"`

  - `"agent-memory-2026-07-22"`

  - `"mid-conversation-tool-changes-2026-07-01"`

  - `"compact-2026-01-12"`

  - `"computer-use-2025-11-24"`

  - `"mcp-tunnels-2026-06-22"`

  - `"structured-outputs-2025-11-13"`

  - `"task-budgets-2026-03-13"`

  - `"thinking-display-updates-2026-08-18"`

  - `"mid-conversation-output-config-2026-07-01"`

  - `"thinking-binding-controls-2026-08-01"`

  - `"mid-conversation-system-clear-at-2026-08-21"`

  - `"compact-2026-09-04"`

  - `"inline-tools-2026-09-15"`

  - `"mcp-client-2026-09-15"`

  - `"ce-plugins-2026-09-01"`

  - `"spend-limit-reads-2026-09-26"`

  - `"telemetry-destinations-2026-08-11"`

  - `"webhooks-2026-10-07"`

  - `"admin-user-sign-out-2026-10-08"`

  - `"message-threads-2026-08-12"`

  - `"analytics-usage-cost-2026-08-24"`

  - `"experimental-claude-tag-2026-10-21"`

  - `"admin-ip-allowlist-2026-10-22"`

  - `"ce-claude-code-managed-settings-2026-10-06"`

  - `"ce-connectors-2026-09-16"`

  - `"ce-project-tags-2026-10-09"`

  - `"efs-2026-10-01"`

  - `"google-managed-data-controls-2026-09-01"`

  - `"mcp-client-2026-11-21"`

  - `"platform-efs-attestation-2026-11-05"`

  - `"resumption-2026-10-08"`

  - `"thinking-display-titles-2026-12-01"`

  - `"user-profiles-billing-2026-10-01"`

- `"anthropic-workspace-id": optional string`

  Optional header to select the Workspace for this request. The value is a Workspace ID (for example, `wrkspc_011CZkZaBF1tNoB5wlCeusgy`).

  Only needed for credentials that can act on more than one Workspace. A credential that belongs to a specific Workspace may omit it; if sent, it must match that Workspace.

### Returns

- `data: array of BetaManagedAgentsAgent`

  Agent versions.

  - `type: "agent"`

  - `id: string`

  - `archived_at: string or null`

    When the agent was archived. Null if not archived.

    format: date-time

  - `created_at: string`

    A timestamp in RFC 3339 format

    format: date-time

  - `description: string or null`

  - `execution_identity: BetaManagedAgentsExecutionIdentity`

    Execution principal for runs of this agent. Always present; `{"type": "service_account"}` when runs carry no customer-named principal.

    - `BetaManagedAgentsAWSRoleExecutionIdentity object`

      An AWS IAM role principal as returned in API responses.

      - `type: "aws_role"`

      - `role_arn: string`

        The IAM role's ARN.

    - `BetaManagedAgentsServiceAccountExecutionIdentity object`

      The Anthropic-managed service account as returned in API responses.

      - `type: "service_account"`

  - `mcp_servers: array of BetaManagedAgentsMCPServerURLDefinition`

    - `type: "url"`

    - `name: string`

    - `url: string`

  - `metadata: map[string]`

  - `model: BetaManagedAgentsModelConfig`

    Model identifier and configuration.

    - `id: BetaManagedAgentsModel`

      The model that will power your agent.

      See [models](https://docs.anthropic.com/en/docs/models-overview) for additional details and options.

      - `"claude-opus-5-6"`

        Powerful intelligence for coding, knowledge work, and long-running agents

      - `"claude-sonnet-5-6"`

        Efficient model for coding and agents

      - `"claude-fable-5-2"`

        Built for the most ambitious work in coding, enterprise workflows, and the sciences

      - `"claude-haiku-5-5"`

        Fastest model for high-volume, real-time tasks

      - `"claude-sonnet-5-5"`

        Efficient model for coding and agents

      - `"claude-opus-5-5"`

        Powerful intelligence for coding, knowledge work, and long-running agents

      - `"claude-fable-5-1"`

        Frontier intelligence for ambitious tasks across coding, scientific discovery, and enterprise workflows

      - `"claude-sonnet-5"`

        Efficient model for coding and agents

      - `"claude-fable-5"`

        Next generation of intelligence for the hardest knowledge work and coding problems

      - `"claude-opus-5"`

        Powerful intelligence for long-running agents and coding

      - `"claude-opus-4-8"`

        Powerful intelligence for long-running agents and coding

      - `"claude-opus-4-7"`

        Powerful intelligence for long-running agents and coding

      - `"claude-opus-4-6"`

        Powerful intelligence for long-running agents and coding

      - `"claude-sonnet-4-6"`

        Best combination of speed and intelligence

      - `"claude-haiku-4-5"`

      - `"claude-haiku-4-5-20251001"`

      - `"claude-opus-4-5"`

        **Deprecated**: Will reach end-of-life on January 22, 2027. Please migrate to claude-opus-5-5. Visit https://docs.anthropic.com/en/docs/resources/model-deprecations for more information.

        Powerful intelligence for long-running agents and coding

      - `"claude-opus-4-5-20251101"`

        **Deprecated**: Will reach end-of-life on January 22, 2027. Please migrate to claude-opus-5-5. Visit https://docs.anthropic.com/en/docs/resources/model-deprecations for more information.

        Powerful intelligence for long-running agents and coding

      - `string`

    - `effort: optional BetaManagedAgentsEffortLow or BetaManagedAgentsEffortMedium or BetaManagedAgentsEffortHigh or 2 more`

      How hard Claude works on each inference call. One of `low`, `medium`, `high`, `xhigh`, `max`. Always present; resolved to the per-model default at save time when not supplied.

      - `BetaManagedAgentsEffortLow object`

        Low effort. Favors latency over reasoning depth.

        - `type: "low"`

      - `BetaManagedAgentsEffortMedium object`

        Medium effort. Balances latency and reasoning depth.

        - `type: "medium"`

      - `BetaManagedAgentsEffortHigh object`

        High effort. Favors reasoning depth.

        - `type: "high"`

      - `BetaManagedAgentsEffortXHigh object`

        Extra-high effort. Not all models accept this level.

        - `type: "xhigh"`

      - `BetaManagedAgentsEffortMax object`

        Maximum effort. Favors reasoning depth over latency.

        - `type: "max"`

    - `inference_geo: optional string`

      Geographic region for model inference. When unset, requests fall through to the workspace's default_inference_geo.

    - `speed: optional "standard" or "fast"`

      Inference speed mode. `fast` provides significantly faster output token generation at premium pricing. Defaults to `standard`. Not all models support `fast`; invalid combinations are rejected at create time.

      - `"standard"`

      - `"fast"`

  - `multiagent: BetaManagedAgentsMultiagent or null`

    Multiagent orchestration configuration. Null when the agent is single-threaded.

    - `BetaManagedAgentsMultiagentCoordinator object`

      Resolved coordinator topology with a concrete agent roster.

      - `type: "coordinator"`

      - `agents: array of BetaManagedAgentsAgentReference or BetaManagedAgentsAdvisor`

        Agents the coordinator may spawn as session threads, each resolved to a specific version.

        - `BetaManagedAgentsAgentReference object`

          A resolved agent reference with a concrete version.

          - `type: "agent"`

          - `id: string`

          - `version: number`

            format: int32

        - `BetaManagedAgentsAdvisor object`

          Platform advisor roster entry: a model the session's primary thread may consult mid-turn.

          - `type: "advisor"`

          - `model: string`

            The advisor model id.

    - `BetaManagedAgentsMultiagent20261001 object`

      Resolved multiagent configuration with three members, each enabled or disabled on its own.

      - `type: "multiagent_20261001"`

      - `advisor: BetaManagedAgentsMultiagentAdvisor`

        Whether the session's primary thread can consult an advisor model.

        - `BetaManagedAgentsMultiagentAdvisorEnabled object`

          The session's primary thread can consult `model` mid-turn.

          - `type: "enabled"`

          - `model: string`

            The advisor model id.

        - `BetaManagedAgentsMultiagentAdvisorDisabled object`

          The agent has no advisor.

          - `type: "disabled"`

      - `subagents: BetaManagedAgentsMultiagentSubagents`

        Whether the agent can spawn session threads.

        - `BetaManagedAgentsMultiagentSubagentsEnabled object`

          The agent can spawn session threads.

          - `type: "enabled"`

          - `inline_agents: BetaManagedAgentsMultiagentInlineAgents`

            Whether the agent can define inline agents, which are not saved, when it spawns session threads.

            - `BetaManagedAgentsMultiagentInlineAgentsEnabled object`

              The agent can define inline agents.

              - `type: "enabled"`

            - `BetaManagedAgentsMultiagentInlineAgentsDisabled object`

              The agent cannot define inline agents.

              - `type: "disabled"`

          - `predefined_agents: array of BetaManagedAgentsAgentReference`

            Predefined agents, which are saved agents that this agent can spawn as session threads, each resolved to a specific version.

            - `type: "agent"`

            - `id: string`

            - `version: number`

              format: int32

        - `BetaManagedAgentsMultiagentSubagentsDisabled object`

          The agent cannot spawn session threads.

          - `type: "disabled"`

      - `workflows: BetaManagedAgentsMultiagentWorkflows`

        Whether the agent can start workflow runs.

        - `BetaManagedAgentsMultiagentWorkflowsEnabled object`

          The agent can start workflow runs.

          - `type: "enabled"`

          - `inline_agents: BetaManagedAgentsMultiagentInlineAgents`

            Whether a run's plan can define inline agents, which are not saved.

          - `predefined_agents: array of BetaManagedAgentsAgentReference`

            Predefined agents, which are saved agents that a run's plan can use, each resolved to a specific version.

            - `type: "agent"`

            - `id: string`

            - `version: number`

              format: int32

        - `BetaManagedAgentsMultiagentWorkflowsDisabled object`

          The agent cannot start workflow runs.

          - `type: "disabled"`

  - `name: string`

  - `skills: array of BetaManagedAgentsAnthropicSkill or BetaManagedAgentsCustomSkill`

    - `BetaManagedAgentsAnthropicSkill object`

      A resolved Anthropic-managed skill.

      - `type: "anthropic"`

      - `skill_id: string`

      - `version: string`

    - `BetaManagedAgentsCustomSkill object`

      A resolved user-created custom skill.

      - `type: "custom"`

      - `skill_id: string`

      - `version: string`

  - `system: string or null`

  - `tools: array of BetaManagedAgentsAgentToolset20260401 or BetaManagedAgentsMCPToolset or BetaManagedAgentsCustomTool`

    - `BetaManagedAgentsAgentToolset20260401 object`

      - `type: "agent_toolset_20260401"`

      - `configs: array of BetaManagedAgentsAgentToolConfig`

        - `BetaManagedAgentsBashToolConfig object`

          Configuration for the bash tool.

          - `type: "bash"`

          - `enabled: boolean`

          - `name: "bash"`

          - `permission_policy: BetaManagedAgentsAlwaysAllowPolicy or BetaManagedAgentsAlwaysAskPolicy or BetaManagedAgentsAutoPolicy`

            Permission policy for tool execution.

            - `BetaManagedAgentsAlwaysAllowPolicy object`

              Tool calls are automatically approved without user confirmation.

              - `type: "always_allow"`

            - `BetaManagedAgentsAlwaysAskPolicy object`

              Tool calls require user confirmation before execution.

              - `type: "always_ask"`

            - `BetaManagedAgentsAutoPolicy object`

              The server decides each tool call individually: it judges, from the tool, its input, and the session content so far, whether the call is safe to execute or high-risk, and evaluates it to allow when judged safe and to deny when judged high-risk. A call the server cannot reach a judgement on evaluates to ask, or for some causes to deny, for example when the organization is out of credits or has reached a spend limit.

              - `type: "auto"`

        - `BetaManagedAgentsEditToolConfig object`

          Configuration for the edit tool.

          - `type: "edit"`

          - `enabled: boolean`

          - `name: "edit"`

          - `permission_policy: BetaManagedAgentsAlwaysAllowPolicy or BetaManagedAgentsAlwaysAskPolicy or BetaManagedAgentsAutoPolicy`

            Permission policy for tool execution.

            - `BetaManagedAgentsAlwaysAllowPolicy object`

              Tool calls are automatically approved without user confirmation.

            - `BetaManagedAgentsAlwaysAskPolicy object`

              Tool calls require user confirmation before execution.

            - `BetaManagedAgentsAutoPolicy object`

              The server decides each tool call individually: it judges, from the tool, its input, and the session content so far, whether the call is safe to execute or high-risk, and evaluates it to allow when judged safe and to deny when judged high-risk. A call the server cannot reach a judgement on evaluates to ask, or for some causes to deny, for example when the organization is out of credits or has reached a spend limit.

        - `BetaManagedAgentsReadToolConfig object`

          Configuration for the read tool.

          - `type: "read"`

          - `enabled: boolean`

          - `name: "read"`

          - `permission_policy: BetaManagedAgentsAlwaysAllowPolicy or BetaManagedAgentsAlwaysAskPolicy or BetaManagedAgentsAutoPolicy`

            Permission policy for tool execution.

            - `BetaManagedAgentsAlwaysAllowPolicy object`

              Tool calls are automatically approved without user confirmation.

            - `BetaManagedAgentsAlwaysAskPolicy object`

              Tool calls require user confirmation before execution.

            - `BetaManagedAgentsAutoPolicy object`

              The server decides each tool call individually: it judges, from the tool, its input, and the session content so far, whether the call is safe to execute or high-risk, and evaluates it to allow when judged safe and to deny when judged high-risk. A call the server cannot reach a judgement on evaluates to ask, or for some causes to deny, for example when the organization is out of credits or has reached a spend limit.

        - `BetaManagedAgentsWriteToolConfig object`

          Configuration for the write tool.

          - `type: "write"`

          - `enabled: boolean`

          - `name: "write"`

          - `permission_policy: BetaManagedAgentsAlwaysAllowPolicy or BetaManagedAgentsAlwaysAskPolicy or BetaManagedAgentsAutoPolicy`

            Permission policy for tool execution.

            - `BetaManagedAgentsAlwaysAllowPolicy object`

              Tool calls are automatically approved without user confirmation.

            - `BetaManagedAgentsAlwaysAskPolicy object`

              Tool calls require user confirmation before execution.

            - `BetaManagedAgentsAutoPolicy object`

              The server decides each tool call individually: it judges, from the tool, its input, and the session content so far, whether the call is safe to execute or high-risk, and evaluates it to allow when judged safe and to deny when judged high-risk. A call the server cannot reach a judgement on evaluates to ask, or for some causes to deny, for example when the organization is out of credits or has reached a spend limit.

        - `BetaManagedAgentsGlobToolConfig object`

          Configuration for the glob tool.

          - `type: "glob"`

          - `enabled: boolean`

          - `name: "glob"`

          - `permission_policy: BetaManagedAgentsAlwaysAllowPolicy or BetaManagedAgentsAlwaysAskPolicy or BetaManagedAgentsAutoPolicy`

            Permission policy for tool execution.

            - `BetaManagedAgentsAlwaysAllowPolicy object`

              Tool calls are automatically approved without user confirmation.

            - `BetaManagedAgentsAlwaysAskPolicy object`

              Tool calls require user confirmation before execution.

            - `BetaManagedAgentsAutoPolicy object`

              The server decides each tool call individually: it judges, from the tool, its input, and the session content so far, whether the call is safe to execute or high-risk, and evaluates it to allow when judged safe and to deny when judged high-risk. A call the server cannot reach a judgement on evaluates to ask, or for some causes to deny, for example when the organization is out of credits or has reached a spend limit.

        - `BetaManagedAgentsGrepToolConfig object`

          Configuration for the grep tool.

          - `type: "grep"`

          - `enabled: boolean`

          - `name: "grep"`

          - `permission_policy: BetaManagedAgentsAlwaysAllowPolicy or BetaManagedAgentsAlwaysAskPolicy or BetaManagedAgentsAutoPolicy`

            Permission policy for tool execution.

            - `BetaManagedAgentsAlwaysAllowPolicy object`

              Tool calls are automatically approved without user confirmation.

            - `BetaManagedAgentsAlwaysAskPolicy object`

              Tool calls require user confirmation before execution.

            - `BetaManagedAgentsAutoPolicy object`

              The server decides each tool call individually: it judges, from the tool, its input, and the session content so far, whether the call is safe to execute or high-risk, and evaluates it to allow when judged safe and to deny when judged high-risk. A call the server cannot reach a judgement on evaluates to ask, or for some causes to deny, for example when the organization is out of credits or has reached a spend limit.

        - `BetaManagedAgentsWebFetchToolConfig object`

          Configuration for the web_fetch tool.

          - `type: "web_fetch"`

          - `enabled: boolean`

          - `name: "web_fetch"`

          - `permission_policy: BetaManagedAgentsAlwaysAllowPolicy or BetaManagedAgentsAlwaysAskPolicy or BetaManagedAgentsAutoPolicy`

            Permission policy for tool execution.

            - `BetaManagedAgentsAlwaysAllowPolicy object`

              Tool calls are automatically approved without user confirmation.

            - `BetaManagedAgentsAlwaysAskPolicy object`

              Tool calls require user confirmation before execution.

            - `BetaManagedAgentsAutoPolicy object`

              The server decides each tool call individually: it judges, from the tool, its input, and the session content so far, whether the call is safe to execute or high-risk, and evaluates it to allow when judged safe and to deny when judged high-risk. A call the server cannot reach a judgement on evaluates to ask, or for some causes to deny, for example when the organization is out of credits or has reached a spend limit.

          - `url_sources: BetaManagedAgentsWebFetchURLSources or null`

            Which sources contribute URLs the tool may fetch, always in the object form. Null when not set, which allows every source.

            - `client_tool_results: BetaManagedAgentsWebFetchURLSourceToolFilter or null`

              Which custom tools' results contribute URLs that may be fetched. Null when not set, which allows every custom tool's results.

              - `BetaManagedAgentsWebFetchURLSourceAll object`

                Every URL from this source may be fetched. This is the default.

                - `type: "all"`

              - `BetaManagedAgentsWebFetchURLSourceNone object`

                This source contributes no URLs that may be fetched.

                - `type: "none"`

              - `BetaManagedAgentsWebFetchURLSourceOnly object`

                Only the named tools' results contribute URLs that may be fetched.

                - `type: "only"`

                - `tools: array of BetaManagedAgentsWebFetchURLSourceToolReference`

                  The tools whose results contribute. Between 1 and 128 entries, each with a different name. An empty list is rejected; use "none" to allow no tool's results.

                  - `type: "tool_reference"`

                    Must be "tool_reference".

                  - `name: string`

                    Name of the tool. Compared exactly, so upper and lower case letters are different.

                    minLength: 1, maxLength: 128

              - `BetaManagedAgentsWebFetchURLSourceExcept object`

                Every tool's results contribute URLs that may be fetched, except the named tools' results.

                - `type: "except"`

                - `tools: array of BetaManagedAgentsWebFetchURLSourceToolReference`

                  The tools whose results do not contribute. Between 1 and 128 entries, each with a different name. An empty list is rejected; use "all" to leave out no tool's results.

                  - `type: "tool_reference"`

                    Must be "tool_reference".

                  - `name: string`

                    Name of the tool. Compared exactly, so upper and lower case letters are different.

                    minLength: 1, maxLength: 128

            - `server_tool_results: BetaManagedAgentsWebFetchURLSourceToolFilter or null`

              Which of the web_search and web_fetch tools' results contribute URLs that may be fetched. Null when not set, which allows both.

            - `user_input: BetaManagedAgentsWebFetchURLSourceUserInput or null`

              Whether URLs in the text of user messages may be fetched. Null when not set, which allows them.

              - `BetaManagedAgentsWebFetchURLSourceAll object`

                Every URL from this source may be fetched. This is the default.

              - `BetaManagedAgentsWebFetchURLSourceNone object`

                This source contributes no URLs that may be fetched.

          - `allowed_domains: optional array of string`

          - `blocked_domains: optional array of string`

          - `max_content_tokens: optional number or null`

            format: int32

        - `BetaManagedAgentsWebSearchToolConfig object`

          Configuration for the web_search tool.

          - `type: "web_search"`

          - `enabled: boolean`

          - `name: "web_search"`

          - `permission_policy: BetaManagedAgentsAlwaysAllowPolicy or BetaManagedAgentsAlwaysAskPolicy or BetaManagedAgentsAutoPolicy`

            Permission policy for tool execution.

            - `BetaManagedAgentsAlwaysAllowPolicy object`

              Tool calls are automatically approved without user confirmation.

            - `BetaManagedAgentsAlwaysAskPolicy object`

              Tool calls require user confirmation before execution.

            - `BetaManagedAgentsAutoPolicy object`

              The server decides each tool call individually: it judges, from the tool, its input, and the session content so far, whether the call is safe to execute or high-risk, and evaluates it to allow when judged safe and to deny when judged high-risk. A call the server cannot reach a judgement on evaluates to ask, or for some causes to deny, for example when the organization is out of credits or has reached a spend limit.

          - `allowed_domains: optional array of string`

          - `blocked_domains: optional array of string`

          - `user_location: optional BetaManagedAgentsUserLocation or null`

            Approximate user location for search result localization.

            - `type: "approximate"`

              Location precision. Only "approximate" is supported.

            - `city: optional string or null`

              City name.

              minLength: 1, maxLength: 255

            - `country: optional string or null`

              Two-letter ISO 3166-1 country code, uppercase.

              pattern: ^[A-Z]{2}$

            - `region: optional string or null`

              Region or state name.

              minLength: 1, maxLength: 255

            - `timezone: optional string or null`

              IANA timezone identifier, e.g. "America/Los_Angeles".

              minLength: 1, maxLength: 255

      - `default_config: BetaManagedAgentsAgentToolsetDefaultConfig`

        Resolved default configuration for agent tools.

        - `enabled: boolean`

        - `permission_policy: BetaManagedAgentsAlwaysAllowPolicy or BetaManagedAgentsAlwaysAskPolicy or BetaManagedAgentsAutoPolicy`

          Permission policy for tool execution.

          - `BetaManagedAgentsAlwaysAllowPolicy object`

            Tool calls are automatically approved without user confirmation.

          - `BetaManagedAgentsAlwaysAskPolicy object`

            Tool calls require user confirmation before execution.

          - `BetaManagedAgentsAutoPolicy object`

            The server decides each tool call individually: it judges, from the tool, its input, and the session content so far, whether the call is safe to execute or high-risk, and evaluates it to allow when judged safe and to deny when judged high-risk. A call the server cannot reach a judgement on evaluates to ask, or for some causes to deny, for example when the organization is out of credits or has reached a spend limit.

    - `BetaManagedAgentsMCPToolset object`

      - `type: "mcp_toolset"`

      - `configs: array of BetaManagedAgentsMCPToolConfig`

        - `enabled: boolean`

        - `name: string`

        - `permission_policy: BetaManagedAgentsAlwaysAllowPolicy or BetaManagedAgentsAlwaysAskPolicy or BetaManagedAgentsAutoPolicy`

          Permission policy for tool execution.

          - `BetaManagedAgentsAlwaysAllowPolicy object`

            Tool calls are automatically approved without user confirmation.

          - `BetaManagedAgentsAlwaysAskPolicy object`

            Tool calls require user confirmation before execution.

          - `BetaManagedAgentsAutoPolicy object`

            The server decides each tool call individually: it judges, from the tool, its input, and the session content so far, whether the call is safe to execute or high-risk, and evaluates it to allow when judged safe and to deny when judged high-risk. A call the server cannot reach a judgement on evaluates to ask, or for some causes to deny, for example when the organization is out of credits or has reached a spend limit.

      - `default_config: BetaManagedAgentsMCPToolsetDefaultConfig`

        Resolved default configuration for all tools from an MCP server.

        - `enabled: boolean`

        - `permission_policy: BetaManagedAgentsAlwaysAllowPolicy or BetaManagedAgentsAlwaysAskPolicy or BetaManagedAgentsAutoPolicy`

          Permission policy for tool execution.

          - `BetaManagedAgentsAlwaysAllowPolicy object`

            Tool calls are automatically approved without user confirmation.

          - `BetaManagedAgentsAlwaysAskPolicy object`

            Tool calls require user confirmation before execution.

          - `BetaManagedAgentsAutoPolicy object`

            The server decides each tool call individually: it judges, from the tool, its input, and the session content so far, whether the call is safe to execute or high-risk, and evaluates it to allow when judged safe and to deny when judged high-risk. A call the server cannot reach a judgement on evaluates to ask, or for some causes to deny, for example when the organization is out of credits or has reached a spend limit.

      - `mcp_server_name: string`

    - `BetaManagedAgentsCustomTool object`

      A custom tool as returned in API responses.

      - `type: "custom"`

      - `description: string`

      - `input_schema: BetaManagedAgentsCustomToolInputSchema`

        JSON Schema for custom tool input parameters.

        - `type: "object"`

        - `properties: optional map[unknown] or null`

        - `required: optional array of string or null`

      - `name: string`

      - `permission_policy: optional BetaManagedAgentsAlwaysAllowPolicy or BetaManagedAgentsAlwaysAskPolicy or BetaManagedAgentsAutoPolicy`

        Permission policy for this tool. Can be absent when none was set, which means always_allow.

        - `BetaManagedAgentsAlwaysAllowPolicy object`

          Tool calls are automatically approved without user confirmation.

        - `BetaManagedAgentsAlwaysAskPolicy object`

          Tool calls require user confirmation before execution.

        - `BetaManagedAgentsAutoPolicy object`

          The server decides each tool call individually: it judges, from the tool, its input, and the session content so far, whether the call is safe to execute or high-risk, and evaluates it to allow when judged safe and to deny when judged high-risk. A call the server cannot reach a judgement on evaluates to ask, or for some causes to deny, for example when the organization is out of credits or has reached a spend limit.

  - `updated_at: string`

    A timestamp in RFC 3339 format

    format: date-time

  - `version: number`

    The agent's current version. Starts at 1 and increments when the agent is modified.

    format: int32

- `next_page: optional string or null`

  Opaque cursor for the next page. Null when no more results.

### Example

```bash
curl https://api.anthropic.com/v1/agents/$AGENT_ID/versions \
    -H 'anthropic-version: 2026-10-21' \
    -H 'anthropic-beta: managed-agents-2026-04-01' \
    -H "Authorization: Bearer $ANTHROPIC_API_KEY"
```

#### Response (200)

```json
{
  "data": [
    {
      "id": "agent_011CZkYpogX7uDKUyvBTophP",
      "archived_at": null,
      "created_at": "2026-03-15T10:00:00Z",
      "description": "A general-purpose starter agent.",
      "execution_identity": {
        "type": "service_account"
      },
      "mcp_servers": [
        {
          "name": "example-mcp",
          "type": "url",
          "url": "https://example-server.modelcontextprotocol.io/sse"
        }
      ],
      "metadata": {
        "foo": "bar"
      },
      "model": {
        "id": "claude-opus-5-5",
        "effort": {
          "type": "low"
        },
        "inference_geo": "inference_geo",
        "speed": "standard"
      },
      "multiagent": null,
      "name": "My First Agent",
      "skills": [
        {
          "skill_id": "xlsx",
          "type": "anthropic",
          "version": "1"
        },
        {
          "skill_id": "skill_011CZkZFNu9hAbo3jZPRgTmx",
          "type": "custom",
          "version": "2"
        }
      ],
      "system": "You are a general-purpose agent that can research, write code, run commands, and use connected tools to complete the user's task end to end.",
      "tools": [
        {
          "configs": [],
          "default_config": {
            "enabled": true,
            "permission_policy": {
              "type": "always_ask"
            }
          },
          "type": "agent_toolset_20260401"
        }
      ],
      "type": "agent",
      "updated_at": "2026-03-15T10:00:00Z",
      "version": 1
    }
  ],
  "next_page": "next_page"
}
```

### Example (Claude Platform on AWS)

```bash
curl https://aws-external-anthropic.$AWS_REGION.api.aws/v1/agents/$AGENT_ID/versions \
    -H 'anthropic-version: 2026-10-21' \
    -H 'anthropic-beta: managed-agents-2026-04-01' \
    --aws-sigv4 "aws:amz:$AWS_REGION:aws-external-anthropic" \
    --user "$AWS_ACCESS_KEY_ID:$AWS_SECRET_ACCESS_KEY" \
    -H "x-amz-security-token: $AWS_SESSION_TOKEN" \
    -H "anthropic-workspace-id: $ANTHROPIC_AWS_WORKSPACE_ID"
```

### Example (Google Cloud, Anthropic managed)

```bash
curl https://claude.googleapis.com/v1/projects/$ANTHROPIC_GOOGLE_CLOUD_PROJECT/locations/global/workspaces/$ANTHROPIC_GOOGLE_CLOUD_WORKSPACE_ID/invoke/v1/agents/$AGENT_ID/versions \
    -H 'anthropic-version: 2026-10-21' \
    -H 'anthropic-beta: managed-agents-2026-04-01' \
    -H "Authorization: Bearer $(gcloud auth application-default print-access-token)"
```