---
title: Versions
url: https://platform.claude.com/docs/en/api/beta/skills/versions
---

# Versions

## Create Skill Version

**POST** `/v1/skills/{skill_id}/versions`

Create Skill Version

### Path parameters

- `skill_id: string`

  Unique identifier for the skill.

  The format and length of IDs may change over time.

### Headers

- `"anthropic-version": optional string`

  The version of the Claude API you want to use.

  Read more about versioning and our version history [here](https://platform.claude.com/docs/en/api/versioning?sdk=http).

- `"anthropic-beta": optional array of AnthropicBeta`

  Optional header to specify the beta version(s) you want to use.

  - `string`

  - `"computer-use-2024-10-22"`

  - `"computer-use-2025-01-24"`

  - `"output-128k-2025-02-19"`

  - `"mcp-client-2025-04-04"`

  - `"mcp-client-2025-11-20"`

  - `"dev-full-thinking-2025-05-14"`

  - `"interleaved-thinking-2025-05-14"`

  - `"code-execution-2025-05-22"`

  - `"context-1m-2025-08-07"`

  - `"context-management-2025-06-27"`

  - `"model-context-window-exceeded-2025-08-26"`

  - `"fast-mode-2026-02-01"`

  - `"output-300k-2026-03-24"`

  - `"user-profiles-2026-03-24"`

  - `"user-profiles-2026-08-18"`

  - `"user-profiles-2026-09-04"`

  - `"advisor-tool-2026-03-01"`

  - `"managed-agents-2026-04-01"`

  - `"dreaming-2026-04-21"`

  - `"thinking-token-count-2026-05-13"`

  - `"server-side-fallback-2026-06-01"`

  - `"server-side-fallback-2026-07-01"`

  - `"fallback-credit-2026-06-01"`

  - `"fallback-credit-2026-07-01"`

  - `"agent-memory-2026-07-22"`

  - `"mid-conversation-tool-changes-2026-07-01"`

  - `"compact-2026-01-12"`

  - `"computer-use-2025-11-24"`

  - `"mcp-tunnels-2026-06-22"`

  - `"structured-outputs-2025-11-13"`

  - `"task-budgets-2026-03-13"`

  - `"thinking-display-updates-2026-08-18"`

  - `"mid-conversation-output-config-2026-07-01"`

  - `"thinking-binding-controls-2026-08-01"`

  - `"mid-conversation-system-clear-at-2026-08-21"`

  - `"compact-2026-09-04"`

  - `"inline-tools-2026-09-15"`

  - `"mcp-client-2026-09-15"`

  - `"ce-plugins-2026-09-01"`

  - `"spend-limit-reads-2026-09-26"`

  - `"telemetry-destinations-2026-08-11"`

  - `"webhooks-2026-10-07"`

  - `"admin-user-sign-out-2026-10-08"`

  - `"message-threads-2026-08-12"`

  - `"analytics-usage-cost-2026-08-24"`

  - `"experimental-claude-tag-2026-10-21"`

  - `"admin-ip-allowlist-2026-10-22"`

  - `"ce-claude-code-managed-settings-2026-10-06"`

  - `"ce-connectors-2026-09-16"`

  - `"ce-project-tags-2026-10-09"`

  - `"efs-2026-10-01"`

  - `"google-managed-data-controls-2026-09-01"`

  - `"mcp-client-2026-11-21"`

  - `"platform-efs-attestation-2026-11-05"`

  - `"resumption-2026-10-08"`

  - `"thinking-display-titles-2026-12-01"`

  - `"user-profiles-billing-2026-10-01"`

- `"anthropic-workspace-id": optional string`

  Optional header to select the Workspace for this request. The value is a Workspace ID (for example, `wrkspc_011CZkZaBF1tNoB5wlCeusgy`).

  Only needed for credentials that can act on more than one Workspace. A credential that belongs to a specific Workspace may omit it; if sent, it must match that Workspace.

### Body parameters (form-data)

- `"files[]": array of file`

  Files to upload for the skill.

  All files must be in the same top-level directory and must include a SKILL.md file at the root of that directory.

### Returns

- `BetaSkillVersion object`

  - `type: "skill_version"`

    Object type.

    For Skill Versions, this is always `"skill_version"`.

    default: skill_version

  - `id: string`

    Unique identifier for this Skill Version. The id addresses the version in
    paths and pins it in references.

  - `created_at: string`

    ISO 8601 timestamp of when the skill was created.

    format: date-time

  - `description: string`

    Description of the skill version.

    This is extracted from the SKILL.md file in the skill upload.

  - `name: string`

    The Skill's immutable kebab-case slug, set at creation from the first
    upload's SKILL.md frontmatter `name` (or its enclosing directory). Every
    later upload must resolve to the same value. Also the top-level directory
    of the Skill's mounted files and the base name of a downloaded archive.

  - `skill_id: string`

    Unique identifier for the skill.

    The format and length of IDs may change over time.

### Errors

Any method can also return the general [HTTP errors](https://platform.claude.com/docs/en/api/errors?sdk=http).

Each code below is the value of `error.details.error_code` in the response body.

- `claude_code_key_creator_not_member` (HTTP status 400)

  The API key belongs to the Claude Code workspace, and the user who created it is no longer a member of the organization or of that workspace.

- `cmek_key_disabled` (HTTP status 400)

  The workspace's customer-managed encryption key is disabled or revoked. Re-enable the key, then retry.

- `cmek_key_network_blocked` (HTTP status 400)

  The key management service's network access controls blocked the request to the workspace's customer-managed encryption key. The key itself may be healthy.

- `organization_on_hold` (HTTP status 400)

  Anthropic has disabled the organization for trust and safety reasons. An organization disabled for any other reason, such as billing, does not get this code. `appeal_url`, when present, is where the organization can appeal.

- `storage_quota_exceeded` (HTTP status 400)

  The organization's file storage quota is exhausted. Delete files to free up space, then retry the upload.

- `cmek_context_unavailable` (HTTP status 503)

  The workspace's encryption settings could not be read, so the request was refused. Retry in a few minutes.

### Example

```bash
curl https://api.anthropic.com/v1/skills/$SKILL_ID/versions \
    -H 'Content-Type: multipart/form-data' \
    -H 'anthropic-version: 2026-10-21' \
    -H "Authorization: Bearer $ANTHROPIC_API_KEY" \
    -F 'files[]=@/path/to/file'
```

#### Response (200)

```json
{
  "id": "id",
  "created_at": "2024-10-30T23:58:27.427722Z",
  "description": "description",
  "name": "name",
  "skill_id": "skill_01JAbcdefghijklmnopqrstuvw",
  "type": "skill_version"
}
```

### Example (Claude Platform on AWS)

```bash
curl https://aws-external-anthropic.$AWS_REGION.api.aws/v1/skills/$SKILL_ID/versions \
    -H 'Content-Type: multipart/form-data' \
    -H 'anthropic-version: 2026-10-21' \
    -H "Authorization: Bearer $ANTHROPIC_AWS_API_KEY" \
    -H "anthropic-workspace-id: $ANTHROPIC_AWS_WORKSPACE_ID" \
    -F 'files[]=@/path/to/file'
```

### Example (Google Cloud, Anthropic managed)

```bash
curl https://claude.googleapis.com/v1/projects/$ANTHROPIC_GOOGLE_CLOUD_PROJECT/locations/global/workspaces/$ANTHROPIC_GOOGLE_CLOUD_WORKSPACE_ID/invoke/v1/skills/$SKILL_ID/versions \
    -H 'Content-Type: multipart/form-data' \
    -H 'anthropic-version: 2026-10-21' \
    -H "Authorization: Bearer $(gcloud auth application-default print-access-token)" \
    -F 'files[]=@/path/to/file'
```

### Example (Microsoft Foundry)

```bash
curl https://$ANTHROPIC_FOUNDRY_RESOURCE.services.ai.azure.com/anthropic/v1/skills/$SKILL_ID/versions \
    -H 'Content-Type: multipart/form-data' \
    -H 'anthropic-version: 2026-10-21' \
    -H "api-key: $ANTHROPIC_FOUNDRY_API_KEY" \
    -F 'files[]=@/path/to/file'
```

## List Skill Versions

**GET** `/v1/skills/{skill_id}/versions`

List Skill Versions

### Path parameters

- `skill_id: string`

  Unique identifier for the skill.

  The format and length of IDs may change over time.

### Query parameters

- `limit: optional number`

  Number of results to return per page.

  Ranges from `1` to `1000`. Defaults to `20`.

  default: 20, minimum: 1, maximum: 1000

- `page: optional string`

  Optionally set to the `next_page` token from the previous response.

### Headers

- `"anthropic-version": optional string`

  The version of the Claude API you want to use.

  Read more about versioning and our version history [here](https://platform.claude.com/docs/en/api/versioning?sdk=http).

- `"anthropic-beta": optional array of AnthropicBeta`

  Optional header to specify the beta version(s) you want to use.

  - `string`

  - `"computer-use-2024-10-22"`

  - `"computer-use-2025-01-24"`

  - `"output-128k-2025-02-19"`

  - `"mcp-client-2025-04-04"`

  - `"mcp-client-2025-11-20"`

  - `"dev-full-thinking-2025-05-14"`

  - `"interleaved-thinking-2025-05-14"`

  - `"code-execution-2025-05-22"`

  - `"context-1m-2025-08-07"`

  - `"context-management-2025-06-27"`

  - `"model-context-window-exceeded-2025-08-26"`

  - `"fast-mode-2026-02-01"`

  - `"output-300k-2026-03-24"`

  - `"user-profiles-2026-03-24"`

  - `"user-profiles-2026-08-18"`

  - `"user-profiles-2026-09-04"`

  - `"advisor-tool-2026-03-01"`

  - `"managed-agents-2026-04-01"`

  - `"dreaming-2026-04-21"`

  - `"thinking-token-count-2026-05-13"`

  - `"server-side-fallback-2026-06-01"`

  - `"server-side-fallback-2026-07-01"`

  - `"fallback-credit-2026-06-01"`

  - `"fallback-credit-2026-07-01"`

  - `"agent-memory-2026-07-22"`

  - `"mid-conversation-tool-changes-2026-07-01"`

  - `"compact-2026-01-12"`

  - `"computer-use-2025-11-24"`

  - `"mcp-tunnels-2026-06-22"`

  - `"structured-outputs-2025-11-13"`

  - `"task-budgets-2026-03-13"`

  - `"thinking-display-updates-2026-08-18"`

  - `"mid-conversation-output-config-2026-07-01"`

  - `"thinking-binding-controls-2026-08-01"`

  - `"mid-conversation-system-clear-at-2026-08-21"`

  - `"compact-2026-09-04"`

  - `"inline-tools-2026-09-15"`

  - `"mcp-client-2026-09-15"`

  - `"ce-plugins-2026-09-01"`

  - `"spend-limit-reads-2026-09-26"`

  - `"telemetry-destinations-2026-08-11"`

  - `"webhooks-2026-10-07"`

  - `"admin-user-sign-out-2026-10-08"`

  - `"message-threads-2026-08-12"`

  - `"analytics-usage-cost-2026-08-24"`

  - `"experimental-claude-tag-2026-10-21"`

  - `"admin-ip-allowlist-2026-10-22"`

  - `"ce-claude-code-managed-settings-2026-10-06"`

  - `"ce-connectors-2026-09-16"`

  - `"ce-project-tags-2026-10-09"`

  - `"efs-2026-10-01"`

  - `"google-managed-data-controls-2026-09-01"`

  - `"mcp-client-2026-11-21"`

  - `"platform-efs-attestation-2026-11-05"`

  - `"resumption-2026-10-08"`

  - `"thinking-display-titles-2026-12-01"`

  - `"user-profiles-billing-2026-10-01"`

- `"anthropic-workspace-id": optional string`

  Optional header to select the Workspace for this request. The value is a Workspace ID (for example, `wrkspc_011CZkZaBF1tNoB5wlCeusgy`).

  Only needed for credentials that can act on more than one Workspace. A credential that belongs to a specific Workspace may omit it; if sent, it must match that Workspace.

### Returns

- `data: array of BetaSkillVersion`

  List of skills.

  - `type: "skill_version"`

    Object type.

    For Skill Versions, this is always `"skill_version"`.

    default: skill_version

  - `id: string`

    Unique identifier for this Skill Version. The id addresses the version in
    paths and pins it in references.

  - `created_at: string`

    ISO 8601 timestamp of when the skill was created.

    format: date-time

  - `description: string`

    Description of the skill version.

    This is extracted from the SKILL.md file in the skill upload.

  - `name: string`

    The Skill's immutable kebab-case slug, set at creation from the first
    upload's SKILL.md frontmatter `name` (or its enclosing directory). Every
    later upload must resolve to the same value. Also the top-level directory
    of the Skill's mounted files and the base name of a downloaded archive.

  - `skill_id: string`

    Unique identifier for the skill.

    The format and length of IDs may change over time.

- `next_page: string or null`

  Token for fetching the next page of results.

  If `null`, there are no more results available. Pass this value to the `page` parameter in the next request to get the next page.

### Errors

Any method can also return the general [HTTP errors](https://platform.claude.com/docs/en/api/errors?sdk=http).

Each code below is the value of `error.details.error_code` in the response body.

- `claude_code_key_creator_not_member` (HTTP status 400)

  The API key belongs to the Claude Code workspace, and the user who created it is no longer a member of the organization or of that workspace.

- `organization_on_hold` (HTTP status 400)

  Anthropic has disabled the organization for trust and safety reasons. An organization disabled for any other reason, such as billing, does not get this code. `appeal_url`, when present, is where the organization can appeal.

### Example

```bash
curl https://api.anthropic.com/v1/skills/$SKILL_ID/versions \
    -H 'anthropic-version: 2026-10-21' \
    -H "Authorization: Bearer $ANTHROPIC_API_KEY"
```

#### Response (200)

```json
{
  "data": [
    {
      "id": "id",
      "created_at": "2024-10-30T23:58:27.427722Z",
      "description": "description",
      "name": "name",
      "skill_id": "skill_01JAbcdefghijklmnopqrstuvw",
      "type": "skill_version"
    }
  ],
  "next_page": "next_page"
}
```

### Example (Claude Platform on AWS)

```bash
curl https://aws-external-anthropic.$AWS_REGION.api.aws/v1/skills/$SKILL_ID/versions \
    -H 'anthropic-version: 2026-10-21' \
    --aws-sigv4 "aws:amz:$AWS_REGION:aws-external-anthropic" \
    --user "$AWS_ACCESS_KEY_ID:$AWS_SECRET_ACCESS_KEY" \
    -H "x-amz-security-token: $AWS_SESSION_TOKEN" \
    -H "anthropic-workspace-id: $ANTHROPIC_AWS_WORKSPACE_ID"
```

### Example (Google Cloud, Anthropic managed)

```bash
curl https://claude.googleapis.com/v1/projects/$ANTHROPIC_GOOGLE_CLOUD_PROJECT/locations/global/workspaces/$ANTHROPIC_GOOGLE_CLOUD_WORKSPACE_ID/invoke/v1/skills/$SKILL_ID/versions \
    -H 'anthropic-version: 2026-10-21' \
    -H "Authorization: Bearer $(gcloud auth application-default print-access-token)"
```

### Example (Microsoft Foundry)

```bash
curl https://$ANTHROPIC_FOUNDRY_RESOURCE.services.ai.azure.com/anthropic/v1/skills/$SKILL_ID/versions \
    -H 'anthropic-version: 2026-10-21' \
    -H "api-key: $ANTHROPIC_FOUNDRY_API_KEY"
```

## Download Skill Version Content

**GET** `/v1/skills/{skill_id}/versions/{version}/content`

Download a skill version's content as a zip archive.

### Path parameters

- `skill_id: string`

  Unique identifier for the skill.

  The format and length of IDs may change over time.

- `version: string`

  Identifies the skill version by its version ID.

  Requests carrying the `skills-2025-10-02` beta header address versions by their Unix epoch timestamp instead (e.g., "1759178010641129").

### Headers

- `"anthropic-version": optional string`

  The version of the Claude API you want to use.

  Read more about versioning and our version history [here](https://platform.claude.com/docs/en/api/versioning?sdk=http).

- `"anthropic-beta": optional array of AnthropicBeta`

  Optional header to specify the beta version(s) you want to use.

  - `string`

  - `"computer-use-2024-10-22"`

  - `"computer-use-2025-01-24"`

  - `"output-128k-2025-02-19"`

  - `"mcp-client-2025-04-04"`

  - `"mcp-client-2025-11-20"`

  - `"dev-full-thinking-2025-05-14"`

  - `"interleaved-thinking-2025-05-14"`

  - `"code-execution-2025-05-22"`

  - `"context-1m-2025-08-07"`

  - `"context-management-2025-06-27"`

  - `"model-context-window-exceeded-2025-08-26"`

  - `"fast-mode-2026-02-01"`

  - `"output-300k-2026-03-24"`

  - `"user-profiles-2026-03-24"`

  - `"user-profiles-2026-08-18"`

  - `"user-profiles-2026-09-04"`

  - `"advisor-tool-2026-03-01"`

  - `"managed-agents-2026-04-01"`

  - `"dreaming-2026-04-21"`

  - `"thinking-token-count-2026-05-13"`

  - `"server-side-fallback-2026-06-01"`

  - `"server-side-fallback-2026-07-01"`

  - `"fallback-credit-2026-06-01"`

  - `"fallback-credit-2026-07-01"`

  - `"agent-memory-2026-07-22"`

  - `"mid-conversation-tool-changes-2026-07-01"`

  - `"compact-2026-01-12"`

  - `"computer-use-2025-11-24"`

  - `"mcp-tunnels-2026-06-22"`

  - `"structured-outputs-2025-11-13"`

  - `"task-budgets-2026-03-13"`

  - `"thinking-display-updates-2026-08-18"`

  - `"mid-conversation-output-config-2026-07-01"`

  - `"thinking-binding-controls-2026-08-01"`

  - `"mid-conversation-system-clear-at-2026-08-21"`

  - `"compact-2026-09-04"`

  - `"inline-tools-2026-09-15"`

  - `"mcp-client-2026-09-15"`

  - `"ce-plugins-2026-09-01"`

  - `"spend-limit-reads-2026-09-26"`

  - `"telemetry-destinations-2026-08-11"`

  - `"webhooks-2026-10-07"`

  - `"admin-user-sign-out-2026-10-08"`

  - `"message-threads-2026-08-12"`

  - `"analytics-usage-cost-2026-08-24"`

  - `"experimental-claude-tag-2026-10-21"`

  - `"admin-ip-allowlist-2026-10-22"`

  - `"ce-claude-code-managed-settings-2026-10-06"`

  - `"ce-connectors-2026-09-16"`

  - `"ce-project-tags-2026-10-09"`

  - `"efs-2026-10-01"`

  - `"google-managed-data-controls-2026-09-01"`

  - `"mcp-client-2026-11-21"`

  - `"platform-efs-attestation-2026-11-05"`

  - `"resumption-2026-10-08"`

  - `"thinking-display-titles-2026-12-01"`

  - `"user-profiles-billing-2026-10-01"`

- `"anthropic-workspace-id": optional string`

  Optional header to select the Workspace for this request. The value is a Workspace ID (for example, `wrkspc_011CZkZaBF1tNoB5wlCeusgy`).

  Only needed for credentials that can act on more than one Workspace. A credential that belongs to a specific Workspace may omit it; if sent, it must match that Workspace.

### Example

```bash
curl https://api.anthropic.com/v1/skills/$SKILL_ID/versions/$VERSION/content \
    -H 'anthropic-version: 2026-10-21' \
    -H "Authorization: Bearer $ANTHROPIC_API_KEY"
```

### Example (Claude Platform on AWS)

```bash
curl https://aws-external-anthropic.$AWS_REGION.api.aws/v1/skills/$SKILL_ID/versions/$VERSION/content \
    -H 'anthropic-version: 2026-10-21' \
    --aws-sigv4 "aws:amz:$AWS_REGION:aws-external-anthropic" \
    --user "$AWS_ACCESS_KEY_ID:$AWS_SECRET_ACCESS_KEY" \
    -H "x-amz-security-token: $AWS_SESSION_TOKEN" \
    -H "anthropic-workspace-id: $ANTHROPIC_AWS_WORKSPACE_ID"
```

### Example (Google Cloud, Anthropic managed)

```bash
curl https://claude.googleapis.com/v1/projects/$ANTHROPIC_GOOGLE_CLOUD_PROJECT/locations/global/workspaces/$ANTHROPIC_GOOGLE_CLOUD_WORKSPACE_ID/invoke/v1/skills/$SKILL_ID/versions/$VERSION/content \
    -H 'anthropic-version: 2026-10-21' \
    -H "Authorization: Bearer $(gcloud auth application-default print-access-token)"
```

### Example (Microsoft Foundry)

```bash
curl https://$ANTHROPIC_FOUNDRY_RESOURCE.services.ai.azure.com/anthropic/v1/skills/$SKILL_ID/versions/$VERSION/content \
    -H 'anthropic-version: 2026-10-21' \
    -H "api-key: $ANTHROPIC_FOUNDRY_API_KEY"
```

## Get Skill Version

**GET** `/v1/skills/{skill_id}/versions/{version}`

Get Skill Version

### Path parameters

- `skill_id: string`

  Unique identifier for the skill.

  The format and length of IDs may change over time.

- `version: string`

  Identifies the skill version: a version ID, or the literal `latest` for the skill's most recent version.

  Requests carrying the `skills-2025-10-02` beta header address versions by their Unix epoch timestamp instead (e.g., "1759178010641129").

### Headers

- `"anthropic-version": optional string`

  The version of the Claude API you want to use.

  Read more about versioning and our version history [here](https://platform.claude.com/docs/en/api/versioning?sdk=http).

- `"anthropic-beta": optional array of AnthropicBeta`

  Optional header to specify the beta version(s) you want to use.

  - `string`

  - `"computer-use-2024-10-22"`

  - `"computer-use-2025-01-24"`

  - `"output-128k-2025-02-19"`

  - `"mcp-client-2025-04-04"`

  - `"mcp-client-2025-11-20"`

  - `"dev-full-thinking-2025-05-14"`

  - `"interleaved-thinking-2025-05-14"`

  - `"code-execution-2025-05-22"`

  - `"context-1m-2025-08-07"`

  - `"context-management-2025-06-27"`

  - `"model-context-window-exceeded-2025-08-26"`

  - `"fast-mode-2026-02-01"`

  - `"output-300k-2026-03-24"`

  - `"user-profiles-2026-03-24"`

  - `"user-profiles-2026-08-18"`

  - `"user-profiles-2026-09-04"`

  - `"advisor-tool-2026-03-01"`

  - `"managed-agents-2026-04-01"`

  - `"dreaming-2026-04-21"`

  - `"thinking-token-count-2026-05-13"`

  - `"server-side-fallback-2026-06-01"`

  - `"server-side-fallback-2026-07-01"`

  - `"fallback-credit-2026-06-01"`

  - `"fallback-credit-2026-07-01"`

  - `"agent-memory-2026-07-22"`

  - `"mid-conversation-tool-changes-2026-07-01"`

  - `"compact-2026-01-12"`

  - `"computer-use-2025-11-24"`

  - `"mcp-tunnels-2026-06-22"`

  - `"structured-outputs-2025-11-13"`

  - `"task-budgets-2026-03-13"`

  - `"thinking-display-updates-2026-08-18"`

  - `"mid-conversation-output-config-2026-07-01"`

  - `"thinking-binding-controls-2026-08-01"`

  - `"mid-conversation-system-clear-at-2026-08-21"`

  - `"compact-2026-09-04"`

  - `"inline-tools-2026-09-15"`

  - `"mcp-client-2026-09-15"`

  - `"ce-plugins-2026-09-01"`

  - `"spend-limit-reads-2026-09-26"`

  - `"telemetry-destinations-2026-08-11"`

  - `"webhooks-2026-10-07"`

  - `"admin-user-sign-out-2026-10-08"`

  - `"message-threads-2026-08-12"`

  - `"analytics-usage-cost-2026-08-24"`

  - `"experimental-claude-tag-2026-10-21"`

  - `"admin-ip-allowlist-2026-10-22"`

  - `"ce-claude-code-managed-settings-2026-10-06"`

  - `"ce-connectors-2026-09-16"`

  - `"ce-project-tags-2026-10-09"`

  - `"efs-2026-10-01"`

  - `"google-managed-data-controls-2026-09-01"`

  - `"mcp-client-2026-11-21"`

  - `"platform-efs-attestation-2026-11-05"`

  - `"resumption-2026-10-08"`

  - `"thinking-display-titles-2026-12-01"`

  - `"user-profiles-billing-2026-10-01"`

- `"anthropic-workspace-id": optional string`

  Optional header to select the Workspace for this request. The value is a Workspace ID (for example, `wrkspc_011CZkZaBF1tNoB5wlCeusgy`).

  Only needed for credentials that can act on more than one Workspace. A credential that belongs to a specific Workspace may omit it; if sent, it must match that Workspace.

### Returns

- `BetaSkillVersion object`

  - `type: "skill_version"`

    Object type.

    For Skill Versions, this is always `"skill_version"`.

    default: skill_version

  - `id: string`

    Unique identifier for this Skill Version. The id addresses the version in
    paths and pins it in references.

  - `created_at: string`

    ISO 8601 timestamp of when the skill was created.

    format: date-time

  - `description: string`

    Description of the skill version.

    This is extracted from the SKILL.md file in the skill upload.

  - `name: string`

    The Skill's immutable kebab-case slug, set at creation from the first
    upload's SKILL.md frontmatter `name` (or its enclosing directory). Every
    later upload must resolve to the same value. Also the top-level directory
    of the Skill's mounted files and the base name of a downloaded archive.

  - `skill_id: string`

    Unique identifier for the skill.

    The format and length of IDs may change over time.

### Errors

Any method can also return the general [HTTP errors](https://platform.claude.com/docs/en/api/errors?sdk=http).

Each code below is the value of `error.details.error_code` in the response body.

- `claude_code_key_creator_not_member` (HTTP status 400)

  The API key belongs to the Claude Code workspace, and the user who created it is no longer a member of the organization or of that workspace.

- `organization_on_hold` (HTTP status 400)

  Anthropic has disabled the organization for trust and safety reasons. An organization disabled for any other reason, such as billing, does not get this code. `appeal_url`, when present, is where the organization can appeal.

### Example

```bash
curl https://api.anthropic.com/v1/skills/$SKILL_ID/versions/$VERSION \
    -H 'anthropic-version: 2026-10-21' \
    -H "Authorization: Bearer $ANTHROPIC_API_KEY"
```

#### Response (200)

```json
{
  "id": "id",
  "created_at": "2024-10-30T23:58:27.427722Z",
  "description": "description",
  "name": "name",
  "skill_id": "skill_01JAbcdefghijklmnopqrstuvw",
  "type": "skill_version"
}
```

### Example (Claude Platform on AWS)

```bash
curl https://aws-external-anthropic.$AWS_REGION.api.aws/v1/skills/$SKILL_ID/versions/$VERSION \
    -H 'anthropic-version: 2026-10-21' \
    --aws-sigv4 "aws:amz:$AWS_REGION:aws-external-anthropic" \
    --user "$AWS_ACCESS_KEY_ID:$AWS_SECRET_ACCESS_KEY" \
    -H "x-amz-security-token: $AWS_SESSION_TOKEN" \
    -H "anthropic-workspace-id: $ANTHROPIC_AWS_WORKSPACE_ID"
```

### Example (Google Cloud, Anthropic managed)

```bash
curl https://claude.googleapis.com/v1/projects/$ANTHROPIC_GOOGLE_CLOUD_PROJECT/locations/global/workspaces/$ANTHROPIC_GOOGLE_CLOUD_WORKSPACE_ID/invoke/v1/skills/$SKILL_ID/versions/$VERSION \
    -H 'anthropic-version: 2026-10-21' \
    -H "Authorization: Bearer $(gcloud auth application-default print-access-token)"
```

### Example (Microsoft Foundry)

```bash
curl https://$ANTHROPIC_FOUNDRY_RESOURCE.services.ai.azure.com/anthropic/v1/skills/$SKILL_ID/versions/$VERSION \
    -H 'anthropic-version: 2026-10-21' \
    -H "api-key: $ANTHROPIC_FOUNDRY_API_KEY"
```

## Delete Skill Version

**DELETE** `/v1/skills/{skill_id}/versions/{version}`

Delete Skill Version

### Path parameters

- `skill_id: string`

  Unique identifier for the skill.

  The format and length of IDs may change over time.

- `version: string`

  Identifies the skill version by its version ID.

  Requests carrying the `skills-2025-10-02` beta header address versions by their Unix epoch timestamp instead (e.g., "1759178010641129").

### Headers

- `"anthropic-version": optional string`

  The version of the Claude API you want to use.

  Read more about versioning and our version history [here](https://platform.claude.com/docs/en/api/versioning?sdk=http).

- `"anthropic-beta": optional array of AnthropicBeta`

  Optional header to specify the beta version(s) you want to use.

  - `string`

  - `"computer-use-2024-10-22"`

  - `"computer-use-2025-01-24"`

  - `"output-128k-2025-02-19"`

  - `"mcp-client-2025-04-04"`

  - `"mcp-client-2025-11-20"`

  - `"dev-full-thinking-2025-05-14"`

  - `"interleaved-thinking-2025-05-14"`

  - `"code-execution-2025-05-22"`

  - `"context-1m-2025-08-07"`

  - `"context-management-2025-06-27"`

  - `"model-context-window-exceeded-2025-08-26"`

  - `"fast-mode-2026-02-01"`

  - `"output-300k-2026-03-24"`

  - `"user-profiles-2026-03-24"`

  - `"user-profiles-2026-08-18"`

  - `"user-profiles-2026-09-04"`

  - `"advisor-tool-2026-03-01"`

  - `"managed-agents-2026-04-01"`

  - `"dreaming-2026-04-21"`

  - `"thinking-token-count-2026-05-13"`

  - `"server-side-fallback-2026-06-01"`

  - `"server-side-fallback-2026-07-01"`

  - `"fallback-credit-2026-06-01"`

  - `"fallback-credit-2026-07-01"`

  - `"agent-memory-2026-07-22"`

  - `"mid-conversation-tool-changes-2026-07-01"`

  - `"compact-2026-01-12"`

  - `"computer-use-2025-11-24"`

  - `"mcp-tunnels-2026-06-22"`

  - `"structured-outputs-2025-11-13"`

  - `"task-budgets-2026-03-13"`

  - `"thinking-display-updates-2026-08-18"`

  - `"mid-conversation-output-config-2026-07-01"`

  - `"thinking-binding-controls-2026-08-01"`

  - `"mid-conversation-system-clear-at-2026-08-21"`

  - `"compact-2026-09-04"`

  - `"inline-tools-2026-09-15"`

  - `"mcp-client-2026-09-15"`

  - `"ce-plugins-2026-09-01"`

  - `"spend-limit-reads-2026-09-26"`

  - `"telemetry-destinations-2026-08-11"`

  - `"webhooks-2026-10-07"`

  - `"admin-user-sign-out-2026-10-08"`

  - `"message-threads-2026-08-12"`

  - `"analytics-usage-cost-2026-08-24"`

  - `"experimental-claude-tag-2026-10-21"`

  - `"admin-ip-allowlist-2026-10-22"`

  - `"ce-claude-code-managed-settings-2026-10-06"`

  - `"ce-connectors-2026-09-16"`

  - `"ce-project-tags-2026-10-09"`

  - `"efs-2026-10-01"`

  - `"google-managed-data-controls-2026-09-01"`

  - `"mcp-client-2026-11-21"`

  - `"platform-efs-attestation-2026-11-05"`

  - `"resumption-2026-10-08"`

  - `"thinking-display-titles-2026-12-01"`

  - `"user-profiles-billing-2026-10-01"`

- `"anthropic-workspace-id": optional string`

  Optional header to select the Workspace for this request. The value is a Workspace ID (for example, `wrkspc_011CZkZaBF1tNoB5wlCeusgy`).

  Only needed for credentials that can act on more than one Workspace. A credential that belongs to a specific Workspace may omit it; if sent, it must match that Workspace.

### Returns

- `BetaDeletedSkillVersion object`

  - `type: "skill_version_deleted"`

    Deleted object type.

    For Skill Versions, this is always `"skill_version_deleted"`.

    default: skill_version_deleted

  - `skill_version_id: string`

    ID of the deleted Skill Version.

  - `id: string`

    **Deprecated**: Use `skill_version_id` instead; `id` always has the same value.

    Unique identifier for this Skill Version. The id addresses the version in
    paths and pins it in references.

### Errors

Any method can also return the general [HTTP errors](https://platform.claude.com/docs/en/api/errors?sdk=http).

Each code below is the value of `error.details.error_code` in the response body.

- `claude_code_key_creator_not_member` (HTTP status 400)

  The API key belongs to the Claude Code workspace, and the user who created it is no longer a member of the organization or of that workspace.

- `organization_on_hold` (HTTP status 400)

  Anthropic has disabled the organization for trust and safety reasons. An organization disabled for any other reason, such as billing, does not get this code. `appeal_url`, when present, is where the organization can appeal.

### Example

```bash
curl https://api.anthropic.com/v1/skills/$SKILL_ID/versions/$VERSION \
    -X DELETE \
    -H 'anthropic-version: 2026-10-21' \
    -H "Authorization: Bearer $ANTHROPIC_API_KEY"
```

#### Response (200)

```json
{
  "id": "id",
  "skill_version_id": "skill_version_id",
  "type": "skill_version_deleted"
}
```

### Example (Claude Platform on AWS)

```bash
curl https://aws-external-anthropic.$AWS_REGION.api.aws/v1/skills/$SKILL_ID/versions/$VERSION \
    -X DELETE \
    -H 'anthropic-version: 2026-10-21' \
    --aws-sigv4 "aws:amz:$AWS_REGION:aws-external-anthropic" \
    --user "$AWS_ACCESS_KEY_ID:$AWS_SECRET_ACCESS_KEY" \
    -H "x-amz-security-token: $AWS_SESSION_TOKEN" \
    -H "anthropic-workspace-id: $ANTHROPIC_AWS_WORKSPACE_ID"
```

### Example (Google Cloud, Anthropic managed)

```bash
curl https://claude.googleapis.com/v1/projects/$ANTHROPIC_GOOGLE_CLOUD_PROJECT/locations/global/workspaces/$ANTHROPIC_GOOGLE_CLOUD_WORKSPACE_ID/invoke/v1/skills/$SKILL_ID/versions/$VERSION \
    -X DELETE \
    -H 'anthropic-version: 2026-10-21' \
    -H "Authorization: Bearer $(gcloud auth application-default print-access-token)"
```

### Example (Microsoft Foundry)

```bash
curl https://$ANTHROPIC_FOUNDRY_RESOURCE.services.ai.azure.com/anthropic/v1/skills/$SKILL_ID/versions/$VERSION \
    -X DELETE \
    -H 'anthropic-version: 2026-10-21' \
    -H "api-key: $ANTHROPIC_FOUNDRY_API_KEY"
```

## Domain types

### Beta Deleted Skill Version

- `BetaDeletedSkillVersion object`

  - `type: "skill_version_deleted"`

    Deleted object type.

    For Skill Versions, this is always `"skill_version_deleted"`.

    default: skill_version_deleted

  - `skill_version_id: string`

    ID of the deleted Skill Version.

  - `id: string`

    **Deprecated**: Use `skill_version_id` instead; `id` always has the same value.

    Unique identifier for this Skill Version. The id addresses the version in
    paths and pins it in references.

### Beta Skill Version

- `BetaSkillVersion object`

  - `type: "skill_version"`

    Object type.

    For Skill Versions, this is always `"skill_version"`.

    default: skill_version

  - `id: string`

    Unique identifier for this Skill Version. The id addresses the version in
    paths and pins it in references.

  - `created_at: string`

    ISO 8601 timestamp of when the skill was created.

    format: date-time

  - `description: string`

    Description of the skill version.

    This is extracted from the SKILL.md file in the skill upload.

  - `name: string`

    The Skill's immutable kebab-case slug, set at creation from the first
    upload's SKILL.md frontmatter `name` (or its enclosing directory). Every
    later upload must resolve to the same value. Also the top-level directory
    of the Skill's mounted files and the base name of a downloaded archive.

  - `skill_id: string`

    Unique identifier for the skill.

    The format and length of IDs may change over time.