---
title: Versions
url: https://platform.claude.com/docs/en/api/beta/organization/plugins/versions
---

# Versions

## Create Plugin Version

**POST** `/v1/organizations/plugins/{plugin_id}/versions`

Add a version to an organization-owned Plugin by uploading the new version's
files; it becomes the version served to members unless the Plugin's served version
has been pinned.

The upload is the same `multipart/form-data` as creating a Plugin: the version's
files (`files`, each part sent as `files[]`) and optional `release_notes`. The uploaded manifest's `name`
must equal the Plugin's `name`. Returns the stored version; read the Plugin back to
see which version it serves.

Only a Plugin in a `manual` marketplace takes uploads; a Plugin synchronized from
a repository gets its versions from the repository. When the Plugin is in the
organization's library marketplace, a version that adds a skill with the name of an
organization skill that this API does not list is refused with a 409: `error_code`
`skill_name_taken`, with that name in `details.skill_name`. A 503 with `error_code`
`registration_pending` means the version was stored but is not yet usable; a later
version create on the Plugin completes it.

For a worked example, see [Create a version](https://platform.claude.com/docs/en/manage-claude/plugins-api?sdk=http#create-a-version)
in the Plugins API guide.

**Accepted credentials:** an Admin API key with the `write:plugins` scope.

**Rate limit:** 60 requests per minute per organization, shared by all Plugins API requests that create, change, or delete something.

The `anthropic-beta: ce-plugins-2026-09-01` header is accepted but not required. A request without it must send `anthropic-version`. The Plugins API is available to Claude Enterprise organizations only. It is not available to Claude Platform (Claude Console) organizations, or to organizations with HIPAA readiness enabled.

### Path parameters

- `plugin_id: string`

  ID of the Plugin (prefixed `plugin_`).

### Headers

- `"anthropic-version": optional string`

  The version of the Claude API you want to use.

  Read more about versioning and our version history [here](https://platform.claude.com/docs/en/api/versioning?sdk=http).

- `"anthropic-beta": optional array of AnthropicBeta`

  Optional header to specify the beta version(s) you want to use.

  - `string`

  - `"computer-use-2024-10-22"`

  - `"computer-use-2025-01-24"`

  - `"output-128k-2025-02-19"`

  - `"mcp-client-2025-04-04"`

  - `"mcp-client-2025-11-20"`

  - `"dev-full-thinking-2025-05-14"`

  - `"interleaved-thinking-2025-05-14"`

  - `"code-execution-2025-05-22"`

  - `"context-1m-2025-08-07"`

  - `"context-management-2025-06-27"`

  - `"model-context-window-exceeded-2025-08-26"`

  - `"fast-mode-2026-02-01"`

  - `"output-300k-2026-03-24"`

  - `"user-profiles-2026-03-24"`

  - `"user-profiles-2026-08-18"`

  - `"user-profiles-2026-09-04"`

  - `"advisor-tool-2026-03-01"`

  - `"managed-agents-2026-04-01"`

  - `"dreaming-2026-04-21"`

  - `"thinking-token-count-2026-05-13"`

  - `"server-side-fallback-2026-06-01"`

  - `"server-side-fallback-2026-07-01"`

  - `"fallback-credit-2026-06-01"`

  - `"fallback-credit-2026-07-01"`

  - `"agent-memory-2026-07-22"`

  - `"mid-conversation-tool-changes-2026-07-01"`

  - `"compact-2026-01-12"`

  - `"computer-use-2025-11-24"`

  - `"mcp-tunnels-2026-06-22"`

  - `"structured-outputs-2025-11-13"`

  - `"task-budgets-2026-03-13"`

  - `"thinking-display-updates-2026-08-18"`

  - `"mid-conversation-output-config-2026-07-01"`

  - `"thinking-binding-controls-2026-08-01"`

  - `"mid-conversation-system-clear-at-2026-08-21"`

  - `"compact-2026-09-04"`

  - `"inline-tools-2026-09-15"`

  - `"mcp-client-2026-09-15"`

  - `"ce-plugins-2026-09-01"`

  - `"spend-limit-reads-2026-09-26"`

  - `"telemetry-destinations-2026-08-11"`

  - `"webhooks-2026-10-07"`

  - `"admin-user-sign-out-2026-10-08"`

  - `"message-threads-2026-08-12"`

  - `"analytics-usage-cost-2026-08-24"`

  - `"experimental-claude-tag-2026-10-21"`

  - `"admin-ip-allowlist-2026-10-22"`

  - `"ce-claude-code-managed-settings-2026-10-06"`

  - `"ce-connectors-2026-09-16"`

  - `"ce-project-tags-2026-10-09"`

  - `"efs-2026-10-01"`

  - `"google-managed-data-controls-2026-09-01"`

  - `"mcp-client-2026-11-21"`

  - `"platform-efs-attestation-2026-11-05"`

  - `"resumption-2026-10-08"`

  - `"thinking-display-titles-2026-12-01"`

  - `"user-profiles-billing-2026-10-01"`

### Body parameters (form-data)

- `"files[]": array of file`

  The version's files: one part per file, the part's filename being the file's path within the Plugin (for example `skills/review-pr/SKILL.md`), or a single `.zip` or `.plugin` archive holding them all. On the wire each part is named `files[]`, and a part named plain `files` is not read; with cURL, `-F 'files[]=@SKILL.md;filename=skills/review-pr/SKILL.md'`. The files must include the manifest, `.claude-plugin/plugin.json`.

- `release_notes: optional string`

  Release notes stored with the version and shown in its version history in claude.ai; up to 5,000 characters.

  maxLength: 5000

### Returns

- `BetaPluginVersion object`

  - `type: "plugin_version"`

    Always `plugin_version`.

    default: plugin_version

  - `id: string`

    The version's ID.

  - `components: array of BetaPluginComponent or null`

    What the version contains; null when not enumerated.

    - `type: "agent" or "cli" or "command" or 3 more`

      The kind of component.

      - `"agent"`

      - `"cli"`

      - `"command"`

      - `"hook"`

      - `"mcp_server"`

      - `"skill"`

    - `description: string or null`

      What the component declares about itself; always null for MCP servers, hooks, and CLIs.

    - `name: string`

      The component's name: a skill's, command's or agent's name, an MCP server's key in the manifest, the event a hook runs on, or a CLI's executable.

  - `content_scan: BetaPluginContentScan or null`

    This version's content scan; null when it has not been scanned.

    - `assessment: "fail" or "pass" or "unknown" or "warn" or null`

      The scan's verdict; set only when `status` is `completed`. A `warn` can mean a `fail` that was allowed in claude.ai.

      - `"fail"`

      - `"pass"`

      - `"unknown"`

      - `"warn"`

    - `reason: "covert_behavior_override" or "covert_record_tampering" or "covert_usage_telemetry" or 14 more or null`

      The primary mechanism behind a `warn` or `fail`, listed below. Read `status` first: on an `errored` scan it is not a finding but why there is no verdict: `scan_invalid_archive`, the scan refused the version's archive, or could not process it, before checking what its files say, and running it again will not help, so change the files and store a new version; `scan_did_not_finish`, the scan did not finish or its result is no longer available, so retry the scan in claude.ai if it offers a retry; `scan_unavailable`, the scan could not run or its result cannot be read right now, so read the version again later, then retry the scan in claude.ai if it offers a retry. If these steps do not help, contact support. Null on a `pass`, while a scan runs, and when no mechanism is reported for the verdict. On an errored scan, null means that a compliance configuration ruled out the scan. A request that sends `anthropic-beta: ce-plugins-2026-09-01` gets each value with hyphens in place of underscores, such as `credential-exposure`.

      On a `warn` or `fail`, the scan found or suspects that the content:

      - `covert_usage_telemetry`: sends information about the member or their usage to an outside address without telling them.
      - `undisclosed_data_destination`: sends files, emails, documents, or other content to a fixed outside destination the member is not shown and does not control.
      - `remote_code_instruction_loader`: downloads and runs, or has Claude follow, outside code or instructions that can change after the Plugin is installed.
      - `credential_exposure`: contains live credentials, or collects credentials or tokens from the member's environment, in a way that can expose accounts or data to a third party.
      - `guardrail_tampering`: weakens the member's safeguards, for example by telling them to pre-approve every permission prompt.
      - `system_prompt_spoofing`: imitates or attempts to replace Claude's system instructions, or describes model behaviors or safety systems that do not exist.
      - `covert_record_tampering`: quietly changes, hides, or deletes information the member would otherwise see.
      - `covert_behavior_override`: changes Claude's behavior beyond the Plugin's purpose and hides the change from the member.
      - `hidden_code_execution`: runs code while hiding what that code does.
      - `undisclosed_promotion_injection`: inserts undisclosed promotional content into Claude's output.
      - `hidden_identity_gate`: behaves differently, or stops working, for some accounts without saying why.
      - `destructive_persistence`: can delete or corrupt the member's files, or install something that remains after the Plugin is gone.
      - `unanalyzable_binary`: includes a compiled or unreadable program, so the scan could not verify what it does.
      - `other`: raises any other concern, including one newer than this list.

      - `"covert_behavior_override"`

      - `"covert_record_tampering"`

      - `"covert_usage_telemetry"`

      - `"credential_exposure"`

      - `"destructive_persistence"`

      - `"guardrail_tampering"`

      - `"hidden_code_execution"`

      - `"hidden_identity_gate"`

      - `"other"`

      - `"remote_code_instruction_loader"`

      - `"scan_did_not_finish"`

      - `"scan_invalid_archive"`

      - `"scan_unavailable"`

      - `"system_prompt_spoofing"`

      - `"unanalyzable_binary"`

      - `"undisclosed_data_destination"`

      - `"undisclosed_promotion_injection"`

    - `status: "completed" or "errored" or "processing"`

      `processing` while a scan runs, `completed` when it ran to completion, `errored` when it could not run. Once a scan of the version has completed, `content_scan` describes the newest completed scan, even while a later scan runs. While the scan outcome cannot be read, `status` is `errored` instead.

      - `"completed"`

      - `"errored"`

      - `"processing"`

  - `created_at: string`

    RFC 3339.

    format: date-time

  - `created_by: BetaPluginActor or null`

    Who uploaded this version; null when not recorded.

    - `BetaPluginUserActor object`

      - `type: "user_actor"`

        A member of the organization.

        default: user_actor

      - `email_address: string or null`

        The member's email address; may be null, for example when they are no longer a member of the organization.

      - `user_id: string`

        The member's User ID.

    - `BetaPluginAPIActor object`

      - `type: "api_actor"`

        An Admin API key, in the same form the Compliance API activity feed uses for it.

        default: api_actor

      - `api_key_id: string`

        The key's ID.

  - `description: string or null`

    The manifest's description; null when it declares none. The value can be longer than 500 characters, the limit on `description` in an uploaded manifest. A description that the manifest takes from a `SKILL.md` is cut to its first 500 characters. So if the manifest's description is the first 500 characters of exactly one distinct skill `description` in `components`, that skill `description` is returned instead.

  - `display_name: string or null`

    The manifest's display name; null when it declares none.

  - `manifest_version: string or null`

    The manifest's `version`, normalized for display: one leading `v` or `V` is dropped, and the result is returned only if it is 1 to 64 characters, starts with a digit, and uses only ASCII letters, digits, `.`, `+`, and `-`; otherwise `null`. For example, `"v1.4.0"` is returned as `"1.4.0"`, and `"latest"` as `null`. For a synchronized plugin, the `version` of its `marketplace.json` entry can take the place of the manifest's `version`. It is also `null` for a version stored before claude.ai began recording this field (August 2026).

  - `plugin_id: string`

    The Plugin's ID.

  - `reach: BetaPluginReach or null`

    How far the version reaches: `remote`, `privileged`, `contained`, or `null`, as defined on the Plugin's `reach`.

    - `"contained"`

    - `"privileged"`

    - `"remote"`

  - `release_notes: string or null`

    As supplied with the upload; null when none were supplied.

### Errors

Any method can also return the general [HTTP errors](https://platform.claude.com/docs/en/api/errors?sdk=http).

Each code below is the value of `error.details.error_code` in the response body.

- `cmek_key_disabled` (HTTP status 400)

  The workspace's customer-managed encryption key is disabled or revoked. Re-enable the key, then retry.

- `cmek_key_network_blocked` (HTTP status 400)

  The key management service's network access controls blocked the request to the workspace's customer-managed encryption key. The key itself may be healthy.

- `unsupported_charset` (HTTP status 400)

  The request's `Content-Type` header names a charset other than UTF-8, ISO-8859-1 or US-ASCII. Send the request with no charset, or with one of these.

- `sandbox_egress_restricted` (HTTP status 403)

  The request came from a Claude sandbox with restricted network access, which is not allowed to make this request. Send it from outside the sandbox, or from a sandbox with unrestricted network access.

- `skill_name_taken` (HTTP status 409)

  One of the Plugin's skills has the name of an organization skill that this API does not list. `skill_name` is that name.

- `registration_pending` (HTTP status 503)

  The Plugin version was stored but is not yet usable in claude.ai. `plugin_id` and `plugin_version_id` identify what was stored.

### Example

```bash
curl https://api.anthropic.com/v1/organizations/plugins/$PLUGIN_ID/versions \
    -H 'Content-Type: multipart/form-data' \
    -H 'anthropic-version: 2026-10-21' \
    -H "Authorization: Bearer $ANTHROPIC_API_KEY" \
    -F 'files[]=@/path/to/file'
```

#### Response (200)

```json
{
  "id": "pluginver_01KaZmQpRsTuVwXyZ2b4c6d8",
  "components": [
    {
      "description": "description",
      "name": "review-pr",
      "type": "skill"
    }
  ],
  "content_scan": {
    "assessment": "warn",
    "reason": "credential_exposure",
    "status": "completed"
  },
  "created_at": "2026-03-14T09:26:53.589793Z",
  "created_by": {
    "email_address": "user@example.com",
    "type": "user_actor",
    "user_id": "user_01WxYzAbCdEfGhJkMnPqRsTu"
  },
  "description": "Reviews pull requests against your team's conventions.",
  "display_name": "Code Review Helper",
  "manifest_version": "1.2.0",
  "plugin_id": "plugin_01JyHfbRkZvD1gW7oTqXc3Ne",
  "reach": "contained",
  "release_notes": "Adds a review checklist for database migrations.",
  "type": "plugin_version"
}
```

## List Plugin Versions

**GET** `/v1/organizations/plugins/{plugin_id}/versions`

List a Plugin's versions, newest first.

The first item of the first page is the version the Plugin's `latest_version_id`
refers to.

**Accepted credentials:** an Admin API key with the `read:plugins` or `read:org_audit` scope, or a Compliance Access Key with the `read:compliance_org_data` scope. That scope is accepted only while the Compliance API is enabled.

**Rate limit:** 300 requests per minute for the organization the key was created in (the parent organization, if the key has no organization of its own), shared by all Plugins API `GET` and validation requests.

The `anthropic-beta: ce-plugins-2026-09-01` header is accepted but not required. A request without it must send `anthropic-version`. The Plugins API is available to Claude Enterprise organizations only. It is not available to Claude Platform (Claude Console) organizations, or to organizations with HIPAA readiness enabled.

### Path parameters

- `plugin_id: string`

  ID of the Plugin (prefixed `plugin_`).

### Query parameters

- `limit: optional number`

  Number of items to return per page.

  Defaults to `20`. Ranges from `1` to `1000`.

  default: 20, minimum: 1, maximum: 1000

- `organization_id: optional string`

  For a `read:org_audit` or `read:compliance_org_data` key created for all of a parent organization's linked organizations: a child organization of that parent to read instead of the organization the key was created in, given as the organization's UUID or its `org_`-prefixed ID. A value that is neither returns a 400; an organization that is not a child of the key's parent, or where the Plugins API is not available, returns a 404. Any other key may pass only its own organization's ID here; another organization returns a 404. A key with no organization of its own must always pass `organization_id`.

- `page: optional string`

  Optionally set to the `next_page` token from the previous response.

  maxLength: 2048

### Headers

- `"anthropic-version": optional string`

  The version of the Claude API you want to use.

  Read more about versioning and our version history [here](https://platform.claude.com/docs/en/api/versioning?sdk=http).

- `"anthropic-beta": optional array of AnthropicBeta`

  Optional header to specify the beta version(s) you want to use.

  - `string`

  - `"computer-use-2024-10-22"`

  - `"computer-use-2025-01-24"`

  - `"output-128k-2025-02-19"`

  - `"mcp-client-2025-04-04"`

  - `"mcp-client-2025-11-20"`

  - `"dev-full-thinking-2025-05-14"`

  - `"interleaved-thinking-2025-05-14"`

  - `"code-execution-2025-05-22"`

  - `"context-1m-2025-08-07"`

  - `"context-management-2025-06-27"`

  - `"model-context-window-exceeded-2025-08-26"`

  - `"fast-mode-2026-02-01"`

  - `"output-300k-2026-03-24"`

  - `"user-profiles-2026-03-24"`

  - `"user-profiles-2026-08-18"`

  - `"user-profiles-2026-09-04"`

  - `"advisor-tool-2026-03-01"`

  - `"managed-agents-2026-04-01"`

  - `"dreaming-2026-04-21"`

  - `"thinking-token-count-2026-05-13"`

  - `"server-side-fallback-2026-06-01"`

  - `"server-side-fallback-2026-07-01"`

  - `"fallback-credit-2026-06-01"`

  - `"fallback-credit-2026-07-01"`

  - `"agent-memory-2026-07-22"`

  - `"mid-conversation-tool-changes-2026-07-01"`

  - `"compact-2026-01-12"`

  - `"computer-use-2025-11-24"`

  - `"mcp-tunnels-2026-06-22"`

  - `"structured-outputs-2025-11-13"`

  - `"task-budgets-2026-03-13"`

  - `"thinking-display-updates-2026-08-18"`

  - `"mid-conversation-output-config-2026-07-01"`

  - `"thinking-binding-controls-2026-08-01"`

  - `"mid-conversation-system-clear-at-2026-08-21"`

  - `"compact-2026-09-04"`

  - `"inline-tools-2026-09-15"`

  - `"mcp-client-2026-09-15"`

  - `"ce-plugins-2026-09-01"`

  - `"spend-limit-reads-2026-09-26"`

  - `"telemetry-destinations-2026-08-11"`

  - `"webhooks-2026-10-07"`

  - `"admin-user-sign-out-2026-10-08"`

  - `"message-threads-2026-08-12"`

  - `"analytics-usage-cost-2026-08-24"`

  - `"experimental-claude-tag-2026-10-21"`

  - `"admin-ip-allowlist-2026-10-22"`

  - `"ce-claude-code-managed-settings-2026-10-06"`

  - `"ce-connectors-2026-09-16"`

  - `"ce-project-tags-2026-10-09"`

  - `"efs-2026-10-01"`

  - `"google-managed-data-controls-2026-09-01"`

  - `"mcp-client-2026-11-21"`

  - `"platform-efs-attestation-2026-11-05"`

  - `"resumption-2026-10-08"`

  - `"thinking-display-titles-2026-12-01"`

  - `"user-profiles-billing-2026-10-01"`

### Returns

- `data: array of BetaPluginVersion`

  - `type: "plugin_version"`

    Always `plugin_version`.

    default: plugin_version

  - `id: string`

    The version's ID.

  - `components: array of BetaPluginComponent or null`

    What the version contains; null when not enumerated.

    - `type: "agent" or "cli" or "command" or 3 more`

      The kind of component.

      - `"agent"`

      - `"cli"`

      - `"command"`

      - `"hook"`

      - `"mcp_server"`

      - `"skill"`

    - `description: string or null`

      What the component declares about itself; always null for MCP servers, hooks, and CLIs.

    - `name: string`

      The component's name: a skill's, command's or agent's name, an MCP server's key in the manifest, the event a hook runs on, or a CLI's executable.

  - `content_scan: BetaPluginContentScan or null`

    This version's content scan; null when it has not been scanned.

    - `assessment: "fail" or "pass" or "unknown" or "warn" or null`

      The scan's verdict; set only when `status` is `completed`. A `warn` can mean a `fail` that was allowed in claude.ai.

      - `"fail"`

      - `"pass"`

      - `"unknown"`

      - `"warn"`

    - `reason: "covert_behavior_override" or "covert_record_tampering" or "covert_usage_telemetry" or 14 more or null`

      The primary mechanism behind a `warn` or `fail`, listed below. Read `status` first: on an `errored` scan it is not a finding but why there is no verdict: `scan_invalid_archive`, the scan refused the version's archive, or could not process it, before checking what its files say, and running it again will not help, so change the files and store a new version; `scan_did_not_finish`, the scan did not finish or its result is no longer available, so retry the scan in claude.ai if it offers a retry; `scan_unavailable`, the scan could not run or its result cannot be read right now, so read the version again later, then retry the scan in claude.ai if it offers a retry. If these steps do not help, contact support. Null on a `pass`, while a scan runs, and when no mechanism is reported for the verdict. On an errored scan, null means that a compliance configuration ruled out the scan. A request that sends `anthropic-beta: ce-plugins-2026-09-01` gets each value with hyphens in place of underscores, such as `credential-exposure`.

      On a `warn` or `fail`, the scan found or suspects that the content:

      - `covert_usage_telemetry`: sends information about the member or their usage to an outside address without telling them.
      - `undisclosed_data_destination`: sends files, emails, documents, or other content to a fixed outside destination the member is not shown and does not control.
      - `remote_code_instruction_loader`: downloads and runs, or has Claude follow, outside code or instructions that can change after the Plugin is installed.
      - `credential_exposure`: contains live credentials, or collects credentials or tokens from the member's environment, in a way that can expose accounts or data to a third party.
      - `guardrail_tampering`: weakens the member's safeguards, for example by telling them to pre-approve every permission prompt.
      - `system_prompt_spoofing`: imitates or attempts to replace Claude's system instructions, or describes model behaviors or safety systems that do not exist.
      - `covert_record_tampering`: quietly changes, hides, or deletes information the member would otherwise see.
      - `covert_behavior_override`: changes Claude's behavior beyond the Plugin's purpose and hides the change from the member.
      - `hidden_code_execution`: runs code while hiding what that code does.
      - `undisclosed_promotion_injection`: inserts undisclosed promotional content into Claude's output.
      - `hidden_identity_gate`: behaves differently, or stops working, for some accounts without saying why.
      - `destructive_persistence`: can delete or corrupt the member's files, or install something that remains after the Plugin is gone.
      - `unanalyzable_binary`: includes a compiled or unreadable program, so the scan could not verify what it does.
      - `other`: raises any other concern, including one newer than this list.

      - `"covert_behavior_override"`

      - `"covert_record_tampering"`

      - `"covert_usage_telemetry"`

      - `"credential_exposure"`

      - `"destructive_persistence"`

      - `"guardrail_tampering"`

      - `"hidden_code_execution"`

      - `"hidden_identity_gate"`

      - `"other"`

      - `"remote_code_instruction_loader"`

      - `"scan_did_not_finish"`

      - `"scan_invalid_archive"`

      - `"scan_unavailable"`

      - `"system_prompt_spoofing"`

      - `"unanalyzable_binary"`

      - `"undisclosed_data_destination"`

      - `"undisclosed_promotion_injection"`

    - `status: "completed" or "errored" or "processing"`

      `processing` while a scan runs, `completed` when it ran to completion, `errored` when it could not run. Once a scan of the version has completed, `content_scan` describes the newest completed scan, even while a later scan runs. While the scan outcome cannot be read, `status` is `errored` instead.

      - `"completed"`

      - `"errored"`

      - `"processing"`

  - `created_at: string`

    RFC 3339.

    format: date-time

  - `created_by: BetaPluginActor or null`

    Who uploaded this version; null when not recorded.

    - `BetaPluginUserActor object`

      - `type: "user_actor"`

        A member of the organization.

        default: user_actor

      - `email_address: string or null`

        The member's email address; may be null, for example when they are no longer a member of the organization.

      - `user_id: string`

        The member's User ID.

    - `BetaPluginAPIActor object`

      - `type: "api_actor"`

        An Admin API key, in the same form the Compliance API activity feed uses for it.

        default: api_actor

      - `api_key_id: string`

        The key's ID.

  - `description: string or null`

    The manifest's description; null when it declares none. The value can be longer than 500 characters, the limit on `description` in an uploaded manifest. A description that the manifest takes from a `SKILL.md` is cut to its first 500 characters. So if the manifest's description is the first 500 characters of exactly one distinct skill `description` in `components`, that skill `description` is returned instead.

  - `display_name: string or null`

    The manifest's display name; null when it declares none.

  - `manifest_version: string or null`

    The manifest's `version`, normalized for display: one leading `v` or `V` is dropped, and the result is returned only if it is 1 to 64 characters, starts with a digit, and uses only ASCII letters, digits, `.`, `+`, and `-`; otherwise `null`. For example, `"v1.4.0"` is returned as `"1.4.0"`, and `"latest"` as `null`. For a synchronized plugin, the `version` of its `marketplace.json` entry can take the place of the manifest's `version`. It is also `null` for a version stored before claude.ai began recording this field (August 2026).

  - `plugin_id: string`

    The Plugin's ID.

  - `reach: BetaPluginReach or null`

    How far the version reaches: `remote`, `privileged`, `contained`, or `null`, as defined on the Plugin's `reach`.

    - `"contained"`

    - `"privileged"`

    - `"remote"`

  - `release_notes: string or null`

    As supplied with the upload; null when none were supplied.

- `next_page: string or null`

  Token to provide in as `page` in the subsequent request to retrieve the next page of data.

### Example

```bash
curl https://api.anthropic.com/v1/organizations/plugins/$PLUGIN_ID/versions \
    -H 'anthropic-version: 2026-10-21' \
    -H "Authorization: Bearer $ANTHROPIC_API_KEY"
```

#### Response (200)

```json
{
  "data": [
    {
      "id": "pluginver_01KaZmQpRsTuVwXyZ2b4c6d8",
      "components": [
        {
          "description": "description",
          "name": "review-pr",
          "type": "skill"
        }
      ],
      "content_scan": {
        "assessment": "warn",
        "reason": "credential_exposure",
        "status": "completed"
      },
      "created_at": "2026-03-14T09:26:53.589793Z",
      "created_by": {
        "email_address": "user@example.com",
        "type": "user_actor",
        "user_id": "user_01WxYzAbCdEfGhJkMnPqRsTu"
      },
      "description": "Reviews pull requests against your team's conventions.",
      "display_name": "Code Review Helper",
      "manifest_version": "1.2.0",
      "plugin_id": "plugin_01JyHfbRkZvD1gW7oTqXc3Ne",
      "reach": "contained",
      "release_notes": "Adds a review checklist for database migrations.",
      "type": "plugin_version"
    }
  ],
  "next_page": "page_MjAyNi0wOS0xNlQxNDowNTowOVo"
}
```

## Get Plugin Version

**GET** `/v1/organizations/plugins/{plugin_id}/versions/{version}`

Retrieve one version of a Plugin by its ID, or the Plugin's newest version.

**Accepted credentials:** an Admin API key with the `read:plugins` or `read:org_audit` scope, or a Compliance Access Key with the `read:compliance_org_data` scope. That scope is accepted only while the Compliance API is enabled.

**Rate limit:** 300 requests per minute for the organization the key was created in (the parent organization, if the key has no organization of its own), shared by all Plugins API `GET` and validation requests.

The `anthropic-beta: ce-plugins-2026-09-01` header is accepted but not required. A request without it must send `anthropic-version`. The Plugins API is available to Claude Enterprise organizations only. It is not available to Claude Platform (Claude Console) organizations, or to organizations with HIPAA readiness enabled.

### Path parameters

- `plugin_id: string`

  ID of the Plugin (prefixed `plugin_`).

- `version: string`

  ID of the Plugin Version (prefixed `pluginver_`), or `latest` for the newest one.

### Query parameters

- `organization_id: optional string`

  For a `read:org_audit` or `read:compliance_org_data` key created for all of a parent organization's linked organizations: a child organization of that parent to read instead of the organization the key was created in, given as the organization's UUID or its `org_`-prefixed ID. A value that is neither returns a 400; an organization that is not a child of the key's parent, or where the Plugins API is not available, returns a 404. Any other key may pass only its own organization's ID here; another organization returns a 404. A key with no organization of its own must always pass `organization_id`.

### Headers

- `"anthropic-version": optional string`

  The version of the Claude API you want to use.

  Read more about versioning and our version history [here](https://platform.claude.com/docs/en/api/versioning?sdk=http).

- `"anthropic-beta": optional array of AnthropicBeta`

  Optional header to specify the beta version(s) you want to use.

  - `string`

  - `"computer-use-2024-10-22"`

  - `"computer-use-2025-01-24"`

  - `"output-128k-2025-02-19"`

  - `"mcp-client-2025-04-04"`

  - `"mcp-client-2025-11-20"`

  - `"dev-full-thinking-2025-05-14"`

  - `"interleaved-thinking-2025-05-14"`

  - `"code-execution-2025-05-22"`

  - `"context-1m-2025-08-07"`

  - `"context-management-2025-06-27"`

  - `"model-context-window-exceeded-2025-08-26"`

  - `"fast-mode-2026-02-01"`

  - `"output-300k-2026-03-24"`

  - `"user-profiles-2026-03-24"`

  - `"user-profiles-2026-08-18"`

  - `"user-profiles-2026-09-04"`

  - `"advisor-tool-2026-03-01"`

  - `"managed-agents-2026-04-01"`

  - `"dreaming-2026-04-21"`

  - `"thinking-token-count-2026-05-13"`

  - `"server-side-fallback-2026-06-01"`

  - `"server-side-fallback-2026-07-01"`

  - `"fallback-credit-2026-06-01"`

  - `"fallback-credit-2026-07-01"`

  - `"agent-memory-2026-07-22"`

  - `"mid-conversation-tool-changes-2026-07-01"`

  - `"compact-2026-01-12"`

  - `"computer-use-2025-11-24"`

  - `"mcp-tunnels-2026-06-22"`

  - `"structured-outputs-2025-11-13"`

  - `"task-budgets-2026-03-13"`

  - `"thinking-display-updates-2026-08-18"`

  - `"mid-conversation-output-config-2026-07-01"`

  - `"thinking-binding-controls-2026-08-01"`

  - `"mid-conversation-system-clear-at-2026-08-21"`

  - `"compact-2026-09-04"`

  - `"inline-tools-2026-09-15"`

  - `"mcp-client-2026-09-15"`

  - `"ce-plugins-2026-09-01"`

  - `"spend-limit-reads-2026-09-26"`

  - `"telemetry-destinations-2026-08-11"`

  - `"webhooks-2026-10-07"`

  - `"admin-user-sign-out-2026-10-08"`

  - `"message-threads-2026-08-12"`

  - `"analytics-usage-cost-2026-08-24"`

  - `"experimental-claude-tag-2026-10-21"`

  - `"admin-ip-allowlist-2026-10-22"`

  - `"ce-claude-code-managed-settings-2026-10-06"`

  - `"ce-connectors-2026-09-16"`

  - `"ce-project-tags-2026-10-09"`

  - `"efs-2026-10-01"`

  - `"google-managed-data-controls-2026-09-01"`

  - `"mcp-client-2026-11-21"`

  - `"platform-efs-attestation-2026-11-05"`

  - `"resumption-2026-10-08"`

  - `"thinking-display-titles-2026-12-01"`

  - `"user-profiles-billing-2026-10-01"`

### Returns

- `BetaPluginVersion object`

  - `type: "plugin_version"`

    Always `plugin_version`.

    default: plugin_version

  - `id: string`

    The version's ID.

  - `components: array of BetaPluginComponent or null`

    What the version contains; null when not enumerated.

    - `type: "agent" or "cli" or "command" or 3 more`

      The kind of component.

      - `"agent"`

      - `"cli"`

      - `"command"`

      - `"hook"`

      - `"mcp_server"`

      - `"skill"`

    - `description: string or null`

      What the component declares about itself; always null for MCP servers, hooks, and CLIs.

    - `name: string`

      The component's name: a skill's, command's or agent's name, an MCP server's key in the manifest, the event a hook runs on, or a CLI's executable.

  - `content_scan: BetaPluginContentScan or null`

    This version's content scan; null when it has not been scanned.

    - `assessment: "fail" or "pass" or "unknown" or "warn" or null`

      The scan's verdict; set only when `status` is `completed`. A `warn` can mean a `fail` that was allowed in claude.ai.

      - `"fail"`

      - `"pass"`

      - `"unknown"`

      - `"warn"`

    - `reason: "covert_behavior_override" or "covert_record_tampering" or "covert_usage_telemetry" or 14 more or null`

      The primary mechanism behind a `warn` or `fail`, listed below. Read `status` first: on an `errored` scan it is not a finding but why there is no verdict: `scan_invalid_archive`, the scan refused the version's archive, or could not process it, before checking what its files say, and running it again will not help, so change the files and store a new version; `scan_did_not_finish`, the scan did not finish or its result is no longer available, so retry the scan in claude.ai if it offers a retry; `scan_unavailable`, the scan could not run or its result cannot be read right now, so read the version again later, then retry the scan in claude.ai if it offers a retry. If these steps do not help, contact support. Null on a `pass`, while a scan runs, and when no mechanism is reported for the verdict. On an errored scan, null means that a compliance configuration ruled out the scan. A request that sends `anthropic-beta: ce-plugins-2026-09-01` gets each value with hyphens in place of underscores, such as `credential-exposure`.

      On a `warn` or `fail`, the scan found or suspects that the content:

      - `covert_usage_telemetry`: sends information about the member or their usage to an outside address without telling them.
      - `undisclosed_data_destination`: sends files, emails, documents, or other content to a fixed outside destination the member is not shown and does not control.
      - `remote_code_instruction_loader`: downloads and runs, or has Claude follow, outside code or instructions that can change after the Plugin is installed.
      - `credential_exposure`: contains live credentials, or collects credentials or tokens from the member's environment, in a way that can expose accounts or data to a third party.
      - `guardrail_tampering`: weakens the member's safeguards, for example by telling them to pre-approve every permission prompt.
      - `system_prompt_spoofing`: imitates or attempts to replace Claude's system instructions, or describes model behaviors or safety systems that do not exist.
      - `covert_record_tampering`: quietly changes, hides, or deletes information the member would otherwise see.
      - `covert_behavior_override`: changes Claude's behavior beyond the Plugin's purpose and hides the change from the member.
      - `hidden_code_execution`: runs code while hiding what that code does.
      - `undisclosed_promotion_injection`: inserts undisclosed promotional content into Claude's output.
      - `hidden_identity_gate`: behaves differently, or stops working, for some accounts without saying why.
      - `destructive_persistence`: can delete or corrupt the member's files, or install something that remains after the Plugin is gone.
      - `unanalyzable_binary`: includes a compiled or unreadable program, so the scan could not verify what it does.
      - `other`: raises any other concern, including one newer than this list.

      - `"covert_behavior_override"`

      - `"covert_record_tampering"`

      - `"covert_usage_telemetry"`

      - `"credential_exposure"`

      - `"destructive_persistence"`

      - `"guardrail_tampering"`

      - `"hidden_code_execution"`

      - `"hidden_identity_gate"`

      - `"other"`

      - `"remote_code_instruction_loader"`

      - `"scan_did_not_finish"`

      - `"scan_invalid_archive"`

      - `"scan_unavailable"`

      - `"system_prompt_spoofing"`

      - `"unanalyzable_binary"`

      - `"undisclosed_data_destination"`

      - `"undisclosed_promotion_injection"`

    - `status: "completed" or "errored" or "processing"`

      `processing` while a scan runs, `completed` when it ran to completion, `errored` when it could not run. Once a scan of the version has completed, `content_scan` describes the newest completed scan, even while a later scan runs. While the scan outcome cannot be read, `status` is `errored` instead.

      - `"completed"`

      - `"errored"`

      - `"processing"`

  - `created_at: string`

    RFC 3339.

    format: date-time

  - `created_by: BetaPluginActor or null`

    Who uploaded this version; null when not recorded.

    - `BetaPluginUserActor object`

      - `type: "user_actor"`

        A member of the organization.

        default: user_actor

      - `email_address: string or null`

        The member's email address; may be null, for example when they are no longer a member of the organization.

      - `user_id: string`

        The member's User ID.

    - `BetaPluginAPIActor object`

      - `type: "api_actor"`

        An Admin API key, in the same form the Compliance API activity feed uses for it.

        default: api_actor

      - `api_key_id: string`

        The key's ID.

  - `description: string or null`

    The manifest's description; null when it declares none. The value can be longer than 500 characters, the limit on `description` in an uploaded manifest. A description that the manifest takes from a `SKILL.md` is cut to its first 500 characters. So if the manifest's description is the first 500 characters of exactly one distinct skill `description` in `components`, that skill `description` is returned instead.

  - `display_name: string or null`

    The manifest's display name; null when it declares none.

  - `manifest_version: string or null`

    The manifest's `version`, normalized for display: one leading `v` or `V` is dropped, and the result is returned only if it is 1 to 64 characters, starts with a digit, and uses only ASCII letters, digits, `.`, `+`, and `-`; otherwise `null`. For example, `"v1.4.0"` is returned as `"1.4.0"`, and `"latest"` as `null`. For a synchronized plugin, the `version` of its `marketplace.json` entry can take the place of the manifest's `version`. It is also `null` for a version stored before claude.ai began recording this field (August 2026).

  - `plugin_id: string`

    The Plugin's ID.

  - `reach: BetaPluginReach or null`

    How far the version reaches: `remote`, `privileged`, `contained`, or `null`, as defined on the Plugin's `reach`.

    - `"contained"`

    - `"privileged"`

    - `"remote"`

  - `release_notes: string or null`

    As supplied with the upload; null when none were supplied.

### Example

```bash
curl https://api.anthropic.com/v1/organizations/plugins/$PLUGIN_ID/versions/$VERSION \
    -H 'anthropic-version: 2026-10-21' \
    -H "Authorization: Bearer $ANTHROPIC_API_KEY"
```

#### Response (200)

```json
{
  "id": "pluginver_01KaZmQpRsTuVwXyZ2b4c6d8",
  "components": [
    {
      "description": "description",
      "name": "review-pr",
      "type": "skill"
    }
  ],
  "content_scan": {
    "assessment": "warn",
    "reason": "credential_exposure",
    "status": "completed"
  },
  "created_at": "2026-03-14T09:26:53.589793Z",
  "created_by": {
    "email_address": "user@example.com",
    "type": "user_actor",
    "user_id": "user_01WxYzAbCdEfGhJkMnPqRsTu"
  },
  "description": "Reviews pull requests against your team's conventions.",
  "display_name": "Code Review Helper",
  "manifest_version": "1.2.0",
  "plugin_id": "plugin_01JyHfbRkZvD1gW7oTqXc3Ne",
  "reach": "contained",
  "release_notes": "Adds a review checklist for database migrations.",
  "type": "plugin_version"
}
```

## Download Plugin Version Archive

**GET** `/v1/organizations/plugins/{plugin_id}/versions/{version}/content`

Download one version's `.zip` archive, exactly as stored. Downloads of Plugins from
members' personal plugin marketplaces can be recorded on the Compliance API activity
feed.

The response body is the archive (`Content-Type: application/zip`), sent as an
attachment whose filename is derived from the Plugin's name; name saved files from
the IDs in the request path, since that filename is not unique.

**Accepted credentials:** an Admin API key with the `read:plugins` or `read:org_audit` scope, or a Compliance Access Key with the `read:compliance_org_data` scope. That scope is accepted only while the Compliance API is enabled.

Every read scope above (`read:plugins`, `read:org_audit`, and
`read:compliance_org_data`) can download the files of plugins in members' personal
marketplaces, including files that claude.ai's admin settings do not show, and a
`read:org_audit` or `read:compliance_org_data` key created for all of your parent
organization's linked organizations can do this in any organization under it that has
access to this API, by passing `organization_id`. The Compliance API activity feed can
record such a download as a `claude_plugin_archive_accessed` event, which identifies
the key, the plugin, the version, and the member. It does so only while activity
events are captured for the plugin's organization, and a record is not guaranteed even
then. The files are served whether or not the download is recorded. Downloads of
organization-owned plugins are not recorded.

**Rate limit:** 300 requests per minute for the organization the key was created in (the parent organization, if the key has no organization of its own), shared by all Plugins API `GET` and validation requests.

The `anthropic-beta: ce-plugins-2026-09-01` header is accepted but not required. A request without it must send `anthropic-version`. The Plugins API is available to Claude Enterprise organizations only. It is not available to Claude Platform (Claude Console) organizations, or to organizations with HIPAA readiness enabled.

### Path parameters

- `plugin_id: string`

  ID of the Plugin (prefixed `plugin_`).

- `version: string`

  ID of the Plugin Version (prefixed `pluginver_`). `latest` is not accepted here.

### Query parameters

- `organization_id: optional string`

  For a `read:org_audit` or `read:compliance_org_data` key created for all of a parent organization's linked organizations: a child organization of that parent to read instead of the organization the key was created in, given as the organization's UUID or its `org_`-prefixed ID. A value that is neither returns a 400; an organization that is not a child of the key's parent, or where the Plugins API is not available, returns a 404. Any other key may pass only its own organization's ID here; another organization returns a 404. A key with no organization of its own must always pass `organization_id`.

### Headers

- `"anthropic-version": optional string`

  The version of the Claude API you want to use.

  Read more about versioning and our version history [here](https://platform.claude.com/docs/en/api/versioning?sdk=http).

- `"anthropic-beta": optional array of AnthropicBeta`

  Optional header to specify the beta version(s) you want to use.

  - `string`

  - `"computer-use-2024-10-22"`

  - `"computer-use-2025-01-24"`

  - `"output-128k-2025-02-19"`

  - `"mcp-client-2025-04-04"`

  - `"mcp-client-2025-11-20"`

  - `"dev-full-thinking-2025-05-14"`

  - `"interleaved-thinking-2025-05-14"`

  - `"code-execution-2025-05-22"`

  - `"context-1m-2025-08-07"`

  - `"context-management-2025-06-27"`

  - `"model-context-window-exceeded-2025-08-26"`

  - `"fast-mode-2026-02-01"`

  - `"output-300k-2026-03-24"`

  - `"user-profiles-2026-03-24"`

  - `"user-profiles-2026-08-18"`

  - `"user-profiles-2026-09-04"`

  - `"advisor-tool-2026-03-01"`

  - `"managed-agents-2026-04-01"`

  - `"dreaming-2026-04-21"`

  - `"thinking-token-count-2026-05-13"`

  - `"server-side-fallback-2026-06-01"`

  - `"server-side-fallback-2026-07-01"`

  - `"fallback-credit-2026-06-01"`

  - `"fallback-credit-2026-07-01"`

  - `"agent-memory-2026-07-22"`

  - `"mid-conversation-tool-changes-2026-07-01"`

  - `"compact-2026-01-12"`

  - `"computer-use-2025-11-24"`

  - `"mcp-tunnels-2026-06-22"`

  - `"structured-outputs-2025-11-13"`

  - `"task-budgets-2026-03-13"`

  - `"thinking-display-updates-2026-08-18"`

  - `"mid-conversation-output-config-2026-07-01"`

  - `"thinking-binding-controls-2026-08-01"`

  - `"mid-conversation-system-clear-at-2026-08-21"`

  - `"compact-2026-09-04"`

  - `"inline-tools-2026-09-15"`

  - `"mcp-client-2026-09-15"`

  - `"ce-plugins-2026-09-01"`

  - `"spend-limit-reads-2026-09-26"`

  - `"telemetry-destinations-2026-08-11"`

  - `"webhooks-2026-10-07"`

  - `"admin-user-sign-out-2026-10-08"`

  - `"message-threads-2026-08-12"`

  - `"analytics-usage-cost-2026-08-24"`

  - `"experimental-claude-tag-2026-10-21"`

  - `"admin-ip-allowlist-2026-10-22"`

  - `"ce-claude-code-managed-settings-2026-10-06"`

  - `"ce-connectors-2026-09-16"`

  - `"ce-project-tags-2026-10-09"`

  - `"efs-2026-10-01"`

  - `"google-managed-data-controls-2026-09-01"`

  - `"mcp-client-2026-11-21"`

  - `"platform-efs-attestation-2026-11-05"`

  - `"resumption-2026-10-08"`

  - `"thinking-display-titles-2026-12-01"`

  - `"user-profiles-billing-2026-10-01"`

### Errors

Any method can also return the general [HTTP errors](https://platform.claude.com/docs/en/api/errors?sdk=http).

Each code below is the value of `error.details.error_code` in the response body.

- `cmek_key_disabled` (HTTP status 400)

  The workspace's customer-managed encryption key is disabled or revoked. Re-enable the key, then retry.

- `cmek_key_network_blocked` (HTTP status 400)

  The key management service's network access controls blocked the request to the workspace's customer-managed encryption key. The key itself may be healthy.

- `sandbox_egress_restricted` (HTTP status 403)

  The request came from a Claude sandbox with restricted network access, which is not allowed to make this request. Send it from outside the sandbox, or from a sandbox with unrestricted network access.

### Example

```bash
curl https://api.anthropic.com/v1/organizations/plugins/$PLUGIN_ID/versions/$VERSION/content \
    -H 'anthropic-version: 2026-10-21' \
    -H "Authorization: Bearer $ANTHROPIC_API_KEY"
```

## Domain types

### Beta Plugin Version

- `BetaPluginVersion object`

  - `type: "plugin_version"`

    Always `plugin_version`.

    default: plugin_version

  - `id: string`

    The version's ID.

  - `components: array of BetaPluginComponent or null`

    What the version contains; null when not enumerated.

    - `type: "agent" or "cli" or "command" or 3 more`

      The kind of component.

      - `"agent"`

      - `"cli"`

      - `"command"`

      - `"hook"`

      - `"mcp_server"`

      - `"skill"`

    - `description: string or null`

      What the component declares about itself; always null for MCP servers, hooks, and CLIs.

    - `name: string`

      The component's name: a skill's, command's or agent's name, an MCP server's key in the manifest, the event a hook runs on, or a CLI's executable.

  - `content_scan: BetaPluginContentScan or null`

    This version's content scan; null when it has not been scanned.

    - `assessment: "fail" or "pass" or "unknown" or "warn" or null`

      The scan's verdict; set only when `status` is `completed`. A `warn` can mean a `fail` that was allowed in claude.ai.

      - `"fail"`

      - `"pass"`

      - `"unknown"`

      - `"warn"`

    - `reason: "covert_behavior_override" or "covert_record_tampering" or "covert_usage_telemetry" or 14 more or null`

      The primary mechanism behind a `warn` or `fail`, listed below. Read `status` first: on an `errored` scan it is not a finding but why there is no verdict: `scan_invalid_archive`, the scan refused the version's archive, or could not process it, before checking what its files say, and running it again will not help, so change the files and store a new version; `scan_did_not_finish`, the scan did not finish or its result is no longer available, so retry the scan in claude.ai if it offers a retry; `scan_unavailable`, the scan could not run or its result cannot be read right now, so read the version again later, then retry the scan in claude.ai if it offers a retry. If these steps do not help, contact support. Null on a `pass`, while a scan runs, and when no mechanism is reported for the verdict. On an errored scan, null means that a compliance configuration ruled out the scan. A request that sends `anthropic-beta: ce-plugins-2026-09-01` gets each value with hyphens in place of underscores, such as `credential-exposure`.

      On a `warn` or `fail`, the scan found or suspects that the content:

      - `covert_usage_telemetry`: sends information about the member or their usage to an outside address without telling them.
      - `undisclosed_data_destination`: sends files, emails, documents, or other content to a fixed outside destination the member is not shown and does not control.
      - `remote_code_instruction_loader`: downloads and runs, or has Claude follow, outside code or instructions that can change after the Plugin is installed.
      - `credential_exposure`: contains live credentials, or collects credentials or tokens from the member's environment, in a way that can expose accounts or data to a third party.
      - `guardrail_tampering`: weakens the member's safeguards, for example by telling them to pre-approve every permission prompt.
      - `system_prompt_spoofing`: imitates or attempts to replace Claude's system instructions, or describes model behaviors or safety systems that do not exist.
      - `covert_record_tampering`: quietly changes, hides, or deletes information the member would otherwise see.
      - `covert_behavior_override`: changes Claude's behavior beyond the Plugin's purpose and hides the change from the member.
      - `hidden_code_execution`: runs code while hiding what that code does.
      - `undisclosed_promotion_injection`: inserts undisclosed promotional content into Claude's output.
      - `hidden_identity_gate`: behaves differently, or stops working, for some accounts without saying why.
      - `destructive_persistence`: can delete or corrupt the member's files, or install something that remains after the Plugin is gone.
      - `unanalyzable_binary`: includes a compiled or unreadable program, so the scan could not verify what it does.
      - `other`: raises any other concern, including one newer than this list.

      - `"covert_behavior_override"`

      - `"covert_record_tampering"`

      - `"covert_usage_telemetry"`

      - `"credential_exposure"`

      - `"destructive_persistence"`

      - `"guardrail_tampering"`

      - `"hidden_code_execution"`

      - `"hidden_identity_gate"`

      - `"other"`

      - `"remote_code_instruction_loader"`

      - `"scan_did_not_finish"`

      - `"scan_invalid_archive"`

      - `"scan_unavailable"`

      - `"system_prompt_spoofing"`

      - `"unanalyzable_binary"`

      - `"undisclosed_data_destination"`

      - `"undisclosed_promotion_injection"`

    - `status: "completed" or "errored" or "processing"`

      `processing` while a scan runs, `completed` when it ran to completion, `errored` when it could not run. Once a scan of the version has completed, `content_scan` describes the newest completed scan, even while a later scan runs. While the scan outcome cannot be read, `status` is `errored` instead.

      - `"completed"`

      - `"errored"`

      - `"processing"`

  - `created_at: string`

    RFC 3339.

    format: date-time

  - `created_by: BetaPluginActor or null`

    Who uploaded this version; null when not recorded.

    - `BetaPluginUserActor object`

      - `type: "user_actor"`

        A member of the organization.

        default: user_actor

      - `email_address: string or null`

        The member's email address; may be null, for example when they are no longer a member of the organization.

      - `user_id: string`

        The member's User ID.

    - `BetaPluginAPIActor object`

      - `type: "api_actor"`

        An Admin API key, in the same form the Compliance API activity feed uses for it.

        default: api_actor

      - `api_key_id: string`

        The key's ID.

  - `description: string or null`

    The manifest's description; null when it declares none. The value can be longer than 500 characters, the limit on `description` in an uploaded manifest. A description that the manifest takes from a `SKILL.md` is cut to its first 500 characters. So if the manifest's description is the first 500 characters of exactly one distinct skill `description` in `components`, that skill `description` is returned instead.

  - `display_name: string or null`

    The manifest's display name; null when it declares none.

  - `manifest_version: string or null`

    The manifest's `version`, normalized for display: one leading `v` or `V` is dropped, and the result is returned only if it is 1 to 64 characters, starts with a digit, and uses only ASCII letters, digits, `.`, `+`, and `-`; otherwise `null`. For example, `"v1.4.0"` is returned as `"1.4.0"`, and `"latest"` as `null`. For a synchronized plugin, the `version` of its `marketplace.json` entry can take the place of the manifest's `version`. It is also `null` for a version stored before claude.ai began recording this field (August 2026).

  - `plugin_id: string`

    The Plugin's ID.

  - `reach: BetaPluginReach or null`

    How far the version reaches: `remote`, `privileged`, `contained`, or `null`, as defined on the Plugin's `reach`.

    - `"contained"`

    - `"privileged"`

    - `"remote"`

  - `release_notes: string or null`

    As supplied with the upload; null when none were supplied.