---
title: Webhooks
url: https://platform.claude.com/docs/en/api/beta/organization/webhooks
---

# Webhooks

## Create Organization Webhook Endpoint

**POST** `/v1/organizations/webhooks`

Create an organization webhook endpoint.

An organization webhook endpoint belongs to the organization rather than to one of its workspaces. An organization can have at most 32 organization
webhook endpoints, enabled or disabled.

The response includes the endpoint's signing secret. No read returns it, so store
it when you receive it.

Every request must include the beta header `anthropic-beta: webhooks-2026-10-07`. A request without it returns `404`, exactly as if this API did not exist. Anthropic turns organization webhook endpoints on for each organization; until yours is on, requests also return `404`. Organization webhook endpoints are in beta and are not available to organizations with HIPAA readiness enabled.

### Headers

- `"anthropic-version": optional string`

  The version of the Claude API you want to use.

  Read more about versioning and our version history [here](https://platform.claude.com/docs/en/api/versioning?sdk=http).

- `"anthropic-beta": array of AnthropicBeta`

  This endpoint is in beta: requests must send `webhooks-2026-10-07` in this header.

  - `string`

  - `"computer-use-2024-10-22"`

  - `"computer-use-2025-01-24"`

  - `"output-128k-2025-02-19"`

  - `"mcp-client-2025-04-04"`

  - `"mcp-client-2025-11-20"`

  - `"dev-full-thinking-2025-05-14"`

  - `"interleaved-thinking-2025-05-14"`

  - `"code-execution-2025-05-22"`

  - `"context-1m-2025-08-07"`

  - `"context-management-2025-06-27"`

  - `"model-context-window-exceeded-2025-08-26"`

  - `"fast-mode-2026-02-01"`

  - `"output-300k-2026-03-24"`

  - `"user-profiles-2026-03-24"`

  - `"user-profiles-2026-08-18"`

  - `"user-profiles-2026-09-04"`

  - `"advisor-tool-2026-03-01"`

  - `"managed-agents-2026-04-01"`

  - `"dreaming-2026-04-21"`

  - `"thinking-token-count-2026-05-13"`

  - `"server-side-fallback-2026-06-01"`

  - `"server-side-fallback-2026-07-01"`

  - `"fallback-credit-2026-06-01"`

  - `"fallback-credit-2026-07-01"`

  - `"agent-memory-2026-07-22"`

  - `"mid-conversation-tool-changes-2026-07-01"`

  - `"compact-2026-01-12"`

  - `"computer-use-2025-11-24"`

  - `"mcp-tunnels-2026-06-22"`

  - `"structured-outputs-2025-11-13"`

  - `"task-budgets-2026-03-13"`

  - `"thinking-display-updates-2026-08-18"`

  - `"mid-conversation-output-config-2026-07-01"`

  - `"thinking-binding-controls-2026-08-01"`

  - `"mid-conversation-system-clear-at-2026-08-21"`

  - `"compact-2026-09-04"`

  - `"inline-tools-2026-09-15"`

  - `"mcp-client-2026-09-15"`

  - `"ce-plugins-2026-09-01"`

  - `"spend-limit-reads-2026-09-26"`

  - `"telemetry-destinations-2026-08-11"`

  - `"webhooks-2026-10-07"`

  - `"admin-user-sign-out-2026-10-08"`

  - `"message-threads-2026-08-12"`

  - `"analytics-usage-cost-2026-08-24"`

  - `"experimental-claude-tag-2026-10-21"`

  - `"admin-ip-allowlist-2026-10-22"`

  - `"ce-claude-code-managed-settings-2026-10-06"`

  - `"ce-connectors-2026-09-16"`

  - `"ce-project-tags-2026-10-09"`

  - `"efs-2026-10-01"`

  - `"google-managed-data-controls-2026-09-01"`

  - `"mcp-client-2026-11-21"`

  - `"platform-efs-attestation-2026-11-05"`

  - `"resumption-2026-10-08"`

  - `"thinking-display-titles-2026-12-01"`

  - `"user-profiles-billing-2026-10-01"`

### Body parameters

- `enabled_events: array of "external_key.failed" or "external_key.recovered" or "external_storage.failed" or 4 more`

  The event types to deliver to the endpoint. Must list at least one.

  - `"external_key.failed"`

  - `"external_key.recovered"`

  - `"external_storage.failed"`

  - `"external_storage.recovered"`

  - `"user_profile.enforcement_action_opened"`

  - `"user_profile.enforcement_action_resolved"`

  - `"user_profile.program_status_updated"`

- `url: string`

  The HTTPS URL that deliveries are sent to.

  minLength: 1

- `description: optional string`

  Notes about the endpoint.

- `name: optional string`

  A short label for the endpoint.

### Returns

- `BetaNewOrganizationWebhookEndpoint object`

  A new organization webhook endpoint, with its signing secret.

  - `id: string`

    ID of the webhook endpoint.

  - `created_at: string`

    When the endpoint was created, in RFC 3339 format.

    format: date-time

  - `description: string`

    Notes about the endpoint. An empty string when none were given.

  - `disabled_reason: string`

    Why Anthropic disabled the endpoint automatically. An empty string when the endpoint is enabled, or when you disabled it.

  - `enabled_events: array of "external_key.failed" or "external_key.recovered" or "external_storage.failed" or 4 more`

    The event types delivered to the endpoint.

    - `"external_key.failed"`

    - `"external_key.recovered"`

    - `"external_storage.failed"`

    - `"external_storage.recovered"`

    - `"user_profile.enforcement_action_opened"`

    - `"user_profile.enforcement_action_resolved"`

    - `"user_profile.program_status_updated"`

  - `name: string`

    A short label for the endpoint. An empty string when none was given.

  - `signing_secret: string`

    The secret Anthropic signs deliveries to the endpoint with (prefix `whsec_`). No other response returns it, so store it now. To replace it, regenerate the signing secret.

  - `state: BetaOrganizationWebhookEndpointState`

    Whether deliveries are sent to the endpoint.

    - `"disabled"`

    - `"enabled"`

  - `updated_at: string`

    When the endpoint was last changed, in RFC 3339 format.

    format: date-time

  - `url: string`

    The HTTPS URL that deliveries are sent to.

### Example

```bash
curl https://api.anthropic.com/v1/organizations/webhooks \
    -H 'Content-Type: application/json' \
    -H 'anthropic-version: 2026-10-21' \
    -H 'anthropic-beta: webhooks-2026-10-07' \
    -H "Authorization: Bearer $ANTHROPIC_API_KEY" \
    -d '{
          "enabled_events": [
            "user_profile.enforcement_action_opened",
            "user_profile.enforcement_action_resolved"
          ],
          "url": "https://example.com/anthropic-webhooks",
          "name": "Enforcement actions"
        }'
```

#### Response (200)

```json
{
  "id": "id",
  "created_at": "2019-12-27T18:11:19.117Z",
  "description": "description",
  "disabled_reason": "disabled_reason",
  "enabled_events": [
    "external_key.failed"
  ],
  "name": "name",
  "signing_secret": "signing_secret",
  "state": "disabled",
  "updated_at": "2019-12-27T18:11:19.117Z",
  "url": "url"
}
```

## List Organization Webhook Endpoints

**GET** `/v1/organizations/webhooks`

List the organization's webhook endpoints.

An organization webhook endpoint belongs to the organization rather than to one of its workspaces. The list does not include webhook endpoints that
belong to a workspace.

Every request must include the beta header `anthropic-beta: webhooks-2026-10-07`. A request without it returns `404`, exactly as if this API did not exist. Anthropic turns organization webhook endpoints on for each organization; until yours is on, requests also return `404`. Organization webhook endpoints are in beta and are not available to organizations with HIPAA readiness enabled.

### Query parameters

- `after_id: optional string`

  ID of the object to use as a cursor for pagination. When provided, returns the page of results immediately after this object.

- `before_id: optional string`

  ID of a webhook endpoint to use as a cursor. Returns the first `limit` endpoints that come before it in list order, not the `limit` endpoints just before it.

- `limit: optional number`

  Number of items to return per page, up to `100`. The default, `0`, means `20`.

  default: 0, minimum: 0, maximum: 100

- `order: optional "asc" or "desc"`

  Sort order by `created_at`. Defaults to `desc`, newest first.

  - `"asc"`

  - `"desc"`

### Headers

- `"anthropic-version": optional string`

  The version of the Claude API you want to use.

  Read more about versioning and our version history [here](https://platform.claude.com/docs/en/api/versioning?sdk=http).

- `"anthropic-beta": array of AnthropicBeta`

  This endpoint is in beta: requests must send `webhooks-2026-10-07` in this header.

  - `string`

  - `"computer-use-2024-10-22"`

  - `"computer-use-2025-01-24"`

  - `"output-128k-2025-02-19"`

  - `"mcp-client-2025-04-04"`

  - `"mcp-client-2025-11-20"`

  - `"dev-full-thinking-2025-05-14"`

  - `"interleaved-thinking-2025-05-14"`

  - `"code-execution-2025-05-22"`

  - `"context-1m-2025-08-07"`

  - `"context-management-2025-06-27"`

  - `"model-context-window-exceeded-2025-08-26"`

  - `"fast-mode-2026-02-01"`

  - `"output-300k-2026-03-24"`

  - `"user-profiles-2026-03-24"`

  - `"user-profiles-2026-08-18"`

  - `"user-profiles-2026-09-04"`

  - `"advisor-tool-2026-03-01"`

  - `"managed-agents-2026-04-01"`

  - `"dreaming-2026-04-21"`

  - `"thinking-token-count-2026-05-13"`

  - `"server-side-fallback-2026-06-01"`

  - `"server-side-fallback-2026-07-01"`

  - `"fallback-credit-2026-06-01"`

  - `"fallback-credit-2026-07-01"`

  - `"agent-memory-2026-07-22"`

  - `"mid-conversation-tool-changes-2026-07-01"`

  - `"compact-2026-01-12"`

  - `"computer-use-2025-11-24"`

  - `"mcp-tunnels-2026-06-22"`

  - `"structured-outputs-2025-11-13"`

  - `"task-budgets-2026-03-13"`

  - `"thinking-display-updates-2026-08-18"`

  - `"mid-conversation-output-config-2026-07-01"`

  - `"thinking-binding-controls-2026-08-01"`

  - `"mid-conversation-system-clear-at-2026-08-21"`

  - `"compact-2026-09-04"`

  - `"inline-tools-2026-09-15"`

  - `"mcp-client-2026-09-15"`

  - `"ce-plugins-2026-09-01"`

  - `"spend-limit-reads-2026-09-26"`

  - `"telemetry-destinations-2026-08-11"`

  - `"webhooks-2026-10-07"`

  - `"admin-user-sign-out-2026-10-08"`

  - `"message-threads-2026-08-12"`

  - `"analytics-usage-cost-2026-08-24"`

  - `"experimental-claude-tag-2026-10-21"`

  - `"admin-ip-allowlist-2026-10-22"`

  - `"ce-claude-code-managed-settings-2026-10-06"`

  - `"ce-connectors-2026-09-16"`

  - `"ce-project-tags-2026-10-09"`

  - `"efs-2026-10-01"`

  - `"google-managed-data-controls-2026-09-01"`

  - `"mcp-client-2026-11-21"`

  - `"platform-efs-attestation-2026-11-05"`

  - `"resumption-2026-10-08"`

  - `"thinking-display-titles-2026-12-01"`

  - `"user-profiles-billing-2026-10-01"`

### Returns

- `data: array of BetaOrganizationWebhookEndpoint`

  The organization webhook endpoints on this page.

  - `id: string`

    ID of the webhook endpoint.

  - `created_at: string`

    When the endpoint was created, in RFC 3339 format.

    format: date-time

  - `description: string`

    Notes about the endpoint. An empty string when none were given.

  - `disabled_reason: string`

    Why Anthropic disabled the endpoint automatically. An empty string when the endpoint is enabled, or when you disabled it.

  - `enabled_events: array of "external_key.failed" or "external_key.recovered" or "external_storage.failed" or 4 more`

    The event types delivered to the endpoint.

    - `"external_key.failed"`

    - `"external_key.recovered"`

    - `"external_storage.failed"`

    - `"external_storage.recovered"`

    - `"user_profile.enforcement_action_opened"`

    - `"user_profile.enforcement_action_resolved"`

    - `"user_profile.program_status_updated"`

  - `name: string`

    A short label for the endpoint. An empty string when none was given.

  - `state: BetaOrganizationWebhookEndpointState`

    Whether deliveries are sent to the endpoint.

    - `"disabled"`

    - `"enabled"`

  - `updated_at: string`

    When the endpoint was last changed, in RFC 3339 format.

    format: date-time

  - `url: string`

    The HTTPS URL that deliveries are sent to.

- `has_more: boolean`

  Whether more endpoints follow this page in list order. With `before_id`, only endpoints before the cursor count.

- `first_id: optional string or null`

  First ID in the `data` list.

- `last_id: optional string or null`

  Last ID in the `data` list. Can be used as the `after_id` for the next page.

### Example

```bash
curl https://api.anthropic.com/v1/organizations/webhooks \
    -H 'anthropic-version: 2026-10-21' \
    -H 'anthropic-beta: webhooks-2026-10-07' \
    -H "Authorization: Bearer $ANTHROPIC_API_KEY"
```

#### Response (200)

```json
{
  "data": [
    {
      "id": "id",
      "created_at": "2019-12-27T18:11:19.117Z",
      "description": "description",
      "disabled_reason": "disabled_reason",
      "enabled_events": [
        "external_key.failed"
      ],
      "name": "name",
      "state": "disabled",
      "updated_at": "2019-12-27T18:11:19.117Z",
      "url": "url"
    }
  ],
  "has_more": true,
  "first_id": "first_id",
  "last_id": "last_id"
}
```

## Get Organization Webhook Endpoint

**GET** `/v1/organizations/webhooks/{webhook_endpoint_id}`

Retrieve an organization webhook endpoint by ID.

Every request must include the beta header `anthropic-beta: webhooks-2026-10-07`. A request without it returns `404`, exactly as if this API did not exist. Anthropic turns organization webhook endpoints on for each organization; until yours is on, requests also return `404`. Organization webhook endpoints are in beta and are not available to organizations with HIPAA readiness enabled.

### Path parameters

- `webhook_endpoint_id: string`

  ID of the webhook endpoint.

  maxLength: 2048

### Headers

- `"anthropic-version": optional string`

  The version of the Claude API you want to use.

  Read more about versioning and our version history [here](https://platform.claude.com/docs/en/api/versioning?sdk=http).

- `"anthropic-beta": array of AnthropicBeta`

  This endpoint is in beta: requests must send `webhooks-2026-10-07` in this header.

  - `string`

  - `"computer-use-2024-10-22"`

  - `"computer-use-2025-01-24"`

  - `"output-128k-2025-02-19"`

  - `"mcp-client-2025-04-04"`

  - `"mcp-client-2025-11-20"`

  - `"dev-full-thinking-2025-05-14"`

  - `"interleaved-thinking-2025-05-14"`

  - `"code-execution-2025-05-22"`

  - `"context-1m-2025-08-07"`

  - `"context-management-2025-06-27"`

  - `"model-context-window-exceeded-2025-08-26"`

  - `"fast-mode-2026-02-01"`

  - `"output-300k-2026-03-24"`

  - `"user-profiles-2026-03-24"`

  - `"user-profiles-2026-08-18"`

  - `"user-profiles-2026-09-04"`

  - `"advisor-tool-2026-03-01"`

  - `"managed-agents-2026-04-01"`

  - `"dreaming-2026-04-21"`

  - `"thinking-token-count-2026-05-13"`

  - `"server-side-fallback-2026-06-01"`

  - `"server-side-fallback-2026-07-01"`

  - `"fallback-credit-2026-06-01"`

  - `"fallback-credit-2026-07-01"`

  - `"agent-memory-2026-07-22"`

  - `"mid-conversation-tool-changes-2026-07-01"`

  - `"compact-2026-01-12"`

  - `"computer-use-2025-11-24"`

  - `"mcp-tunnels-2026-06-22"`

  - `"structured-outputs-2025-11-13"`

  - `"task-budgets-2026-03-13"`

  - `"thinking-display-updates-2026-08-18"`

  - `"mid-conversation-output-config-2026-07-01"`

  - `"thinking-binding-controls-2026-08-01"`

  - `"mid-conversation-system-clear-at-2026-08-21"`

  - `"compact-2026-09-04"`

  - `"inline-tools-2026-09-15"`

  - `"mcp-client-2026-09-15"`

  - `"ce-plugins-2026-09-01"`

  - `"spend-limit-reads-2026-09-26"`

  - `"telemetry-destinations-2026-08-11"`

  - `"webhooks-2026-10-07"`

  - `"admin-user-sign-out-2026-10-08"`

  - `"message-threads-2026-08-12"`

  - `"analytics-usage-cost-2026-08-24"`

  - `"experimental-claude-tag-2026-10-21"`

  - `"admin-ip-allowlist-2026-10-22"`

  - `"ce-claude-code-managed-settings-2026-10-06"`

  - `"ce-connectors-2026-09-16"`

  - `"ce-project-tags-2026-10-09"`

  - `"efs-2026-10-01"`

  - `"google-managed-data-controls-2026-09-01"`

  - `"mcp-client-2026-11-21"`

  - `"platform-efs-attestation-2026-11-05"`

  - `"resumption-2026-10-08"`

  - `"thinking-display-titles-2026-12-01"`

  - `"user-profiles-billing-2026-10-01"`

### Returns

- `BetaOrganizationWebhookEndpoint object`

  A webhook endpoint that belongs to the organization rather than to one of
  its workspaces.

  - `id: string`

    ID of the webhook endpoint.

  - `created_at: string`

    When the endpoint was created, in RFC 3339 format.

    format: date-time

  - `description: string`

    Notes about the endpoint. An empty string when none were given.

  - `disabled_reason: string`

    Why Anthropic disabled the endpoint automatically. An empty string when the endpoint is enabled, or when you disabled it.

  - `enabled_events: array of "external_key.failed" or "external_key.recovered" or "external_storage.failed" or 4 more`

    The event types delivered to the endpoint.

    - `"external_key.failed"`

    - `"external_key.recovered"`

    - `"external_storage.failed"`

    - `"external_storage.recovered"`

    - `"user_profile.enforcement_action_opened"`

    - `"user_profile.enforcement_action_resolved"`

    - `"user_profile.program_status_updated"`

  - `name: string`

    A short label for the endpoint. An empty string when none was given.

  - `state: BetaOrganizationWebhookEndpointState`

    Whether deliveries are sent to the endpoint.

    - `"disabled"`

    - `"enabled"`

  - `updated_at: string`

    When the endpoint was last changed, in RFC 3339 format.

    format: date-time

  - `url: string`

    The HTTPS URL that deliveries are sent to.

### Example

```bash
curl https://api.anthropic.com/v1/organizations/webhooks/$WEBHOOK_ENDPOINT_ID \
    -H 'anthropic-version: 2026-10-21' \
    -H 'anthropic-beta: webhooks-2026-10-07' \
    -H "Authorization: Bearer $ANTHROPIC_API_KEY"
```

#### Response (200)

```json
{
  "id": "id",
  "created_at": "2019-12-27T18:11:19.117Z",
  "description": "description",
  "disabled_reason": "disabled_reason",
  "enabled_events": [
    "external_key.failed"
  ],
  "name": "name",
  "state": "disabled",
  "updated_at": "2019-12-27T18:11:19.117Z",
  "url": "url"
}
```

## Update Organization Webhook Endpoint

**POST** `/v1/organizations/webhooks/{webhook_endpoint_id}`

Update an organization webhook endpoint. Only the fields you send are changed.

Every request must include the beta header `anthropic-beta: webhooks-2026-10-07`. A request without it returns `404`, exactly as if this API did not exist. Anthropic turns organization webhook endpoints on for each organization; until yours is on, requests also return `404`. Organization webhook endpoints are in beta and are not available to organizations with HIPAA readiness enabled.

### Path parameters

- `webhook_endpoint_id: string`

  ID of the webhook endpoint.

  maxLength: 2048

### Headers

- `"anthropic-version": optional string`

  The version of the Claude API you want to use.

  Read more about versioning and our version history [here](https://platform.claude.com/docs/en/api/versioning?sdk=http).

- `"anthropic-beta": array of AnthropicBeta`

  This endpoint is in beta: requests must send `webhooks-2026-10-07` in this header.

  - `string`

  - `"computer-use-2024-10-22"`

  - `"computer-use-2025-01-24"`

  - `"output-128k-2025-02-19"`

  - `"mcp-client-2025-04-04"`

  - `"mcp-client-2025-11-20"`

  - `"dev-full-thinking-2025-05-14"`

  - `"interleaved-thinking-2025-05-14"`

  - `"code-execution-2025-05-22"`

  - `"context-1m-2025-08-07"`

  - `"context-management-2025-06-27"`

  - `"model-context-window-exceeded-2025-08-26"`

  - `"fast-mode-2026-02-01"`

  - `"output-300k-2026-03-24"`

  - `"user-profiles-2026-03-24"`

  - `"user-profiles-2026-08-18"`

  - `"user-profiles-2026-09-04"`

  - `"advisor-tool-2026-03-01"`

  - `"managed-agents-2026-04-01"`

  - `"dreaming-2026-04-21"`

  - `"thinking-token-count-2026-05-13"`

  - `"server-side-fallback-2026-06-01"`

  - `"server-side-fallback-2026-07-01"`

  - `"fallback-credit-2026-06-01"`

  - `"fallback-credit-2026-07-01"`

  - `"agent-memory-2026-07-22"`

  - `"mid-conversation-tool-changes-2026-07-01"`

  - `"compact-2026-01-12"`

  - `"computer-use-2025-11-24"`

  - `"mcp-tunnels-2026-06-22"`

  - `"structured-outputs-2025-11-13"`

  - `"task-budgets-2026-03-13"`

  - `"thinking-display-updates-2026-08-18"`

  - `"mid-conversation-output-config-2026-07-01"`

  - `"thinking-binding-controls-2026-08-01"`

  - `"mid-conversation-system-clear-at-2026-08-21"`

  - `"compact-2026-09-04"`

  - `"inline-tools-2026-09-15"`

  - `"mcp-client-2026-09-15"`

  - `"ce-plugins-2026-09-01"`

  - `"spend-limit-reads-2026-09-26"`

  - `"telemetry-destinations-2026-08-11"`

  - `"webhooks-2026-10-07"`

  - `"admin-user-sign-out-2026-10-08"`

  - `"message-threads-2026-08-12"`

  - `"analytics-usage-cost-2026-08-24"`

  - `"experimental-claude-tag-2026-10-21"`

  - `"admin-ip-allowlist-2026-10-22"`

  - `"ce-claude-code-managed-settings-2026-10-06"`

  - `"ce-connectors-2026-09-16"`

  - `"ce-project-tags-2026-10-09"`

  - `"efs-2026-10-01"`

  - `"google-managed-data-controls-2026-09-01"`

  - `"mcp-client-2026-11-21"`

  - `"platform-efs-attestation-2026-11-05"`

  - `"resumption-2026-10-08"`

  - `"thinking-display-titles-2026-12-01"`

  - `"user-profiles-billing-2026-10-01"`

### Body parameters

- `description: optional string`

  Notes about the endpoint.

- `enabled_events: optional array of "external_key.failed" or "external_key.recovered" or "external_storage.failed" or 4 more`

  The event types to deliver to the endpoint. Replaces the whole set; an empty list leaves it unchanged.

  - `"external_key.failed"`

  - `"external_key.recovered"`

  - `"external_storage.failed"`

  - `"external_storage.recovered"`

  - `"user_profile.enforcement_action_opened"`

  - `"user_profile.enforcement_action_resolved"`

  - `"user_profile.program_status_updated"`

- `name: optional string`

  A short label for the endpoint.

- `state: optional "disabled" or "enabled"`

  `disabled` stops deliveries. `enabled` resumes them and clears `disabled_reason`. Events that happen while the endpoint is disabled are never delivered.

  - `"disabled"`

  - `"enabled"`

- `url: optional string`

  The HTTPS URL that deliveries are sent to.

  minLength: 1

### Returns

- `BetaOrganizationWebhookEndpoint object`

  A webhook endpoint that belongs to the organization rather than to one of
  its workspaces.

  - `id: string`

    ID of the webhook endpoint.

  - `created_at: string`

    When the endpoint was created, in RFC 3339 format.

    format: date-time

  - `description: string`

    Notes about the endpoint. An empty string when none were given.

  - `disabled_reason: string`

    Why Anthropic disabled the endpoint automatically. An empty string when the endpoint is enabled, or when you disabled it.

  - `enabled_events: array of "external_key.failed" or "external_key.recovered" or "external_storage.failed" or 4 more`

    The event types delivered to the endpoint.

    - `"external_key.failed"`

    - `"external_key.recovered"`

    - `"external_storage.failed"`

    - `"external_storage.recovered"`

    - `"user_profile.enforcement_action_opened"`

    - `"user_profile.enforcement_action_resolved"`

    - `"user_profile.program_status_updated"`

  - `name: string`

    A short label for the endpoint. An empty string when none was given.

  - `state: BetaOrganizationWebhookEndpointState`

    Whether deliveries are sent to the endpoint.

    - `"disabled"`

    - `"enabled"`

  - `updated_at: string`

    When the endpoint was last changed, in RFC 3339 format.

    format: date-time

  - `url: string`

    The HTTPS URL that deliveries are sent to.

### Example

```bash
curl https://api.anthropic.com/v1/organizations/webhooks/$WEBHOOK_ENDPOINT_ID \
    -H 'Content-Type: application/json' \
    -H 'anthropic-version: 2026-10-21' \
    -H 'anthropic-beta: webhooks-2026-10-07' \
    -H "Authorization: Bearer $ANTHROPIC_API_KEY" \
    -d '{}'
```

#### Response (200)

```json
{
  "id": "id",
  "created_at": "2019-12-27T18:11:19.117Z",
  "description": "description",
  "disabled_reason": "disabled_reason",
  "enabled_events": [
    "external_key.failed"
  ],
  "name": "name",
  "state": "disabled",
  "updated_at": "2019-12-27T18:11:19.117Z",
  "url": "url"
}
```

## Delete Organization Webhook Endpoint

**DELETE** `/v1/organizations/webhooks/{webhook_endpoint_id}`

Delete an organization webhook endpoint.

Every request must include the beta header `anthropic-beta: webhooks-2026-10-07`. A request without it returns `404`, exactly as if this API did not exist. Anthropic turns organization webhook endpoints on for each organization; until yours is on, requests also return `404`. Organization webhook endpoints are in beta and are not available to organizations with HIPAA readiness enabled.

### Path parameters

- `webhook_endpoint_id: string`

  ID of the webhook endpoint.

  maxLength: 2048

### Headers

- `"anthropic-version": optional string`

  The version of the Claude API you want to use.

  Read more about versioning and our version history [here](https://platform.claude.com/docs/en/api/versioning?sdk=http).

- `"anthropic-beta": array of AnthropicBeta`

  This endpoint is in beta: requests must send `webhooks-2026-10-07` in this header.

  - `string`

  - `"computer-use-2024-10-22"`

  - `"computer-use-2025-01-24"`

  - `"output-128k-2025-02-19"`

  - `"mcp-client-2025-04-04"`

  - `"mcp-client-2025-11-20"`

  - `"dev-full-thinking-2025-05-14"`

  - `"interleaved-thinking-2025-05-14"`

  - `"code-execution-2025-05-22"`

  - `"context-1m-2025-08-07"`

  - `"context-management-2025-06-27"`

  - `"model-context-window-exceeded-2025-08-26"`

  - `"fast-mode-2026-02-01"`

  - `"output-300k-2026-03-24"`

  - `"user-profiles-2026-03-24"`

  - `"user-profiles-2026-08-18"`

  - `"user-profiles-2026-09-04"`

  - `"advisor-tool-2026-03-01"`

  - `"managed-agents-2026-04-01"`

  - `"dreaming-2026-04-21"`

  - `"thinking-token-count-2026-05-13"`

  - `"server-side-fallback-2026-06-01"`

  - `"server-side-fallback-2026-07-01"`

  - `"fallback-credit-2026-06-01"`

  - `"fallback-credit-2026-07-01"`

  - `"agent-memory-2026-07-22"`

  - `"mid-conversation-tool-changes-2026-07-01"`

  - `"compact-2026-01-12"`

  - `"computer-use-2025-11-24"`

  - `"mcp-tunnels-2026-06-22"`

  - `"structured-outputs-2025-11-13"`

  - `"task-budgets-2026-03-13"`

  - `"thinking-display-updates-2026-08-18"`

  - `"mid-conversation-output-config-2026-07-01"`

  - `"thinking-binding-controls-2026-08-01"`

  - `"mid-conversation-system-clear-at-2026-08-21"`

  - `"compact-2026-09-04"`

  - `"inline-tools-2026-09-15"`

  - `"mcp-client-2026-09-15"`

  - `"ce-plugins-2026-09-01"`

  - `"spend-limit-reads-2026-09-26"`

  - `"telemetry-destinations-2026-08-11"`

  - `"webhooks-2026-10-07"`

  - `"admin-user-sign-out-2026-10-08"`

  - `"message-threads-2026-08-12"`

  - `"analytics-usage-cost-2026-08-24"`

  - `"experimental-claude-tag-2026-10-21"`

  - `"admin-ip-allowlist-2026-10-22"`

  - `"ce-claude-code-managed-settings-2026-10-06"`

  - `"ce-connectors-2026-09-16"`

  - `"ce-project-tags-2026-10-09"`

  - `"efs-2026-10-01"`

  - `"google-managed-data-controls-2026-09-01"`

  - `"mcp-client-2026-11-21"`

  - `"platform-efs-attestation-2026-11-05"`

  - `"resumption-2026-10-08"`

  - `"thinking-display-titles-2026-12-01"`

  - `"user-profiles-billing-2026-10-01"`

### Returns

- `BetaDeletedOrganizationWebhookEndpoint object`

  A deleted organization webhook endpoint.

  - `type: "webhook_endpoint_deleted"`

    Always `webhook_endpoint_deleted`.

    default: webhook_endpoint_deleted

  - `webhook_endpoint_id: string`

    ID of the deleted webhook endpoint.

  - `id: string`

    **Deprecated**: Use `webhook_endpoint_id` instead; `id` always has the same value.

    ID of the deleted webhook endpoint.

### Errors

Any method can also return the general [HTTP errors](https://platform.claude.com/docs/en/api/errors?sdk=http).

Each code below is the value of `error.details.error_code` in the response body.

- `sandbox_egress_restricted` (HTTP status 403)

  The request came from a Claude sandbox with restricted network access, which is not allowed to make this request. Send it from outside the sandbox, or from a sandbox with unrestricted network access.

### Example

```bash
curl https://api.anthropic.com/v1/organizations/webhooks/$WEBHOOK_ENDPOINT_ID \
    -X DELETE \
    -H 'anthropic-version: 2026-10-21' \
    -H 'anthropic-beta: webhooks-2026-10-07' \
    -H "Authorization: Bearer $ANTHROPIC_API_KEY"
```

#### Response (200)

```json
{
  "id": "id",
  "type": "webhook_endpoint_deleted",
  "webhook_endpoint_id": "webhook_endpoint_id"
}
```

## Regenerate Organization Webhook Endpoint Signing Secret

**POST** `/v1/organizations/webhooks/{webhook_endpoint_id}/regenerate_signing_secret`

Replace an organization webhook endpoint's signing secret. The old secret stops
working immediately. The new secret is returned only in this response.

Every request must include the beta header `anthropic-beta: webhooks-2026-10-07`. A request without it returns `404`, exactly as if this API did not exist. Anthropic turns organization webhook endpoints on for each organization; until yours is on, requests also return `404`. Organization webhook endpoints are in beta and are not available to organizations with HIPAA readiness enabled.

### Path parameters

- `webhook_endpoint_id: string`

  ID of the webhook endpoint.

  maxLength: 2048

### Headers

- `"anthropic-version": optional string`

  The version of the Claude API you want to use.

  Read more about versioning and our version history [here](https://platform.claude.com/docs/en/api/versioning?sdk=http).

- `"anthropic-beta": array of AnthropicBeta`

  This endpoint is in beta: requests must send `webhooks-2026-10-07` in this header.

  - `string`

  - `"computer-use-2024-10-22"`

  - `"computer-use-2025-01-24"`

  - `"output-128k-2025-02-19"`

  - `"mcp-client-2025-04-04"`

  - `"mcp-client-2025-11-20"`

  - `"dev-full-thinking-2025-05-14"`

  - `"interleaved-thinking-2025-05-14"`

  - `"code-execution-2025-05-22"`

  - `"context-1m-2025-08-07"`

  - `"context-management-2025-06-27"`

  - `"model-context-window-exceeded-2025-08-26"`

  - `"fast-mode-2026-02-01"`

  - `"output-300k-2026-03-24"`

  - `"user-profiles-2026-03-24"`

  - `"user-profiles-2026-08-18"`

  - `"user-profiles-2026-09-04"`

  - `"advisor-tool-2026-03-01"`

  - `"managed-agents-2026-04-01"`

  - `"dreaming-2026-04-21"`

  - `"thinking-token-count-2026-05-13"`

  - `"server-side-fallback-2026-06-01"`

  - `"server-side-fallback-2026-07-01"`

  - `"fallback-credit-2026-06-01"`

  - `"fallback-credit-2026-07-01"`

  - `"agent-memory-2026-07-22"`

  - `"mid-conversation-tool-changes-2026-07-01"`

  - `"compact-2026-01-12"`

  - `"computer-use-2025-11-24"`

  - `"mcp-tunnels-2026-06-22"`

  - `"structured-outputs-2025-11-13"`

  - `"task-budgets-2026-03-13"`

  - `"thinking-display-updates-2026-08-18"`

  - `"mid-conversation-output-config-2026-07-01"`

  - `"thinking-binding-controls-2026-08-01"`

  - `"mid-conversation-system-clear-at-2026-08-21"`

  - `"compact-2026-09-04"`

  - `"inline-tools-2026-09-15"`

  - `"mcp-client-2026-09-15"`

  - `"ce-plugins-2026-09-01"`

  - `"spend-limit-reads-2026-09-26"`

  - `"telemetry-destinations-2026-08-11"`

  - `"webhooks-2026-10-07"`

  - `"admin-user-sign-out-2026-10-08"`

  - `"message-threads-2026-08-12"`

  - `"analytics-usage-cost-2026-08-24"`

  - `"experimental-claude-tag-2026-10-21"`

  - `"admin-ip-allowlist-2026-10-22"`

  - `"ce-claude-code-managed-settings-2026-10-06"`

  - `"ce-connectors-2026-09-16"`

  - `"ce-project-tags-2026-10-09"`

  - `"efs-2026-10-01"`

  - `"google-managed-data-controls-2026-09-01"`

  - `"mcp-client-2026-11-21"`

  - `"platform-efs-attestation-2026-11-05"`

  - `"resumption-2026-10-08"`

  - `"thinking-display-titles-2026-12-01"`

  - `"user-profiles-billing-2026-10-01"`

### Returns

- `BetaOrganizationWebhookEndpointSigningSecret object`

  An organization webhook endpoint's new signing secret.

  - `signing_secret: string`

    The new signing secret. Deliveries are signed with it from now on, and no other response returns it.

### Errors

Any method can also return the general [HTTP errors](https://platform.claude.com/docs/en/api/errors?sdk=http).

Each code below is the value of `error.details.error_code` in the response body.

- `sandbox_egress_restricted` (HTTP status 403)

  The request came from a Claude sandbox with restricted network access, which is not allowed to make this request. Send it from outside the sandbox, or from a sandbox with unrestricted network access.

### Example

```bash
curl https://api.anthropic.com/v1/organizations/webhooks/$WEBHOOK_ENDPOINT_ID/regenerate_signing_secret \
    -X POST \
    -H 'Content-Length: 0' \
    -H 'anthropic-version: 2026-10-21' \
    -H 'anthropic-beta: webhooks-2026-10-07' \
    -H "Authorization: Bearer $ANTHROPIC_API_KEY"
```

#### Response (200)

```json
{
  "signing_secret": "signing_secret"
}
```

## Domain types

### Beta Deleted Organization Webhook Endpoint

- `BetaDeletedOrganizationWebhookEndpoint object`

  A deleted organization webhook endpoint.

  - `type: "webhook_endpoint_deleted"`

    Always `webhook_endpoint_deleted`.

    default: webhook_endpoint_deleted

  - `webhook_endpoint_id: string`

    ID of the deleted webhook endpoint.

  - `id: string`

    **Deprecated**: Use `webhook_endpoint_id` instead; `id` always has the same value.

    ID of the deleted webhook endpoint.

### Beta New Organization Webhook Endpoint

- `BetaNewOrganizationWebhookEndpoint object`

  A new organization webhook endpoint, with its signing secret.

  - `id: string`

    ID of the webhook endpoint.

  - `created_at: string`

    When the endpoint was created, in RFC 3339 format.

    format: date-time

  - `description: string`

    Notes about the endpoint. An empty string when none were given.

  - `disabled_reason: string`

    Why Anthropic disabled the endpoint automatically. An empty string when the endpoint is enabled, or when you disabled it.

  - `enabled_events: array of "external_key.failed" or "external_key.recovered" or "external_storage.failed" or 4 more`

    The event types delivered to the endpoint.

    - `"external_key.failed"`

    - `"external_key.recovered"`

    - `"external_storage.failed"`

    - `"external_storage.recovered"`

    - `"user_profile.enforcement_action_opened"`

    - `"user_profile.enforcement_action_resolved"`

    - `"user_profile.program_status_updated"`

  - `name: string`

    A short label for the endpoint. An empty string when none was given.

  - `signing_secret: string`

    The secret Anthropic signs deliveries to the endpoint with (prefix `whsec_`). No other response returns it, so store it now. To replace it, regenerate the signing secret.

  - `state: BetaOrganizationWebhookEndpointState`

    Whether deliveries are sent to the endpoint.

    - `"disabled"`

    - `"enabled"`

  - `updated_at: string`

    When the endpoint was last changed, in RFC 3339 format.

    format: date-time

  - `url: string`

    The HTTPS URL that deliveries are sent to.

### Beta Organization Webhook Endpoint

- `BetaOrganizationWebhookEndpoint object`

  A webhook endpoint that belongs to the organization rather than to one of
  its workspaces.

  - `id: string`

    ID of the webhook endpoint.

  - `created_at: string`

    When the endpoint was created, in RFC 3339 format.

    format: date-time

  - `description: string`

    Notes about the endpoint. An empty string when none were given.

  - `disabled_reason: string`

    Why Anthropic disabled the endpoint automatically. An empty string when the endpoint is enabled, or when you disabled it.

  - `enabled_events: array of "external_key.failed" or "external_key.recovered" or "external_storage.failed" or 4 more`

    The event types delivered to the endpoint.

    - `"external_key.failed"`

    - `"external_key.recovered"`

    - `"external_storage.failed"`

    - `"external_storage.recovered"`

    - `"user_profile.enforcement_action_opened"`

    - `"user_profile.enforcement_action_resolved"`

    - `"user_profile.program_status_updated"`

  - `name: string`

    A short label for the endpoint. An empty string when none was given.

  - `state: BetaOrganizationWebhookEndpointState`

    Whether deliveries are sent to the endpoint.

    - `"disabled"`

    - `"enabled"`

  - `updated_at: string`

    When the endpoint was last changed, in RFC 3339 format.

    format: date-time

  - `url: string`

    The HTTPS URL that deliveries are sent to.

### Beta Organization Webhook Endpoint Signing Secret

- `BetaOrganizationWebhookEndpointSigningSecret object`

  An organization webhook endpoint's new signing secret.

  - `signing_secret: string`

    The new signing secret. Deliveries are signed with it from now on, and no other response returns it.

### Beta Organization Webhook Endpoint State

- `BetaOrganizationWebhookEndpointState = "disabled" or "enabled"`

  Whether deliveries are sent to an organization webhook endpoint.

  - `"disabled"`

  - `"enabled"`