---
title: Webhooks
url: https://platform.claude.com/docs/en/api/beta/webhooks
---

# Webhooks

## Domain types

### Beta Webhook Agent Archived Event Data

- `BetaWebhookAgentArchivedEventData object`

  - `type: "agent.archived"`

  - `agent_id: string`

    ID of the agent that triggered the event.

  - `organization_id: string`

  - `workspace_id: string`

  - `id: string`

    **Deprecated**: Use the field named for the event's resource instead, such as `session_id` on a session event.

    ID of the resource named by the prefix of `type`.

### Beta Webhook Agent Created Event Data

- `BetaWebhookAgentCreatedEventData object`

  - `type: "agent.created"`

  - `agent_id: string`

    ID of the agent that triggered the event.

  - `organization_id: string`

  - `workspace_id: string`

  - `id: string`

    **Deprecated**: Use the field named for the event's resource instead, such as `session_id` on a session event.

    ID of the resource named by the prefix of `type`.

### Beta Webhook Agent Deleted Event Data

- `BetaWebhookAgentDeletedEventData object`

  - `type: "agent.deleted"`

  - `agent_id: string`

    ID of the agent that triggered the event.

  - `organization_id: string`

  - `workspace_id: string`

  - `id: string`

    **Deprecated**: Use the field named for the event's resource instead, such as `session_id` on a session event.

    ID of the resource named by the prefix of `type`.

### Beta Webhook Agent Updated Event Data

- `BetaWebhookAgentUpdatedEventData object`

  - `type: "agent.updated"`

  - `agent_id: string`

    ID of the agent that triggered the event.

  - `organization_id: string`

  - `workspace_id: string`

  - `id: string`

    **Deprecated**: Use the field named for the event's resource instead, such as `session_id` on a session event.

    ID of the resource named by the prefix of `type`.

### Beta Webhook Deployment Archived Event Data

- `BetaWebhookDeploymentArchivedEventData object`

  - `type: "deployment.archived"`

  - `deployment_id: string`

    ID of the deployment that triggered the event.

  - `organization_id: string`

  - `workspace_id: string`

  - `id: string`

    **Deprecated**: Use the field named for the event's resource instead, such as `session_id` on a session event.

    ID of the resource named by the prefix of `type`.

### Beta Webhook Deployment Created Event Data

- `BetaWebhookDeploymentCreatedEventData object`

  - `type: "deployment.created"`

  - `deployment_id: string`

    ID of the deployment that triggered the event.

  - `organization_id: string`

  - `workspace_id: string`

  - `id: string`

    **Deprecated**: Use the field named for the event's resource instead, such as `session_id` on a session event.

    ID of the resource named by the prefix of `type`.

### Beta Webhook Deployment Deleted Event Data

- `BetaWebhookDeploymentDeletedEventData object`

  - `type: "deployment.deleted"`

  - `deployment_id: string`

    ID of the deployment that triggered the event.

  - `organization_id: string`

  - `workspace_id: string`

  - `id: string`

    **Deprecated**: Use the field named for the event's resource instead, such as `session_id` on a session event.

    ID of the resource named by the prefix of `type`.

### Beta Webhook Deployment Paused Event Data

- `BetaWebhookDeploymentPausedEventData object`

  - `type: "deployment.paused"`

  - `deployment_id: string`

    ID of the deployment that triggered the event.

  - `organization_id: string`

  - `workspace_id: string`

  - `id: string`

    **Deprecated**: Use the field named for the event's resource instead, such as `session_id` on a session event.

    ID of the resource named by the prefix of `type`.

### Beta Webhook Deployment Run Failed Event Data

- `BetaWebhookDeploymentRunFailedEventData object`

  - `type: "deployment_run.failed"`

  - `deployment_run_id: string`

    ID of the deployment run that triggered the event.

  - `organization_id: string`

  - `workspace_id: string`

  - `id: string`

    **Deprecated**: Use the field named for the event's resource instead, such as `session_id` on a session event.

    ID of the resource named by the prefix of `type`.

### Beta Webhook Deployment Run Started Event Data

- `BetaWebhookDeploymentRunStartedEventData object`

  - `type: "deployment_run.started"`

  - `deployment_run_id: string`

    ID of the deployment run that triggered the event.

  - `organization_id: string`

  - `workspace_id: string`

  - `id: string`

    **Deprecated**: Use the field named for the event's resource instead, such as `session_id` on a session event.

    ID of the resource named by the prefix of `type`.

### Beta Webhook Deployment Run Succeeded Event Data

- `BetaWebhookDeploymentRunSucceededEventData object`

  - `type: "deployment_run.succeeded"`

  - `deployment_run_id: string`

    ID of the deployment run that triggered the event.

  - `organization_id: string`

  - `workspace_id: string`

  - `id: string`

    **Deprecated**: Use the field named for the event's resource instead, such as `session_id` on a session event.

    ID of the resource named by the prefix of `type`.

### Beta Webhook Deployment Unpaused Event Data

- `BetaWebhookDeploymentUnpausedEventData object`

  - `type: "deployment.unpaused"`

  - `deployment_id: string`

    ID of the deployment that triggered the event.

  - `organization_id: string`

  - `workspace_id: string`

  - `id: string`

    **Deprecated**: Use the field named for the event's resource instead, such as `session_id` on a session event.

    ID of the resource named by the prefix of `type`.

### Beta Webhook Deployment Updated Event Data

- `BetaWebhookDeploymentUpdatedEventData object`

  - `type: "deployment.updated"`

  - `deployment_id: string`

    ID of the deployment that triggered the event.

  - `organization_id: string`

  - `workspace_id: string`

  - `id: string`

    **Deprecated**: Use the field named for the event's resource instead, such as `session_id` on a session event.

    ID of the resource named by the prefix of `type`.

### Beta Webhook Environment Archived Event Data

- `BetaWebhookEnvironmentArchivedEventData object`

  - `type: "environment.archived"`

  - `environment_id: string`

    ID of the environment that triggered the event.

  - `organization_id: string`

  - `workspace_id: string`

  - `id: string`

    **Deprecated**: Use the field named for the event's resource instead, such as `session_id` on a session event.

    ID of the resource named by the prefix of `type`.

### Beta Webhook Environment Created Event Data

- `BetaWebhookEnvironmentCreatedEventData object`

  - `type: "environment.created"`

  - `environment_id: string`

    ID of the environment that triggered the event.

  - `organization_id: string`

  - `workspace_id: string`

  - `id: string`

    **Deprecated**: Use the field named for the event's resource instead, such as `session_id` on a session event.

    ID of the resource named by the prefix of `type`.

### Beta Webhook Environment Deleted Event Data

- `BetaWebhookEnvironmentDeletedEventData object`

  - `type: "environment.deleted"`

  - `environment_id: string`

    ID of the environment that triggered the event.

  - `organization_id: string`

  - `workspace_id: string`

  - `id: string`

    **Deprecated**: Use the field named for the event's resource instead, such as `session_id` on a session event.

    ID of the resource named by the prefix of `type`.

### Beta Webhook Environment Updated Event Data

- `BetaWebhookEnvironmentUpdatedEventData object`

  - `type: "environment.updated"`

  - `environment_id: string`

    ID of the environment that triggered the event.

  - `organization_id: string`

  - `workspace_id: string`

  - `id: string`

    **Deprecated**: Use the field named for the event's resource instead, such as `session_id` on a session event.

    ID of the resource named by the prefix of `type`.

### Beta Webhook Event

- `BetaWebhookEvent object`

  - `type: "event"`

    Object type. Always `event` for webhook payloads.

  - `id: string`

    Unique event identifier for idempotency.

  - `created_at: string`

    RFC 3339 timestamp when the event occurred.

    format: date-time

  - `data: BetaWebhookEventData`

    - `BetaWebhookSessionCreatedEventData object`

      - `type: "session.created"`

      - `organization_id: string`

      - `session_id: string`

        ID of the session that triggered the event.

      - `workspace_id: string`

      - `id: string`

        **Deprecated**: Use the field named for the event's resource instead, such as `session_id` on a session event.

        ID of the resource named by the prefix of `type`.

    - `BetaWebhookSessionPendingEventData object`

      - `type: "session.pending"`

      - `organization_id: string`

      - `session_id: string`

        ID of the session that triggered the event.

      - `workspace_id: string`

      - `id: string`

        **Deprecated**: Use the field named for the event's resource instead, such as `session_id` on a session event.

        ID of the resource named by the prefix of `type`.

    - `BetaWebhookSessionRunningEventData object`

      - `type: "session.running"`

      - `organization_id: string`

      - `session_id: string`

        ID of the session that triggered the event.

      - `workspace_id: string`

      - `id: string`

        **Deprecated**: Use the field named for the event's resource instead, such as `session_id` on a session event.

        ID of the resource named by the prefix of `type`.

    - `BetaWebhookSessionIdledEventData object`

      - `type: "session.idled"`

      - `organization_id: string`

      - `session_id: string`

        ID of the session that triggered the event.

      - `workspace_id: string`

      - `id: string`

        **Deprecated**: Use the field named for the event's resource instead, such as `session_id` on a session event.

        ID of the resource named by the prefix of `type`.

    - `BetaWebhookSessionRequiresActionEventData object`

      - `type: "session.requires_action"`

      - `organization_id: string`

      - `session_id: string`

        ID of the session that triggered the event.

      - `workspace_id: string`

      - `id: string`

        **Deprecated**: Use the field named for the event's resource instead, such as `session_id` on a session event.

        ID of the resource named by the prefix of `type`.

    - `BetaWebhookSessionArchivedEventData object`

      - `type: "session.archived"`

      - `organization_id: string`

      - `session_id: string`

        ID of the session that triggered the event.

      - `workspace_id: string`

      - `id: string`

        **Deprecated**: Use the field named for the event's resource instead, such as `session_id` on a session event.

        ID of the resource named by the prefix of `type`.

    - `BetaWebhookSessionDeletedEventData object`

      - `type: "session.deleted"`

      - `organization_id: string`

      - `session_id: string`

        ID of the session that triggered the event.

      - `workspace_id: string`

      - `id: string`

        **Deprecated**: Use the field named for the event's resource instead, such as `session_id` on a session event.

        ID of the resource named by the prefix of `type`.

    - `BetaWebhookSessionStatusRescheduledEventData object`

      - `type: "session.status_rescheduled"`

      - `organization_id: string`

      - `session_id: string`

        ID of the session that triggered the event.

      - `workspace_id: string`

      - `id: string`

        **Deprecated**: Use the field named for the event's resource instead, such as `session_id` on a session event.

        ID of the resource named by the prefix of `type`.

    - `BetaWebhookSessionStatusRunStartedEventData object`

      - `type: "session.status_run_started"`

      - `organization_id: string`

      - `session_id: string`

        ID of the session that triggered the event.

      - `workspace_id: string`

      - `id: string`

        **Deprecated**: Use the field named for the event's resource instead, such as `session_id` on a session event.

        ID of the resource named by the prefix of `type`.

    - `BetaWebhookSessionStatusIdledEventData object`

      - `type: "session.status_idled"`

      - `organization_id: string`

      - `session_id: string`

        ID of the session that triggered the event.

      - `workspace_id: string`

      - `id: string`

        **Deprecated**: Use the field named for the event's resource instead, such as `session_id` on a session event.

        ID of the resource named by the prefix of `type`.

    - `BetaWebhookSessionStatusTerminatedEventData object`

      - `type: "session.status_terminated"`

      - `organization_id: string`

      - `session_id: string`

        ID of the session that triggered the event.

      - `workspace_id: string`

      - `id: string`

        **Deprecated**: Use the field named for the event's resource instead, such as `session_id` on a session event.

        ID of the resource named by the prefix of `type`.

    - `BetaWebhookSessionThreadCreatedEventData object`

      - `type: "session.thread_created"`

      - `organization_id: string`

      - `session_id: string`

        ID of the session that triggered the event.

      - `session_thread_id: string`

        ID of the session thread this event refers to.

      - `workspace_id: string`

      - `id: string`

        **Deprecated**: Use the field named for the event's resource instead, such as `session_id` on a session event.

        ID of the resource named by the prefix of `type`.

    - `BetaWebhookSessionThreadIdledEventData object`

      - `type: "session.thread_idled"`

      - `organization_id: string`

      - `session_id: string`

        ID of the session that triggered the event.

      - `session_thread_id: string`

        ID of the session thread this event refers to.

      - `workspace_id: string`

      - `id: string`

        **Deprecated**: Use the field named for the event's resource instead, such as `session_id` on a session event.

        ID of the resource named by the prefix of `type`.

    - `BetaWebhookSessionThreadTerminatedEventData object`

      - `type: "session.thread_terminated"`

      - `organization_id: string`

      - `session_id: string`

        ID of the session that triggered the event.

      - `session_thread_id: string`

        ID of the session thread this event refers to.

      - `workspace_id: string`

      - `id: string`

        **Deprecated**: Use the field named for the event's resource instead, such as `session_id` on a session event.

        ID of the resource named by the prefix of `type`.

    - `BetaWebhookSessionOutcomeEvaluationEndedEventData object`

      - `type: "session.outcome_evaluation_ended"`

      - `organization_id: string`

      - `session_id: string`

        ID of the session that triggered the event.

      - `workspace_id: string`

      - `id: string`

        **Deprecated**: Use the field named for the event's resource instead, such as `session_id` on a session event.

        ID of the resource named by the prefix of `type`.

    - `BetaWebhookVaultCreatedEventData object`

      - `type: "vault.created"`

      - `organization_id: string`

      - `vault_id: string`

        ID of the vault that triggered the event.

      - `workspace_id: string`

      - `id: string`

        **Deprecated**: Use the field named for the event's resource instead, such as `session_id` on a session event.

        ID of the resource named by the prefix of `type`.

    - `BetaWebhookVaultArchivedEventData object`

      - `type: "vault.archived"`

      - `organization_id: string`

      - `vault_id: string`

        ID of the vault that triggered the event.

      - `workspace_id: string`

      - `id: string`

        **Deprecated**: Use the field named for the event's resource instead, such as `session_id` on a session event.

        ID of the resource named by the prefix of `type`.

    - `BetaWebhookVaultDeletedEventData object`

      - `type: "vault.deleted"`

      - `organization_id: string`

      - `vault_id: string`

        ID of the vault that triggered the event.

      - `workspace_id: string`

      - `id: string`

        **Deprecated**: Use the field named for the event's resource instead, such as `session_id` on a session event.

        ID of the resource named by the prefix of `type`.

    - `BetaWebhookVaultCredentialCreatedEventData object`

      - `type: "vault_credential.created"`

      - `organization_id: string`

      - `vault_credential_id: string`

        ID of the vault credential that triggered the event.

      - `vault_id: string`

        ID of the vault that owns this credential.

      - `workspace_id: string`

      - `id: string`

        **Deprecated**: Use the field named for the event's resource instead, such as `session_id` on a session event.

        ID of the resource named by the prefix of `type`.

    - `BetaWebhookVaultCredentialArchivedEventData object`

      - `type: "vault_credential.archived"`

      - `organization_id: string`

      - `vault_credential_id: string`

        ID of the vault credential that triggered the event.

      - `vault_id: string`

        ID of the vault that owns this credential.

      - `workspace_id: string`

      - `id: string`

        **Deprecated**: Use the field named for the event's resource instead, such as `session_id` on a session event.

        ID of the resource named by the prefix of `type`.

    - `BetaWebhookVaultCredentialDeletedEventData object`

      - `type: "vault_credential.deleted"`

      - `organization_id: string`

      - `vault_credential_id: string`

        ID of the vault credential that triggered the event.

      - `vault_id: string`

        ID of the vault that owns this credential.

      - `workspace_id: string`

      - `id: string`

        **Deprecated**: Use the field named for the event's resource instead, such as `session_id` on a session event.

        ID of the resource named by the prefix of `type`.

    - `BetaWebhookVaultCredentialRefreshFailedEventData object`

      - `type: "vault_credential.refresh_failed"`

      - `organization_id: string`

      - `vault_credential_id: string`

        ID of the vault credential that triggered the event.

      - `vault_id: string`

        ID of the vault that owns this credential.

      - `workspace_id: string`

      - `id: string`

        **Deprecated**: Use the field named for the event's resource instead, such as `session_id` on a session event.

        ID of the resource named by the prefix of `type`.

    - `BetaWebhookSessionUpdatedEventData object`

      - `type: "session.updated"`

      - `organization_id: string`

      - `session_id: string`

        ID of the session that triggered the event.

      - `workspace_id: string`

      - `id: string`

        **Deprecated**: Use the field named for the event's resource instead, such as `session_id` on a session event.

        ID of the resource named by the prefix of `type`.

    - `BetaWebhookAgentCreatedEventData object`

      - `type: "agent.created"`

      - `agent_id: string`

        ID of the agent that triggered the event.

      - `organization_id: string`

      - `workspace_id: string`

      - `id: string`

        **Deprecated**: Use the field named for the event's resource instead, such as `session_id` on a session event.

        ID of the resource named by the prefix of `type`.

    - `BetaWebhookAgentArchivedEventData object`

      - `type: "agent.archived"`

      - `agent_id: string`

        ID of the agent that triggered the event.

      - `organization_id: string`

      - `workspace_id: string`

      - `id: string`

        **Deprecated**: Use the field named for the event's resource instead, such as `session_id` on a session event.

        ID of the resource named by the prefix of `type`.

    - `BetaWebhookAgentDeletedEventData object`

      - `type: "agent.deleted"`

      - `agent_id: string`

        ID of the agent that triggered the event.

      - `organization_id: string`

      - `workspace_id: string`

      - `id: string`

        **Deprecated**: Use the field named for the event's resource instead, such as `session_id` on a session event.

        ID of the resource named by the prefix of `type`.

    - `BetaWebhookDeploymentPausedEventData object`

      - `type: "deployment.paused"`

      - `deployment_id: string`

        ID of the deployment that triggered the event.

      - `organization_id: string`

      - `workspace_id: string`

      - `id: string`

        **Deprecated**: Use the field named for the event's resource instead, such as `session_id` on a session event.

        ID of the resource named by the prefix of `type`.

    - `BetaWebhookDeploymentRunFailedEventData object`

      - `type: "deployment_run.failed"`

      - `deployment_run_id: string`

        ID of the deployment run that triggered the event.

      - `organization_id: string`

      - `workspace_id: string`

      - `id: string`

        **Deprecated**: Use the field named for the event's resource instead, such as `session_id` on a session event.

        ID of the resource named by the prefix of `type`.

    - `BetaWebhookDeploymentCreatedEventData object`

      - `type: "deployment.created"`

      - `deployment_id: string`

        ID of the deployment that triggered the event.

      - `organization_id: string`

      - `workspace_id: string`

      - `id: string`

        **Deprecated**: Use the field named for the event's resource instead, such as `session_id` on a session event.

        ID of the resource named by the prefix of `type`.

    - `BetaWebhookDeploymentUpdatedEventData object`

      - `type: "deployment.updated"`

      - `deployment_id: string`

        ID of the deployment that triggered the event.

      - `organization_id: string`

      - `workspace_id: string`

      - `id: string`

        **Deprecated**: Use the field named for the event's resource instead, such as `session_id` on a session event.

        ID of the resource named by the prefix of `type`.

    - `BetaWebhookDeploymentUnpausedEventData object`

      - `type: "deployment.unpaused"`

      - `deployment_id: string`

        ID of the deployment that triggered the event.

      - `organization_id: string`

      - `workspace_id: string`

      - `id: string`

        **Deprecated**: Use the field named for the event's resource instead, such as `session_id` on a session event.

        ID of the resource named by the prefix of `type`.

    - `BetaWebhookAgentUpdatedEventData object`

      - `type: "agent.updated"`

      - `agent_id: string`

        ID of the agent that triggered the event.

      - `organization_id: string`

      - `workspace_id: string`

      - `id: string`

        **Deprecated**: Use the field named for the event's resource instead, such as `session_id` on a session event.

        ID of the resource named by the prefix of `type`.

    - `BetaWebhookDeploymentArchivedEventData object`

      - `type: "deployment.archived"`

      - `deployment_id: string`

        ID of the deployment that triggered the event.

      - `organization_id: string`

      - `workspace_id: string`

      - `id: string`

        **Deprecated**: Use the field named for the event's resource instead, such as `session_id` on a session event.

        ID of the resource named by the prefix of `type`.

    - `BetaWebhookDeploymentRunStartedEventData object`

      - `type: "deployment_run.started"`

      - `deployment_run_id: string`

        ID of the deployment run that triggered the event.

      - `organization_id: string`

      - `workspace_id: string`

      - `id: string`

        **Deprecated**: Use the field named for the event's resource instead, such as `session_id` on a session event.

        ID of the resource named by the prefix of `type`.

    - `BetaWebhookDeploymentDeletedEventData object`

      - `type: "deployment.deleted"`

      - `deployment_id: string`

        ID of the deployment that triggered the event.

      - `organization_id: string`

      - `workspace_id: string`

      - `id: string`

        **Deprecated**: Use the field named for the event's resource instead, such as `session_id` on a session event.

        ID of the resource named by the prefix of `type`.

    - `BetaWebhookDeploymentRunSucceededEventData object`

      - `type: "deployment_run.succeeded"`

      - `deployment_run_id: string`

        ID of the deployment run that triggered the event.

      - `organization_id: string`

      - `workspace_id: string`

      - `id: string`

        **Deprecated**: Use the field named for the event's resource instead, such as `session_id` on a session event.

        ID of the resource named by the prefix of `type`.

    - `BetaWebhookEnvironmentCreatedEventData object`

      - `type: "environment.created"`

      - `environment_id: string`

        ID of the environment that triggered the event.

      - `organization_id: string`

      - `workspace_id: string`

      - `id: string`

        **Deprecated**: Use the field named for the event's resource instead, such as `session_id` on a session event.

        ID of the resource named by the prefix of `type`.

    - `BetaWebhookEnvironmentUpdatedEventData object`

      - `type: "environment.updated"`

      - `environment_id: string`

        ID of the environment that triggered the event.

      - `organization_id: string`

      - `workspace_id: string`

      - `id: string`

        **Deprecated**: Use the field named for the event's resource instead, such as `session_id` on a session event.

        ID of the resource named by the prefix of `type`.

    - `BetaWebhookEnvironmentArchivedEventData object`

      - `type: "environment.archived"`

      - `environment_id: string`

        ID of the environment that triggered the event.

      - `organization_id: string`

      - `workspace_id: string`

      - `id: string`

        **Deprecated**: Use the field named for the event's resource instead, such as `session_id` on a session event.

        ID of the resource named by the prefix of `type`.

    - `BetaWebhookEnvironmentDeletedEventData object`

      - `type: "environment.deleted"`

      - `environment_id: string`

        ID of the environment that triggered the event.

      - `organization_id: string`

      - `workspace_id: string`

      - `id: string`

        **Deprecated**: Use the field named for the event's resource instead, such as `session_id` on a session event.

        ID of the resource named by the prefix of `type`.

    - `BetaWebhookMemoryStoreCreatedEventData object`

      - `type: "memory_store.created"`

      - `memory_store_id: string`

        ID of the memory store that triggered the event.

      - `organization_id: string`

      - `workspace_id: string`

      - `id: string`

        **Deprecated**: Use the field named for the event's resource instead, such as `session_id` on a session event.

        ID of the resource named by the prefix of `type`.

    - `BetaWebhookMemoryStoreArchivedEventData object`

      - `type: "memory_store.archived"`

      - `memory_store_id: string`

        ID of the memory store that triggered the event.

      - `organization_id: string`

      - `workspace_id: string`

      - `id: string`

        **Deprecated**: Use the field named for the event's resource instead, such as `session_id` on a session event.

        ID of the resource named by the prefix of `type`.

    - `BetaWebhookMemoryStoreDeletedEventData object`

      - `type: "memory_store.deleted"`

      - `memory_store_id: string`

        ID of the memory store that triggered the event.

      - `organization_id: string`

      - `workspace_id: string`

      - `id: string`

        **Deprecated**: Use the field named for the event's resource instead, such as `session_id` on a session event.

        ID of the resource named by the prefix of `type`.

    - `BetaWebhookSessionBudgetReachedEventData object`

      - `type: "session.budget_reached"`

      - `organization_id: string`

      - `session_id: string`

        ID of the session that triggered the event.

      - `workspace_id: string`

      - `id: string`

        **Deprecated**: Use the field named for the event's resource instead, such as `session_id` on a session event.

        ID of the resource named by the prefix of `type`.

    - `BetaWebhookUserProfileEnforcementActionOpenedEventData object`

      - `type: "user_profile.enforcement_action_opened"`

      - `enforcement_action_id: string`

        ID (`enac_...`) of the enforcement action that was opened or resolved.

      - `organization_id: string`

      - `user_profile_id: string`

        ID of the user profile the enforcement action is on.

      - `id: string`

        **Deprecated**: Use the field named for the event's resource instead, such as `session_id` on a session event.

        ID of the resource named by the prefix of `type`.

    - `BetaWebhookUserProfileEnforcementActionResolvedEventData object`

      - `type: "user_profile.enforcement_action_resolved"`

      - `enforcement_action_id: string`

        ID (`enac_...`) of the enforcement action that was opened or resolved.

      - `organization_id: string`

      - `user_profile_id: string`

        ID of the user profile the enforcement action is on.

      - `id: string`

        **Deprecated**: Use the field named for the event's resource instead, such as `session_id` on a session event.

        ID of the resource named by the prefix of `type`.

    - `BetaWebhookUserProfileProgramStatusUpdatedEventData object`

      - `type: "user_profile.program_status_updated"`

      - `organization_id: string`

      - `user_profile_id: string`

        ID of the user profile that triggered the event.

      - `id: string`

        **Deprecated**: Use the field named for the event's resource instead, such as `session_id` on a session event.

        ID of the resource named by the prefix of `type`.

    - `BetaWebhookExternalKeyFailedEventData object`

      - `type: "external_key.failed"`

      - `external_key_id: string`

        ID (`ekey_...`) of the external key that stopped working or works again.

      - `organization_id: string`

      - `id: string`

        **Deprecated**: Use the field named for the event's resource instead, such as `session_id` on a session event.

        ID of the resource named by the prefix of `type`.

    - `BetaWebhookExternalKeyRecoveredEventData object`

      - `type: "external_key.recovered"`

      - `external_key_id: string`

        ID (`ekey_...`) of the external key that stopped working or works again.

      - `organization_id: string`

      - `id: string`

        **Deprecated**: Use the field named for the event's resource instead, such as `session_id` on a session event.

        ID of the resource named by the prefix of `type`.

    - `BetaWebhookExternalStorageFailedEventData object`

      - `type: "external_storage.failed"`

      - `external_storage_id: string`

        ID (`estrg_...`) of the External Storage whose bucket failed Anthropic's check or passes it again.

      - `organization_id: string`

      - `id: string`

        **Deprecated**: Use the field named for the event's resource instead, such as `session_id` on a session event.

        ID of the resource named by the prefix of `type`.

    - `BetaWebhookExternalStorageRecoveredEventData object`

      - `type: "external_storage.recovered"`

      - `external_storage_id: string`

        ID (`estrg_...`) of the External Storage whose bucket failed Anthropic's check or passes it again.

      - `organization_id: string`

      - `id: string`

        **Deprecated**: Use the field named for the event's resource instead, such as `session_id` on a session event.

        ID of the resource named by the prefix of `type`.

### Beta Webhook Event Data

- `BetaWebhookEventData = BetaWebhookSessionCreatedEventData or BetaWebhookSessionPendingEventData or BetaWebhookSessionRunningEventData or 48 more`

  - `BetaWebhookSessionCreatedEventData object`

    - `type: "session.created"`

    - `organization_id: string`

    - `session_id: string`

      ID of the session that triggered the event.

    - `workspace_id: string`

    - `id: string`

      **Deprecated**: Use the field named for the event's resource instead, such as `session_id` on a session event.

      ID of the resource named by the prefix of `type`.

  - `BetaWebhookSessionPendingEventData object`

    - `type: "session.pending"`

    - `organization_id: string`

    - `session_id: string`

      ID of the session that triggered the event.

    - `workspace_id: string`

    - `id: string`

      **Deprecated**: Use the field named for the event's resource instead, such as `session_id` on a session event.

      ID of the resource named by the prefix of `type`.

  - `BetaWebhookSessionRunningEventData object`

    - `type: "session.running"`

    - `organization_id: string`

    - `session_id: string`

      ID of the session that triggered the event.

    - `workspace_id: string`

    - `id: string`

      **Deprecated**: Use the field named for the event's resource instead, such as `session_id` on a session event.

      ID of the resource named by the prefix of `type`.

  - `BetaWebhookSessionIdledEventData object`

    - `type: "session.idled"`

    - `organization_id: string`

    - `session_id: string`

      ID of the session that triggered the event.

    - `workspace_id: string`

    - `id: string`

      **Deprecated**: Use the field named for the event's resource instead, such as `session_id` on a session event.

      ID of the resource named by the prefix of `type`.

  - `BetaWebhookSessionRequiresActionEventData object`

    - `type: "session.requires_action"`

    - `organization_id: string`

    - `session_id: string`

      ID of the session that triggered the event.

    - `workspace_id: string`

    - `id: string`

      **Deprecated**: Use the field named for the event's resource instead, such as `session_id` on a session event.

      ID of the resource named by the prefix of `type`.

  - `BetaWebhookSessionArchivedEventData object`

    - `type: "session.archived"`

    - `organization_id: string`

    - `session_id: string`

      ID of the session that triggered the event.

    - `workspace_id: string`

    - `id: string`

      **Deprecated**: Use the field named for the event's resource instead, such as `session_id` on a session event.

      ID of the resource named by the prefix of `type`.

  - `BetaWebhookSessionDeletedEventData object`

    - `type: "session.deleted"`

    - `organization_id: string`

    - `session_id: string`

      ID of the session that triggered the event.

    - `workspace_id: string`

    - `id: string`

      **Deprecated**: Use the field named for the event's resource instead, such as `session_id` on a session event.

      ID of the resource named by the prefix of `type`.

  - `BetaWebhookSessionStatusRescheduledEventData object`

    - `type: "session.status_rescheduled"`

    - `organization_id: string`

    - `session_id: string`

      ID of the session that triggered the event.

    - `workspace_id: string`

    - `id: string`

      **Deprecated**: Use the field named for the event's resource instead, such as `session_id` on a session event.

      ID of the resource named by the prefix of `type`.

  - `BetaWebhookSessionStatusRunStartedEventData object`

    - `type: "session.status_run_started"`

    - `organization_id: string`

    - `session_id: string`

      ID of the session that triggered the event.

    - `workspace_id: string`

    - `id: string`

      **Deprecated**: Use the field named for the event's resource instead, such as `session_id` on a session event.

      ID of the resource named by the prefix of `type`.

  - `BetaWebhookSessionStatusIdledEventData object`

    - `type: "session.status_idled"`

    - `organization_id: string`

    - `session_id: string`

      ID of the session that triggered the event.

    - `workspace_id: string`

    - `id: string`

      **Deprecated**: Use the field named for the event's resource instead, such as `session_id` on a session event.

      ID of the resource named by the prefix of `type`.

  - `BetaWebhookSessionStatusTerminatedEventData object`

    - `type: "session.status_terminated"`

    - `organization_id: string`

    - `session_id: string`

      ID of the session that triggered the event.

    - `workspace_id: string`

    - `id: string`

      **Deprecated**: Use the field named for the event's resource instead, such as `session_id` on a session event.

      ID of the resource named by the prefix of `type`.

  - `BetaWebhookSessionThreadCreatedEventData object`

    - `type: "session.thread_created"`

    - `organization_id: string`

    - `session_id: string`

      ID of the session that triggered the event.

    - `session_thread_id: string`

      ID of the session thread this event refers to.

    - `workspace_id: string`

    - `id: string`

      **Deprecated**: Use the field named for the event's resource instead, such as `session_id` on a session event.

      ID of the resource named by the prefix of `type`.

  - `BetaWebhookSessionThreadIdledEventData object`

    - `type: "session.thread_idled"`

    - `organization_id: string`

    - `session_id: string`

      ID of the session that triggered the event.

    - `session_thread_id: string`

      ID of the session thread this event refers to.

    - `workspace_id: string`

    - `id: string`

      **Deprecated**: Use the field named for the event's resource instead, such as `session_id` on a session event.

      ID of the resource named by the prefix of `type`.

  - `BetaWebhookSessionThreadTerminatedEventData object`

    - `type: "session.thread_terminated"`

    - `organization_id: string`

    - `session_id: string`

      ID of the session that triggered the event.

    - `session_thread_id: string`

      ID of the session thread this event refers to.

    - `workspace_id: string`

    - `id: string`

      **Deprecated**: Use the field named for the event's resource instead, such as `session_id` on a session event.

      ID of the resource named by the prefix of `type`.

  - `BetaWebhookSessionOutcomeEvaluationEndedEventData object`

    - `type: "session.outcome_evaluation_ended"`

    - `organization_id: string`

    - `session_id: string`

      ID of the session that triggered the event.

    - `workspace_id: string`

    - `id: string`

      **Deprecated**: Use the field named for the event's resource instead, such as `session_id` on a session event.

      ID of the resource named by the prefix of `type`.

  - `BetaWebhookVaultCreatedEventData object`

    - `type: "vault.created"`

    - `organization_id: string`

    - `vault_id: string`

      ID of the vault that triggered the event.

    - `workspace_id: string`

    - `id: string`

      **Deprecated**: Use the field named for the event's resource instead, such as `session_id` on a session event.

      ID of the resource named by the prefix of `type`.

  - `BetaWebhookVaultArchivedEventData object`

    - `type: "vault.archived"`

    - `organization_id: string`

    - `vault_id: string`

      ID of the vault that triggered the event.

    - `workspace_id: string`

    - `id: string`

      **Deprecated**: Use the field named for the event's resource instead, such as `session_id` on a session event.

      ID of the resource named by the prefix of `type`.

  - `BetaWebhookVaultDeletedEventData object`

    - `type: "vault.deleted"`

    - `organization_id: string`

    - `vault_id: string`

      ID of the vault that triggered the event.

    - `workspace_id: string`

    - `id: string`

      **Deprecated**: Use the field named for the event's resource instead, such as `session_id` on a session event.

      ID of the resource named by the prefix of `type`.

  - `BetaWebhookVaultCredentialCreatedEventData object`

    - `type: "vault_credential.created"`

    - `organization_id: string`

    - `vault_credential_id: string`

      ID of the vault credential that triggered the event.

    - `vault_id: string`

      ID of the vault that owns this credential.

    - `workspace_id: string`

    - `id: string`

      **Deprecated**: Use the field named for the event's resource instead, such as `session_id` on a session event.

      ID of the resource named by the prefix of `type`.

  - `BetaWebhookVaultCredentialArchivedEventData object`

    - `type: "vault_credential.archived"`

    - `organization_id: string`

    - `vault_credential_id: string`

      ID of the vault credential that triggered the event.

    - `vault_id: string`

      ID of the vault that owns this credential.

    - `workspace_id: string`

    - `id: string`

      **Deprecated**: Use the field named for the event's resource instead, such as `session_id` on a session event.

      ID of the resource named by the prefix of `type`.

  - `BetaWebhookVaultCredentialDeletedEventData object`

    - `type: "vault_credential.deleted"`

    - `organization_id: string`

    - `vault_credential_id: string`

      ID of the vault credential that triggered the event.

    - `vault_id: string`

      ID of the vault that owns this credential.

    - `workspace_id: string`

    - `id: string`

      **Deprecated**: Use the field named for the event's resource instead, such as `session_id` on a session event.

      ID of the resource named by the prefix of `type`.

  - `BetaWebhookVaultCredentialRefreshFailedEventData object`

    - `type: "vault_credential.refresh_failed"`

    - `organization_id: string`

    - `vault_credential_id: string`

      ID of the vault credential that triggered the event.

    - `vault_id: string`

      ID of the vault that owns this credential.

    - `workspace_id: string`

    - `id: string`

      **Deprecated**: Use the field named for the event's resource instead, such as `session_id` on a session event.

      ID of the resource named by the prefix of `type`.

  - `BetaWebhookSessionUpdatedEventData object`

    - `type: "session.updated"`

    - `organization_id: string`

    - `session_id: string`

      ID of the session that triggered the event.

    - `workspace_id: string`

    - `id: string`

      **Deprecated**: Use the field named for the event's resource instead, such as `session_id` on a session event.

      ID of the resource named by the prefix of `type`.

  - `BetaWebhookAgentCreatedEventData object`

    - `type: "agent.created"`

    - `agent_id: string`

      ID of the agent that triggered the event.

    - `organization_id: string`

    - `workspace_id: string`

    - `id: string`

      **Deprecated**: Use the field named for the event's resource instead, such as `session_id` on a session event.

      ID of the resource named by the prefix of `type`.

  - `BetaWebhookAgentArchivedEventData object`

    - `type: "agent.archived"`

    - `agent_id: string`

      ID of the agent that triggered the event.

    - `organization_id: string`

    - `workspace_id: string`

    - `id: string`

      **Deprecated**: Use the field named for the event's resource instead, such as `session_id` on a session event.

      ID of the resource named by the prefix of `type`.

  - `BetaWebhookAgentDeletedEventData object`

    - `type: "agent.deleted"`

    - `agent_id: string`

      ID of the agent that triggered the event.

    - `organization_id: string`

    - `workspace_id: string`

    - `id: string`

      **Deprecated**: Use the field named for the event's resource instead, such as `session_id` on a session event.

      ID of the resource named by the prefix of `type`.

  - `BetaWebhookDeploymentPausedEventData object`

    - `type: "deployment.paused"`

    - `deployment_id: string`

      ID of the deployment that triggered the event.

    - `organization_id: string`

    - `workspace_id: string`

    - `id: string`

      **Deprecated**: Use the field named for the event's resource instead, such as `session_id` on a session event.

      ID of the resource named by the prefix of `type`.

  - `BetaWebhookDeploymentRunFailedEventData object`

    - `type: "deployment_run.failed"`

    - `deployment_run_id: string`

      ID of the deployment run that triggered the event.

    - `organization_id: string`

    - `workspace_id: string`

    - `id: string`

      **Deprecated**: Use the field named for the event's resource instead, such as `session_id` on a session event.

      ID of the resource named by the prefix of `type`.

  - `BetaWebhookDeploymentCreatedEventData object`

    - `type: "deployment.created"`

    - `deployment_id: string`

      ID of the deployment that triggered the event.

    - `organization_id: string`

    - `workspace_id: string`

    - `id: string`

      **Deprecated**: Use the field named for the event's resource instead, such as `session_id` on a session event.

      ID of the resource named by the prefix of `type`.

  - `BetaWebhookDeploymentUpdatedEventData object`

    - `type: "deployment.updated"`

    - `deployment_id: string`

      ID of the deployment that triggered the event.

    - `organization_id: string`

    - `workspace_id: string`

    - `id: string`

      **Deprecated**: Use the field named for the event's resource instead, such as `session_id` on a session event.

      ID of the resource named by the prefix of `type`.

  - `BetaWebhookDeploymentUnpausedEventData object`

    - `type: "deployment.unpaused"`

    - `deployment_id: string`

      ID of the deployment that triggered the event.

    - `organization_id: string`

    - `workspace_id: string`

    - `id: string`

      **Deprecated**: Use the field named for the event's resource instead, such as `session_id` on a session event.

      ID of the resource named by the prefix of `type`.

  - `BetaWebhookAgentUpdatedEventData object`

    - `type: "agent.updated"`

    - `agent_id: string`

      ID of the agent that triggered the event.

    - `organization_id: string`

    - `workspace_id: string`

    - `id: string`

      **Deprecated**: Use the field named for the event's resource instead, such as `session_id` on a session event.

      ID of the resource named by the prefix of `type`.

  - `BetaWebhookDeploymentArchivedEventData object`

    - `type: "deployment.archived"`

    - `deployment_id: string`

      ID of the deployment that triggered the event.

    - `organization_id: string`

    - `workspace_id: string`

    - `id: string`

      **Deprecated**: Use the field named for the event's resource instead, such as `session_id` on a session event.

      ID of the resource named by the prefix of `type`.

  - `BetaWebhookDeploymentRunStartedEventData object`

    - `type: "deployment_run.started"`

    - `deployment_run_id: string`

      ID of the deployment run that triggered the event.

    - `organization_id: string`

    - `workspace_id: string`

    - `id: string`

      **Deprecated**: Use the field named for the event's resource instead, such as `session_id` on a session event.

      ID of the resource named by the prefix of `type`.

  - `BetaWebhookDeploymentDeletedEventData object`

    - `type: "deployment.deleted"`

    - `deployment_id: string`

      ID of the deployment that triggered the event.

    - `organization_id: string`

    - `workspace_id: string`

    - `id: string`

      **Deprecated**: Use the field named for the event's resource instead, such as `session_id` on a session event.

      ID of the resource named by the prefix of `type`.

  - `BetaWebhookDeploymentRunSucceededEventData object`

    - `type: "deployment_run.succeeded"`

    - `deployment_run_id: string`

      ID of the deployment run that triggered the event.

    - `organization_id: string`

    - `workspace_id: string`

    - `id: string`

      **Deprecated**: Use the field named for the event's resource instead, such as `session_id` on a session event.

      ID of the resource named by the prefix of `type`.

  - `BetaWebhookEnvironmentCreatedEventData object`

    - `type: "environment.created"`

    - `environment_id: string`

      ID of the environment that triggered the event.

    - `organization_id: string`

    - `workspace_id: string`

    - `id: string`

      **Deprecated**: Use the field named for the event's resource instead, such as `session_id` on a session event.

      ID of the resource named by the prefix of `type`.

  - `BetaWebhookEnvironmentUpdatedEventData object`

    - `type: "environment.updated"`

    - `environment_id: string`

      ID of the environment that triggered the event.

    - `organization_id: string`

    - `workspace_id: string`

    - `id: string`

      **Deprecated**: Use the field named for the event's resource instead, such as `session_id` on a session event.

      ID of the resource named by the prefix of `type`.

  - `BetaWebhookEnvironmentArchivedEventData object`

    - `type: "environment.archived"`

    - `environment_id: string`

      ID of the environment that triggered the event.

    - `organization_id: string`

    - `workspace_id: string`

    - `id: string`

      **Deprecated**: Use the field named for the event's resource instead, such as `session_id` on a session event.

      ID of the resource named by the prefix of `type`.

  - `BetaWebhookEnvironmentDeletedEventData object`

    - `type: "environment.deleted"`

    - `environment_id: string`

      ID of the environment that triggered the event.

    - `organization_id: string`

    - `workspace_id: string`

    - `id: string`

      **Deprecated**: Use the field named for the event's resource instead, such as `session_id` on a session event.

      ID of the resource named by the prefix of `type`.

  - `BetaWebhookMemoryStoreCreatedEventData object`

    - `type: "memory_store.created"`

    - `memory_store_id: string`

      ID of the memory store that triggered the event.

    - `organization_id: string`

    - `workspace_id: string`

    - `id: string`

      **Deprecated**: Use the field named for the event's resource instead, such as `session_id` on a session event.

      ID of the resource named by the prefix of `type`.

  - `BetaWebhookMemoryStoreArchivedEventData object`

    - `type: "memory_store.archived"`

    - `memory_store_id: string`

      ID of the memory store that triggered the event.

    - `organization_id: string`

    - `workspace_id: string`

    - `id: string`

      **Deprecated**: Use the field named for the event's resource instead, such as `session_id` on a session event.

      ID of the resource named by the prefix of `type`.

  - `BetaWebhookMemoryStoreDeletedEventData object`

    - `type: "memory_store.deleted"`

    - `memory_store_id: string`

      ID of the memory store that triggered the event.

    - `organization_id: string`

    - `workspace_id: string`

    - `id: string`

      **Deprecated**: Use the field named for the event's resource instead, such as `session_id` on a session event.

      ID of the resource named by the prefix of `type`.

  - `BetaWebhookSessionBudgetReachedEventData object`

    - `type: "session.budget_reached"`

    - `organization_id: string`

    - `session_id: string`

      ID of the session that triggered the event.

    - `workspace_id: string`

    - `id: string`

      **Deprecated**: Use the field named for the event's resource instead, such as `session_id` on a session event.

      ID of the resource named by the prefix of `type`.

  - `BetaWebhookUserProfileEnforcementActionOpenedEventData object`

    - `type: "user_profile.enforcement_action_opened"`

    - `enforcement_action_id: string`

      ID (`enac_...`) of the enforcement action that was opened or resolved.

    - `organization_id: string`

    - `user_profile_id: string`

      ID of the user profile the enforcement action is on.

    - `id: string`

      **Deprecated**: Use the field named for the event's resource instead, such as `session_id` on a session event.

      ID of the resource named by the prefix of `type`.

  - `BetaWebhookUserProfileEnforcementActionResolvedEventData object`

    - `type: "user_profile.enforcement_action_resolved"`

    - `enforcement_action_id: string`

      ID (`enac_...`) of the enforcement action that was opened or resolved.

    - `organization_id: string`

    - `user_profile_id: string`

      ID of the user profile the enforcement action is on.

    - `id: string`

      **Deprecated**: Use the field named for the event's resource instead, such as `session_id` on a session event.

      ID of the resource named by the prefix of `type`.

  - `BetaWebhookUserProfileProgramStatusUpdatedEventData object`

    - `type: "user_profile.program_status_updated"`

    - `organization_id: string`

    - `user_profile_id: string`

      ID of the user profile that triggered the event.

    - `id: string`

      **Deprecated**: Use the field named for the event's resource instead, such as `session_id` on a session event.

      ID of the resource named by the prefix of `type`.

  - `BetaWebhookExternalKeyFailedEventData object`

    - `type: "external_key.failed"`

    - `external_key_id: string`

      ID (`ekey_...`) of the external key that stopped working or works again.

    - `organization_id: string`

    - `id: string`

      **Deprecated**: Use the field named for the event's resource instead, such as `session_id` on a session event.

      ID of the resource named by the prefix of `type`.

  - `BetaWebhookExternalKeyRecoveredEventData object`

    - `type: "external_key.recovered"`

    - `external_key_id: string`

      ID (`ekey_...`) of the external key that stopped working or works again.

    - `organization_id: string`

    - `id: string`

      **Deprecated**: Use the field named for the event's resource instead, such as `session_id` on a session event.

      ID of the resource named by the prefix of `type`.

  - `BetaWebhookExternalStorageFailedEventData object`

    - `type: "external_storage.failed"`

    - `external_storage_id: string`

      ID (`estrg_...`) of the External Storage whose bucket failed Anthropic's check or passes it again.

    - `organization_id: string`

    - `id: string`

      **Deprecated**: Use the field named for the event's resource instead, such as `session_id` on a session event.

      ID of the resource named by the prefix of `type`.

  - `BetaWebhookExternalStorageRecoveredEventData object`

    - `type: "external_storage.recovered"`

    - `external_storage_id: string`

      ID (`estrg_...`) of the External Storage whose bucket failed Anthropic's check or passes it again.

    - `organization_id: string`

    - `id: string`

      **Deprecated**: Use the field named for the event's resource instead, such as `session_id` on a session event.

      ID of the resource named by the prefix of `type`.

### Beta Webhook External Key Failed Event Data

- `BetaWebhookExternalKeyFailedEventData object`

  - `type: "external_key.failed"`

  - `external_key_id: string`

    ID (`ekey_...`) of the external key that stopped working or works again.

  - `organization_id: string`

  - `id: string`

    **Deprecated**: Use the field named for the event's resource instead, such as `session_id` on a session event.

    ID of the resource named by the prefix of `type`.

### Beta Webhook External Key Recovered Event Data

- `BetaWebhookExternalKeyRecoveredEventData object`

  - `type: "external_key.recovered"`

  - `external_key_id: string`

    ID (`ekey_...`) of the external key that stopped working or works again.

  - `organization_id: string`

  - `id: string`

    **Deprecated**: Use the field named for the event's resource instead, such as `session_id` on a session event.

    ID of the resource named by the prefix of `type`.

### Beta Webhook External Storage Failed Event Data

- `BetaWebhookExternalStorageFailedEventData object`

  - `type: "external_storage.failed"`

  - `external_storage_id: string`

    ID (`estrg_...`) of the External Storage whose bucket failed Anthropic's check or passes it again.

  - `organization_id: string`

  - `id: string`

    **Deprecated**: Use the field named for the event's resource instead, such as `session_id` on a session event.

    ID of the resource named by the prefix of `type`.

### Beta Webhook External Storage Recovered Event Data

- `BetaWebhookExternalStorageRecoveredEventData object`

  - `type: "external_storage.recovered"`

  - `external_storage_id: string`

    ID (`estrg_...`) of the External Storage whose bucket failed Anthropic's check or passes it again.

  - `organization_id: string`

  - `id: string`

    **Deprecated**: Use the field named for the event's resource instead, such as `session_id` on a session event.

    ID of the resource named by the prefix of `type`.

### Beta Webhook Memory Store Archived Event Data

- `BetaWebhookMemoryStoreArchivedEventData object`

  - `type: "memory_store.archived"`

  - `memory_store_id: string`

    ID of the memory store that triggered the event.

  - `organization_id: string`

  - `workspace_id: string`

  - `id: string`

    **Deprecated**: Use the field named for the event's resource instead, such as `session_id` on a session event.

    ID of the resource named by the prefix of `type`.

### Beta Webhook Memory Store Created Event Data

- `BetaWebhookMemoryStoreCreatedEventData object`

  - `type: "memory_store.created"`

  - `memory_store_id: string`

    ID of the memory store that triggered the event.

  - `organization_id: string`

  - `workspace_id: string`

  - `id: string`

    **Deprecated**: Use the field named for the event's resource instead, such as `session_id` on a session event.

    ID of the resource named by the prefix of `type`.

### Beta Webhook Memory Store Deleted Event Data

- `BetaWebhookMemoryStoreDeletedEventData object`

  - `type: "memory_store.deleted"`

  - `memory_store_id: string`

    ID of the memory store that triggered the event.

  - `organization_id: string`

  - `workspace_id: string`

  - `id: string`

    **Deprecated**: Use the field named for the event's resource instead, such as `session_id` on a session event.

    ID of the resource named by the prefix of `type`.

### Beta Webhook Session Archived Event Data

- `BetaWebhookSessionArchivedEventData object`

  - `type: "session.archived"`

  - `organization_id: string`

  - `session_id: string`

    ID of the session that triggered the event.

  - `workspace_id: string`

  - `id: string`

    **Deprecated**: Use the field named for the event's resource instead, such as `session_id` on a session event.

    ID of the resource named by the prefix of `type`.

### Beta Webhook Session Budget Reached Event Data

- `BetaWebhookSessionBudgetReachedEventData object`

  - `type: "session.budget_reached"`

  - `organization_id: string`

  - `session_id: string`

    ID of the session that triggered the event.

  - `workspace_id: string`

  - `id: string`

    **Deprecated**: Use the field named for the event's resource instead, such as `session_id` on a session event.

    ID of the resource named by the prefix of `type`.

### Beta Webhook Session Created Event Data

- `BetaWebhookSessionCreatedEventData object`

  - `type: "session.created"`

  - `organization_id: string`

  - `session_id: string`

    ID of the session that triggered the event.

  - `workspace_id: string`

  - `id: string`

    **Deprecated**: Use the field named for the event's resource instead, such as `session_id` on a session event.

    ID of the resource named by the prefix of `type`.

### Beta Webhook Session Deleted Event Data

- `BetaWebhookSessionDeletedEventData object`

  - `type: "session.deleted"`

  - `organization_id: string`

  - `session_id: string`

    ID of the session that triggered the event.

  - `workspace_id: string`

  - `id: string`

    **Deprecated**: Use the field named for the event's resource instead, such as `session_id` on a session event.

    ID of the resource named by the prefix of `type`.

### Beta Webhook Session Idled Event Data

- `BetaWebhookSessionIdledEventData object`

  - `type: "session.idled"`

  - `organization_id: string`

  - `session_id: string`

    ID of the session that triggered the event.

  - `workspace_id: string`

  - `id: string`

    **Deprecated**: Use the field named for the event's resource instead, such as `session_id` on a session event.

    ID of the resource named by the prefix of `type`.

### Beta Webhook Session Outcome Evaluation Ended Event Data

- `BetaWebhookSessionOutcomeEvaluationEndedEventData object`

  - `type: "session.outcome_evaluation_ended"`

  - `organization_id: string`

  - `session_id: string`

    ID of the session that triggered the event.

  - `workspace_id: string`

  - `id: string`

    **Deprecated**: Use the field named for the event's resource instead, such as `session_id` on a session event.

    ID of the resource named by the prefix of `type`.

### Beta Webhook Session Pending Event Data

- `BetaWebhookSessionPendingEventData object`

  - `type: "session.pending"`

  - `organization_id: string`

  - `session_id: string`

    ID of the session that triggered the event.

  - `workspace_id: string`

  - `id: string`

    **Deprecated**: Use the field named for the event's resource instead, such as `session_id` on a session event.

    ID of the resource named by the prefix of `type`.

### Beta Webhook Session Requires Action Event Data

- `BetaWebhookSessionRequiresActionEventData object`

  - `type: "session.requires_action"`

  - `organization_id: string`

  - `session_id: string`

    ID of the session that triggered the event.

  - `workspace_id: string`

  - `id: string`

    **Deprecated**: Use the field named for the event's resource instead, such as `session_id` on a session event.

    ID of the resource named by the prefix of `type`.

### Beta Webhook Session Running Event Data

- `BetaWebhookSessionRunningEventData object`

  - `type: "session.running"`

  - `organization_id: string`

  - `session_id: string`

    ID of the session that triggered the event.

  - `workspace_id: string`

  - `id: string`

    **Deprecated**: Use the field named for the event's resource instead, such as `session_id` on a session event.

    ID of the resource named by the prefix of `type`.

### Beta Webhook Session Status Idled Event Data

- `BetaWebhookSessionStatusIdledEventData object`

  - `type: "session.status_idled"`

  - `organization_id: string`

  - `session_id: string`

    ID of the session that triggered the event.

  - `workspace_id: string`

  - `id: string`

    **Deprecated**: Use the field named for the event's resource instead, such as `session_id` on a session event.

    ID of the resource named by the prefix of `type`.

### Beta Webhook Session Status Rescheduled Event Data

- `BetaWebhookSessionStatusRescheduledEventData object`

  - `type: "session.status_rescheduled"`

  - `organization_id: string`

  - `session_id: string`

    ID of the session that triggered the event.

  - `workspace_id: string`

  - `id: string`

    **Deprecated**: Use the field named for the event's resource instead, such as `session_id` on a session event.

    ID of the resource named by the prefix of `type`.

### Beta Webhook Session Status Run Started Event Data

- `BetaWebhookSessionStatusRunStartedEventData object`

  - `type: "session.status_run_started"`

  - `organization_id: string`

  - `session_id: string`

    ID of the session that triggered the event.

  - `workspace_id: string`

  - `id: string`

    **Deprecated**: Use the field named for the event's resource instead, such as `session_id` on a session event.

    ID of the resource named by the prefix of `type`.

### Beta Webhook Session Status Terminated Event Data

- `BetaWebhookSessionStatusTerminatedEventData object`

  - `type: "session.status_terminated"`

  - `organization_id: string`

  - `session_id: string`

    ID of the session that triggered the event.

  - `workspace_id: string`

  - `id: string`

    **Deprecated**: Use the field named for the event's resource instead, such as `session_id` on a session event.

    ID of the resource named by the prefix of `type`.

### Beta Webhook Session Thread Created Event Data

- `BetaWebhookSessionThreadCreatedEventData object`

  - `type: "session.thread_created"`

  - `organization_id: string`

  - `session_id: string`

    ID of the session that triggered the event.

  - `session_thread_id: string`

    ID of the session thread this event refers to.

  - `workspace_id: string`

  - `id: string`

    **Deprecated**: Use the field named for the event's resource instead, such as `session_id` on a session event.

    ID of the resource named by the prefix of `type`.

### Beta Webhook Session Thread Idled Event Data

- `BetaWebhookSessionThreadIdledEventData object`

  - `type: "session.thread_idled"`

  - `organization_id: string`

  - `session_id: string`

    ID of the session that triggered the event.

  - `session_thread_id: string`

    ID of the session thread this event refers to.

  - `workspace_id: string`

  - `id: string`

    **Deprecated**: Use the field named for the event's resource instead, such as `session_id` on a session event.

    ID of the resource named by the prefix of `type`.

### Beta Webhook Session Thread Terminated Event Data

- `BetaWebhookSessionThreadTerminatedEventData object`

  - `type: "session.thread_terminated"`

  - `organization_id: string`

  - `session_id: string`

    ID of the session that triggered the event.

  - `session_thread_id: string`

    ID of the session thread this event refers to.

  - `workspace_id: string`

  - `id: string`

    **Deprecated**: Use the field named for the event's resource instead, such as `session_id` on a session event.

    ID of the resource named by the prefix of `type`.

### Beta Webhook Session Updated Event Data

- `BetaWebhookSessionUpdatedEventData object`

  - `type: "session.updated"`

  - `organization_id: string`

  - `session_id: string`

    ID of the session that triggered the event.

  - `workspace_id: string`

  - `id: string`

    **Deprecated**: Use the field named for the event's resource instead, such as `session_id` on a session event.

    ID of the resource named by the prefix of `type`.

### Beta Webhook User Profile Enforcement Action Opened Event Data

- `BetaWebhookUserProfileEnforcementActionOpenedEventData object`

  - `type: "user_profile.enforcement_action_opened"`

  - `enforcement_action_id: string`

    ID (`enac_...`) of the enforcement action that was opened or resolved.

  - `organization_id: string`

  - `user_profile_id: string`

    ID of the user profile the enforcement action is on.

  - `id: string`

    **Deprecated**: Use the field named for the event's resource instead, such as `session_id` on a session event.

    ID of the resource named by the prefix of `type`.

### Beta Webhook User Profile Enforcement Action Resolved Event Data

- `BetaWebhookUserProfileEnforcementActionResolvedEventData object`

  - `type: "user_profile.enforcement_action_resolved"`

  - `enforcement_action_id: string`

    ID (`enac_...`) of the enforcement action that was opened or resolved.

  - `organization_id: string`

  - `user_profile_id: string`

    ID of the user profile the enforcement action is on.

  - `id: string`

    **Deprecated**: Use the field named for the event's resource instead, such as `session_id` on a session event.

    ID of the resource named by the prefix of `type`.

### Beta Webhook User Profile Program Status Updated Event Data

- `BetaWebhookUserProfileProgramStatusUpdatedEventData object`

  - `type: "user_profile.program_status_updated"`

  - `organization_id: string`

  - `user_profile_id: string`

    ID of the user profile that triggered the event.

  - `id: string`

    **Deprecated**: Use the field named for the event's resource instead, such as `session_id` on a session event.

    ID of the resource named by the prefix of `type`.

### Beta Webhook Vault Archived Event Data

- `BetaWebhookVaultArchivedEventData object`

  - `type: "vault.archived"`

  - `organization_id: string`

  - `vault_id: string`

    ID of the vault that triggered the event.

  - `workspace_id: string`

  - `id: string`

    **Deprecated**: Use the field named for the event's resource instead, such as `session_id` on a session event.

    ID of the resource named by the prefix of `type`.

### Beta Webhook Vault Created Event Data

- `BetaWebhookVaultCreatedEventData object`

  - `type: "vault.created"`

  - `organization_id: string`

  - `vault_id: string`

    ID of the vault that triggered the event.

  - `workspace_id: string`

  - `id: string`

    **Deprecated**: Use the field named for the event's resource instead, such as `session_id` on a session event.

    ID of the resource named by the prefix of `type`.

### Beta Webhook Vault Credential Archived Event Data

- `BetaWebhookVaultCredentialArchivedEventData object`

  - `type: "vault_credential.archived"`

  - `organization_id: string`

  - `vault_credential_id: string`

    ID of the vault credential that triggered the event.

  - `vault_id: string`

    ID of the vault that owns this credential.

  - `workspace_id: string`

  - `id: string`

    **Deprecated**: Use the field named for the event's resource instead, such as `session_id` on a session event.

    ID of the resource named by the prefix of `type`.

### Beta Webhook Vault Credential Created Event Data

- `BetaWebhookVaultCredentialCreatedEventData object`

  - `type: "vault_credential.created"`

  - `organization_id: string`

  - `vault_credential_id: string`

    ID of the vault credential that triggered the event.

  - `vault_id: string`

    ID of the vault that owns this credential.

  - `workspace_id: string`

  - `id: string`

    **Deprecated**: Use the field named for the event's resource instead, such as `session_id` on a session event.

    ID of the resource named by the prefix of `type`.

### Beta Webhook Vault Credential Deleted Event Data

- `BetaWebhookVaultCredentialDeletedEventData object`

  - `type: "vault_credential.deleted"`

  - `organization_id: string`

  - `vault_credential_id: string`

    ID of the vault credential that triggered the event.

  - `vault_id: string`

    ID of the vault that owns this credential.

  - `workspace_id: string`

  - `id: string`

    **Deprecated**: Use the field named for the event's resource instead, such as `session_id` on a session event.

    ID of the resource named by the prefix of `type`.

### Beta Webhook Vault Credential Refresh Failed Event Data

- `BetaWebhookVaultCredentialRefreshFailedEventData object`

  - `type: "vault_credential.refresh_failed"`

  - `organization_id: string`

  - `vault_credential_id: string`

    ID of the vault credential that triggered the event.

  - `vault_id: string`

    ID of the vault that owns this credential.

  - `workspace_id: string`

  - `id: string`

    **Deprecated**: Use the field named for the event's resource instead, such as `session_id` on a session event.

    ID of the resource named by the prefix of `type`.

### Beta Webhook Vault Deleted Event Data

- `BetaWebhookVaultDeletedEventData object`

  - `type: "vault.deleted"`

  - `organization_id: string`

  - `vault_id: string`

    ID of the vault that triggered the event.

  - `workspace_id: string`

  - `id: string`

    **Deprecated**: Use the field named for the event's resource instead, such as `session_id` on a session event.

    ID of the resource named by the prefix of `type`.