---
title: Work
url: https://platform.claude.com/docs/en/api/beta/environments/work
---

# Work

## Get Work Item

**GET** `/v1/environments/{environment_id}/work/{work_id}`

Retrieve detailed information about a specific work item.

This endpoint accepts a Claude API key. It rejects the environment key and the work item's `secret`. On [Claude Platform on AWS](https://platform.claude.com/docs/en/build-with-claude/claude-platform-on-aws?sdk=http) or [Claude Models on Google Cloud (Anthropic managed)](https://platform.claude.com/docs/en/build-with-claude/claude-models-on-google-cloud/anthropic-managed?sdk=http), use that platform's credentials instead.

### Path parameters

- `environment_id: string`

- `work_id: string`

### Headers

- `"anthropic-version": optional string`

  The version of the Claude API you want to use.

  Read more about versioning and our version history [here](https://platform.claude.com/docs/en/api/versioning?sdk=http).

- `"anthropic-beta": optional array of AnthropicBeta`

  Optional header to specify the beta version(s) you want to use.

  - `string`

  - `"computer-use-2024-10-22"`

  - `"computer-use-2025-01-24"`

  - `"output-128k-2025-02-19"`

  - `"mcp-client-2025-04-04"`

  - `"mcp-client-2025-11-20"`

  - `"dev-full-thinking-2025-05-14"`

  - `"interleaved-thinking-2025-05-14"`

  - `"code-execution-2025-05-22"`

  - `"context-1m-2025-08-07"`

  - `"context-management-2025-06-27"`

  - `"model-context-window-exceeded-2025-08-26"`

  - `"fast-mode-2026-02-01"`

  - `"output-300k-2026-03-24"`

  - `"user-profiles-2026-03-24"`

  - `"user-profiles-2026-08-18"`

  - `"user-profiles-2026-09-04"`

  - `"advisor-tool-2026-03-01"`

  - `"managed-agents-2026-04-01"`

  - `"dreaming-2026-04-21"`

  - `"thinking-token-count-2026-05-13"`

  - `"server-side-fallback-2026-06-01"`

  - `"server-side-fallback-2026-07-01"`

  - `"fallback-credit-2026-06-01"`

  - `"fallback-credit-2026-07-01"`

  - `"agent-memory-2026-07-22"`

  - `"mid-conversation-tool-changes-2026-07-01"`

  - `"compact-2026-01-12"`

  - `"computer-use-2025-11-24"`

  - `"mcp-tunnels-2026-06-22"`

  - `"structured-outputs-2025-11-13"`

  - `"task-budgets-2026-03-13"`

  - `"thinking-display-updates-2026-08-18"`

  - `"mid-conversation-output-config-2026-07-01"`

  - `"thinking-binding-controls-2026-08-01"`

  - `"mid-conversation-system-clear-at-2026-08-21"`

  - `"compact-2026-09-04"`

  - `"inline-tools-2026-09-15"`

  - `"mcp-client-2026-09-15"`

  - `"ce-plugins-2026-09-01"`

  - `"spend-limit-reads-2026-09-26"`

  - `"telemetry-destinations-2026-08-11"`

  - `"webhooks-2026-10-07"`

  - `"admin-user-sign-out-2026-10-08"`

  - `"message-threads-2026-08-12"`

  - `"analytics-usage-cost-2026-08-24"`

  - `"experimental-claude-tag-2026-10-21"`

  - `"admin-ip-allowlist-2026-10-22"`

  - `"ce-claude-code-managed-settings-2026-10-06"`

  - `"ce-connectors-2026-09-16"`

  - `"ce-project-tags-2026-10-09"`

  - `"efs-2026-10-01"`

  - `"google-managed-data-controls-2026-09-01"`

  - `"mcp-client-2026-11-21"`

  - `"platform-efs-attestation-2026-11-05"`

  - `"resumption-2026-10-08"`

  - `"thinking-display-titles-2026-12-01"`

  - `"user-profiles-billing-2026-10-01"`

- `"anthropic-workspace-id": optional string`

  Optional header to select the Workspace for this request. The value is a Workspace ID (for example, `wrkspc_011CZkZaBF1tNoB5wlCeusgy`).

  Only needed for credentials that can act on more than one Workspace. A credential that belongs to a specific Workspace may omit it; if sent, it must match that Workspace.

### Returns

- `BetaSelfHostedWork object`

  Work resource representing a unit of work in a self-hosted environment.

  Work items are queued when sessions are created or when long-dormant sessions
  receive new messages. The environment worker polls for work to execute in a
  self-hosted sandbox.

  - `type: "work"`

    The type of object (always 'work')

    default: work

  - `id: string`

    Work identifier (e.g., 'work_...')

  - `acknowledged_at: string or null`

    RFC 3339 timestamp when the work item was acknowledged and assigned to a self-hosted sandbox

  - `created_at: string`

    RFC 3339 timestamp when work was created

  - `data: BetaSessionWorkData`

    The actual work to be performed

    - `type: "session"`

      Type of work data

    - `id: string`

      Session identifier (e.g., 'session_...')

  - `environment_id: string`

    Environment identifier this work belongs to (e.g., `env_...`)

  - `latest_heartbeat_at: string or null`

    RFC 3339 timestamp of the most recent heartbeat

  - `metadata: map[string]`

    User-provided metadata key-value pairs associated with this work item

  - `secret: string or null`

    Credential payload used by the environment worker to execute this work item. May be populated when polling for work; null on all other retrieval paths.

  - `started_at: string or null`

    RFC 3339 timestamp when work execution started

  - `state: "queued" or "starting" or "active" or 2 more`

    Current state of the work item

    - `"queued"`

    - `"starting"`

    - `"active"`

    - `"stopping"`

    - `"stopped"`

  - `stop_requested_at: string or null`

    RFC 3339 timestamp when stop was requested

  - `stopped_at: string or null`

    RFC 3339 timestamp when work execution stopped

### Errors

Any method can also return the general [HTTP errors](https://platform.claude.com/docs/en/api/errors?sdk=http).

Each code below is the value of `error.details.error_code` in the response body.

- `claude_code_key_creator_not_member` (HTTP status 400)

  The API key belongs to the Claude Code workspace, and the user who created it is no longer a member of the organization or of that workspace.

- `organization_on_hold` (HTTP status 400)

  Anthropic has disabled the organization for trust and safety reasons. An organization disabled for any other reason, such as billing, does not get this code. `appeal_url`, when present, is where the organization can appeal.

### Example

```bash
curl https://api.anthropic.com/v1/environments/$ENVIRONMENT_ID/work/$WORK_ID \
    -H 'anthropic-version: 2026-10-21' \
    -H 'anthropic-beta: managed-agents-2026-04-01' \
    -H "Authorization: Bearer $ANTHROPIC_API_KEY"
```

#### Response (200)

```json
{
  "id": "id",
  "acknowledged_at": "acknowledged_at",
  "created_at": "created_at",
  "data": {
    "id": "id",
    "type": "session"
  },
  "environment_id": "environment_id",
  "latest_heartbeat_at": "latest_heartbeat_at",
  "metadata": {
    "foo": "string"
  },
  "secret": "secret",
  "started_at": "started_at",
  "state": "queued",
  "stop_requested_at": "stop_requested_at",
  "stopped_at": "stopped_at",
  "type": "work"
}
```

### Example (Claude Platform on AWS)

```bash
curl https://aws-external-anthropic.$AWS_REGION.api.aws/v1/environments/$ENVIRONMENT_ID/work/$WORK_ID \
    -H 'anthropic-version: 2026-10-21' \
    -H 'anthropic-beta: managed-agents-2026-04-01' \
    --aws-sigv4 "aws:amz:$AWS_REGION:aws-external-anthropic" \
    --user "$AWS_ACCESS_KEY_ID:$AWS_SECRET_ACCESS_KEY" \
    -H "x-amz-security-token: $AWS_SESSION_TOKEN" \
    -H "anthropic-workspace-id: $ANTHROPIC_AWS_WORKSPACE_ID"
```

### Example (Google Cloud, Anthropic managed)

```bash
curl https://claude.googleapis.com/v1/projects/$ANTHROPIC_GOOGLE_CLOUD_PROJECT/locations/global/workspaces/$ANTHROPIC_GOOGLE_CLOUD_WORKSPACE_ID/invoke/v1/environments/$ENVIRONMENT_ID/work/$WORK_ID \
    -H 'anthropic-version: 2026-10-21' \
    -H 'anthropic-beta: managed-agents-2026-04-01' \
    -H "Authorization: Bearer $(gcloud auth application-default print-access-token)"
```

## Poll for Work

**GET** `/v1/environments/{environment_id}/work/poll`

Note: these endpoints are called automatically by the pre-built environment worker provided in the SDKs and CLI, for orchestrating sessions with self-hosted sandbox environments. They are included here as a reference; you do not need to invoke them directly.

Long poll for work items in the queue.

### Path parameters

- `environment_id: string`

### Query parameters

- `block_ms: optional number`

  How long to wait for work to arrive before returning. Must be 1-999 in milliseconds. Defaults to non-blocking (returns immediately if no work is available).

  minimum: 1

- `reclaim_older_than_ms: optional number`

  Reclaim unacknowledged work items older than this many milliseconds. If omitted, uses the default (5000ms).

  minimum: 1

### Headers

- `"anthropic-version": optional string`

  The version of the Claude API you want to use.

  Read more about versioning and our version history [here](https://platform.claude.com/docs/en/api/versioning?sdk=http).

- `"anthropic-beta": optional array of AnthropicBeta`

  Optional header to specify the beta version(s) you want to use.

  - `string`

  - `"computer-use-2024-10-22"`

  - `"computer-use-2025-01-24"`

  - `"output-128k-2025-02-19"`

  - `"mcp-client-2025-04-04"`

  - `"mcp-client-2025-11-20"`

  - `"dev-full-thinking-2025-05-14"`

  - `"interleaved-thinking-2025-05-14"`

  - `"code-execution-2025-05-22"`

  - `"context-1m-2025-08-07"`

  - `"context-management-2025-06-27"`

  - `"model-context-window-exceeded-2025-08-26"`

  - `"fast-mode-2026-02-01"`

  - `"output-300k-2026-03-24"`

  - `"user-profiles-2026-03-24"`

  - `"user-profiles-2026-08-18"`

  - `"user-profiles-2026-09-04"`

  - `"advisor-tool-2026-03-01"`

  - `"managed-agents-2026-04-01"`

  - `"dreaming-2026-04-21"`

  - `"thinking-token-count-2026-05-13"`

  - `"server-side-fallback-2026-06-01"`

  - `"server-side-fallback-2026-07-01"`

  - `"fallback-credit-2026-06-01"`

  - `"fallback-credit-2026-07-01"`

  - `"agent-memory-2026-07-22"`

  - `"mid-conversation-tool-changes-2026-07-01"`

  - `"compact-2026-01-12"`

  - `"computer-use-2025-11-24"`

  - `"mcp-tunnels-2026-06-22"`

  - `"structured-outputs-2025-11-13"`

  - `"task-budgets-2026-03-13"`

  - `"thinking-display-updates-2026-08-18"`

  - `"mid-conversation-output-config-2026-07-01"`

  - `"thinking-binding-controls-2026-08-01"`

  - `"mid-conversation-system-clear-at-2026-08-21"`

  - `"compact-2026-09-04"`

  - `"inline-tools-2026-09-15"`

  - `"mcp-client-2026-09-15"`

  - `"ce-plugins-2026-09-01"`

  - `"spend-limit-reads-2026-09-26"`

  - `"telemetry-destinations-2026-08-11"`

  - `"webhooks-2026-10-07"`

  - `"admin-user-sign-out-2026-10-08"`

  - `"message-threads-2026-08-12"`

  - `"analytics-usage-cost-2026-08-24"`

  - `"experimental-claude-tag-2026-10-21"`

  - `"admin-ip-allowlist-2026-10-22"`

  - `"ce-claude-code-managed-settings-2026-10-06"`

  - `"ce-connectors-2026-09-16"`

  - `"ce-project-tags-2026-10-09"`

  - `"efs-2026-10-01"`

  - `"google-managed-data-controls-2026-09-01"`

  - `"mcp-client-2026-11-21"`

  - `"platform-efs-attestation-2026-11-05"`

  - `"resumption-2026-10-08"`

  - `"thinking-display-titles-2026-12-01"`

  - `"user-profiles-billing-2026-10-01"`

- `"Anthropic-Worker-ID": optional string`

  Unique identifier for the specific worker polling, used to track aggregated environment-level work metrics in Console

### Returns

- `BetaSelfHostedWork object`

  Work resource representing a unit of work in a self-hosted environment.

  Work items are queued when sessions are created or when long-dormant sessions
  receive new messages. The environment worker polls for work to execute in a
  self-hosted sandbox.

  - `type: "work"`

    The type of object (always 'work')

    default: work

  - `id: string`

    Work identifier (e.g., 'work_...')

  - `acknowledged_at: string or null`

    RFC 3339 timestamp when the work item was acknowledged and assigned to a self-hosted sandbox

  - `created_at: string`

    RFC 3339 timestamp when work was created

  - `data: BetaSessionWorkData`

    The actual work to be performed

    - `type: "session"`

      Type of work data

    - `id: string`

      Session identifier (e.g., 'session_...')

  - `environment_id: string`

    Environment identifier this work belongs to (e.g., `env_...`)

  - `latest_heartbeat_at: string or null`

    RFC 3339 timestamp of the most recent heartbeat

  - `metadata: map[string]`

    User-provided metadata key-value pairs associated with this work item

  - `secret: string or null`

    Credential payload used by the environment worker to execute this work item. May be populated when polling for work; null on all other retrieval paths.

  - `started_at: string or null`

    RFC 3339 timestamp when work execution started

  - `state: "queued" or "starting" or "active" or 2 more`

    Current state of the work item

    - `"queued"`

    - `"starting"`

    - `"active"`

    - `"stopping"`

    - `"stopped"`

  - `stop_requested_at: string or null`

    RFC 3339 timestamp when stop was requested

  - `stopped_at: string or null`

    RFC 3339 timestamp when work execution stopped

### Example

```bash
curl https://api.anthropic.com/v1/environments/$ENVIRONMENT_ID/work/poll \
    -H 'anthropic-version: 2026-10-21' \
    -H 'anthropic-beta: managed-agents-2026-04-01' \
    -H "Authorization: Bearer $ANTHROPIC_API_KEY"
```

#### Response (200)

```json
{
  "id": "id",
  "acknowledged_at": "acknowledged_at",
  "created_at": "created_at",
  "data": {
    "id": "id",
    "type": "session"
  },
  "environment_id": "environment_id",
  "latest_heartbeat_at": "latest_heartbeat_at",
  "metadata": {
    "foo": "string"
  },
  "secret": "secret",
  "started_at": "started_at",
  "state": "queued",
  "stop_requested_at": "stop_requested_at",
  "stopped_at": "stopped_at",
  "type": "work"
}
```

### Example (Claude Platform on AWS)

```bash
curl https://aws-external-anthropic.$AWS_REGION.api.aws/v1/environments/$ENVIRONMENT_ID/work/poll \
    -H 'anthropic-version: 2026-10-21' \
    -H 'anthropic-beta: managed-agents-2026-04-01' \
    --aws-sigv4 "aws:amz:$AWS_REGION:aws-external-anthropic" \
    --user "$AWS_ACCESS_KEY_ID:$AWS_SECRET_ACCESS_KEY" \
    -H "x-amz-security-token: $AWS_SESSION_TOKEN" \
    -H "anthropic-workspace-id: $ANTHROPIC_AWS_WORKSPACE_ID"
```

### Example (Google Cloud, Anthropic managed)

```bash
curl https://claude.googleapis.com/v1/projects/$ANTHROPIC_GOOGLE_CLOUD_PROJECT/locations/global/workspaces/$ANTHROPIC_GOOGLE_CLOUD_WORKSPACE_ID/invoke/v1/environments/$ENVIRONMENT_ID/work/poll \
    -H 'anthropic-version: 2026-10-21' \
    -H 'anthropic-beta: managed-agents-2026-04-01' \
    -H "Authorization: Bearer $(gcloud auth application-default print-access-token)"
```

## Acknowledge Work

**POST** `/v1/environments/{environment_id}/work/{work_id}/ack`

Note: these endpoints are called automatically by the pre-built environment worker provided in the SDKs and CLI, for orchestrating sessions with self-hosted sandbox environments. They are included here as a reference; you do not need to invoke them directly.

Acknowledge receipt of a work item, transitioning it from 'queued' to 'starting' and removing it from the queue.

### Path parameters

- `environment_id: string`

- `work_id: string`

### Headers

- `"anthropic-version": optional string`

  The version of the Claude API you want to use.

  Read more about versioning and our version history [here](https://platform.claude.com/docs/en/api/versioning?sdk=http).

- `"anthropic-beta": optional array of AnthropicBeta`

  Optional header to specify the beta version(s) you want to use.

  - `string`

  - `"computer-use-2024-10-22"`

  - `"computer-use-2025-01-24"`

  - `"output-128k-2025-02-19"`

  - `"mcp-client-2025-04-04"`

  - `"mcp-client-2025-11-20"`

  - `"dev-full-thinking-2025-05-14"`

  - `"interleaved-thinking-2025-05-14"`

  - `"code-execution-2025-05-22"`

  - `"context-1m-2025-08-07"`

  - `"context-management-2025-06-27"`

  - `"model-context-window-exceeded-2025-08-26"`

  - `"fast-mode-2026-02-01"`

  - `"output-300k-2026-03-24"`

  - `"user-profiles-2026-03-24"`

  - `"user-profiles-2026-08-18"`

  - `"user-profiles-2026-09-04"`

  - `"advisor-tool-2026-03-01"`

  - `"managed-agents-2026-04-01"`

  - `"dreaming-2026-04-21"`

  - `"thinking-token-count-2026-05-13"`

  - `"server-side-fallback-2026-06-01"`

  - `"server-side-fallback-2026-07-01"`

  - `"fallback-credit-2026-06-01"`

  - `"fallback-credit-2026-07-01"`

  - `"agent-memory-2026-07-22"`

  - `"mid-conversation-tool-changes-2026-07-01"`

  - `"compact-2026-01-12"`

  - `"computer-use-2025-11-24"`

  - `"mcp-tunnels-2026-06-22"`

  - `"structured-outputs-2025-11-13"`

  - `"task-budgets-2026-03-13"`

  - `"thinking-display-updates-2026-08-18"`

  - `"mid-conversation-output-config-2026-07-01"`

  - `"thinking-binding-controls-2026-08-01"`

  - `"mid-conversation-system-clear-at-2026-08-21"`

  - `"compact-2026-09-04"`

  - `"inline-tools-2026-09-15"`

  - `"mcp-client-2026-09-15"`

  - `"ce-plugins-2026-09-01"`

  - `"spend-limit-reads-2026-09-26"`

  - `"telemetry-destinations-2026-08-11"`

  - `"webhooks-2026-10-07"`

  - `"admin-user-sign-out-2026-10-08"`

  - `"message-threads-2026-08-12"`

  - `"analytics-usage-cost-2026-08-24"`

  - `"experimental-claude-tag-2026-10-21"`

  - `"admin-ip-allowlist-2026-10-22"`

  - `"ce-claude-code-managed-settings-2026-10-06"`

  - `"ce-connectors-2026-09-16"`

  - `"ce-project-tags-2026-10-09"`

  - `"efs-2026-10-01"`

  - `"google-managed-data-controls-2026-09-01"`

  - `"mcp-client-2026-11-21"`

  - `"platform-efs-attestation-2026-11-05"`

  - `"resumption-2026-10-08"`

  - `"thinking-display-titles-2026-12-01"`

  - `"user-profiles-billing-2026-10-01"`

### Returns

- `BetaSelfHostedWork object`

  Work resource representing a unit of work in a self-hosted environment.

  Work items are queued when sessions are created or when long-dormant sessions
  receive new messages. The environment worker polls for work to execute in a
  self-hosted sandbox.

  - `type: "work"`

    The type of object (always 'work')

    default: work

  - `id: string`

    Work identifier (e.g., 'work_...')

  - `acknowledged_at: string or null`

    RFC 3339 timestamp when the work item was acknowledged and assigned to a self-hosted sandbox

  - `created_at: string`

    RFC 3339 timestamp when work was created

  - `data: BetaSessionWorkData`

    The actual work to be performed

    - `type: "session"`

      Type of work data

    - `id: string`

      Session identifier (e.g., 'session_...')

  - `environment_id: string`

    Environment identifier this work belongs to (e.g., `env_...`)

  - `latest_heartbeat_at: string or null`

    RFC 3339 timestamp of the most recent heartbeat

  - `metadata: map[string]`

    User-provided metadata key-value pairs associated with this work item

  - `secret: string or null`

    Credential payload used by the environment worker to execute this work item. May be populated when polling for work; null on all other retrieval paths.

  - `started_at: string or null`

    RFC 3339 timestamp when work execution started

  - `state: "queued" or "starting" or "active" or 2 more`

    Current state of the work item

    - `"queued"`

    - `"starting"`

    - `"active"`

    - `"stopping"`

    - `"stopped"`

  - `stop_requested_at: string or null`

    RFC 3339 timestamp when stop was requested

  - `stopped_at: string or null`

    RFC 3339 timestamp when work execution stopped

### Example

```bash
curl https://api.anthropic.com/v1/environments/$ENVIRONMENT_ID/work/$WORK_ID/ack \
    -X POST \
    -H 'Content-Length: 0' \
    -H 'anthropic-version: 2026-10-21' \
    -H 'anthropic-beta: managed-agents-2026-04-01' \
    -H "Authorization: Bearer $ANTHROPIC_API_KEY"
```

#### Response (200)

```json
{
  "id": "id",
  "acknowledged_at": "acknowledged_at",
  "created_at": "created_at",
  "data": {
    "id": "id",
    "type": "session"
  },
  "environment_id": "environment_id",
  "latest_heartbeat_at": "latest_heartbeat_at",
  "metadata": {
    "foo": "string"
  },
  "secret": "secret",
  "started_at": "started_at",
  "state": "queued",
  "stop_requested_at": "stop_requested_at",
  "stopped_at": "stopped_at",
  "type": "work"
}
```

### Example (Claude Platform on AWS)

```bash
curl https://aws-external-anthropic.$AWS_REGION.api.aws/v1/environments/$ENVIRONMENT_ID/work/$WORK_ID/ack \
    -X POST \
    -H 'anthropic-version: 2026-10-21' \
    -H 'anthropic-beta: managed-agents-2026-04-01' \
    --aws-sigv4 "aws:amz:$AWS_REGION:aws-external-anthropic" \
    --user "$AWS_ACCESS_KEY_ID:$AWS_SECRET_ACCESS_KEY" \
    -H "x-amz-security-token: $AWS_SESSION_TOKEN" \
    -H "anthropic-workspace-id: $ANTHROPIC_AWS_WORKSPACE_ID"
```

### Example (Google Cloud, Anthropic managed)

```bash
curl https://claude.googleapis.com/v1/projects/$ANTHROPIC_GOOGLE_CLOUD_PROJECT/locations/global/workspaces/$ANTHROPIC_GOOGLE_CLOUD_WORKSPACE_ID/invoke/v1/environments/$ENVIRONMENT_ID/work/$WORK_ID/ack \
    -X POST \
    -H 'Content-Length: 0' \
    -H 'anthropic-version: 2026-10-21' \
    -H 'anthropic-beta: managed-agents-2026-04-01' \
    -H "Authorization: Bearer $(gcloud auth application-default print-access-token)"
```

## Record Heartbeat

**POST** `/v1/environments/{environment_id}/work/{work_id}/heartbeat`

Note: these endpoints are called automatically by the pre-built environment worker provided in the SDKs and CLI, for orchestrating sessions with self-hosted sandbox environments. They are included here as a reference; you do not need to invoke them directly.

Record a heartbeat for a work item to maintain the lease.

### Path parameters

- `environment_id: string`

- `work_id: string`

### Query parameters

- `desired_ttl_seconds: optional number`

  Desired TTL in seconds

- `expected_last_heartbeat: optional string`

  Expected last_heartbeat for conditional update (optimistic concurrency). Use literal 'NO_HEARTBEAT' to claim an unclaimed lease (first heartbeat). For subsequent heartbeats, echo the server's previous last_heartbeat value exactly. Returns 412 Precondition Failed if the actual value doesn't match. The server does not compare the value when the work item is 'stopping' or 'stopped'.

### Headers

- `"anthropic-version": optional string`

  The version of the Claude API you want to use.

  Read more about versioning and our version history [here](https://platform.claude.com/docs/en/api/versioning?sdk=http).

- `"anthropic-beta": optional array of AnthropicBeta`

  Optional header to specify the beta version(s) you want to use.

  - `string`

  - `"computer-use-2024-10-22"`

  - `"computer-use-2025-01-24"`

  - `"output-128k-2025-02-19"`

  - `"mcp-client-2025-04-04"`

  - `"mcp-client-2025-11-20"`

  - `"dev-full-thinking-2025-05-14"`

  - `"interleaved-thinking-2025-05-14"`

  - `"code-execution-2025-05-22"`

  - `"context-1m-2025-08-07"`

  - `"context-management-2025-06-27"`

  - `"model-context-window-exceeded-2025-08-26"`

  - `"fast-mode-2026-02-01"`

  - `"output-300k-2026-03-24"`

  - `"user-profiles-2026-03-24"`

  - `"user-profiles-2026-08-18"`

  - `"user-profiles-2026-09-04"`

  - `"advisor-tool-2026-03-01"`

  - `"managed-agents-2026-04-01"`

  - `"dreaming-2026-04-21"`

  - `"thinking-token-count-2026-05-13"`

  - `"server-side-fallback-2026-06-01"`

  - `"server-side-fallback-2026-07-01"`

  - `"fallback-credit-2026-06-01"`

  - `"fallback-credit-2026-07-01"`

  - `"agent-memory-2026-07-22"`

  - `"mid-conversation-tool-changes-2026-07-01"`

  - `"compact-2026-01-12"`

  - `"computer-use-2025-11-24"`

  - `"mcp-tunnels-2026-06-22"`

  - `"structured-outputs-2025-11-13"`

  - `"task-budgets-2026-03-13"`

  - `"thinking-display-updates-2026-08-18"`

  - `"mid-conversation-output-config-2026-07-01"`

  - `"thinking-binding-controls-2026-08-01"`

  - `"mid-conversation-system-clear-at-2026-08-21"`

  - `"compact-2026-09-04"`

  - `"inline-tools-2026-09-15"`

  - `"mcp-client-2026-09-15"`

  - `"ce-plugins-2026-09-01"`

  - `"spend-limit-reads-2026-09-26"`

  - `"telemetry-destinations-2026-08-11"`

  - `"webhooks-2026-10-07"`

  - `"admin-user-sign-out-2026-10-08"`

  - `"message-threads-2026-08-12"`

  - `"analytics-usage-cost-2026-08-24"`

  - `"experimental-claude-tag-2026-10-21"`

  - `"admin-ip-allowlist-2026-10-22"`

  - `"ce-claude-code-managed-settings-2026-10-06"`

  - `"ce-connectors-2026-09-16"`

  - `"ce-project-tags-2026-10-09"`

  - `"efs-2026-10-01"`

  - `"google-managed-data-controls-2026-09-01"`

  - `"mcp-client-2026-11-21"`

  - `"platform-efs-attestation-2026-11-05"`

  - `"resumption-2026-10-08"`

  - `"thinking-display-titles-2026-12-01"`

  - `"user-profiles-billing-2026-10-01"`

### Returns

- `BetaSelfHostedWorkHeartbeatResponse object`

  Response after recording a heartbeat for a work item.

  - `type: "work_heartbeat"`

    The type of response

    default: work_heartbeat

  - `last_heartbeat: string`

    RFC 3339 timestamp of the most recent heartbeat recorded for this work item, or an empty string if none has been recorded

  - `lease_extended: boolean`

    Whether the heartbeat succeeded in extending the lease

  - `state: "queued" or "starting" or "active" or 2 more`

    Current state of the work item (active/stopping/stopped)

    - `"queued"`

    - `"starting"`

    - `"active"`

    - `"stopping"`

    - `"stopped"`

  - `ttl_seconds: number`

    Effective TTL applied to the lease

### Errors

Any method can also return the general [HTTP errors](https://platform.claude.com/docs/en/api/errors?sdk=http).

Each code below is the value of `error.details.error_code` in the response body.

- `heartbeat_precondition_failed` (HTTP status 412)

  `expected_last_heartbeat` does not match the stored heartbeat, so another worker may hold the lease.

### Example

```bash
curl https://api.anthropic.com/v1/environments/$ENVIRONMENT_ID/work/$WORK_ID/heartbeat \
    -X POST \
    -H 'Content-Length: 0' \
    -H 'anthropic-version: 2026-10-21' \
    -H 'anthropic-beta: managed-agents-2026-04-01' \
    -H "Authorization: Bearer $ANTHROPIC_API_KEY"
```

#### Response (200)

```json
{
  "last_heartbeat": "last_heartbeat",
  "lease_extended": true,
  "state": "queued",
  "ttl_seconds": 0,
  "type": "work_heartbeat"
}
```

### Example (Claude Platform on AWS)

```bash
curl https://aws-external-anthropic.$AWS_REGION.api.aws/v1/environments/$ENVIRONMENT_ID/work/$WORK_ID/heartbeat \
    -X POST \
    -H 'anthropic-version: 2026-10-21' \
    -H 'anthropic-beta: managed-agents-2026-04-01' \
    --aws-sigv4 "aws:amz:$AWS_REGION:aws-external-anthropic" \
    --user "$AWS_ACCESS_KEY_ID:$AWS_SECRET_ACCESS_KEY" \
    -H "x-amz-security-token: $AWS_SESSION_TOKEN" \
    -H "anthropic-workspace-id: $ANTHROPIC_AWS_WORKSPACE_ID"
```

### Example (Google Cloud, Anthropic managed)

```bash
curl https://claude.googleapis.com/v1/projects/$ANTHROPIC_GOOGLE_CLOUD_PROJECT/locations/global/workspaces/$ANTHROPIC_GOOGLE_CLOUD_WORKSPACE_ID/invoke/v1/environments/$ENVIRONMENT_ID/work/$WORK_ID/heartbeat \
    -X POST \
    -H 'Content-Length: 0' \
    -H 'anthropic-version: 2026-10-21' \
    -H 'anthropic-beta: managed-agents-2026-04-01' \
    -H "Authorization: Bearer $(gcloud auth application-default print-access-token)"
```

## Stop Work

**POST** `/v1/environments/{environment_id}/work/{work_id}/stop`

Stop a work item, initiating graceful or forced shutdown.

### Path parameters

- `environment_id: string`

- `work_id: string`

### Headers

- `"anthropic-version": optional string`

  The version of the Claude API you want to use.

  Read more about versioning and our version history [here](https://platform.claude.com/docs/en/api/versioning?sdk=http).

- `"anthropic-beta": optional array of AnthropicBeta`

  Optional header to specify the beta version(s) you want to use.

  - `string`

  - `"computer-use-2024-10-22"`

  - `"computer-use-2025-01-24"`

  - `"output-128k-2025-02-19"`

  - `"mcp-client-2025-04-04"`

  - `"mcp-client-2025-11-20"`

  - `"dev-full-thinking-2025-05-14"`

  - `"interleaved-thinking-2025-05-14"`

  - `"code-execution-2025-05-22"`

  - `"context-1m-2025-08-07"`

  - `"context-management-2025-06-27"`

  - `"model-context-window-exceeded-2025-08-26"`

  - `"fast-mode-2026-02-01"`

  - `"output-300k-2026-03-24"`

  - `"user-profiles-2026-03-24"`

  - `"user-profiles-2026-08-18"`

  - `"user-profiles-2026-09-04"`

  - `"advisor-tool-2026-03-01"`

  - `"managed-agents-2026-04-01"`

  - `"dreaming-2026-04-21"`

  - `"thinking-token-count-2026-05-13"`

  - `"server-side-fallback-2026-06-01"`

  - `"server-side-fallback-2026-07-01"`

  - `"fallback-credit-2026-06-01"`

  - `"fallback-credit-2026-07-01"`

  - `"agent-memory-2026-07-22"`

  - `"mid-conversation-tool-changes-2026-07-01"`

  - `"compact-2026-01-12"`

  - `"computer-use-2025-11-24"`

  - `"mcp-tunnels-2026-06-22"`

  - `"structured-outputs-2025-11-13"`

  - `"task-budgets-2026-03-13"`

  - `"thinking-display-updates-2026-08-18"`

  - `"mid-conversation-output-config-2026-07-01"`

  - `"thinking-binding-controls-2026-08-01"`

  - `"mid-conversation-system-clear-at-2026-08-21"`

  - `"compact-2026-09-04"`

  - `"inline-tools-2026-09-15"`

  - `"mcp-client-2026-09-15"`

  - `"ce-plugins-2026-09-01"`

  - `"spend-limit-reads-2026-09-26"`

  - `"telemetry-destinations-2026-08-11"`

  - `"webhooks-2026-10-07"`

  - `"admin-user-sign-out-2026-10-08"`

  - `"message-threads-2026-08-12"`

  - `"analytics-usage-cost-2026-08-24"`

  - `"experimental-claude-tag-2026-10-21"`

  - `"admin-ip-allowlist-2026-10-22"`

  - `"ce-claude-code-managed-settings-2026-10-06"`

  - `"ce-connectors-2026-09-16"`

  - `"ce-project-tags-2026-10-09"`

  - `"efs-2026-10-01"`

  - `"google-managed-data-controls-2026-09-01"`

  - `"mcp-client-2026-11-21"`

  - `"platform-efs-attestation-2026-11-05"`

  - `"resumption-2026-10-08"`

  - `"thinking-display-titles-2026-12-01"`

  - `"user-profiles-billing-2026-10-01"`

- `"anthropic-workspace-id": optional string`

  Optional header to select the Workspace for this request. The value is a Workspace ID (for example, `wrkspc_011CZkZaBF1tNoB5wlCeusgy`).

  Only needed for credentials that can act on more than one Workspace. A credential that belongs to a specific Workspace may omit it; if sent, it must match that Workspace.

### Body parameters

- `force: optional boolean`

  If true, immediately stop work without graceful shutdown

  default: false

### Returns

- `BetaSelfHostedWork object`

  Work resource representing a unit of work in a self-hosted environment.

  Work items are queued when sessions are created or when long-dormant sessions
  receive new messages. The environment worker polls for work to execute in a
  self-hosted sandbox.

  - `type: "work"`

    The type of object (always 'work')

    default: work

  - `id: string`

    Work identifier (e.g., 'work_...')

  - `acknowledged_at: string or null`

    RFC 3339 timestamp when the work item was acknowledged and assigned to a self-hosted sandbox

  - `created_at: string`

    RFC 3339 timestamp when work was created

  - `data: BetaSessionWorkData`

    The actual work to be performed

    - `type: "session"`

      Type of work data

    - `id: string`

      Session identifier (e.g., 'session_...')

  - `environment_id: string`

    Environment identifier this work belongs to (e.g., `env_...`)

  - `latest_heartbeat_at: string or null`

    RFC 3339 timestamp of the most recent heartbeat

  - `metadata: map[string]`

    User-provided metadata key-value pairs associated with this work item

  - `secret: string or null`

    Credential payload used by the environment worker to execute this work item. May be populated when polling for work; null on all other retrieval paths.

  - `started_at: string or null`

    RFC 3339 timestamp when work execution started

  - `state: "queued" or "starting" or "active" or 2 more`

    Current state of the work item

    - `"queued"`

    - `"starting"`

    - `"active"`

    - `"stopping"`

    - `"stopped"`

  - `stop_requested_at: string or null`

    RFC 3339 timestamp when stop was requested

  - `stopped_at: string or null`

    RFC 3339 timestamp when work execution stopped

### Errors

Any method can also return the general [HTTP errors](https://platform.claude.com/docs/en/api/errors?sdk=http).

Each code below is the value of `error.details.error_code` in the response body.

- `claude_code_key_creator_not_member` (HTTP status 400)

  The API key belongs to the Claude Code workspace, and the user who created it is no longer a member of the organization or of that workspace.

- `organization_on_hold` (HTTP status 400)

  Anthropic has disabled the organization for trust and safety reasons. An organization disabled for any other reason, such as billing, does not get this code. `appeal_url`, when present, is where the organization can appeal.

### Example

```bash
curl https://api.anthropic.com/v1/environments/$ENVIRONMENT_ID/work/$WORK_ID/stop \
    -H 'Content-Type: application/json' \
    -H 'anthropic-version: 2026-10-21' \
    -H 'anthropic-beta: managed-agents-2026-04-01' \
    -H "Authorization: Bearer $ANTHROPIC_API_KEY" \
    -d '{}'
```

#### Response (200)

```json
{
  "id": "id",
  "acknowledged_at": "acknowledged_at",
  "created_at": "created_at",
  "data": {
    "id": "id",
    "type": "session"
  },
  "environment_id": "environment_id",
  "latest_heartbeat_at": "latest_heartbeat_at",
  "metadata": {
    "foo": "string"
  },
  "secret": "secret",
  "started_at": "started_at",
  "state": "queued",
  "stop_requested_at": "stop_requested_at",
  "stopped_at": "stopped_at",
  "type": "work"
}
```

### Example (Claude Platform on AWS)

```bash
curl https://aws-external-anthropic.$AWS_REGION.api.aws/v1/environments/$ENVIRONMENT_ID/work/$WORK_ID/stop \
    -H 'Content-Type: application/json' \
    -H 'anthropic-version: 2026-10-21' \
    -H 'anthropic-beta: managed-agents-2026-04-01' \
    --aws-sigv4 "aws:amz:$AWS_REGION:aws-external-anthropic" \
    --user "$AWS_ACCESS_KEY_ID:$AWS_SECRET_ACCESS_KEY" \
    -H "x-amz-security-token: $AWS_SESSION_TOKEN" \
    -H "anthropic-workspace-id: $ANTHROPIC_AWS_WORKSPACE_ID" \
    -d '{}'
```

### Example (Google Cloud, Anthropic managed)

```bash
curl https://claude.googleapis.com/v1/projects/$ANTHROPIC_GOOGLE_CLOUD_PROJECT/locations/global/workspaces/$ANTHROPIC_GOOGLE_CLOUD_WORKSPACE_ID/invoke/v1/environments/$ENVIRONMENT_ID/work/$WORK_ID/stop \
    -H 'Content-Type: application/json' \
    -H 'anthropic-version: 2026-10-21' \
    -H 'anthropic-beta: managed-agents-2026-04-01' \
    -H "Authorization: Bearer $(gcloud auth application-default print-access-token)" \
    -d '{}'
```

## List Work Items

**GET** `/v1/environments/{environment_id}/work`

List work items in an environment.

This endpoint accepts the environment key as a bearer token. It rejects a Claude API key. On [Claude Platform on AWS](https://platform.claude.com/docs/en/build-with-claude/claude-platform-on-aws?sdk=http) or [Claude Models on Google Cloud (Anthropic managed)](https://platform.claude.com/docs/en/build-with-claude/claude-models-on-google-cloud/anthropic-managed?sdk=http), use that platform's credentials instead.

### Path parameters

- `environment_id: string`

### Query parameters

- `limit: optional number`

  Maximum number of work items to return

  default: 20, minimum: 1, maximum: 1000

- `page: optional string`

  Opaque cursor from previous response for pagination

### Headers

- `"anthropic-version": optional string`

  The version of the Claude API you want to use.

  Read more about versioning and our version history [here](https://platform.claude.com/docs/en/api/versioning?sdk=http).

- `"anthropic-beta": optional array of AnthropicBeta`

  Optional header to specify the beta version(s) you want to use.

  - `string`

  - `"computer-use-2024-10-22"`

  - `"computer-use-2025-01-24"`

  - `"output-128k-2025-02-19"`

  - `"mcp-client-2025-04-04"`

  - `"mcp-client-2025-11-20"`

  - `"dev-full-thinking-2025-05-14"`

  - `"interleaved-thinking-2025-05-14"`

  - `"code-execution-2025-05-22"`

  - `"context-1m-2025-08-07"`

  - `"context-management-2025-06-27"`

  - `"model-context-window-exceeded-2025-08-26"`

  - `"fast-mode-2026-02-01"`

  - `"output-300k-2026-03-24"`

  - `"user-profiles-2026-03-24"`

  - `"user-profiles-2026-08-18"`

  - `"user-profiles-2026-09-04"`

  - `"advisor-tool-2026-03-01"`

  - `"managed-agents-2026-04-01"`

  - `"dreaming-2026-04-21"`

  - `"thinking-token-count-2026-05-13"`

  - `"server-side-fallback-2026-06-01"`

  - `"server-side-fallback-2026-07-01"`

  - `"fallback-credit-2026-06-01"`

  - `"fallback-credit-2026-07-01"`

  - `"agent-memory-2026-07-22"`

  - `"mid-conversation-tool-changes-2026-07-01"`

  - `"compact-2026-01-12"`

  - `"computer-use-2025-11-24"`

  - `"mcp-tunnels-2026-06-22"`

  - `"structured-outputs-2025-11-13"`

  - `"task-budgets-2026-03-13"`

  - `"thinking-display-updates-2026-08-18"`

  - `"mid-conversation-output-config-2026-07-01"`

  - `"thinking-binding-controls-2026-08-01"`

  - `"mid-conversation-system-clear-at-2026-08-21"`

  - `"compact-2026-09-04"`

  - `"inline-tools-2026-09-15"`

  - `"mcp-client-2026-09-15"`

  - `"ce-plugins-2026-09-01"`

  - `"spend-limit-reads-2026-09-26"`

  - `"telemetry-destinations-2026-08-11"`

  - `"webhooks-2026-10-07"`

  - `"admin-user-sign-out-2026-10-08"`

  - `"message-threads-2026-08-12"`

  - `"analytics-usage-cost-2026-08-24"`

  - `"experimental-claude-tag-2026-10-21"`

  - `"admin-ip-allowlist-2026-10-22"`

  - `"ce-claude-code-managed-settings-2026-10-06"`

  - `"ce-connectors-2026-09-16"`

  - `"ce-project-tags-2026-10-09"`

  - `"efs-2026-10-01"`

  - `"google-managed-data-controls-2026-09-01"`

  - `"mcp-client-2026-11-21"`

  - `"platform-efs-attestation-2026-11-05"`

  - `"resumption-2026-10-08"`

  - `"thinking-display-titles-2026-12-01"`

  - `"user-profiles-billing-2026-10-01"`

### Returns

- `BetaSelfHostedWorkListResponse object`

  Response when listing work items with cursor-based pagination.

  - `data: array of BetaSelfHostedWork`

    List of work items

    - `type: "work"`

      The type of object (always 'work')

      default: work

    - `id: string`

      Work identifier (e.g., 'work_...')

    - `acknowledged_at: string or null`

      RFC 3339 timestamp when the work item was acknowledged and assigned to a self-hosted sandbox

    - `created_at: string`

      RFC 3339 timestamp when work was created

    - `data: BetaSessionWorkData`

      The actual work to be performed

      - `type: "session"`

        Type of work data

      - `id: string`

        Session identifier (e.g., 'session_...')

    - `environment_id: string`

      Environment identifier this work belongs to (e.g., `env_...`)

    - `latest_heartbeat_at: string or null`

      RFC 3339 timestamp of the most recent heartbeat

    - `metadata: map[string]`

      User-provided metadata key-value pairs associated with this work item

    - `secret: string or null`

      Credential payload used by the environment worker to execute this work item. May be populated when polling for work; null on all other retrieval paths.

    - `started_at: string or null`

      RFC 3339 timestamp when work execution started

    - `state: "queued" or "starting" or "active" or 2 more`

      Current state of the work item

      - `"queued"`

      - `"starting"`

      - `"active"`

      - `"stopping"`

      - `"stopped"`

    - `stop_requested_at: string or null`

      RFC 3339 timestamp when stop was requested

    - `stopped_at: string or null`

      RFC 3339 timestamp when work execution stopped

  - `next_page: string or null`

    Opaque cursor for fetching the next page of results

### Example

```bash
curl https://api.anthropic.com/v1/environments/$ENVIRONMENT_ID/work \
    -H 'anthropic-version: 2026-10-21' \
    -H 'anthropic-beta: managed-agents-2026-04-01' \
    -H "Authorization: Bearer $ANTHROPIC_API_KEY"
```

#### Response (200)

```json
{
  "data": [
    {
      "id": "id",
      "acknowledged_at": "acknowledged_at",
      "created_at": "created_at",
      "data": {
        "id": "id",
        "type": "session"
      },
      "environment_id": "environment_id",
      "latest_heartbeat_at": "latest_heartbeat_at",
      "metadata": {
        "foo": "string"
      },
      "secret": "secret",
      "started_at": "started_at",
      "state": "queued",
      "stop_requested_at": "stop_requested_at",
      "stopped_at": "stopped_at",
      "type": "work"
    }
  ],
  "next_page": "next_page"
}
```

### Example (Claude Platform on AWS)

```bash
curl https://aws-external-anthropic.$AWS_REGION.api.aws/v1/environments/$ENVIRONMENT_ID/work \
    -H 'anthropic-version: 2026-10-21' \
    -H 'anthropic-beta: managed-agents-2026-04-01' \
    --aws-sigv4 "aws:amz:$AWS_REGION:aws-external-anthropic" \
    --user "$AWS_ACCESS_KEY_ID:$AWS_SECRET_ACCESS_KEY" \
    -H "x-amz-security-token: $AWS_SESSION_TOKEN" \
    -H "anthropic-workspace-id: $ANTHROPIC_AWS_WORKSPACE_ID"
```

### Example (Google Cloud, Anthropic managed)

```bash
curl https://claude.googleapis.com/v1/projects/$ANTHROPIC_GOOGLE_CLOUD_PROJECT/locations/global/workspaces/$ANTHROPIC_GOOGLE_CLOUD_WORKSPACE_ID/invoke/v1/environments/$ENVIRONMENT_ID/work \
    -H 'anthropic-version: 2026-10-21' \
    -H 'anthropic-beta: managed-agents-2026-04-01' \
    -H "Authorization: Bearer $(gcloud auth application-default print-access-token)"
```

## Update Work Item

**POST** `/v1/environments/{environment_id}/work/{work_id}`

Update work item metadata with merge semantics.

This endpoint accepts a Claude API key. It rejects the environment key and the work item's `secret`. On [Claude Platform on AWS](https://platform.claude.com/docs/en/build-with-claude/claude-platform-on-aws?sdk=http) or [Claude Models on Google Cloud (Anthropic managed)](https://platform.claude.com/docs/en/build-with-claude/claude-models-on-google-cloud/anthropic-managed?sdk=http), use that platform's credentials instead.

### Path parameters

- `environment_id: string`

- `work_id: string`

### Headers

- `"anthropic-version": optional string`

  The version of the Claude API you want to use.

  Read more about versioning and our version history [here](https://platform.claude.com/docs/en/api/versioning?sdk=http).

- `"anthropic-beta": optional array of AnthropicBeta`

  Optional header to specify the beta version(s) you want to use.

  - `string`

  - `"computer-use-2024-10-22"`

  - `"computer-use-2025-01-24"`

  - `"output-128k-2025-02-19"`

  - `"mcp-client-2025-04-04"`

  - `"mcp-client-2025-11-20"`

  - `"dev-full-thinking-2025-05-14"`

  - `"interleaved-thinking-2025-05-14"`

  - `"code-execution-2025-05-22"`

  - `"context-1m-2025-08-07"`

  - `"context-management-2025-06-27"`

  - `"model-context-window-exceeded-2025-08-26"`

  - `"fast-mode-2026-02-01"`

  - `"output-300k-2026-03-24"`

  - `"user-profiles-2026-03-24"`

  - `"user-profiles-2026-08-18"`

  - `"user-profiles-2026-09-04"`

  - `"advisor-tool-2026-03-01"`

  - `"managed-agents-2026-04-01"`

  - `"dreaming-2026-04-21"`

  - `"thinking-token-count-2026-05-13"`

  - `"server-side-fallback-2026-06-01"`

  - `"server-side-fallback-2026-07-01"`

  - `"fallback-credit-2026-06-01"`

  - `"fallback-credit-2026-07-01"`

  - `"agent-memory-2026-07-22"`

  - `"mid-conversation-tool-changes-2026-07-01"`

  - `"compact-2026-01-12"`

  - `"computer-use-2025-11-24"`

  - `"mcp-tunnels-2026-06-22"`

  - `"structured-outputs-2025-11-13"`

  - `"task-budgets-2026-03-13"`

  - `"thinking-display-updates-2026-08-18"`

  - `"mid-conversation-output-config-2026-07-01"`

  - `"thinking-binding-controls-2026-08-01"`

  - `"mid-conversation-system-clear-at-2026-08-21"`

  - `"compact-2026-09-04"`

  - `"inline-tools-2026-09-15"`

  - `"mcp-client-2026-09-15"`

  - `"ce-plugins-2026-09-01"`

  - `"spend-limit-reads-2026-09-26"`

  - `"telemetry-destinations-2026-08-11"`

  - `"webhooks-2026-10-07"`

  - `"admin-user-sign-out-2026-10-08"`

  - `"message-threads-2026-08-12"`

  - `"analytics-usage-cost-2026-08-24"`

  - `"experimental-claude-tag-2026-10-21"`

  - `"admin-ip-allowlist-2026-10-22"`

  - `"ce-claude-code-managed-settings-2026-10-06"`

  - `"ce-connectors-2026-09-16"`

  - `"ce-project-tags-2026-10-09"`

  - `"efs-2026-10-01"`

  - `"google-managed-data-controls-2026-09-01"`

  - `"mcp-client-2026-11-21"`

  - `"platform-efs-attestation-2026-11-05"`

  - `"resumption-2026-10-08"`

  - `"thinking-display-titles-2026-12-01"`

  - `"user-profiles-billing-2026-10-01"`

- `"anthropic-workspace-id": optional string`

  Optional header to select the Workspace for this request. The value is a Workspace ID (for example, `wrkspc_011CZkZaBF1tNoB5wlCeusgy`).

  Only needed for credentials that can act on more than one Workspace. A credential that belongs to a specific Workspace may omit it; if sent, it must match that Workspace.

### Body parameters

- `metadata: map[string]`

  Metadata patch. Set a key to a string to upsert it, or to null to delete it. Omit the field to preserve existing metadata.

### Returns

- `BetaSelfHostedWork object`

  Work resource representing a unit of work in a self-hosted environment.

  Work items are queued when sessions are created or when long-dormant sessions
  receive new messages. The environment worker polls for work to execute in a
  self-hosted sandbox.

  - `type: "work"`

    The type of object (always 'work')

    default: work

  - `id: string`

    Work identifier (e.g., 'work_...')

  - `acknowledged_at: string or null`

    RFC 3339 timestamp when the work item was acknowledged and assigned to a self-hosted sandbox

  - `created_at: string`

    RFC 3339 timestamp when work was created

  - `data: BetaSessionWorkData`

    The actual work to be performed

    - `type: "session"`

      Type of work data

    - `id: string`

      Session identifier (e.g., 'session_...')

  - `environment_id: string`

    Environment identifier this work belongs to (e.g., `env_...`)

  - `latest_heartbeat_at: string or null`

    RFC 3339 timestamp of the most recent heartbeat

  - `metadata: map[string]`

    User-provided metadata key-value pairs associated with this work item

  - `secret: string or null`

    Credential payload used by the environment worker to execute this work item. May be populated when polling for work; null on all other retrieval paths.

  - `started_at: string or null`

    RFC 3339 timestamp when work execution started

  - `state: "queued" or "starting" or "active" or 2 more`

    Current state of the work item

    - `"queued"`

    - `"starting"`

    - `"active"`

    - `"stopping"`

    - `"stopped"`

  - `stop_requested_at: string or null`

    RFC 3339 timestamp when stop was requested

  - `stopped_at: string or null`

    RFC 3339 timestamp when work execution stopped

### Errors

Any method can also return the general [HTTP errors](https://platform.claude.com/docs/en/api/errors?sdk=http).

Each code below is the value of `error.details.error_code` in the response body.

- `claude_code_key_creator_not_member` (HTTP status 400)

  The API key belongs to the Claude Code workspace, and the user who created it is no longer a member of the organization or of that workspace.

- `invalid_metadata` (HTTP status 400)

  `metadata` has too many keys, a key or value that is too long, or a reserved key. The message names each problem.

- `organization_on_hold` (HTTP status 400)

  Anthropic has disabled the organization for trust and safety reasons. An organization disabled for any other reason, such as billing, does not get this code. `appeal_url`, when present, is where the organization can appeal.

### Example

```bash
curl https://api.anthropic.com/v1/environments/$ENVIRONMENT_ID/work/$WORK_ID \
    -H 'Content-Type: application/json' \
    -H 'anthropic-version: 2026-10-21' \
    -H 'anthropic-beta: managed-agents-2026-04-01' \
    -H "Authorization: Bearer $ANTHROPIC_API_KEY" \
    -d '{
          "metadata": {
            "foo": "string"
          }
        }'
```

#### Response (200)

```json
{
  "id": "id",
  "acknowledged_at": "acknowledged_at",
  "created_at": "created_at",
  "data": {
    "id": "id",
    "type": "session"
  },
  "environment_id": "environment_id",
  "latest_heartbeat_at": "latest_heartbeat_at",
  "metadata": {
    "foo": "string"
  },
  "secret": "secret",
  "started_at": "started_at",
  "state": "queued",
  "stop_requested_at": "stop_requested_at",
  "stopped_at": "stopped_at",
  "type": "work"
}
```

### Example (Claude Platform on AWS)

```bash
curl https://aws-external-anthropic.$AWS_REGION.api.aws/v1/environments/$ENVIRONMENT_ID/work/$WORK_ID \
    -H 'Content-Type: application/json' \
    -H 'anthropic-version: 2026-10-21' \
    -H 'anthropic-beta: managed-agents-2026-04-01' \
    --aws-sigv4 "aws:amz:$AWS_REGION:aws-external-anthropic" \
    --user "$AWS_ACCESS_KEY_ID:$AWS_SECRET_ACCESS_KEY" \
    -H "x-amz-security-token: $AWS_SESSION_TOKEN" \
    -H "anthropic-workspace-id: $ANTHROPIC_AWS_WORKSPACE_ID" \
    -d '{
          "metadata": {
            "foo": "string"
          }
        }'
```

### Example (Google Cloud, Anthropic managed)

```bash
curl https://claude.googleapis.com/v1/projects/$ANTHROPIC_GOOGLE_CLOUD_PROJECT/locations/global/workspaces/$ANTHROPIC_GOOGLE_CLOUD_WORKSPACE_ID/invoke/v1/environments/$ENVIRONMENT_ID/work/$WORK_ID \
    -H 'Content-Type: application/json' \
    -H 'anthropic-version: 2026-10-21' \
    -H 'anthropic-beta: managed-agents-2026-04-01' \
    -H "Authorization: Bearer $(gcloud auth application-default print-access-token)" \
    -d '{
          "metadata": {
            "foo": "string"
          }
        }'
```

## Get Queue Statistics

**GET** `/v1/environments/{environment_id}/work/stats`

Get statistics about the work queue for an environment.

### Path parameters

- `environment_id: string`

### Headers

- `"anthropic-version": optional string`

  The version of the Claude API you want to use.

  Read more about versioning and our version history [here](https://platform.claude.com/docs/en/api/versioning?sdk=http).

- `"anthropic-beta": optional array of AnthropicBeta`

  Optional header to specify the beta version(s) you want to use.

  - `string`

  - `"computer-use-2024-10-22"`

  - `"computer-use-2025-01-24"`

  - `"output-128k-2025-02-19"`

  - `"mcp-client-2025-04-04"`

  - `"mcp-client-2025-11-20"`

  - `"dev-full-thinking-2025-05-14"`

  - `"interleaved-thinking-2025-05-14"`

  - `"code-execution-2025-05-22"`

  - `"context-1m-2025-08-07"`

  - `"context-management-2025-06-27"`

  - `"model-context-window-exceeded-2025-08-26"`

  - `"fast-mode-2026-02-01"`

  - `"output-300k-2026-03-24"`

  - `"user-profiles-2026-03-24"`

  - `"user-profiles-2026-08-18"`

  - `"user-profiles-2026-09-04"`

  - `"advisor-tool-2026-03-01"`

  - `"managed-agents-2026-04-01"`

  - `"dreaming-2026-04-21"`

  - `"thinking-token-count-2026-05-13"`

  - `"server-side-fallback-2026-06-01"`

  - `"server-side-fallback-2026-07-01"`

  - `"fallback-credit-2026-06-01"`

  - `"fallback-credit-2026-07-01"`

  - `"agent-memory-2026-07-22"`

  - `"mid-conversation-tool-changes-2026-07-01"`

  - `"compact-2026-01-12"`

  - `"computer-use-2025-11-24"`

  - `"mcp-tunnels-2026-06-22"`

  - `"structured-outputs-2025-11-13"`

  - `"task-budgets-2026-03-13"`

  - `"thinking-display-updates-2026-08-18"`

  - `"mid-conversation-output-config-2026-07-01"`

  - `"thinking-binding-controls-2026-08-01"`

  - `"mid-conversation-system-clear-at-2026-08-21"`

  - `"compact-2026-09-04"`

  - `"inline-tools-2026-09-15"`

  - `"mcp-client-2026-09-15"`

  - `"ce-plugins-2026-09-01"`

  - `"spend-limit-reads-2026-09-26"`

  - `"telemetry-destinations-2026-08-11"`

  - `"webhooks-2026-10-07"`

  - `"admin-user-sign-out-2026-10-08"`

  - `"message-threads-2026-08-12"`

  - `"analytics-usage-cost-2026-08-24"`

  - `"experimental-claude-tag-2026-10-21"`

  - `"admin-ip-allowlist-2026-10-22"`

  - `"ce-claude-code-managed-settings-2026-10-06"`

  - `"ce-connectors-2026-09-16"`

  - `"ce-project-tags-2026-10-09"`

  - `"efs-2026-10-01"`

  - `"google-managed-data-controls-2026-09-01"`

  - `"mcp-client-2026-11-21"`

  - `"platform-efs-attestation-2026-11-05"`

  - `"resumption-2026-10-08"`

  - `"thinking-display-titles-2026-12-01"`

  - `"user-profiles-billing-2026-10-01"`

- `"anthropic-workspace-id": optional string`

  Optional header to select the Workspace for this request. The value is a Workspace ID (for example, `wrkspc_011CZkZaBF1tNoB5wlCeusgy`).

  Only needed for credentials that can act on more than one Workspace. A credential that belongs to a specific Workspace may omit it; if sent, it must match that Workspace.

### Returns

- `BetaSelfHostedWorkQueueStats object`

  Statistics about the work queue for an environment.

  - `type: "work_queue_stats"`

    The type of object

    default: work_queue_stats

  - `depth: number`

    Number of work items waiting to be picked up

  - `oldest_queued_at: string or null`

    RFC 3339 timestamp of oldest item in the work stream (includes both queued and pending items), null if stream empty

  - `pending: number`

    Number of work items being processed (polled but not acknowledged)

    default: 0

  - `workers_polling: number or null`

    Number of workers that have polled for work in the last 30 seconds. Requires worker_id to be sent with poll requests.

### Errors

Any method can also return the general [HTTP errors](https://platform.claude.com/docs/en/api/errors?sdk=http).

Each code below is the value of `error.details.error_code` in the response body.

- `claude_code_key_creator_not_member` (HTTP status 400)

  The API key belongs to the Claude Code workspace, and the user who created it is no longer a member of the organization or of that workspace.

- `organization_on_hold` (HTTP status 400)

  Anthropic has disabled the organization for trust and safety reasons. An organization disabled for any other reason, such as billing, does not get this code. `appeal_url`, when present, is where the organization can appeal.

### Example

```bash
curl https://api.anthropic.com/v1/environments/$ENVIRONMENT_ID/work/stats \
    -H 'anthropic-version: 2026-10-21' \
    -H 'anthropic-beta: managed-agents-2026-04-01' \
    -H "Authorization: Bearer $ANTHROPIC_API_KEY"
```

#### Response (200)

```json
{
  "depth": 0,
  "oldest_queued_at": "oldest_queued_at",
  "pending": 0,
  "type": "work_queue_stats",
  "workers_polling": 0
}
```

### Example (Claude Platform on AWS)

```bash
curl https://aws-external-anthropic.$AWS_REGION.api.aws/v1/environments/$ENVIRONMENT_ID/work/stats \
    -H 'anthropic-version: 2026-10-21' \
    -H 'anthropic-beta: managed-agents-2026-04-01' \
    --aws-sigv4 "aws:amz:$AWS_REGION:aws-external-anthropic" \
    --user "$AWS_ACCESS_KEY_ID:$AWS_SECRET_ACCESS_KEY" \
    -H "x-amz-security-token: $AWS_SESSION_TOKEN" \
    -H "anthropic-workspace-id: $ANTHROPIC_AWS_WORKSPACE_ID"
```

### Example (Google Cloud, Anthropic managed)

```bash
curl https://claude.googleapis.com/v1/projects/$ANTHROPIC_GOOGLE_CLOUD_PROJECT/locations/global/workspaces/$ANTHROPIC_GOOGLE_CLOUD_WORKSPACE_ID/invoke/v1/environments/$ENVIRONMENT_ID/work/stats \
    -H 'anthropic-version: 2026-10-21' \
    -H 'anthropic-beta: managed-agents-2026-04-01' \
    -H "Authorization: Bearer $(gcloud auth application-default print-access-token)"
```

## Domain types

### Beta Heartbeat Precondition Failed Error Details

- `BetaHeartbeatPreconditionFailedErrorDetails object`

  - `current_state: BetaWorkLeaseState`

    The lease as the server holds it.

    - `last_heartbeat: string or null`

      RFC 3339 timestamp of the stored heartbeat, or null if there has been none

    - `lease_extended: boolean`

      Always false: a refused heartbeat does not extend the lease

    - `state: "queued" or "starting" or "active" or 2 more`

      Current state of the work item

      - `"queued"`

      - `"starting"`

      - `"active"`

      - `"stopping"`

      - `"stopped"`

    - `ttl_seconds: number`

      TTL of the lease

  - `error_code: "heartbeat_precondition_failed"`

### Beta Self Hosted Work

- `BetaSelfHostedWork object`

  Work resource representing a unit of work in a self-hosted environment.

  Work items are queued when sessions are created or when long-dormant sessions
  receive new messages. The environment worker polls for work to execute in a
  self-hosted sandbox.

  - `type: "work"`

    The type of object (always 'work')

    default: work

  - `id: string`

    Work identifier (e.g., 'work_...')

  - `acknowledged_at: string or null`

    RFC 3339 timestamp when the work item was acknowledged and assigned to a self-hosted sandbox

  - `created_at: string`

    RFC 3339 timestamp when work was created

  - `data: BetaSessionWorkData`

    The actual work to be performed

    - `type: "session"`

      Type of work data

    - `id: string`

      Session identifier (e.g., 'session_...')

  - `environment_id: string`

    Environment identifier this work belongs to (e.g., `env_...`)

  - `latest_heartbeat_at: string or null`

    RFC 3339 timestamp of the most recent heartbeat

  - `metadata: map[string]`

    User-provided metadata key-value pairs associated with this work item

  - `secret: string or null`

    Credential payload used by the environment worker to execute this work item. May be populated when polling for work; null on all other retrieval paths.

  - `started_at: string or null`

    RFC 3339 timestamp when work execution started

  - `state: "queued" or "starting" or "active" or 2 more`

    Current state of the work item

    - `"queued"`

    - `"starting"`

    - `"active"`

    - `"stopping"`

    - `"stopped"`

  - `stop_requested_at: string or null`

    RFC 3339 timestamp when stop was requested

  - `stopped_at: string or null`

    RFC 3339 timestamp when work execution stopped

### Beta Self Hosted Work Heartbeat Response

- `BetaSelfHostedWorkHeartbeatResponse object`

  Response after recording a heartbeat for a work item.

  - `type: "work_heartbeat"`

    The type of response

    default: work_heartbeat

  - `last_heartbeat: string`

    RFC 3339 timestamp of the most recent heartbeat recorded for this work item, or an empty string if none has been recorded

  - `lease_extended: boolean`

    Whether the heartbeat succeeded in extending the lease

  - `state: "queued" or "starting" or "active" or 2 more`

    Current state of the work item (active/stopping/stopped)

    - `"queued"`

    - `"starting"`

    - `"active"`

    - `"stopping"`

    - `"stopped"`

  - `ttl_seconds: number`

    Effective TTL applied to the lease

### Beta Self Hosted Work List Response

- `BetaSelfHostedWorkListResponse object`

  Response when listing work items with cursor-based pagination.

  - `data: array of BetaSelfHostedWork`

    List of work items

    - `type: "work"`

      The type of object (always 'work')

      default: work

    - `id: string`

      Work identifier (e.g., 'work_...')

    - `acknowledged_at: string or null`

      RFC 3339 timestamp when the work item was acknowledged and assigned to a self-hosted sandbox

    - `created_at: string`

      RFC 3339 timestamp when work was created

    - `data: BetaSessionWorkData`

      The actual work to be performed

      - `type: "session"`

        Type of work data

      - `id: string`

        Session identifier (e.g., 'session_...')

    - `environment_id: string`

      Environment identifier this work belongs to (e.g., `env_...`)

    - `latest_heartbeat_at: string or null`

      RFC 3339 timestamp of the most recent heartbeat

    - `metadata: map[string]`

      User-provided metadata key-value pairs associated with this work item

    - `secret: string or null`

      Credential payload used by the environment worker to execute this work item. May be populated when polling for work; null on all other retrieval paths.

    - `started_at: string or null`

      RFC 3339 timestamp when work execution started

    - `state: "queued" or "starting" or "active" or 2 more`

      Current state of the work item

      - `"queued"`

      - `"starting"`

      - `"active"`

      - `"stopping"`

      - `"stopped"`

    - `stop_requested_at: string or null`

      RFC 3339 timestamp when stop was requested

    - `stopped_at: string or null`

      RFC 3339 timestamp when work execution stopped

  - `next_page: string or null`

    Opaque cursor for fetching the next page of results

### Beta Self Hosted Work Queue Stats

- `BetaSelfHostedWorkQueueStats object`

  Statistics about the work queue for an environment.

  - `type: "work_queue_stats"`

    The type of object

    default: work_queue_stats

  - `depth: number`

    Number of work items waiting to be picked up

  - `oldest_queued_at: string or null`

    RFC 3339 timestamp of oldest item in the work stream (includes both queued and pending items), null if stream empty

  - `pending: number`

    Number of work items being processed (polled but not acknowledged)

    default: 0

  - `workers_polling: number or null`

    Number of workers that have polled for work in the last 30 seconds. Requires worker_id to be sent with poll requests.

### Beta Self Hosted Work Stop Request

- `BetaSelfHostedWorkStopRequest object`

  Request to stop a work item.

  - `force: optional boolean`

    If true, immediately stop work without graceful shutdown

    default: false

### Beta Self Hosted Work Update Request

- `BetaSelfHostedWorkUpdateRequest object`

  Request to update work item metadata.

  - `metadata: map[string]`

    Metadata patch. Set a key to a string to upsert it, or to null to delete it. Omit the field to preserve existing metadata.

### Beta Session Work Data

- `BetaSessionWorkData object`

  Work data for session work items.

  This resource type is used when work represents a session that needs to be executed
  in a self-hosted environment.

  - `type: "session"`

    Type of work data

  - `id: string`

    Session identifier (e.g., 'session_...')

### Beta Work Lease State

- `BetaWorkLeaseState object`

  A work item's lease as the server holds it.

  - `last_heartbeat: string or null`

    RFC 3339 timestamp of the stored heartbeat, or null if there has been none

  - `lease_extended: boolean`

    Always false: a refused heartbeat does not extend the lease

  - `state: "queued" or "starting" or "active" or 2 more`

    Current state of the work item

    - `"queued"`

    - `"starting"`

    - `"active"`

    - `"stopping"`

    - `"stopped"`

  - `ttl_seconds: number`

    TTL of the lease

## Errors

### heartbeat_precondition_failed

HTTP status 412

- `error_code: "heartbeat_precondition_failed"`

  `expected_last_heartbeat` does not match the stored heartbeat, so another worker may hold the lease.

  - `details: BetaHeartbeatPreconditionFailedErrorDetails`

    - `current_state: BetaWorkLeaseState`

      The lease as the server holds it.

      - `last_heartbeat: string or null`

        RFC 3339 timestamp of the stored heartbeat, or null if there has been none

      - `lease_extended: boolean`

        Always false: a refused heartbeat does not extend the lease

      - `state: "queued" or "starting" or "active" or 2 more`

        Current state of the work item

        - `"queued"`

        - `"starting"`

        - `"active"`

        - `"stopping"`

        - `"stopped"`

      - `ttl_seconds: number`

        TTL of the lease

    - `error_code: "heartbeat_precondition_failed"`