---
title: Workspaces
url: https://platform.claude.com/docs/en/api/beta/organization/federation/rules/workspaces
---

# Workspaces

## Add Federation Rule Workspace

**POST** `/v1/organizations/federation_rules/{federation_rule_id}/workspaces`

**Requires an OAuth access token with the `org:admin` scope**, from `ant auth login --scope org:admin` or a workload identity federation rule; Admin API keys are not accepted. See [Manage WIF with the Admin API](https://platform.claude.com/docs/en/manage-claude/wif-admin-api?sdk=http).

Enable a federation rule for a workspace.

Idempotent; re-enabling returns the existing enablement. The rule and
workspace must both belong to your organization. Membership of the
rule's target service account in this workspace is not checked at
enablement: token exchange into this workspace is rejected unless the
target is a member (it is implicitly a member of the default workspace).
Archived rules are rejected with 400. With an OAuth token, you can
manage rules whose `oauth_scope` is `workspace:developer` or
`workspace:inference`. For other scopes, you may need a Console session. See
[Permissions and
constraints](https://platform.claude.com/docs/en/manage-claude/wif-admin-api?sdk=http#permissions-and-constraints).

### Path parameters

- `federation_rule_id: string`

  ID of the federation rule.

### Headers

- `"anthropic-version": optional string`

  The version of the Claude API you want to use.

  Read more about versioning and our version history [here](https://platform.claude.com/docs/en/api/versioning?sdk=http).

- `"anthropic-beta": optional array of AnthropicBeta`

  Optional header to specify the beta version(s) you want to use.

  - `string`

  - `"computer-use-2024-10-22"`

  - `"computer-use-2025-01-24"`

  - `"output-128k-2025-02-19"`

  - `"mcp-client-2025-04-04"`

  - `"mcp-client-2025-11-20"`

  - `"dev-full-thinking-2025-05-14"`

  - `"interleaved-thinking-2025-05-14"`

  - `"code-execution-2025-05-22"`

  - `"context-1m-2025-08-07"`

  - `"context-management-2025-06-27"`

  - `"model-context-window-exceeded-2025-08-26"`

  - `"fast-mode-2026-02-01"`

  - `"output-300k-2026-03-24"`

  - `"user-profiles-2026-03-24"`

  - `"user-profiles-2026-08-18"`

  - `"user-profiles-2026-09-04"`

  - `"advisor-tool-2026-03-01"`

  - `"managed-agents-2026-04-01"`

  - `"dreaming-2026-04-21"`

  - `"thinking-token-count-2026-05-13"`

  - `"server-side-fallback-2026-06-01"`

  - `"server-side-fallback-2026-07-01"`

  - `"fallback-credit-2026-06-01"`

  - `"fallback-credit-2026-07-01"`

  - `"agent-memory-2026-07-22"`

  - `"mid-conversation-tool-changes-2026-07-01"`

  - `"compact-2026-01-12"`

  - `"computer-use-2025-11-24"`

  - `"mcp-tunnels-2026-06-22"`

  - `"structured-outputs-2025-11-13"`

  - `"task-budgets-2026-03-13"`

  - `"thinking-display-updates-2026-08-18"`

  - `"mid-conversation-output-config-2026-07-01"`

  - `"thinking-binding-controls-2026-08-01"`

  - `"mid-conversation-system-clear-at-2026-08-21"`

  - `"compact-2026-09-04"`

  - `"inline-tools-2026-09-15"`

  - `"mcp-client-2026-09-15"`

  - `"ce-plugins-2026-09-01"`

  - `"spend-limit-reads-2026-09-26"`

  - `"telemetry-destinations-2026-08-11"`

  - `"webhooks-2026-10-07"`

  - `"admin-user-sign-out-2026-10-08"`

  - `"message-threads-2026-08-12"`

  - `"analytics-usage-cost-2026-08-24"`

  - `"experimental-claude-tag-2026-10-21"`

  - `"admin-ip-allowlist-2026-10-22"`

  - `"ce-claude-code-managed-settings-2026-10-06"`

  - `"ce-connectors-2026-09-16"`

  - `"ce-project-tags-2026-10-09"`

  - `"efs-2026-10-01"`

  - `"google-managed-data-controls-2026-09-01"`

  - `"mcp-client-2026-11-21"`

  - `"platform-efs-attestation-2026-11-05"`

  - `"resumption-2026-10-08"`

  - `"thinking-display-titles-2026-12-01"`

  - `"user-profiles-billing-2026-10-01"`

### Body parameters

- `workspace_id: string`

  Tagged ID of the workspace to enable this rule for.

### Returns

- `BetaFederationRuleWorkspace object`

  - `type: "federation_rule_workspace"`

    default: federation_rule_workspace

  - `created_at: string`

    When this workspace was enabled for the rule.

    format: date-time

  - `created_by_actor_id: string or null`

    Tagged ID (`user_...` or `svac_...`) of the actor that enabled this workspace for the rule, if known.

  - `federation_rule_id: string`

    Tagged ID of the federation rule.

  - `workspace_id: string`

    Tagged ID of the workspace this rule is enabled for.

  - `workspace_name: string or null`

    Workspace display name. Populated when listing; null in the enable response.

### Errors

Any method can also return the general [HTTP errors](https://platform.claude.com/docs/en/api/errors?sdk=http).

Each code below is the value of `error.details.error_code` in the response body.

- `sandbox_egress_restricted` (HTTP status 403)

  The request came from a Claude sandbox with restricted network access, which is not allowed to make this request. Send it from outside the sandbox, or from a sandbox with unrestricted network access.

### Example

```bash
curl https://api.anthropic.com/v1/organizations/federation_rules/$FEDERATION_RULE_ID/workspaces \
    -H 'Content-Type: application/json' \
    -H 'anthropic-version: 2026-10-21' \
    -H "Authorization: Bearer $ANTHROPIC_API_KEY" \
    -d '{
          "workspace_id": "wrkspc_01AbCdEfGhJkLmNpQrStUvWx"
        }'
```

#### Response (200)

```json
{
  "created_at": "2024-10-30T23:58:27.427722Z",
  "created_by_actor_id": "created_by_actor_id",
  "federation_rule_id": "federation_rule_id",
  "type": "federation_rule_workspace",
  "workspace_id": "workspace_id",
  "workspace_name": "workspace_name"
}
```

## List Federation Rule Workspaces

**GET** `/v1/organizations/federation_rules/{federation_rule_id}/workspaces`

**Requires an OAuth access token with the `org:admin` scope**, from `ant auth login --scope org:admin` or a workload identity federation rule; Admin API keys are not accepted. See [Manage WIF with the Admin API](https://platform.claude.com/docs/en/manage-claude/wif-admin-api?sdk=http).

List workspaces where this federation rule is enabled.

Returns all workspace enablements in a single response; the `limit` and
`page` parameters are accepted but have no effect, and `next_page` is
always `null`. Returns explicit per-workspace enablements only; for
rules with `applies_to_all_workspaces` or a legacy single
`workspace_id`, check those fields on the rule itself.

### Path parameters

- `federation_rule_id: string`

  ID of the federation rule.

### Query parameters

- `limit: optional number`

  Number of results per page.

  default: 20, minimum: 1, maximum: 100

- `page: optional string`

  Opaque cursor from a previous response's `next_page`.

### Headers

- `"anthropic-version": optional string`

  The version of the Claude API you want to use.

  Read more about versioning and our version history [here](https://platform.claude.com/docs/en/api/versioning?sdk=http).

- `"anthropic-beta": optional array of AnthropicBeta`

  Optional header to specify the beta version(s) you want to use.

  - `string`

  - `"computer-use-2024-10-22"`

  - `"computer-use-2025-01-24"`

  - `"output-128k-2025-02-19"`

  - `"mcp-client-2025-04-04"`

  - `"mcp-client-2025-11-20"`

  - `"dev-full-thinking-2025-05-14"`

  - `"interleaved-thinking-2025-05-14"`

  - `"code-execution-2025-05-22"`

  - `"context-1m-2025-08-07"`

  - `"context-management-2025-06-27"`

  - `"model-context-window-exceeded-2025-08-26"`

  - `"fast-mode-2026-02-01"`

  - `"output-300k-2026-03-24"`

  - `"user-profiles-2026-03-24"`

  - `"user-profiles-2026-08-18"`

  - `"user-profiles-2026-09-04"`

  - `"advisor-tool-2026-03-01"`

  - `"managed-agents-2026-04-01"`

  - `"dreaming-2026-04-21"`

  - `"thinking-token-count-2026-05-13"`

  - `"server-side-fallback-2026-06-01"`

  - `"server-side-fallback-2026-07-01"`

  - `"fallback-credit-2026-06-01"`

  - `"fallback-credit-2026-07-01"`

  - `"agent-memory-2026-07-22"`

  - `"mid-conversation-tool-changes-2026-07-01"`

  - `"compact-2026-01-12"`

  - `"computer-use-2025-11-24"`

  - `"mcp-tunnels-2026-06-22"`

  - `"structured-outputs-2025-11-13"`

  - `"task-budgets-2026-03-13"`

  - `"thinking-display-updates-2026-08-18"`

  - `"mid-conversation-output-config-2026-07-01"`

  - `"thinking-binding-controls-2026-08-01"`

  - `"mid-conversation-system-clear-at-2026-08-21"`

  - `"compact-2026-09-04"`

  - `"inline-tools-2026-09-15"`

  - `"mcp-client-2026-09-15"`

  - `"ce-plugins-2026-09-01"`

  - `"spend-limit-reads-2026-09-26"`

  - `"telemetry-destinations-2026-08-11"`

  - `"webhooks-2026-10-07"`

  - `"admin-user-sign-out-2026-10-08"`

  - `"message-threads-2026-08-12"`

  - `"analytics-usage-cost-2026-08-24"`

  - `"experimental-claude-tag-2026-10-21"`

  - `"admin-ip-allowlist-2026-10-22"`

  - `"ce-claude-code-managed-settings-2026-10-06"`

  - `"ce-connectors-2026-09-16"`

  - `"ce-project-tags-2026-10-09"`

  - `"efs-2026-10-01"`

  - `"google-managed-data-controls-2026-09-01"`

  - `"mcp-client-2026-11-21"`

  - `"platform-efs-attestation-2026-11-05"`

  - `"resumption-2026-10-08"`

  - `"thinking-display-titles-2026-12-01"`

  - `"user-profiles-billing-2026-10-01"`

### Returns

- `data: array of BetaFederationRuleWorkspace`

  - `type: "federation_rule_workspace"`

    default: federation_rule_workspace

  - `created_at: string`

    When this workspace was enabled for the rule.

    format: date-time

  - `created_by_actor_id: string or null`

    Tagged ID (`user_...` or `svac_...`) of the actor that enabled this workspace for the rule, if known.

  - `federation_rule_id: string`

    Tagged ID of the federation rule.

  - `workspace_id: string`

    Tagged ID of the workspace this rule is enabled for.

  - `workspace_name: string or null`

    Workspace display name. Populated when listing; null in the enable response.

- `next_page: string or null`

  Opaque cursor for the next page; null when there are no more results.

### Example

```bash
curl https://api.anthropic.com/v1/organizations/federation_rules/$FEDERATION_RULE_ID/workspaces \
    -H 'anthropic-version: 2026-10-21' \
    -H "Authorization: Bearer $ANTHROPIC_API_KEY"
```

#### Response (200)

```json
{
  "data": [
    {
      "created_at": "2024-10-30T23:58:27.427722Z",
      "created_by_actor_id": "created_by_actor_id",
      "federation_rule_id": "federation_rule_id",
      "type": "federation_rule_workspace",
      "workspace_id": "workspace_id",
      "workspace_name": "workspace_name"
    }
  ],
  "next_page": "next_page"
}
```

## Remove Federation Rule Workspace

**DELETE** `/v1/organizations/federation_rules/{federation_rule_id}/workspaces/{workspace_id}`

**Requires an OAuth access token with the `org:admin` scope**, from `ant auth login --scope org:admin` or a workload identity federation rule; Admin API keys are not accepted. See [Manage WIF with the Admin API](https://platform.claude.com/docs/en/manage-claude/wif-admin-api?sdk=http).

Disable a federation rule for a workspace.

Idempotent; succeeds even if the enablement was already removed. With an
OAuth token, you can manage rules whose `oauth_scope` is
`workspace:developer` or `workspace:inference`. For other scopes, you may
need a Console session. See [Permissions and
constraints](https://platform.claude.com/docs/en/manage-claude/wif-admin-api?sdk=http#permissions-and-constraints).

### Path parameters

- `federation_rule_id: string`

  ID of the federation rule.

- `workspace_id: string`

  ID of the workspace to disable for.

### Headers

- `"anthropic-version": optional string`

  The version of the Claude API you want to use.

  Read more about versioning and our version history [here](https://platform.claude.com/docs/en/api/versioning?sdk=http).

- `"anthropic-beta": optional array of AnthropicBeta`

  Optional header to specify the beta version(s) you want to use.

  - `string`

  - `"computer-use-2024-10-22"`

  - `"computer-use-2025-01-24"`

  - `"output-128k-2025-02-19"`

  - `"mcp-client-2025-04-04"`

  - `"mcp-client-2025-11-20"`

  - `"dev-full-thinking-2025-05-14"`

  - `"interleaved-thinking-2025-05-14"`

  - `"code-execution-2025-05-22"`

  - `"context-1m-2025-08-07"`

  - `"context-management-2025-06-27"`

  - `"model-context-window-exceeded-2025-08-26"`

  - `"fast-mode-2026-02-01"`

  - `"output-300k-2026-03-24"`

  - `"user-profiles-2026-03-24"`

  - `"user-profiles-2026-08-18"`

  - `"user-profiles-2026-09-04"`

  - `"advisor-tool-2026-03-01"`

  - `"managed-agents-2026-04-01"`

  - `"dreaming-2026-04-21"`

  - `"thinking-token-count-2026-05-13"`

  - `"server-side-fallback-2026-06-01"`

  - `"server-side-fallback-2026-07-01"`

  - `"fallback-credit-2026-06-01"`

  - `"fallback-credit-2026-07-01"`

  - `"agent-memory-2026-07-22"`

  - `"mid-conversation-tool-changes-2026-07-01"`

  - `"compact-2026-01-12"`

  - `"computer-use-2025-11-24"`

  - `"mcp-tunnels-2026-06-22"`

  - `"structured-outputs-2025-11-13"`

  - `"task-budgets-2026-03-13"`

  - `"thinking-display-updates-2026-08-18"`

  - `"mid-conversation-output-config-2026-07-01"`

  - `"thinking-binding-controls-2026-08-01"`

  - `"mid-conversation-system-clear-at-2026-08-21"`

  - `"compact-2026-09-04"`

  - `"inline-tools-2026-09-15"`

  - `"mcp-client-2026-09-15"`

  - `"ce-plugins-2026-09-01"`

  - `"spend-limit-reads-2026-09-26"`

  - `"telemetry-destinations-2026-08-11"`

  - `"webhooks-2026-10-07"`

  - `"admin-user-sign-out-2026-10-08"`

  - `"message-threads-2026-08-12"`

  - `"analytics-usage-cost-2026-08-24"`

  - `"experimental-claude-tag-2026-10-21"`

  - `"admin-ip-allowlist-2026-10-22"`

  - `"ce-claude-code-managed-settings-2026-10-06"`

  - `"ce-connectors-2026-09-16"`

  - `"ce-project-tags-2026-10-09"`

  - `"efs-2026-10-01"`

  - `"google-managed-data-controls-2026-09-01"`

  - `"mcp-client-2026-11-21"`

  - `"platform-efs-attestation-2026-11-05"`

  - `"resumption-2026-10-08"`

  - `"thinking-display-titles-2026-12-01"`

  - `"user-profiles-billing-2026-10-01"`

### Returns

- `type: "federation_rule_workspace_deleted"`

  default: federation_rule_workspace_deleted

- `federation_rule_id: string`

  Tagged ID of the federation rule.

- `workspace_id: string`

  Tagged ID of the workspace named in the delete request. Removal is idempotent.

### Errors

Any method can also return the general [HTTP errors](https://platform.claude.com/docs/en/api/errors?sdk=http).

Each code below is the value of `error.details.error_code` in the response body.

- `sandbox_egress_restricted` (HTTP status 403)

  The request came from a Claude sandbox with restricted network access, which is not allowed to make this request. Send it from outside the sandbox, or from a sandbox with unrestricted network access.

### Example

```bash
curl https://api.anthropic.com/v1/organizations/federation_rules/$FEDERATION_RULE_ID/workspaces/$WORKSPACE_ID \
    -X DELETE \
    -H 'anthropic-version: 2026-10-21' \
    -H "Authorization: Bearer $ANTHROPIC_API_KEY"
```

#### Response (200)

```json
{
  "federation_rule_id": "federation_rule_id",
  "type": "federation_rule_workspace_deleted",
  "workspace_id": "workspace_id"
}
```

## Domain types

### Workspace Remove Response

- `WorkspaceRemoveResponse object`

  - `type: "federation_rule_workspace_deleted"`

    default: federation_rule_workspace_deleted

  - `federation_rule_id: string`

    Tagged ID of the federation rule.

  - `workspace_id: string`

    Tagged ID of the workspace named in the delete request. Removal is idempotent.