---
title: Workspaces
url: https://platform.claude.com/docs/en/api/beta/organization/service_accounts/workspaces
---

# Workspaces

## Add Workspace To Service Account

**POST** `/v1/organizations/service_accounts/{service_account_id}/workspaces`

**Requires an OAuth access token with the `org:admin` scope**, from `ant auth login --scope org:admin` or a workload identity federation rule; Admin API keys are not accepted. See [Manage WIF with the Admin API](https://platform.claude.com/docs/en/manage-claude/wif-admin-api?sdk=http).

Add a service account to a workspace with the given `workspace_role`.

Mirror of `POST /workspaces/{workspace_id}/service_accounts`, addressed
from the service-account side; both create the same membership. If the
service account is already an explicit member of the workspace, its
`workspace_role` is replaced with the value supplied here. Archived
workspaces return 400. Archived service accounts cannot be added and are
rejected.

### Path parameters

- `service_account_id: string`

  ID of the service account.

### Headers

- `"anthropic-version": optional string`

  The version of the Claude API you want to use.

  Read more about versioning and our version history [here](https://platform.claude.com/docs/en/api/versioning?sdk=http).

- `"anthropic-beta": optional array of AnthropicBeta`

  Optional header to specify the beta version(s) you want to use.

  - `string`

  - `"computer-use-2024-10-22"`

  - `"computer-use-2025-01-24"`

  - `"output-128k-2025-02-19"`

  - `"mcp-client-2025-04-04"`

  - `"mcp-client-2025-11-20"`

  - `"dev-full-thinking-2025-05-14"`

  - `"interleaved-thinking-2025-05-14"`

  - `"code-execution-2025-05-22"`

  - `"context-1m-2025-08-07"`

  - `"context-management-2025-06-27"`

  - `"model-context-window-exceeded-2025-08-26"`

  - `"fast-mode-2026-02-01"`

  - `"output-300k-2026-03-24"`

  - `"user-profiles-2026-03-24"`

  - `"user-profiles-2026-08-18"`

  - `"user-profiles-2026-09-04"`

  - `"advisor-tool-2026-03-01"`

  - `"managed-agents-2026-04-01"`

  - `"dreaming-2026-04-21"`

  - `"thinking-token-count-2026-05-13"`

  - `"server-side-fallback-2026-06-01"`

  - `"server-side-fallback-2026-07-01"`

  - `"fallback-credit-2026-06-01"`

  - `"fallback-credit-2026-07-01"`

  - `"agent-memory-2026-07-22"`

  - `"mid-conversation-tool-changes-2026-07-01"`

  - `"compact-2026-01-12"`

  - `"computer-use-2025-11-24"`

  - `"mcp-tunnels-2026-06-22"`

  - `"structured-outputs-2025-11-13"`

  - `"task-budgets-2026-03-13"`

  - `"thinking-display-updates-2026-08-18"`

  - `"mid-conversation-output-config-2026-07-01"`

  - `"thinking-binding-controls-2026-08-01"`

  - `"mid-conversation-system-clear-at-2026-08-21"`

  - `"compact-2026-09-04"`

  - `"inline-tools-2026-09-15"`

  - `"mcp-client-2026-09-15"`

  - `"ce-plugins-2026-09-01"`

  - `"spend-limit-reads-2026-09-26"`

  - `"telemetry-destinations-2026-08-11"`

  - `"webhooks-2026-10-07"`

  - `"admin-user-sign-out-2026-10-08"`

  - `"message-threads-2026-08-12"`

  - `"analytics-usage-cost-2026-08-24"`

  - `"experimental-claude-tag-2026-10-21"`

  - `"admin-ip-allowlist-2026-10-22"`

  - `"ce-claude-code-managed-settings-2026-10-06"`

  - `"ce-connectors-2026-09-16"`

  - `"ce-project-tags-2026-10-09"`

  - `"efs-2026-10-01"`

  - `"google-managed-data-controls-2026-09-01"`

  - `"mcp-client-2026-11-21"`

  - `"platform-efs-attestation-2026-11-05"`

  - `"resumption-2026-10-08"`

  - `"thinking-display-titles-2026-12-01"`

  - `"user-profiles-billing-2026-10-01"`

### Body parameters

- `workspace_id: string`

  Tagged workspace ID to add the service account to.

- `workspace_role: BetaNoBillingWorkspaceRole`

  Role to assign to the service account in this workspace.

  - `"workspace_admin"`

  - `"workspace_developer"`

  - `"workspace_restricted_developer"`

  - `"workspace_user"`

### Returns

- `BetaServiceAccountWorkspaceMember object`

  - `type: "service_account_workspace_member"`

    default: service_account_workspace_member

  - `created_by_actor_id: string or null`

    Tagged ID (`user_...`/`svac_...`) of the actor who created this membership.

  - `implicit: boolean or null`

    True when this is the implicit default-workspace membership every service account has when no explicit membership exists. Implicit memberships have role `workspace_user` and cannot be removed.

  - `service_account_id: string`

    Tagged service account ID (`svac_...`).

  - `workspace_id: string`

    Tagged workspace ID (`wrkspc_...`).

  - `workspace_role: BetaWorkspaceRole`

    Role of the service account in this workspace. Service accounts cannot hold the `workspace_billing` role.

    - `"workspace_admin"`

    - `"workspace_billing"`

    - `"workspace_developer"`

    - `"workspace_restricted_developer"`

    - `"workspace_user"`

### Errors

Any method can also return the general [HTTP errors](https://platform.claude.com/docs/en/api/errors?sdk=http).

Each code below is the value of `error.details.error_code` in the response body.

- `sandbox_egress_restricted` (HTTP status 403)

  The request came from a Claude sandbox with restricted network access, which is not allowed to make this request. Send it from outside the sandbox, or from a sandbox with unrestricted network access.

### Example

```bash
curl https://api.anthropic.com/v1/organizations/service_accounts/$SERVICE_ACCOUNT_ID/workspaces \
    -H 'Content-Type: application/json' \
    -H 'anthropic-version: 2026-10-21' \
    -H "Authorization: Bearer $ANTHROPIC_API_KEY" \
    -d '{
          "workspace_id": "workspace_id",
          "workspace_role": "workspace_admin"
        }'
```

#### Response (200)

```json
{
  "created_by_actor_id": "created_by_actor_id",
  "implicit": true,
  "service_account_id": "service_account_id",
  "type": "service_account_workspace_member",
  "workspace_id": "workspace_id",
  "workspace_role": "workspace_admin"
}
```

## List Workspaces For Service Account

**GET** `/v1/organizations/service_accounts/{service_account_id}/workspaces`

**Requires an OAuth access token with the `org:admin` scope**, from `ant auth login --scope org:admin` or a workload identity federation rule; Admin API keys are not accepted. See [Manage WIF with the Admin API](https://platform.claude.com/docs/en/manage-claude/wif-admin-api?sdk=http).

List the workspaces a service account is a member of.

Each entry includes the service account's `workspace_role` in that
workspace. Use `limit` and the `next_page` cursor to paginate. When the
service account has no explicit default-workspace membership, the
implicit (`implicit: true`) membership is returned as the first entry on
the first page; with `limit=1` the first page may return up to 2 entries
(the implicit entry plus one explicit membership) so a pagination cursor
can be derived. Memberships are returned only while
the service account is active. Without a `page` cursor, an archived
service account returns an empty list. A `page` cursor that does not
match an active membership returns a 400 invalid-request error. A cursor
stops matching when the membership is removed, the workspace is deleted,
or the service account is archived. Restart pagination from the first
page to recover.

### Path parameters

- `service_account_id: string`

  ID of the service account.

### Query parameters

- `limit: optional number`

  Number of results per page.

  default: 20, minimum: 1, maximum: 100

- `page: optional string`

  Opaque cursor from a previous response's `next_page`.

### Headers

- `"anthropic-version": optional string`

  The version of the Claude API you want to use.

  Read more about versioning and our version history [here](https://platform.claude.com/docs/en/api/versioning?sdk=http).

- `"anthropic-beta": optional array of AnthropicBeta`

  Optional header to specify the beta version(s) you want to use.

  - `string`

  - `"computer-use-2024-10-22"`

  - `"computer-use-2025-01-24"`

  - `"output-128k-2025-02-19"`

  - `"mcp-client-2025-04-04"`

  - `"mcp-client-2025-11-20"`

  - `"dev-full-thinking-2025-05-14"`

  - `"interleaved-thinking-2025-05-14"`

  - `"code-execution-2025-05-22"`

  - `"context-1m-2025-08-07"`

  - `"context-management-2025-06-27"`

  - `"model-context-window-exceeded-2025-08-26"`

  - `"fast-mode-2026-02-01"`

  - `"output-300k-2026-03-24"`

  - `"user-profiles-2026-03-24"`

  - `"user-profiles-2026-08-18"`

  - `"user-profiles-2026-09-04"`

  - `"advisor-tool-2026-03-01"`

  - `"managed-agents-2026-04-01"`

  - `"dreaming-2026-04-21"`

  - `"thinking-token-count-2026-05-13"`

  - `"server-side-fallback-2026-06-01"`

  - `"server-side-fallback-2026-07-01"`

  - `"fallback-credit-2026-06-01"`

  - `"fallback-credit-2026-07-01"`

  - `"agent-memory-2026-07-22"`

  - `"mid-conversation-tool-changes-2026-07-01"`

  - `"compact-2026-01-12"`

  - `"computer-use-2025-11-24"`

  - `"mcp-tunnels-2026-06-22"`

  - `"structured-outputs-2025-11-13"`

  - `"task-budgets-2026-03-13"`

  - `"thinking-display-updates-2026-08-18"`

  - `"mid-conversation-output-config-2026-07-01"`

  - `"thinking-binding-controls-2026-08-01"`

  - `"mid-conversation-system-clear-at-2026-08-21"`

  - `"compact-2026-09-04"`

  - `"inline-tools-2026-09-15"`

  - `"mcp-client-2026-09-15"`

  - `"ce-plugins-2026-09-01"`

  - `"spend-limit-reads-2026-09-26"`

  - `"telemetry-destinations-2026-08-11"`

  - `"webhooks-2026-10-07"`

  - `"admin-user-sign-out-2026-10-08"`

  - `"message-threads-2026-08-12"`

  - `"analytics-usage-cost-2026-08-24"`

  - `"experimental-claude-tag-2026-10-21"`

  - `"admin-ip-allowlist-2026-10-22"`

  - `"ce-claude-code-managed-settings-2026-10-06"`

  - `"ce-connectors-2026-09-16"`

  - `"ce-project-tags-2026-10-09"`

  - `"efs-2026-10-01"`

  - `"google-managed-data-controls-2026-09-01"`

  - `"mcp-client-2026-11-21"`

  - `"platform-efs-attestation-2026-11-05"`

  - `"resumption-2026-10-08"`

  - `"thinking-display-titles-2026-12-01"`

  - `"user-profiles-billing-2026-10-01"`

### Returns

- `data: array of BetaServiceAccountWorkspaceMember`

  - `type: "service_account_workspace_member"`

    default: service_account_workspace_member

  - `created_by_actor_id: string or null`

    Tagged ID (`user_...`/`svac_...`) of the actor who created this membership.

  - `implicit: boolean or null`

    True when this is the implicit default-workspace membership every service account has when no explicit membership exists. Implicit memberships have role `workspace_user` and cannot be removed.

  - `service_account_id: string`

    Tagged service account ID (`svac_...`).

  - `workspace_id: string`

    Tagged workspace ID (`wrkspc_...`).

  - `workspace_role: BetaWorkspaceRole`

    Role of the service account in this workspace. Service accounts cannot hold the `workspace_billing` role.

    - `"workspace_admin"`

    - `"workspace_billing"`

    - `"workspace_developer"`

    - `"workspace_restricted_developer"`

    - `"workspace_user"`

- `next_page: string or null`

  Opaque cursor for the next page, or null if no more results.

### Example

```bash
curl https://api.anthropic.com/v1/organizations/service_accounts/$SERVICE_ACCOUNT_ID/workspaces \
    -H 'anthropic-version: 2026-10-21' \
    -H "Authorization: Bearer $ANTHROPIC_API_KEY"
```

#### Response (200)

```json
{
  "data": [
    {
      "created_by_actor_id": "created_by_actor_id",
      "implicit": true,
      "service_account_id": "service_account_id",
      "type": "service_account_workspace_member",
      "workspace_id": "workspace_id",
      "workspace_role": "workspace_admin"
    }
  ],
  "next_page": "next_page"
}
```

## Remove Workspace From Service Account

**DELETE** `/v1/organizations/service_accounts/{service_account_id}/workspaces/{workspace_id}`

**Requires an OAuth access token with the `org:admin` scope**, from `ant auth login --scope org:admin` or a workload identity federation rule; Admin API keys are not accepted. See [Manage WIF with the Admin API](https://platform.claude.com/docs/en/manage-claude/wif-admin-api?sdk=http).

Remove a service account from a workspace.

Mirror of `DELETE /workspaces/{workspace_id}/service_accounts/{service_account_id}`,
addressed from the service-account side. Removal is idempotent (returns
200 even if the membership was already removed). A DELETE against the
implicit default-workspace membership returns 200 but is a no-op and the
membership persists; deleting an explicit default-workspace row reverts
to the implicit `workspace_user` membership. Archived workspaces return
400.

### Path parameters

- `service_account_id: string`

  ID of the service account.

- `workspace_id: string`

  ID of the workspace.

### Headers

- `"anthropic-version": optional string`

  The version of the Claude API you want to use.

  Read more about versioning and our version history [here](https://platform.claude.com/docs/en/api/versioning?sdk=http).

- `"anthropic-beta": optional array of AnthropicBeta`

  Optional header to specify the beta version(s) you want to use.

  - `string`

  - `"computer-use-2024-10-22"`

  - `"computer-use-2025-01-24"`

  - `"output-128k-2025-02-19"`

  - `"mcp-client-2025-04-04"`

  - `"mcp-client-2025-11-20"`

  - `"dev-full-thinking-2025-05-14"`

  - `"interleaved-thinking-2025-05-14"`

  - `"code-execution-2025-05-22"`

  - `"context-1m-2025-08-07"`

  - `"context-management-2025-06-27"`

  - `"model-context-window-exceeded-2025-08-26"`

  - `"fast-mode-2026-02-01"`

  - `"output-300k-2026-03-24"`

  - `"user-profiles-2026-03-24"`

  - `"user-profiles-2026-08-18"`

  - `"user-profiles-2026-09-04"`

  - `"advisor-tool-2026-03-01"`

  - `"managed-agents-2026-04-01"`

  - `"dreaming-2026-04-21"`

  - `"thinking-token-count-2026-05-13"`

  - `"server-side-fallback-2026-06-01"`

  - `"server-side-fallback-2026-07-01"`

  - `"fallback-credit-2026-06-01"`

  - `"fallback-credit-2026-07-01"`

  - `"agent-memory-2026-07-22"`

  - `"mid-conversation-tool-changes-2026-07-01"`

  - `"compact-2026-01-12"`

  - `"computer-use-2025-11-24"`

  - `"mcp-tunnels-2026-06-22"`

  - `"structured-outputs-2025-11-13"`

  - `"task-budgets-2026-03-13"`

  - `"thinking-display-updates-2026-08-18"`

  - `"mid-conversation-output-config-2026-07-01"`

  - `"thinking-binding-controls-2026-08-01"`

  - `"mid-conversation-system-clear-at-2026-08-21"`

  - `"compact-2026-09-04"`

  - `"inline-tools-2026-09-15"`

  - `"mcp-client-2026-09-15"`

  - `"ce-plugins-2026-09-01"`

  - `"spend-limit-reads-2026-09-26"`

  - `"telemetry-destinations-2026-08-11"`

  - `"webhooks-2026-10-07"`

  - `"admin-user-sign-out-2026-10-08"`

  - `"message-threads-2026-08-12"`

  - `"analytics-usage-cost-2026-08-24"`

  - `"experimental-claude-tag-2026-10-21"`

  - `"admin-ip-allowlist-2026-10-22"`

  - `"ce-claude-code-managed-settings-2026-10-06"`

  - `"ce-connectors-2026-09-16"`

  - `"ce-project-tags-2026-10-09"`

  - `"efs-2026-10-01"`

  - `"google-managed-data-controls-2026-09-01"`

  - `"mcp-client-2026-11-21"`

  - `"platform-efs-attestation-2026-11-05"`

  - `"resumption-2026-10-08"`

  - `"thinking-display-titles-2026-12-01"`

  - `"user-profiles-billing-2026-10-01"`

### Returns

- `type: "service_account_workspace_member_deleted"`

  default: service_account_workspace_member_deleted

- `service_account_id: string`

  Tagged service account ID (`svac_...`) named in the delete request. Removal is idempotent; see the endpoint description for the implicit-membership no-op.

- `workspace_id: string`

  Tagged workspace ID (`wrkspc_...`) named in the delete request.

### Errors

Any method can also return the general [HTTP errors](https://platform.claude.com/docs/en/api/errors?sdk=http).

Each code below is the value of `error.details.error_code` in the response body.

- `sandbox_egress_restricted` (HTTP status 403)

  The request came from a Claude sandbox with restricted network access, which is not allowed to make this request. Send it from outside the sandbox, or from a sandbox with unrestricted network access.

### Example

```bash
curl https://api.anthropic.com/v1/organizations/service_accounts/$SERVICE_ACCOUNT_ID/workspaces/$WORKSPACE_ID \
    -X DELETE \
    -H 'anthropic-version: 2026-10-21' \
    -H "Authorization: Bearer $ANTHROPIC_API_KEY"
```

#### Response (200)

```json
{
  "service_account_id": "service_account_id",
  "type": "service_account_workspace_member_deleted",
  "workspace_id": "workspace_id"
}
```

## Domain types

### Workspace Remove Response

- `WorkspaceRemoveResponse object`

  - `type: "service_account_workspace_member_deleted"`

    default: service_account_workspace_member_deleted

  - `service_account_id: string`

    Tagged service account ID (`svac_...`) named in the delete request. Removal is idempotent; see the endpoint description for the implicit-membership no-op.

  - `workspace_id: string`

    Tagged workspace ID (`wrkspc_...`) named in the delete request.