---
title: Workspaces
url: https://platform.claude.com/docs/en/api/beta/organization/workspaces
---

# Workspaces

## List Workspaces

**GET** `/v1/organizations/workspaces`

List Workspaces

### Query parameters

- `after_id: optional string`

  ID of the object to use as a cursor for pagination. When provided, returns the page of results immediately after this object.

- `before_id: optional string`

  ID of the object to use as a cursor for pagination. When provided, returns the page of results immediately before this object.

- `"ids[]": optional array of string`

  Only the Workspaces with these IDs, at most 100. `include_archived` and `include_default` still apply, and IDs of Workspaces the caller can't list are left out.

- `include_archived: optional boolean`

  Whether to include Workspaces that have been archived in the response

  default: false

- `include_default: optional boolean`

  Whether to include the organization's default Workspace in the response

  default: false

- `limit: optional number`

  Number of items to return per page.

  Defaults to `20`. Ranges from `1` to `1000`.

  default: 20, minimum: 1, maximum: 1000

- `"user_profile_ids[]": optional array of string`

  Only the Workspaces with one of these user profiles (`uprof_...`) attached. At most 10 IDs. `before_id` isn't accepted with this filter; page forward with `after_id`.

  maxItems: 10

### Headers

- `"anthropic-version": optional string`

  The version of the Claude API you want to use.

  Read more about versioning and our version history [here](https://platform.claude.com/docs/en/api/versioning?sdk=http).

- `"anthropic-beta": optional array of AnthropicBeta`

  Optional. Send `efs-2026-10-01` in this header to use this endpoint's beta features: additional parameters, accepted values and response fields.

  - `string`

  - `"computer-use-2024-10-22"`

  - `"computer-use-2025-01-24"`

  - `"output-128k-2025-02-19"`

  - `"mcp-client-2025-04-04"`

  - `"mcp-client-2025-11-20"`

  - `"dev-full-thinking-2025-05-14"`

  - `"interleaved-thinking-2025-05-14"`

  - `"code-execution-2025-05-22"`

  - `"context-1m-2025-08-07"`

  - `"context-management-2025-06-27"`

  - `"model-context-window-exceeded-2025-08-26"`

  - `"fast-mode-2026-02-01"`

  - `"output-300k-2026-03-24"`

  - `"user-profiles-2026-03-24"`

  - `"user-profiles-2026-08-18"`

  - `"user-profiles-2026-09-04"`

  - `"advisor-tool-2026-03-01"`

  - `"managed-agents-2026-04-01"`

  - `"dreaming-2026-04-21"`

  - `"thinking-token-count-2026-05-13"`

  - `"server-side-fallback-2026-06-01"`

  - `"server-side-fallback-2026-07-01"`

  - `"fallback-credit-2026-06-01"`

  - `"fallback-credit-2026-07-01"`

  - `"agent-memory-2026-07-22"`

  - `"mid-conversation-tool-changes-2026-07-01"`

  - `"compact-2026-01-12"`

  - `"computer-use-2025-11-24"`

  - `"mcp-tunnels-2026-06-22"`

  - `"structured-outputs-2025-11-13"`

  - `"task-budgets-2026-03-13"`

  - `"thinking-display-updates-2026-08-18"`

  - `"mid-conversation-output-config-2026-07-01"`

  - `"thinking-binding-controls-2026-08-01"`

  - `"mid-conversation-system-clear-at-2026-08-21"`

  - `"compact-2026-09-04"`

  - `"inline-tools-2026-09-15"`

  - `"mcp-client-2026-09-15"`

  - `"ce-plugins-2026-09-01"`

  - `"spend-limit-reads-2026-09-26"`

  - `"telemetry-destinations-2026-08-11"`

  - `"webhooks-2026-10-07"`

  - `"admin-user-sign-out-2026-10-08"`

  - `"message-threads-2026-08-12"`

  - `"analytics-usage-cost-2026-08-24"`

  - `"experimental-claude-tag-2026-10-21"`

  - `"admin-ip-allowlist-2026-10-22"`

  - `"ce-claude-code-managed-settings-2026-10-06"`

  - `"ce-connectors-2026-09-16"`

  - `"ce-project-tags-2026-10-09"`

  - `"efs-2026-10-01"`

  - `"google-managed-data-controls-2026-09-01"`

  - `"mcp-client-2026-11-21"`

  - `"platform-efs-attestation-2026-11-05"`

  - `"resumption-2026-10-08"`

  - `"thinking-display-titles-2026-12-01"`

  - `"user-profiles-billing-2026-10-01"`

### Returns

- `data: array of BetaWorkspace`

  - `type: "workspace"`

    Object type.

    For Workspaces, this is always `"workspace"`.

    default: workspace

  - `id: string`

    ID of the Workspace.

  - `archived_at: string or null`

    RFC 3339 datetime string indicating when the Workspace was archived, or `null` if the Workspace is not archived.

    format: date-time

  - `compartment_id: string`

    Identifier for this Workspace's encryption compartment. When you configure an
    AWS KMS customer-managed encryption key (CMEK) that isn't bound to a user
    profile, reference this value in your KMS key-policy condition so the key is
    scoped to this compartment. On GCP and Azure, Anthropic enforces the compartment
    binding automatically; you do not need to reference this value in your key
    configuration. See the CMEK integration guide for the required key
    configuration; unless your organization is on Claude Platform on AWS, it
    includes a separate value used during key validation. On Claude Platform on AWS
    there is no separate validation value: your organization's own key is validated
    against this Workspace's own value when it is attached, so if its key policy
    uses the compartment condition, add this value to it before attaching the key.

  - `created_at: string`

    RFC 3339 datetime string indicating when the Workspace was created.

    format: date-time

  - `data_residency: BetaDataResidency`

    Data residency configuration.

    - `allowed_inference_geos: array of BetaAllowedInferenceGeo or "unrestricted"`

      Permitted inference geo values. 'unrestricted' means all geos are allowed.

      - `Geos = array of BetaAllowedInferenceGeo`

        - `"global"`

        - `"us"`

      - `"unrestricted"`

    - `default_inference_geo: "global" or "us"`

      Default inference geo applied when requests omit the parameter.

      - `"global"`

      - `"us"`

    - `workspace_geo: "us"`

      Geographic region for workspace data storage. Immutable after creation.

  - `display_color: string`

    Hex color code representing the Workspace in the Anthropic Console.

  - `external_key_id: string or null`

    ID of the customer-managed encryption key (CMEK) configuration to use for this
    Workspace. Setting this field requires CMEK to be enabled for your
    organization. When set, data stored for this Workspace is encrypted with the
    referenced key. Create key configurations with the External Keys API. On
    Claude Platform on AWS the value for an AWS KMS key is the key's ARN, and your
    organization's own key must be a single-Region key in the same Region as the
    Workspace. If that key is outside the Workspace's AWS account, it can be attached
    only by updating an active Workspace. On that platform the key is validated
    against this Workspace when it is attached, so a key-policy problem is reported
    as an error on this request. This field is write-once: once a key is attached to
    a Workspace it cannot be detached or replaced. To rotate key material, rotate
    the underlying key on your cloud KMS; the `external_key_id` stays the same.

  - `name: string`

    Name of the Workspace.

  - `tags: map[string]`

    User-defined tags as string key-value pairs. Keys may not begin with `anthropic`.

  - `user_profile_id: string or null`

    ID of the user profile attached to the Workspace, or null if it has none. Every inference request through a Workspace that has a user profile must name that profile.

  - `inference_data_privacy: optional BetaInferenceDataPrivacy`

    Where the Workspace's retained inference data and transcript copies go, and whether Anthropic's human review applies. The API returns this object only if you send `efs-2026-10-01` in the `anthropic-beta` header. The object includes `safeguards_storage` even if your organization doesn't have External Storage enabled. Each of the object's other fields appears only if the corresponding feature is enabled.

    - `human_review: optional BetaAnthropicHumanReview`

      The Workspace's human review setting. Human review is off only while this is `disabled` and Anthropic's approval stands.

      - `type: "disabled" or "enabled"`

        - `"disabled"`

        - `"enabled"`

    - `safeguards_storage: optional BetaStorageMember`

      Where the data Anthropic's safeguards systems retain for the Workspace goes. `external` sends it to the External Storage that `external_storage_id` names. `internal` means no External Storage: it goes to Anthropic's storage or, on a cloud provider's platform, to that provider's storage. `none` means that the organization's zero data retention applies, even if External Storage is still attached. A recent change may not have taken effect yet.

      - `BetaInternalStorage object`

        No External Storage for this purpose.

        - `type: "internal"`

          default: internal

      - `BetaExternalStorageMember object`

        The organization's External Storage that `external_storage_id` names.

        - `type: "external"`

          default: external

        - `external_storage_id: string`

          The External Storage ID, which starts with `estrg_`. Through Claude Platform on AWS, storage whose `provider_config.type` is `aws` has its bucket ARN as its ID instead: `arn:<partition>:s3:::<bucket_name>`, where `<partition>` is the partition of the bucket's region.

      - `BetaNoStorage object`

        The organization's zero data retention applies. For `safeguards_storage` only.

        - `type: "none"`

          default: none

    - `transcripts_storage: optional BetaStorageMember`

      Where copies of the Workspace's transcripts and its cases (Anthropic's safety findings about those transcripts) go. `external` sends them to the External Storage that `external_storage_id` names. `internal` means no External Storage, so no copies are made. A recent change may not have taken effect yet.

- `first_id: string or null`

  First ID in the `data` list. Can be used as the `before_id` for the previous page.

- `has_more: boolean`

  Indicates if there are more results in the requested page direction.

- `last_id: string or null`

  Last ID in the `data` list. Can be used as the `after_id` for the next page.

### Example

```bash
curl https://api.anthropic.com/v1/organizations/workspaces \
    -H 'anthropic-version: 2026-10-21' \
    -H "Authorization: Bearer $ANTHROPIC_API_KEY"
```

#### Response (200)

```json
{
  "data": [
    {
      "id": "wrkspc_01AbCdEfGhJkLmNpQrStUvWx",
      "archived_at": "2024-11-01T23:59:27.427722Z",
      "compartment_id": "f8a7b6c5-4d3e-4f1a-8b9c-0d1e2f3a4b5c",
      "created_at": "2024-10-30T23:58:27.427722Z",
      "data_residency": {
        "allowed_inference_geos": "unrestricted",
        "default_inference_geo": "global",
        "workspace_geo": "us"
      },
      "display_color": "#6C5BB9",
      "external_key_id": "ekey_01SDCCSbTxrXDpWc1phhtcfK",
      "name": "Workspace Name",
      "tags": {
        "env": "prod",
        "team": "platform"
      },
      "type": "workspace",
      "user_profile_id": "uprof_01SDCCSbTxrXDpWc1phhtcfK",
      "inference_data_privacy": {
        "human_review": {
          "type": "disabled"
        },
        "safeguards_storage": {
          "type": "internal"
        },
        "transcripts_storage": {
          "type": "internal"
        }
      }
    }
  ],
  "first_id": "first_id",
  "has_more": true,
  "last_id": "last_id"
}
```

### Example (Claude Platform on AWS)

```bash
curl https://aws-external-anthropic.$AWS_REGION.api.aws/v1/organizations/workspaces \
    -H 'anthropic-version: 2026-10-21' \
    --aws-sigv4 "aws:amz:$AWS_REGION:aws-external-anthropic" \
    --user "$AWS_ACCESS_KEY_ID:$AWS_SECRET_ACCESS_KEY" \
    -H "x-amz-security-token: $AWS_SESSION_TOKEN" \
    -H "anthropic-workspace-id: $ANTHROPIC_AWS_WORKSPACE_ID"
```

### Example (Google Cloud, Anthropic managed)

```bash
curl https://claude.googleapis.com/v1/projects/$ANTHROPIC_GOOGLE_CLOUD_PROJECT/locations/global/claudeOrganization/invoke/v1/organizations/workspaces \
    -H 'anthropic-version: 2026-10-21' \
    -H "Authorization: Bearer $(gcloud auth application-default print-access-token)"
```

## Create Workspace

**POST** `/v1/organizations/workspaces`

Create Workspace

### Headers

- `"anthropic-version": optional string`

  The version of the Claude API you want to use.

  Read more about versioning and our version history [here](https://platform.claude.com/docs/en/api/versioning?sdk=http).

- `"anthropic-beta": optional array of AnthropicBeta`

  Optional header to specify the beta version(s) you want to use.

  - `string`

  - `"computer-use-2024-10-22"`

  - `"computer-use-2025-01-24"`

  - `"output-128k-2025-02-19"`

  - `"mcp-client-2025-04-04"`

  - `"mcp-client-2025-11-20"`

  - `"dev-full-thinking-2025-05-14"`

  - `"interleaved-thinking-2025-05-14"`

  - `"code-execution-2025-05-22"`

  - `"context-1m-2025-08-07"`

  - `"context-management-2025-06-27"`

  - `"model-context-window-exceeded-2025-08-26"`

  - `"fast-mode-2026-02-01"`

  - `"output-300k-2026-03-24"`

  - `"user-profiles-2026-03-24"`

  - `"user-profiles-2026-08-18"`

  - `"user-profiles-2026-09-04"`

  - `"advisor-tool-2026-03-01"`

  - `"managed-agents-2026-04-01"`

  - `"dreaming-2026-04-21"`

  - `"thinking-token-count-2026-05-13"`

  - `"server-side-fallback-2026-06-01"`

  - `"server-side-fallback-2026-07-01"`

  - `"fallback-credit-2026-06-01"`

  - `"fallback-credit-2026-07-01"`

  - `"agent-memory-2026-07-22"`

  - `"mid-conversation-tool-changes-2026-07-01"`

  - `"compact-2026-01-12"`

  - `"computer-use-2025-11-24"`

  - `"mcp-tunnels-2026-06-22"`

  - `"structured-outputs-2025-11-13"`

  - `"task-budgets-2026-03-13"`

  - `"thinking-display-updates-2026-08-18"`

  - `"mid-conversation-output-config-2026-07-01"`

  - `"thinking-binding-controls-2026-08-01"`

  - `"mid-conversation-system-clear-at-2026-08-21"`

  - `"compact-2026-09-04"`

  - `"inline-tools-2026-09-15"`

  - `"mcp-client-2026-09-15"`

  - `"ce-plugins-2026-09-01"`

  - `"spend-limit-reads-2026-09-26"`

  - `"telemetry-destinations-2026-08-11"`

  - `"webhooks-2026-10-07"`

  - `"admin-user-sign-out-2026-10-08"`

  - `"message-threads-2026-08-12"`

  - `"analytics-usage-cost-2026-08-24"`

  - `"experimental-claude-tag-2026-10-21"`

  - `"admin-ip-allowlist-2026-10-22"`

  - `"ce-claude-code-managed-settings-2026-10-06"`

  - `"ce-connectors-2026-09-16"`

  - `"ce-project-tags-2026-10-09"`

  - `"efs-2026-10-01"`

  - `"google-managed-data-controls-2026-09-01"`

  - `"mcp-client-2026-11-21"`

  - `"platform-efs-attestation-2026-11-05"`

  - `"resumption-2026-10-08"`

  - `"thinking-display-titles-2026-12-01"`

  - `"user-profiles-billing-2026-10-01"`

### Body parameters

- `name: string`

  Name of the Workspace.

  minLength: 1, maxLength: 255

- `data_residency: optional BetaDataResidencyCreateConfig or null`

  Data residency configuration for the workspace. If omitted, defaults to `workspace_geo: "us"`, `allowed_inference_geos: "unrestricted"`, and `default_inference_geo: "global"`.

  - `allowed_inference_geos: optional array of BetaAllowedInferenceGeo or "unrestricted" or null`

    Permitted inference geo values. Defaults to 'unrestricted' if omitted, which allows all geos. Use the string 'unrestricted' to allow all geos, or a list of specific geos.

    - `Geos = array of BetaAllowedInferenceGeo`

      - `"global"`

      - `"us"`

    - `"unrestricted"`

  - `default_inference_geo: optional "global" or "us" or null`

    Default inference geo applied when requests omit the parameter. Defaults to 'global' if omitted. Must be a member of `allowed_inference_geos` unless `allowed_inference_geos` is `"unrestricted"`.

    - `"global"`

    - `"us"`

  - `workspace_geo: optional "us" or null`

    Geographic region for workspace data storage. Immutable after creation. Defaults to 'us' if omitted.

- `display_color: optional string or null`

  Hex color code representing the Workspace in the Anthropic Console.

  maxLength: 7, pattern: ^#[0-9A-Fa-f]{6}$

- `external_key_id: optional string or null`

  ID of the customer-managed encryption key (CMEK) configuration to use for this
  Workspace. Setting this field requires CMEK to be enabled for your
  organization. When set, data stored for this Workspace is encrypted with the
  referenced key. Create key configurations with the External Keys API. On
  Claude Platform on AWS the value for an AWS KMS key is the key's ARN, and your
  organization's own key must be a single-Region key in the same Region as the
  Workspace. If that key is outside the Workspace's AWS account, it can be attached
  only by updating an active Workspace. On that platform the key is validated
  against this Workspace when it is attached, so a key-policy problem is reported
  as an error on this request. This field is write-once: once a key is attached to
  a Workspace it cannot be detached or replaced. To rotate key material, rotate
  the underlying key on your cloud KMS; the `external_key_id` stays the same.

- `inference_data_privacy: optional BetaInferenceDataPrivacyCreateParam`

  Where the Workspace's retained inference data and transcript copies go, and whether Anthropic's human review applies. Requires `efs-2026-10-01` in the `anthropic-beta` header. The field can't be null. If you omit it, `human_review` defaults to `enabled`, and both `safeguards_storage` and `transcripts_storage` default to `internal`. With zero data retention, `safeguards_storage` defaults to `none` instead. To set this field, use an OAuth token or an API key that belongs to a user or a service account. An Admin API key can only set `safeguards_storage` to `none`, and only if the organization is on zero data retention and the change doesn't detach storage.

  - `human_review: optional BetaAnthropicHumanReviewParam`

    Whether Anthropic's human review applies to the Workspace. `disabled` needs Anthropic's approval. When omitted, `enabled`. Cannot be null.

    - `type: "disabled" or "enabled"`

      - `"disabled"`

      - `"enabled"`

  - `safeguards_storage: optional BetaStorageMemberParam`

    Where the data Anthropic's safeguards systems retain for the Workspace goes. `external` sends it, once the attach takes effect, to the External Storage that `external_storage_id` names. `internal` means no External Storage: it goes to Anthropic's storage or, on a cloud provider's platform, to that provider's storage. Organizations with zero data retention must use the Console to change to `internal`. For these organizations, `none` turns retention off and detaches this field's External Storage, while changing to `external` turns retention on. If an existing Workspace can't change to `external`, create a new one with that storage. When omitted, `internal`, or `none` with zero data retention. Cannot be null.

    - `BetaInternalStorageParam object`

      No External Storage for this purpose.

      - `type: "internal"`

    - `BetaExternalStorageMemberParam object`

      The organization's External Storage that `external_storage_id` names.

      - `type: "external"`

      - `external_storage_id: string`

        The External Storage ID, which starts with `estrg_`. Through Claude Platform on AWS, storage whose `provider_config.type` is `aws` has its bucket ARN as its ID instead: `arn:<partition>:s3:::<bucket_name>`, where `<partition>` is the partition of the bucket's region.

    - `BetaNoStorageParam object`

      The organization's zero data retention applies. For `safeguards_storage` only.

      - `type: "none"`

  - `transcripts_storage: optional BetaStorageMemberParam`

    Where copies of the Workspace's transcripts and its cases (Anthropic's safety findings about those transcripts) go. `external` sends them, once the attach takes effect, to the External Storage that `external_storage_id` names. `internal` means no External Storage, so no copies are made. When omitted, `internal`. Cannot be null.

- `tags: optional map[string] or null`

  User-defined tags as string key-value pairs. Keys may not begin with `anthropic`.

- `user_profile_id: optional string or null`

  ID of a user profile to attach to the Workspace. Every inference request through the Workspace must then name this user profile; the API rejects a request that names none or a different one. The user profile can't be replaced or removed later, and it can't be deleted until every Workspace that has it is archived.

### Returns

- `BetaWorkspace object`

  - `type: "workspace"`

    Object type.

    For Workspaces, this is always `"workspace"`.

    default: workspace

  - `id: string`

    ID of the Workspace.

  - `archived_at: string or null`

    RFC 3339 datetime string indicating when the Workspace was archived, or `null` if the Workspace is not archived.

    format: date-time

  - `compartment_id: string`

    Identifier for this Workspace's encryption compartment. When you configure an
    AWS KMS customer-managed encryption key (CMEK) that isn't bound to a user
    profile, reference this value in your KMS key-policy condition so the key is
    scoped to this compartment. On GCP and Azure, Anthropic enforces the compartment
    binding automatically; you do not need to reference this value in your key
    configuration. See the CMEK integration guide for the required key
    configuration; unless your organization is on Claude Platform on AWS, it
    includes a separate value used during key validation. On Claude Platform on AWS
    there is no separate validation value: your organization's own key is validated
    against this Workspace's own value when it is attached, so if its key policy
    uses the compartment condition, add this value to it before attaching the key.

  - `created_at: string`

    RFC 3339 datetime string indicating when the Workspace was created.

    format: date-time

  - `data_residency: BetaDataResidency`

    Data residency configuration.

    - `allowed_inference_geos: array of BetaAllowedInferenceGeo or "unrestricted"`

      Permitted inference geo values. 'unrestricted' means all geos are allowed.

      - `Geos = array of BetaAllowedInferenceGeo`

        - `"global"`

        - `"us"`

      - `"unrestricted"`

    - `default_inference_geo: "global" or "us"`

      Default inference geo applied when requests omit the parameter.

      - `"global"`

      - `"us"`

    - `workspace_geo: "us"`

      Geographic region for workspace data storage. Immutable after creation.

  - `display_color: string`

    Hex color code representing the Workspace in the Anthropic Console.

  - `external_key_id: string or null`

    ID of the customer-managed encryption key (CMEK) configuration to use for this
    Workspace. Setting this field requires CMEK to be enabled for your
    organization. When set, data stored for this Workspace is encrypted with the
    referenced key. Create key configurations with the External Keys API. On
    Claude Platform on AWS the value for an AWS KMS key is the key's ARN, and your
    organization's own key must be a single-Region key in the same Region as the
    Workspace. If that key is outside the Workspace's AWS account, it can be attached
    only by updating an active Workspace. On that platform the key is validated
    against this Workspace when it is attached, so a key-policy problem is reported
    as an error on this request. This field is write-once: once a key is attached to
    a Workspace it cannot be detached or replaced. To rotate key material, rotate
    the underlying key on your cloud KMS; the `external_key_id` stays the same.

  - `name: string`

    Name of the Workspace.

  - `tags: map[string]`

    User-defined tags as string key-value pairs. Keys may not begin with `anthropic`.

  - `user_profile_id: string or null`

    ID of the user profile attached to the Workspace, or null if it has none. Every inference request through a Workspace that has a user profile must name that profile.

  - `inference_data_privacy: optional BetaInferenceDataPrivacy`

    Where the Workspace's retained inference data and transcript copies go, and whether Anthropic's human review applies. The API returns this object only if you send `efs-2026-10-01` in the `anthropic-beta` header. The object includes `safeguards_storage` even if your organization doesn't have External Storage enabled. Each of the object's other fields appears only if the corresponding feature is enabled.

    - `human_review: optional BetaAnthropicHumanReview`

      The Workspace's human review setting. Human review is off only while this is `disabled` and Anthropic's approval stands.

      - `type: "disabled" or "enabled"`

        - `"disabled"`

        - `"enabled"`

    - `safeguards_storage: optional BetaStorageMember`

      Where the data Anthropic's safeguards systems retain for the Workspace goes. `external` sends it to the External Storage that `external_storage_id` names. `internal` means no External Storage: it goes to Anthropic's storage or, on a cloud provider's platform, to that provider's storage. `none` means that the organization's zero data retention applies, even if External Storage is still attached. A recent change may not have taken effect yet.

      - `BetaInternalStorage object`

        No External Storage for this purpose.

        - `type: "internal"`

          default: internal

      - `BetaExternalStorageMember object`

        The organization's External Storage that `external_storage_id` names.

        - `type: "external"`

          default: external

        - `external_storage_id: string`

          The External Storage ID, which starts with `estrg_`. Through Claude Platform on AWS, storage whose `provider_config.type` is `aws` has its bucket ARN as its ID instead: `arn:<partition>:s3:::<bucket_name>`, where `<partition>` is the partition of the bucket's region.

      - `BetaNoStorage object`

        The organization's zero data retention applies. For `safeguards_storage` only.

        - `type: "none"`

          default: none

    - `transcripts_storage: optional BetaStorageMember`

      Where copies of the Workspace's transcripts and its cases (Anthropic's safety findings about those transcripts) go. `external` sends them to the External Storage that `external_storage_id` names. `internal` means no External Storage, so no copies are made. A recent change may not have taken effect yet.

### Errors

Any method can also return the general [HTTP errors](https://platform.claude.com/docs/en/api/errors?sdk=http).

Each code below is the value of `error.details.error_code` in the response body.

- `access_transparency_required` (HTTP status 400)

  The request needs Access Transparency, which is off, and can't turn it on. The error's `message` says what to do next.

- `approval_required` (HTTP status 400)

  Turning human review off needs Anthropic's approval for the organization, and the organization doesn't have it. Contact Anthropic support to request approval.

- `baa_confirmation_required` (HTTP status 400)

  The organization has a Business Associate Agreement (BAA), which does not cover Enterprise Frontier Safeguards, so the request changed nothing. Make the change in the Claude Console and confirm that no protected health information (PHI) will be sent to the Workspace.

- `external_key_validation_failed` (HTTP status 400)

  The External Key failed Anthropic's validation, so the request was refused. The message gives the reason, if there is one.

- `external_key_validation_timed_out` (HTTP status 400)

  Anthropic's validation of the External Key did not finish in time, so the request was refused. Wait a moment, then send the request again.

- `external_storage_not_available` (HTTP status 400)

  External Storage isn't available for this Workspace, so only `internal` storage is accepted. The error's `message` says why.

- `grant_required` (HTTP status 400)

  Anthropic has not approved External Storage for the organization, for the Workspace or, for storage bound to a user profile, for that user profile. Contact your Anthropic account team.

- `human_review_not_available` (HTTP status 400)

  Human review can't be set as requested on this Workspace, so the request changed nothing. The error's `message` says what to do instead.

- `human_review_on_with_external_storage` (HTTP status 400)

  The request would leave the Workspace with `inference_data_privacy.safeguards_storage` set to External Storage and `inference_data_privacy.human_review` enabled. Anthropic doesn't offer human review of data in a customer's own storage. Set `human_review` to `disabled`, or `safeguards_storage` to `internal`.

- `invalid_storage_arn` (HTTP status 400)

  On Claude Platform on AWS, the External Storage ID in the request is neither a bucket ARN nor an `estrg_` ID, or is the `estrg_` ID of AWS storage. Name AWS storage by its bucket ARN, `arn:<partition>:s3:::<bucket_name>`, which responses return as its `id`.

- `key_profile_mismatch` (HTTP status 400)

  After this request, the External Key and the Workspace would not have the same user profile. A key and its Workspace must have the same user profile, or both have none.

- `organization_not_eligible` (HTTP status 400)

  The feature isn't offered to this organization. The error's `message` names the kind of organization or, when it names none, says to contact your Anthropic account team.

- `storage_capacity_reached` (HTTP status 400)

  Anthropic has no room for this External Storage at the moment. Contact your Anthropic account team.

- `storage_not_attachable` (HTTP status 400)

  This External Storage can't be attached to the setting named in `field`. The error's `message` says why.

- `storage_profile_mismatch` (HTTP status 400)

  The Workspace's storage and its user profile don't match: the Workspace and its storage must have the same user profile, or both have none.

- `storage_verification_failed` (HTTP status 400)

  The External Storage failed verification, so the request changed nothing. `failed_checks` lists what to fix.

- `transcripts_storage_required` (HTTP status 400)

  The request would leave the Workspace with `inference_data_privacy.human_review` disabled and `inference_data_privacy.transcripts_storage` not set to External Storage. With human review disabled, the organization reviews its own flagged requests, and for this Workspace it can receive them only in that storage.

- `user_profile_not_found` (HTTP status 400)

  The request depends on a user profile that does not exist in the organization or is no longer active. The request either names this user profile by ID, or names a resource, such as an External Key, that is bound to it.

- `workspace_policy_violation` (HTTP status 400)

  The request breaks the organization's Workspace Policy. The message says which rule it broke; an organization admin can see and change the policy in the Console.

- `sandbox_egress_restricted` (HTTP status 403)

  The request came from a Claude sandbox with restricted network access, which is not allowed to make this request. Send it from outside the sandbox, or from a sandbox with unrestricted network access.

- `external_key_changed` (HTTP status 409)

  The external key changed while the request was validating it. Send the request again.

- `authorization_check_unavailable` (HTTP status 503)

  One of the organization's approvals from Anthropic could not be read right now, so nothing was done. Retry, after the `Retry-After` delay if the response gives one.

- `workspace_created_incomplete` (HTTP status 503)

  The Workspace was created, but some of what the request asked for did not take effect, or may not have. Don't send the create again. The error's `message` says what to do with the Workspace at `workspace_id`.

### Example

```bash
curl https://api.anthropic.com/v1/organizations/workspaces \
    -H 'Content-Type: application/json' \
    -H 'anthropic-version: 2026-10-21' \
    -H "Authorization: Bearer $ANTHROPIC_API_KEY" \
    -d '{
          "name": "Workspace Name",
          "display_color": "#6C5BB9",
          "external_key_id": "ekey_01SDCCSbTxrXDpWc1phhtcfK",
          "tags": {
            "env": "prod",
            "team": "platform"
          },
          "user_profile_id": "uprof_01SDCCSbTxrXDpWc1phhtcfK"
        }'
```

#### Response (200)

```json
{
  "id": "wrkspc_01AbCdEfGhJkLmNpQrStUvWx",
  "archived_at": "2024-11-01T23:59:27.427722Z",
  "compartment_id": "f8a7b6c5-4d3e-4f1a-8b9c-0d1e2f3a4b5c",
  "created_at": "2024-10-30T23:58:27.427722Z",
  "data_residency": {
    "allowed_inference_geos": "unrestricted",
    "default_inference_geo": "global",
    "workspace_geo": "us"
  },
  "display_color": "#6C5BB9",
  "external_key_id": "ekey_01SDCCSbTxrXDpWc1phhtcfK",
  "name": "Workspace Name",
  "tags": {
    "env": "prod",
    "team": "platform"
  },
  "type": "workspace",
  "user_profile_id": "uprof_01SDCCSbTxrXDpWc1phhtcfK",
  "inference_data_privacy": {
    "human_review": {
      "type": "disabled"
    },
    "safeguards_storage": {
      "type": "internal"
    },
    "transcripts_storage": {
      "type": "internal"
    }
  }
}
```

### Example (Claude Platform on AWS)

```bash
curl https://aws-external-anthropic.$AWS_REGION.api.aws/v1/organizations/workspaces \
    -H 'Content-Type: application/json' \
    -H 'anthropic-version: 2026-10-21' \
    --aws-sigv4 "aws:amz:$AWS_REGION:aws-external-anthropic" \
    --user "$AWS_ACCESS_KEY_ID:$AWS_SECRET_ACCESS_KEY" \
    -H "x-amz-security-token: $AWS_SESSION_TOKEN" \
    -H "anthropic-workspace-id: $ANTHROPIC_AWS_WORKSPACE_ID" \
    -d '{
          "name": "Workspace Name",
          "display_color": "#6C5BB9",
          "external_key_id": "ekey_01SDCCSbTxrXDpWc1phhtcfK",
          "tags": {
            "env": "prod",
            "team": "platform"
          },
          "user_profile_id": "uprof_01SDCCSbTxrXDpWc1phhtcfK"
        }'
```

### Example (Google Cloud, Anthropic managed)

```bash
curl https://claude.googleapis.com/v1/projects/$ANTHROPIC_GOOGLE_CLOUD_PROJECT/locations/global/claudeOrganization/invoke/v1/organizations/workspaces \
    -H 'Content-Type: application/json' \
    -H 'anthropic-version: 2026-10-21' \
    -H "Authorization: Bearer $(gcloud auth application-default print-access-token)" \
    -d '{
          "name": "Workspace Name",
          "display_color": "#6C5BB9",
          "external_key_id": "ekey_01SDCCSbTxrXDpWc1phhtcfK",
          "tags": {
            "env": "prod",
            "team": "platform"
          },
          "user_profile_id": "uprof_01SDCCSbTxrXDpWc1phhtcfK"
        }'
```

## Get Workspace

**GET** `/v1/organizations/workspaces/{workspace_id}`

Get Workspace

### Path parameters

- `workspace_id: string`

  ID of the Workspace.

### Headers

- `"anthropic-version": optional string`

  The version of the Claude API you want to use.

  Read more about versioning and our version history [here](https://platform.claude.com/docs/en/api/versioning?sdk=http).

- `"anthropic-beta": optional array of AnthropicBeta`

  Optional. Send `efs-2026-10-01` in this header to use this endpoint's beta features: additional parameters, accepted values and response fields.

  - `string`

  - `"computer-use-2024-10-22"`

  - `"computer-use-2025-01-24"`

  - `"output-128k-2025-02-19"`

  - `"mcp-client-2025-04-04"`

  - `"mcp-client-2025-11-20"`

  - `"dev-full-thinking-2025-05-14"`

  - `"interleaved-thinking-2025-05-14"`

  - `"code-execution-2025-05-22"`

  - `"context-1m-2025-08-07"`

  - `"context-management-2025-06-27"`

  - `"model-context-window-exceeded-2025-08-26"`

  - `"fast-mode-2026-02-01"`

  - `"output-300k-2026-03-24"`

  - `"user-profiles-2026-03-24"`

  - `"user-profiles-2026-08-18"`

  - `"user-profiles-2026-09-04"`

  - `"advisor-tool-2026-03-01"`

  - `"managed-agents-2026-04-01"`

  - `"dreaming-2026-04-21"`

  - `"thinking-token-count-2026-05-13"`

  - `"server-side-fallback-2026-06-01"`

  - `"server-side-fallback-2026-07-01"`

  - `"fallback-credit-2026-06-01"`

  - `"fallback-credit-2026-07-01"`

  - `"agent-memory-2026-07-22"`

  - `"mid-conversation-tool-changes-2026-07-01"`

  - `"compact-2026-01-12"`

  - `"computer-use-2025-11-24"`

  - `"mcp-tunnels-2026-06-22"`

  - `"structured-outputs-2025-11-13"`

  - `"task-budgets-2026-03-13"`

  - `"thinking-display-updates-2026-08-18"`

  - `"mid-conversation-output-config-2026-07-01"`

  - `"thinking-binding-controls-2026-08-01"`

  - `"mid-conversation-system-clear-at-2026-08-21"`

  - `"compact-2026-09-04"`

  - `"inline-tools-2026-09-15"`

  - `"mcp-client-2026-09-15"`

  - `"ce-plugins-2026-09-01"`

  - `"spend-limit-reads-2026-09-26"`

  - `"telemetry-destinations-2026-08-11"`

  - `"webhooks-2026-10-07"`

  - `"admin-user-sign-out-2026-10-08"`

  - `"message-threads-2026-08-12"`

  - `"analytics-usage-cost-2026-08-24"`

  - `"experimental-claude-tag-2026-10-21"`

  - `"admin-ip-allowlist-2026-10-22"`

  - `"ce-claude-code-managed-settings-2026-10-06"`

  - `"ce-connectors-2026-09-16"`

  - `"ce-project-tags-2026-10-09"`

  - `"efs-2026-10-01"`

  - `"google-managed-data-controls-2026-09-01"`

  - `"mcp-client-2026-11-21"`

  - `"platform-efs-attestation-2026-11-05"`

  - `"resumption-2026-10-08"`

  - `"thinking-display-titles-2026-12-01"`

  - `"user-profiles-billing-2026-10-01"`

### Returns

- `BetaWorkspace object`

  - `type: "workspace"`

    Object type.

    For Workspaces, this is always `"workspace"`.

    default: workspace

  - `id: string`

    ID of the Workspace.

  - `archived_at: string or null`

    RFC 3339 datetime string indicating when the Workspace was archived, or `null` if the Workspace is not archived.

    format: date-time

  - `compartment_id: string`

    Identifier for this Workspace's encryption compartment. When you configure an
    AWS KMS customer-managed encryption key (CMEK) that isn't bound to a user
    profile, reference this value in your KMS key-policy condition so the key is
    scoped to this compartment. On GCP and Azure, Anthropic enforces the compartment
    binding automatically; you do not need to reference this value in your key
    configuration. See the CMEK integration guide for the required key
    configuration; unless your organization is on Claude Platform on AWS, it
    includes a separate value used during key validation. On Claude Platform on AWS
    there is no separate validation value: your organization's own key is validated
    against this Workspace's own value when it is attached, so if its key policy
    uses the compartment condition, add this value to it before attaching the key.

  - `created_at: string`

    RFC 3339 datetime string indicating when the Workspace was created.

    format: date-time

  - `data_residency: BetaDataResidency`

    Data residency configuration.

    - `allowed_inference_geos: array of BetaAllowedInferenceGeo or "unrestricted"`

      Permitted inference geo values. 'unrestricted' means all geos are allowed.

      - `Geos = array of BetaAllowedInferenceGeo`

        - `"global"`

        - `"us"`

      - `"unrestricted"`

    - `default_inference_geo: "global" or "us"`

      Default inference geo applied when requests omit the parameter.

      - `"global"`

      - `"us"`

    - `workspace_geo: "us"`

      Geographic region for workspace data storage. Immutable after creation.

  - `display_color: string`

    Hex color code representing the Workspace in the Anthropic Console.

  - `external_key_id: string or null`

    ID of the customer-managed encryption key (CMEK) configuration to use for this
    Workspace. Setting this field requires CMEK to be enabled for your
    organization. When set, data stored for this Workspace is encrypted with the
    referenced key. Create key configurations with the External Keys API. On
    Claude Platform on AWS the value for an AWS KMS key is the key's ARN, and your
    organization's own key must be a single-Region key in the same Region as the
    Workspace. If that key is outside the Workspace's AWS account, it can be attached
    only by updating an active Workspace. On that platform the key is validated
    against this Workspace when it is attached, so a key-policy problem is reported
    as an error on this request. This field is write-once: once a key is attached to
    a Workspace it cannot be detached or replaced. To rotate key material, rotate
    the underlying key on your cloud KMS; the `external_key_id` stays the same.

  - `name: string`

    Name of the Workspace.

  - `tags: map[string]`

    User-defined tags as string key-value pairs. Keys may not begin with `anthropic`.

  - `user_profile_id: string or null`

    ID of the user profile attached to the Workspace, or null if it has none. Every inference request through a Workspace that has a user profile must name that profile.

  - `inference_data_privacy: optional BetaInferenceDataPrivacy`

    Where the Workspace's retained inference data and transcript copies go, and whether Anthropic's human review applies. The API returns this object only if you send `efs-2026-10-01` in the `anthropic-beta` header. The object includes `safeguards_storage` even if your organization doesn't have External Storage enabled. Each of the object's other fields appears only if the corresponding feature is enabled.

    - `human_review: optional BetaAnthropicHumanReview`

      The Workspace's human review setting. Human review is off only while this is `disabled` and Anthropic's approval stands.

      - `type: "disabled" or "enabled"`

        - `"disabled"`

        - `"enabled"`

    - `safeguards_storage: optional BetaStorageMember`

      Where the data Anthropic's safeguards systems retain for the Workspace goes. `external` sends it to the External Storage that `external_storage_id` names. `internal` means no External Storage: it goes to Anthropic's storage or, on a cloud provider's platform, to that provider's storage. `none` means that the organization's zero data retention applies, even if External Storage is still attached. A recent change may not have taken effect yet.

      - `BetaInternalStorage object`

        No External Storage for this purpose.

        - `type: "internal"`

          default: internal

      - `BetaExternalStorageMember object`

        The organization's External Storage that `external_storage_id` names.

        - `type: "external"`

          default: external

        - `external_storage_id: string`

          The External Storage ID, which starts with `estrg_`. Through Claude Platform on AWS, storage whose `provider_config.type` is `aws` has its bucket ARN as its ID instead: `arn:<partition>:s3:::<bucket_name>`, where `<partition>` is the partition of the bucket's region.

      - `BetaNoStorage object`

        The organization's zero data retention applies. For `safeguards_storage` only.

        - `type: "none"`

          default: none

    - `transcripts_storage: optional BetaStorageMember`

      Where copies of the Workspace's transcripts and its cases (Anthropic's safety findings about those transcripts) go. `external` sends them to the External Storage that `external_storage_id` names. `internal` means no External Storage, so no copies are made. A recent change may not have taken effect yet.

### Example

```bash
curl https://api.anthropic.com/v1/organizations/workspaces/$WORKSPACE_ID \
    -H 'anthropic-version: 2026-10-21' \
    -H "Authorization: Bearer $ANTHROPIC_API_KEY"
```

#### Response (200)

```json
{
  "id": "wrkspc_01AbCdEfGhJkLmNpQrStUvWx",
  "archived_at": "2024-11-01T23:59:27.427722Z",
  "compartment_id": "f8a7b6c5-4d3e-4f1a-8b9c-0d1e2f3a4b5c",
  "created_at": "2024-10-30T23:58:27.427722Z",
  "data_residency": {
    "allowed_inference_geos": "unrestricted",
    "default_inference_geo": "global",
    "workspace_geo": "us"
  },
  "display_color": "#6C5BB9",
  "external_key_id": "ekey_01SDCCSbTxrXDpWc1phhtcfK",
  "name": "Workspace Name",
  "tags": {
    "env": "prod",
    "team": "platform"
  },
  "type": "workspace",
  "user_profile_id": "uprof_01SDCCSbTxrXDpWc1phhtcfK",
  "inference_data_privacy": {
    "human_review": {
      "type": "disabled"
    },
    "safeguards_storage": {
      "type": "internal"
    },
    "transcripts_storage": {
      "type": "internal"
    }
  }
}
```

### Example (Claude Platform on AWS)

```bash
curl https://aws-external-anthropic.$AWS_REGION.api.aws/v1/organizations/workspaces/$WORKSPACE_ID \
    -H 'anthropic-version: 2026-10-21' \
    --aws-sigv4 "aws:amz:$AWS_REGION:aws-external-anthropic" \
    --user "$AWS_ACCESS_KEY_ID:$AWS_SECRET_ACCESS_KEY" \
    -H "x-amz-security-token: $AWS_SESSION_TOKEN" \
    -H "anthropic-workspace-id: $ANTHROPIC_AWS_WORKSPACE_ID"
```

### Example (Google Cloud, Anthropic managed)

```bash
curl https://claude.googleapis.com/v1/projects/$ANTHROPIC_GOOGLE_CLOUD_PROJECT/locations/global/claudeOrganization/invoke/v1/organizations/workspaces/$WORKSPACE_ID \
    -H 'anthropic-version: 2026-10-21' \
    -H "Authorization: Bearer $(gcloud auth application-default print-access-token)"
```

## Update Workspace

**POST** `/v1/organizations/workspaces/{workspace_id}`

Update Workspace

### Path parameters

- `workspace_id: string`

### Headers

- `"anthropic-version": optional string`

  The version of the Claude API you want to use.

  Read more about versioning and our version history [here](https://platform.claude.com/docs/en/api/versioning?sdk=http).

- `"anthropic-beta": optional array of AnthropicBeta`

  Optional. Send `efs-2026-10-01` in this header to use this endpoint's beta features: additional parameters, accepted values and response fields.

  - `string`

  - `"computer-use-2024-10-22"`

  - `"computer-use-2025-01-24"`

  - `"output-128k-2025-02-19"`

  - `"mcp-client-2025-04-04"`

  - `"mcp-client-2025-11-20"`

  - `"dev-full-thinking-2025-05-14"`

  - `"interleaved-thinking-2025-05-14"`

  - `"code-execution-2025-05-22"`

  - `"context-1m-2025-08-07"`

  - `"context-management-2025-06-27"`

  - `"model-context-window-exceeded-2025-08-26"`

  - `"fast-mode-2026-02-01"`

  - `"output-300k-2026-03-24"`

  - `"user-profiles-2026-03-24"`

  - `"user-profiles-2026-08-18"`

  - `"user-profiles-2026-09-04"`

  - `"advisor-tool-2026-03-01"`

  - `"managed-agents-2026-04-01"`

  - `"dreaming-2026-04-21"`

  - `"thinking-token-count-2026-05-13"`

  - `"server-side-fallback-2026-06-01"`

  - `"server-side-fallback-2026-07-01"`

  - `"fallback-credit-2026-06-01"`

  - `"fallback-credit-2026-07-01"`

  - `"agent-memory-2026-07-22"`

  - `"mid-conversation-tool-changes-2026-07-01"`

  - `"compact-2026-01-12"`

  - `"computer-use-2025-11-24"`

  - `"mcp-tunnels-2026-06-22"`

  - `"structured-outputs-2025-11-13"`

  - `"task-budgets-2026-03-13"`

  - `"thinking-display-updates-2026-08-18"`

  - `"mid-conversation-output-config-2026-07-01"`

  - `"thinking-binding-controls-2026-08-01"`

  - `"mid-conversation-system-clear-at-2026-08-21"`

  - `"compact-2026-09-04"`

  - `"inline-tools-2026-09-15"`

  - `"mcp-client-2026-09-15"`

  - `"ce-plugins-2026-09-01"`

  - `"spend-limit-reads-2026-09-26"`

  - `"telemetry-destinations-2026-08-11"`

  - `"webhooks-2026-10-07"`

  - `"admin-user-sign-out-2026-10-08"`

  - `"message-threads-2026-08-12"`

  - `"analytics-usage-cost-2026-08-24"`

  - `"experimental-claude-tag-2026-10-21"`

  - `"admin-ip-allowlist-2026-10-22"`

  - `"ce-claude-code-managed-settings-2026-10-06"`

  - `"ce-connectors-2026-09-16"`

  - `"ce-project-tags-2026-10-09"`

  - `"efs-2026-10-01"`

  - `"google-managed-data-controls-2026-09-01"`

  - `"mcp-client-2026-11-21"`

  - `"platform-efs-attestation-2026-11-05"`

  - `"resumption-2026-10-08"`

  - `"thinking-display-titles-2026-12-01"`

  - `"user-profiles-billing-2026-10-01"`

### Body parameters

- `data_residency: optional BetaDataResidencyUpdateConfig or null`

  Data residency configuration for the workspace.

  - `allowed_inference_geos: optional array of BetaAllowedInferenceGeo or "unrestricted" or null`

    Permitted inference geo values. Use 'unrestricted' to allow all geos, or a list of specific geos.

    - `Geos = array of BetaAllowedInferenceGeo`

      - `"global"`

      - `"us"`

    - `"unrestricted"`

  - `default_inference_geo: optional "global" or "us" or null`

    Default inference geo applied when requests omit the parameter. Must be a member of `allowed_inference_geos` unless `allowed_inference_geos` is `"unrestricted"`.

    - `"global"`

    - `"us"`

- `display_color: optional string`

  Hex color code representing the Workspace in the Anthropic Console.

  maxLength: 7, pattern: ^#[0-9A-Fa-f]{6}$

- `external_key_id: optional string`

  ID of the customer-managed encryption key (CMEK) configuration to use for this
  Workspace. Setting this field requires CMEK to be enabled for your
  organization. When set, data stored for this Workspace is encrypted with the
  referenced key. Create key configurations with the External Keys API. On
  Claude Platform on AWS the value for an AWS KMS key is the key's ARN, and your
  organization's own key must be a single-Region key in the same Region as the
  Workspace. If that key is outside the Workspace's AWS account, it can be attached
  only by updating an active Workspace. On that platform the key is validated
  against this Workspace when it is attached, so a key-policy problem is reported
  as an error on this request. This field is write-once: once a key is attached to
  a Workspace it cannot be detached or replaced. To rotate key material, rotate
  the underlying key on your cloud KMS; the `external_key_id` stays the same.

- `inference_data_privacy: optional BetaInferenceDataPrivacyUpdateParam`

  Changes to where the Workspace's retained inference data and transcript copies go, and to whether Anthropic's human review applies. Requires the `efs-2026-10-01` `anthropic-beta` value. An omitted member is unchanged. Cannot be null. To set this field, use an OAuth token or an API key that belongs to a user or a service account. An Admin API key can only set `safeguards_storage` to `none`, and only if the organization is on zero data retention and the change doesn't detach storage.

  - `human_review: optional BetaAnthropicHumanReviewParam`

    Whether Anthropic's human review applies to the Workspace from now on. `disabled` needs Anthropic's approval. When omitted, unchanged. Cannot be null.

    - `type: "disabled" or "enabled"`

      - `"disabled"`

      - `"enabled"`

  - `safeguards_storage: optional BetaStorageMemberParam`

    Where the data Anthropic's safeguards systems retain for the Workspace goes once the change takes effect. `external` sends it to the External Storage that `external_storage_id` names. `internal` means no External Storage: it goes to Anthropic's storage or, on a cloud provider's platform, to that provider's storage. Organizations with zero data retention must use the Console to change to `internal`. For these organizations, `none` turns retention off and detaches this field's External Storage, while changing to `external` turns retention on. If an existing Workspace can't change to `external`, create a new one with that storage. When omitted, unchanged. Cannot be null.

    - `BetaInternalStorageParam object`

      No External Storage for this purpose.

      - `type: "internal"`

    - `BetaExternalStorageMemberParam object`

      The organization's External Storage that `external_storage_id` names.

      - `type: "external"`

      - `external_storage_id: string`

        The External Storage ID, which starts with `estrg_`. Through Claude Platform on AWS, storage whose `provider_config.type` is `aws` has its bucket ARN as its ID instead: `arn:<partition>:s3:::<bucket_name>`, where `<partition>` is the partition of the bucket's region.

    - `BetaNoStorageParam object`

      The organization's zero data retention applies. For `safeguards_storage` only.

      - `type: "none"`

  - `transcripts_storage: optional BetaStorageMemberParam`

    Where copies of the Workspace's transcripts and its cases (Anthropic's safety findings about those transcripts) go once the change takes effect. `external` sends them to the External Storage that `external_storage_id` names. `internal` means no External Storage, so no more copies are made. When omitted, unchanged. Cannot be null.

- `name: optional string`

  Name of the Workspace.

  minLength: 1, maxLength: 255

- `tags: optional map[string] or null`

  User-defined tags as string key-value pairs. Keys may not begin with `anthropic`.

- `user_profile_id: optional string`

  ID of a user profile to attach to the Workspace. Every inference request through the Workspace must then name this user profile; the API rejects a request that names none or a different one. Once set, it can't be replaced or removed (sending the same ID again changes nothing), and the user profile can't be deleted until every Workspace that has it is archived. It can't be set on a Workspace whose External Key isn't bound to this user profile. The default Workspace can't have a user profile.

### Returns

- `BetaWorkspace object`

  - `type: "workspace"`

    Object type.

    For Workspaces, this is always `"workspace"`.

    default: workspace

  - `id: string`

    ID of the Workspace.

  - `archived_at: string or null`

    RFC 3339 datetime string indicating when the Workspace was archived, or `null` if the Workspace is not archived.

    format: date-time

  - `compartment_id: string`

    Identifier for this Workspace's encryption compartment. When you configure an
    AWS KMS customer-managed encryption key (CMEK) that isn't bound to a user
    profile, reference this value in your KMS key-policy condition so the key is
    scoped to this compartment. On GCP and Azure, Anthropic enforces the compartment
    binding automatically; you do not need to reference this value in your key
    configuration. See the CMEK integration guide for the required key
    configuration; unless your organization is on Claude Platform on AWS, it
    includes a separate value used during key validation. On Claude Platform on AWS
    there is no separate validation value: your organization's own key is validated
    against this Workspace's own value when it is attached, so if its key policy
    uses the compartment condition, add this value to it before attaching the key.

  - `created_at: string`

    RFC 3339 datetime string indicating when the Workspace was created.

    format: date-time

  - `data_residency: BetaDataResidency`

    Data residency configuration.

    - `allowed_inference_geos: array of BetaAllowedInferenceGeo or "unrestricted"`

      Permitted inference geo values. 'unrestricted' means all geos are allowed.

      - `Geos = array of BetaAllowedInferenceGeo`

        - `"global"`

        - `"us"`

      - `"unrestricted"`

    - `default_inference_geo: "global" or "us"`

      Default inference geo applied when requests omit the parameter.

      - `"global"`

      - `"us"`

    - `workspace_geo: "us"`

      Geographic region for workspace data storage. Immutable after creation.

  - `display_color: string`

    Hex color code representing the Workspace in the Anthropic Console.

  - `external_key_id: string or null`

    ID of the customer-managed encryption key (CMEK) configuration to use for this
    Workspace. Setting this field requires CMEK to be enabled for your
    organization. When set, data stored for this Workspace is encrypted with the
    referenced key. Create key configurations with the External Keys API. On
    Claude Platform on AWS the value for an AWS KMS key is the key's ARN, and your
    organization's own key must be a single-Region key in the same Region as the
    Workspace. If that key is outside the Workspace's AWS account, it can be attached
    only by updating an active Workspace. On that platform the key is validated
    against this Workspace when it is attached, so a key-policy problem is reported
    as an error on this request. This field is write-once: once a key is attached to
    a Workspace it cannot be detached or replaced. To rotate key material, rotate
    the underlying key on your cloud KMS; the `external_key_id` stays the same.

  - `name: string`

    Name of the Workspace.

  - `tags: map[string]`

    User-defined tags as string key-value pairs. Keys may not begin with `anthropic`.

  - `user_profile_id: string or null`

    ID of the user profile attached to the Workspace, or null if it has none. Every inference request through a Workspace that has a user profile must name that profile.

  - `inference_data_privacy: optional BetaInferenceDataPrivacy`

    Where the Workspace's retained inference data and transcript copies go, and whether Anthropic's human review applies. The API returns this object only if you send `efs-2026-10-01` in the `anthropic-beta` header. The object includes `safeguards_storage` even if your organization doesn't have External Storage enabled. Each of the object's other fields appears only if the corresponding feature is enabled.

    - `human_review: optional BetaAnthropicHumanReview`

      The Workspace's human review setting. Human review is off only while this is `disabled` and Anthropic's approval stands.

      - `type: "disabled" or "enabled"`

        - `"disabled"`

        - `"enabled"`

    - `safeguards_storage: optional BetaStorageMember`

      Where the data Anthropic's safeguards systems retain for the Workspace goes. `external` sends it to the External Storage that `external_storage_id` names. `internal` means no External Storage: it goes to Anthropic's storage or, on a cloud provider's platform, to that provider's storage. `none` means that the organization's zero data retention applies, even if External Storage is still attached. A recent change may not have taken effect yet.

      - `BetaInternalStorage object`

        No External Storage for this purpose.

        - `type: "internal"`

          default: internal

      - `BetaExternalStorageMember object`

        The organization's External Storage that `external_storage_id` names.

        - `type: "external"`

          default: external

        - `external_storage_id: string`

          The External Storage ID, which starts with `estrg_`. Through Claude Platform on AWS, storage whose `provider_config.type` is `aws` has its bucket ARN as its ID instead: `arn:<partition>:s3:::<bucket_name>`, where `<partition>` is the partition of the bucket's region.

      - `BetaNoStorage object`

        The organization's zero data retention applies. For `safeguards_storage` only.

        - `type: "none"`

          default: none

    - `transcripts_storage: optional BetaStorageMember`

      Where copies of the Workspace's transcripts and its cases (Anthropic's safety findings about those transcripts) go. `external` sends them to the External Storage that `external_storage_id` names. `internal` means no External Storage, so no copies are made. A recent change may not have taken effect yet.

### Errors

Any method can also return the general [HTTP errors](https://platform.claude.com/docs/en/api/errors?sdk=http).

Each code below is the value of `error.details.error_code` in the response body.

- `access_transparency_required` (HTTP status 400)

  The request needs Access Transparency, which is off, and can't turn it on. The error's `message` says what to do next.

- `approval_required` (HTTP status 400)

  Turning human review off needs Anthropic's approval for the organization, and the organization doesn't have it. Contact Anthropic support to request approval.

- `baa_confirmation_required` (HTTP status 400)

  The organization has a Business Associate Agreement (BAA), which does not cover Enterprise Frontier Safeguards, so the request changed nothing. Make the change in the Claude Console and confirm that no protected health information (PHI) will be sent to the Workspace.

- `external_key_validation_failed` (HTTP status 400)

  The External Key failed Anthropic's validation, so the request was refused. The message gives the reason, if there is one.

- `external_key_validation_timed_out` (HTTP status 400)

  Anthropic's validation of the External Key did not finish in time, so the request was refused. Wait a moment, then send the request again.

- `external_storage_not_available` (HTTP status 400)

  External Storage isn't available for this Workspace, so only `internal` storage is accepted. The error's `message` says why.

- `grant_required` (HTTP status 400)

  Anthropic has not approved External Storage for the organization, for the Workspace or, for storage bound to a user profile, for that user profile. Contact your Anthropic account team.

- `human_review_not_available` (HTTP status 400)

  Human review can't be set as requested on this Workspace, so the request changed nothing. The error's `message` says what to do instead.

- `human_review_on_with_external_storage` (HTTP status 400)

  The request would leave the Workspace with `inference_data_privacy.safeguards_storage` set to External Storage and `inference_data_privacy.human_review` enabled. Anthropic doesn't offer human review of data in a customer's own storage. Set `human_review` to `disabled`, or `safeguards_storage` to `internal`.

- `invalid_storage_arn` (HTTP status 400)

  On Claude Platform on AWS, the External Storage ID in the request is neither a bucket ARN nor an `estrg_` ID, or is the `estrg_` ID of AWS storage. Name AWS storage by its bucket ARN, `arn:<partition>:s3:::<bucket_name>`, which responses return as its `id`.

- `key_profile_mismatch` (HTTP status 400)

  After this request, the External Key and the Workspace would not have the same user profile. A key and its Workspace must have the same user profile, or both have none.

- `organization_not_eligible` (HTTP status 400)

  The feature isn't offered to this organization. The error's `message` names the kind of organization or, when it names none, says to contact your Anthropic account team.

- `storage_attach_limit_reached` (HTTP status 400)

  The Workspace has reached its limit of 100 different External Storage resources attached over its lifetime. Detached storage counts toward the limit until it is deleted.

- `storage_capacity_reached` (HTTP status 400)

  Anthropic has no room for this External Storage at the moment. Contact your Anthropic account team.

- `storage_not_attachable` (HTTP status 400)

  This External Storage can't be attached to the setting named in `field`. The error's `message` says why.

- `storage_profile_mismatch` (HTTP status 400)

  The Workspace's storage and its user profile don't match: the Workspace and its storage must have the same user profile, or both have none.

- `storage_profile_still_required` (HTTP status 400)

  This storage is bound to a different user profile from storage the Workspace has attached, or from active or draining storage it once had for safeguards data. Detaching storage the Workspace uses only for transcripts clears this. Detaching safeguards storage doesn't, so use a new Workspace instead.

- `storage_verification_failed` (HTTP status 400)

  The External Storage failed verification, so the request changed nothing. `failed_checks` lists what to fix.

- `transcripts_storage_required` (HTTP status 400)

  The request would leave the Workspace with `inference_data_privacy.human_review` disabled and `inference_data_privacy.transcripts_storage` not set to External Storage. With human review disabled, the organization reviews its own flagged requests, and for this Workspace it can receive them only in that storage.

- `user_profile_cleared` (HTTP status 400)

  An earlier delete of a user profile removed it from the Workspace, and a user profile can't be attached to that Workspace again. Create a new Workspace for the user profile.

- `user_profile_not_found` (HTTP status 400)

  The request depends on a user profile that does not exist in the organization or is no longer active. The request either names this user profile by ID, or names a resource, such as an External Key, that is bound to it.

- `workspace_policy_violation` (HTTP status 400)

  The request breaks the organization's Workspace Policy. The message says which rule it broke; an organization admin can see and change the policy in the Console.

- `sandbox_egress_restricted` (HTTP status 403)

  The request came from a Claude sandbox with restricted network access, which is not allowed to make this request. Send it from outside the sandbox, or from a sandbox with unrestricted network access.

- `external_key_changed` (HTTP status 409)

  The external key changed while the request was validating it. Send the request again.

- `storage_changed_concurrently` (HTTP status 409)

  Another request changed this storage setting while this one was running, so this request left it as it is. Read the Workspace and send the request again if you still want the change.

- `workspace_changed_concurrently` (HTTP status 409)

  Another request changed the Workspace, so this request left the setting named in `field` as it is. The error's `message` says which of this request's other changes are in place. Read the Workspace and send the request again if you still want the change.

- `authorization_check_unavailable` (HTTP status 503)

  One of the organization's approvals from Anthropic could not be read right now, so nothing was done. Retry, after the `Retry-After` delay if the response gives one.

- `change_outcome_unknown` (HTTP status 503)

  Some of the request's changes may have been saved and others not. Send the same request again to finish it; changes already saved aren't repeated.

### Example

```bash
curl https://api.anthropic.com/v1/organizations/workspaces/$WORKSPACE_ID \
    -H 'Content-Type: application/json' \
    -H 'anthropic-version: 2026-10-21' \
    -H "Authorization: Bearer $ANTHROPIC_API_KEY" \
    -d '{
          "display_color": "#6C5BB9",
          "external_key_id": "ekey_01SDCCSbTxrXDpWc1phhtcfK",
          "name": "Workspace Name",
          "tags": {
            "env": "prod",
            "team": "platform"
          },
          "user_profile_id": "uprof_01SDCCSbTxrXDpWc1phhtcfK"
        }'
```

#### Response (200)

```json
{
  "id": "wrkspc_01AbCdEfGhJkLmNpQrStUvWx",
  "archived_at": "2024-11-01T23:59:27.427722Z",
  "compartment_id": "f8a7b6c5-4d3e-4f1a-8b9c-0d1e2f3a4b5c",
  "created_at": "2024-10-30T23:58:27.427722Z",
  "data_residency": {
    "allowed_inference_geos": "unrestricted",
    "default_inference_geo": "global",
    "workspace_geo": "us"
  },
  "display_color": "#6C5BB9",
  "external_key_id": "ekey_01SDCCSbTxrXDpWc1phhtcfK",
  "name": "Workspace Name",
  "tags": {
    "env": "prod",
    "team": "platform"
  },
  "type": "workspace",
  "user_profile_id": "uprof_01SDCCSbTxrXDpWc1phhtcfK",
  "inference_data_privacy": {
    "human_review": {
      "type": "disabled"
    },
    "safeguards_storage": {
      "type": "internal"
    },
    "transcripts_storage": {
      "type": "internal"
    }
  }
}
```

### Example (Claude Platform on AWS)

```bash
curl https://aws-external-anthropic.$AWS_REGION.api.aws/v1/organizations/workspaces/$WORKSPACE_ID \
    -H 'Content-Type: application/json' \
    -H 'anthropic-version: 2026-10-21' \
    --aws-sigv4 "aws:amz:$AWS_REGION:aws-external-anthropic" \
    --user "$AWS_ACCESS_KEY_ID:$AWS_SECRET_ACCESS_KEY" \
    -H "x-amz-security-token: $AWS_SESSION_TOKEN" \
    -H "anthropic-workspace-id: $ANTHROPIC_AWS_WORKSPACE_ID" \
    -d '{
          "display_color": "#6C5BB9",
          "external_key_id": "ekey_01SDCCSbTxrXDpWc1phhtcfK",
          "name": "Workspace Name",
          "tags": {
            "env": "prod",
            "team": "platform"
          },
          "user_profile_id": "uprof_01SDCCSbTxrXDpWc1phhtcfK"
        }'
```

### Example (Google Cloud, Anthropic managed)

```bash
curl https://claude.googleapis.com/v1/projects/$ANTHROPIC_GOOGLE_CLOUD_PROJECT/locations/global/claudeOrganization/invoke/v1/organizations/workspaces/$WORKSPACE_ID \
    -H 'Content-Type: application/json' \
    -H 'anthropic-version: 2026-10-21' \
    -H "Authorization: Bearer $(gcloud auth application-default print-access-token)" \
    -d '{
          "display_color": "#6C5BB9",
          "external_key_id": "ekey_01SDCCSbTxrXDpWc1phhtcfK",
          "name": "Workspace Name",
          "tags": {
            "env": "prod",
            "team": "platform"
          },
          "user_profile_id": "uprof_01SDCCSbTxrXDpWc1phhtcfK"
        }'
```

## Archive Workspace

**POST** `/v1/organizations/workspaces/{workspace_id}/archive`

Archive Workspace

### Path parameters

- `workspace_id: string`

### Headers

- `"anthropic-version": optional string`

  The version of the Claude API you want to use.

  Read more about versioning and our version history [here](https://platform.claude.com/docs/en/api/versioning?sdk=http).

- `"anthropic-beta": optional array of AnthropicBeta`

  Optional. Send `efs-2026-10-01` in this header to use this endpoint's beta features: additional parameters, accepted values and response fields.

  - `string`

  - `"computer-use-2024-10-22"`

  - `"computer-use-2025-01-24"`

  - `"output-128k-2025-02-19"`

  - `"mcp-client-2025-04-04"`

  - `"mcp-client-2025-11-20"`

  - `"dev-full-thinking-2025-05-14"`

  - `"interleaved-thinking-2025-05-14"`

  - `"code-execution-2025-05-22"`

  - `"context-1m-2025-08-07"`

  - `"context-management-2025-06-27"`

  - `"model-context-window-exceeded-2025-08-26"`

  - `"fast-mode-2026-02-01"`

  - `"output-300k-2026-03-24"`

  - `"user-profiles-2026-03-24"`

  - `"user-profiles-2026-08-18"`

  - `"user-profiles-2026-09-04"`

  - `"advisor-tool-2026-03-01"`

  - `"managed-agents-2026-04-01"`

  - `"dreaming-2026-04-21"`

  - `"thinking-token-count-2026-05-13"`

  - `"server-side-fallback-2026-06-01"`

  - `"server-side-fallback-2026-07-01"`

  - `"fallback-credit-2026-06-01"`

  - `"fallback-credit-2026-07-01"`

  - `"agent-memory-2026-07-22"`

  - `"mid-conversation-tool-changes-2026-07-01"`

  - `"compact-2026-01-12"`

  - `"computer-use-2025-11-24"`

  - `"mcp-tunnels-2026-06-22"`

  - `"structured-outputs-2025-11-13"`

  - `"task-budgets-2026-03-13"`

  - `"thinking-display-updates-2026-08-18"`

  - `"mid-conversation-output-config-2026-07-01"`

  - `"thinking-binding-controls-2026-08-01"`

  - `"mid-conversation-system-clear-at-2026-08-21"`

  - `"compact-2026-09-04"`

  - `"inline-tools-2026-09-15"`

  - `"mcp-client-2026-09-15"`

  - `"ce-plugins-2026-09-01"`

  - `"spend-limit-reads-2026-09-26"`

  - `"telemetry-destinations-2026-08-11"`

  - `"webhooks-2026-10-07"`

  - `"admin-user-sign-out-2026-10-08"`

  - `"message-threads-2026-08-12"`

  - `"analytics-usage-cost-2026-08-24"`

  - `"experimental-claude-tag-2026-10-21"`

  - `"admin-ip-allowlist-2026-10-22"`

  - `"ce-claude-code-managed-settings-2026-10-06"`

  - `"ce-connectors-2026-09-16"`

  - `"ce-project-tags-2026-10-09"`

  - `"efs-2026-10-01"`

  - `"google-managed-data-controls-2026-09-01"`

  - `"mcp-client-2026-11-21"`

  - `"platform-efs-attestation-2026-11-05"`

  - `"resumption-2026-10-08"`

  - `"thinking-display-titles-2026-12-01"`

  - `"user-profiles-billing-2026-10-01"`

### Returns

- `BetaWorkspace object`

  - `type: "workspace"`

    Object type.

    For Workspaces, this is always `"workspace"`.

    default: workspace

  - `id: string`

    ID of the Workspace.

  - `archived_at: string or null`

    RFC 3339 datetime string indicating when the Workspace was archived, or `null` if the Workspace is not archived.

    format: date-time

  - `compartment_id: string`

    Identifier for this Workspace's encryption compartment. When you configure an
    AWS KMS customer-managed encryption key (CMEK) that isn't bound to a user
    profile, reference this value in your KMS key-policy condition so the key is
    scoped to this compartment. On GCP and Azure, Anthropic enforces the compartment
    binding automatically; you do not need to reference this value in your key
    configuration. See the CMEK integration guide for the required key
    configuration; unless your organization is on Claude Platform on AWS, it
    includes a separate value used during key validation. On Claude Platform on AWS
    there is no separate validation value: your organization's own key is validated
    against this Workspace's own value when it is attached, so if its key policy
    uses the compartment condition, add this value to it before attaching the key.

  - `created_at: string`

    RFC 3339 datetime string indicating when the Workspace was created.

    format: date-time

  - `data_residency: BetaDataResidency`

    Data residency configuration.

    - `allowed_inference_geos: array of BetaAllowedInferenceGeo or "unrestricted"`

      Permitted inference geo values. 'unrestricted' means all geos are allowed.

      - `Geos = array of BetaAllowedInferenceGeo`

        - `"global"`

        - `"us"`

      - `"unrestricted"`

    - `default_inference_geo: "global" or "us"`

      Default inference geo applied when requests omit the parameter.

      - `"global"`

      - `"us"`

    - `workspace_geo: "us"`

      Geographic region for workspace data storage. Immutable after creation.

  - `display_color: string`

    Hex color code representing the Workspace in the Anthropic Console.

  - `external_key_id: string or null`

    ID of the customer-managed encryption key (CMEK) configuration to use for this
    Workspace. Setting this field requires CMEK to be enabled for your
    organization. When set, data stored for this Workspace is encrypted with the
    referenced key. Create key configurations with the External Keys API. On
    Claude Platform on AWS the value for an AWS KMS key is the key's ARN, and your
    organization's own key must be a single-Region key in the same Region as the
    Workspace. If that key is outside the Workspace's AWS account, it can be attached
    only by updating an active Workspace. On that platform the key is validated
    against this Workspace when it is attached, so a key-policy problem is reported
    as an error on this request. This field is write-once: once a key is attached to
    a Workspace it cannot be detached or replaced. To rotate key material, rotate
    the underlying key on your cloud KMS; the `external_key_id` stays the same.

  - `name: string`

    Name of the Workspace.

  - `tags: map[string]`

    User-defined tags as string key-value pairs. Keys may not begin with `anthropic`.

  - `user_profile_id: string or null`

    ID of the user profile attached to the Workspace, or null if it has none. Every inference request through a Workspace that has a user profile must name that profile.

  - `inference_data_privacy: optional BetaInferenceDataPrivacy`

    Where the Workspace's retained inference data and transcript copies go, and whether Anthropic's human review applies. The API returns this object only if you send `efs-2026-10-01` in the `anthropic-beta` header. The object includes `safeguards_storage` even if your organization doesn't have External Storage enabled. Each of the object's other fields appears only if the corresponding feature is enabled.

    - `human_review: optional BetaAnthropicHumanReview`

      The Workspace's human review setting. Human review is off only while this is `disabled` and Anthropic's approval stands.

      - `type: "disabled" or "enabled"`

        - `"disabled"`

        - `"enabled"`

    - `safeguards_storage: optional BetaStorageMember`

      Where the data Anthropic's safeguards systems retain for the Workspace goes. `external` sends it to the External Storage that `external_storage_id` names. `internal` means no External Storage: it goes to Anthropic's storage or, on a cloud provider's platform, to that provider's storage. `none` means that the organization's zero data retention applies, even if External Storage is still attached. A recent change may not have taken effect yet.

      - `BetaInternalStorage object`

        No External Storage for this purpose.

        - `type: "internal"`

          default: internal

      - `BetaExternalStorageMember object`

        The organization's External Storage that `external_storage_id` names.

        - `type: "external"`

          default: external

        - `external_storage_id: string`

          The External Storage ID, which starts with `estrg_`. Through Claude Platform on AWS, storage whose `provider_config.type` is `aws` has its bucket ARN as its ID instead: `arn:<partition>:s3:::<bucket_name>`, where `<partition>` is the partition of the bucket's region.

      - `BetaNoStorage object`

        The organization's zero data retention applies. For `safeguards_storage` only.

        - `type: "none"`

          default: none

    - `transcripts_storage: optional BetaStorageMember`

      Where copies of the Workspace's transcripts and its cases (Anthropic's safety findings about those transcripts) go. `external` sends them to the External Storage that `external_storage_id` names. `internal` means no External Storage, so no copies are made. A recent change may not have taken effect yet.

### Errors

Any method can also return the general [HTTP errors](https://platform.claude.com/docs/en/api/errors?sdk=http).

Each code below is the value of `error.details.error_code` in the response body.

- `sandbox_egress_restricted` (HTTP status 403)

  The request came from a Claude sandbox with restricted network access, which is not allowed to make this request. Send it from outside the sandbox, or from a sandbox with unrestricted network access.

- `storage_attached_during_archive` (HTTP status 409)

  The Workspace was archived, but External Storage was attached to it during the archive and is still attached. To detach it, archive the Workspace again as a caller with the `data-controls:external-storage:attach` permission.

### Example

```bash
curl https://api.anthropic.com/v1/organizations/workspaces/$WORKSPACE_ID/archive \
    -X POST \
    -H 'Content-Length: 0' \
    -H 'anthropic-version: 2026-10-21' \
    -H "Authorization: Bearer $ANTHROPIC_API_KEY"
```

#### Response (200)

```json
{
  "id": "wrkspc_01AbCdEfGhJkLmNpQrStUvWx",
  "archived_at": "2024-11-01T23:59:27.427722Z",
  "compartment_id": "f8a7b6c5-4d3e-4f1a-8b9c-0d1e2f3a4b5c",
  "created_at": "2024-10-30T23:58:27.427722Z",
  "data_residency": {
    "allowed_inference_geos": "unrestricted",
    "default_inference_geo": "global",
    "workspace_geo": "us"
  },
  "display_color": "#6C5BB9",
  "external_key_id": "ekey_01SDCCSbTxrXDpWc1phhtcfK",
  "name": "Workspace Name",
  "tags": {
    "env": "prod",
    "team": "platform"
  },
  "type": "workspace",
  "user_profile_id": "uprof_01SDCCSbTxrXDpWc1phhtcfK",
  "inference_data_privacy": {
    "human_review": {
      "type": "disabled"
    },
    "safeguards_storage": {
      "type": "internal"
    },
    "transcripts_storage": {
      "type": "internal"
    }
  }
}
```

### Example (Claude Platform on AWS)

```bash
curl https://aws-external-anthropic.$AWS_REGION.api.aws/v1/organizations/workspaces/$WORKSPACE_ID/archive \
    -X POST \
    -H 'anthropic-version: 2026-10-21' \
    --aws-sigv4 "aws:amz:$AWS_REGION:aws-external-anthropic" \
    --user "$AWS_ACCESS_KEY_ID:$AWS_SECRET_ACCESS_KEY" \
    -H "x-amz-security-token: $AWS_SESSION_TOKEN" \
    -H "anthropic-workspace-id: $ANTHROPIC_AWS_WORKSPACE_ID"
```

### Example (Google Cloud, Anthropic managed)

```bash
curl https://claude.googleapis.com/v1/projects/$ANTHROPIC_GOOGLE_CLOUD_PROJECT/locations/global/claudeOrganization/invoke/v1/organizations/workspaces/$WORKSPACE_ID/archive \
    -X POST \
    -H 'Content-Length: 0' \
    -H 'anthropic-version: 2026-10-21' \
    -H "Authorization: Bearer $(gcloud auth application-default print-access-token)"
```

## Domain types

### Beta Allowed Inference Geo

- `BetaAllowedInferenceGeo = "global" or "us"`

  - `"global"`

  - `"us"`

### Beta Anthropic Human Review

- `BetaAnthropicHumanReview object`

  The Workspace's human review setting.

  - `type: "disabled" or "enabled"`

    - `"disabled"`

    - `"enabled"`

### Beta Anthropic Human Review Param

- `BetaAnthropicHumanReviewParam object`

  Whether Anthropic's human review applies to the Workspace's inference
  data.

  - `type: "disabled" or "enabled"`

    - `"disabled"`

    - `"enabled"`

### Beta Data Residency

- `BetaDataResidency object`

  - `allowed_inference_geos: array of BetaAllowedInferenceGeo or "unrestricted"`

    Permitted inference geo values. 'unrestricted' means all geos are allowed.

    - `Geos = array of BetaAllowedInferenceGeo`

      - `"global"`

      - `"us"`

    - `"unrestricted"`

  - `default_inference_geo: "global" or "us"`

    Default inference geo applied when requests omit the parameter.

    - `"global"`

    - `"us"`

  - `workspace_geo: "us"`

    Geographic region for workspace data storage. Immutable after creation.

### Beta Data Residency Create Config

- `BetaDataResidencyCreateConfig object`

  - `allowed_inference_geos: optional array of BetaAllowedInferenceGeo or "unrestricted" or null`

    Permitted inference geo values. Defaults to 'unrestricted' if omitted, which allows all geos. Use the string 'unrestricted' to allow all geos, or a list of specific geos.

    - `Geos = array of BetaAllowedInferenceGeo`

      - `"global"`

      - `"us"`

    - `"unrestricted"`

  - `default_inference_geo: optional "global" or "us" or null`

    Default inference geo applied when requests omit the parameter. Defaults to 'global' if omitted. Must be a member of `allowed_inference_geos` unless `allowed_inference_geos` is `"unrestricted"`.

    - `"global"`

    - `"us"`

  - `workspace_geo: optional "us" or null`

    Geographic region for workspace data storage. Immutable after creation. Defaults to 'us' if omitted.

### Beta Data Residency Update Config

- `BetaDataResidencyUpdateConfig object`

  - `allowed_inference_geos: optional array of BetaAllowedInferenceGeo or "unrestricted" or null`

    Permitted inference geo values. Use 'unrestricted' to allow all geos, or a list of specific geos.

    - `Geos = array of BetaAllowedInferenceGeo`

      - `"global"`

      - `"us"`

    - `"unrestricted"`

  - `default_inference_geo: optional "global" or "us" or null`

    Default inference geo applied when requests omit the parameter. Must be a member of `allowed_inference_geos` unless `allowed_inference_geos` is `"unrestricted"`.

    - `"global"`

    - `"us"`

### Beta External Storage Member

- `BetaExternalStorageMember object`

  The organization's External Storage that `external_storage_id` names.

  - `type: "external"`

    default: external

  - `external_storage_id: string`

    The External Storage ID, which starts with `estrg_`. Through Claude Platform on AWS, storage whose `provider_config.type` is `aws` has its bucket ARN as its ID instead: `arn:<partition>:s3:::<bucket_name>`, where `<partition>` is the partition of the bucket's region.

### Beta External Storage Member Param

- `BetaExternalStorageMemberParam object`

  The organization's External Storage that `external_storage_id` names.

  - `type: "external"`

  - `external_storage_id: string`

    The External Storage ID, which starts with `estrg_`. Through Claude Platform on AWS, storage whose `provider_config.type` is `aws` has its bucket ARN as its ID instead: `arn:<partition>:s3:::<bucket_name>`, where `<partition>` is the partition of the bucket's region.

### Beta Human Review On With External Storage Error Details

- `BetaHumanReviewOnWithExternalStorageErrorDetails object`

  - `error_code: "human_review_on_with_external_storage"`

### Beta Inference Data Privacy

- `BetaInferenceDataPrivacy object`

  - `human_review: optional BetaAnthropicHumanReview`

    The Workspace's human review setting. Human review is off only while this is `disabled` and Anthropic's approval stands.

    - `type: "disabled" or "enabled"`

      - `"disabled"`

      - `"enabled"`

  - `safeguards_storage: optional BetaStorageMember`

    Where the data Anthropic's safeguards systems retain for the Workspace goes. `external` sends it to the External Storage that `external_storage_id` names. `internal` means no External Storage: it goes to Anthropic's storage or, on a cloud provider's platform, to that provider's storage. `none` means that the organization's zero data retention applies, even if External Storage is still attached. A recent change may not have taken effect yet.

    - `BetaInternalStorage object`

      No External Storage for this purpose.

      - `type: "internal"`

        default: internal

    - `BetaExternalStorageMember object`

      The organization's External Storage that `external_storage_id` names.

      - `type: "external"`

        default: external

      - `external_storage_id: string`

        The External Storage ID, which starts with `estrg_`. Through Claude Platform on AWS, storage whose `provider_config.type` is `aws` has its bucket ARN as its ID instead: `arn:<partition>:s3:::<bucket_name>`, where `<partition>` is the partition of the bucket's region.

    - `BetaNoStorage object`

      The organization's zero data retention applies. For `safeguards_storage` only.

      - `type: "none"`

        default: none

  - `transcripts_storage: optional BetaStorageMember`

    Where copies of the Workspace's transcripts and its cases (Anthropic's safety findings about those transcripts) go. `external` sends them to the External Storage that `external_storage_id` names. `internal` means no External Storage, so no copies are made. A recent change may not have taken effect yet.

### Beta Inference Data Privacy Create Param

- `BetaInferenceDataPrivacyCreateParam object`

  Where the Workspace's retained inference data and transcript copies go, and
  whether Anthropic's human review applies. A member cannot be null; omit it
  instead.

  - `human_review: optional BetaAnthropicHumanReviewParam`

    Whether Anthropic's human review applies to the Workspace. `disabled` needs Anthropic's approval. When omitted, `enabled`. Cannot be null.

    - `type: "disabled" or "enabled"`

      - `"disabled"`

      - `"enabled"`

  - `safeguards_storage: optional BetaStorageMemberParam`

    Where the data Anthropic's safeguards systems retain for the Workspace goes. `external` sends it, once the attach takes effect, to the External Storage that `external_storage_id` names. `internal` means no External Storage: it goes to Anthropic's storage or, on a cloud provider's platform, to that provider's storage. Organizations with zero data retention must use the Console to change to `internal`. For these organizations, `none` turns retention off and detaches this field's External Storage, while changing to `external` turns retention on. If an existing Workspace can't change to `external`, create a new one with that storage. When omitted, `internal`, or `none` with zero data retention. Cannot be null.

    - `BetaInternalStorageParam object`

      No External Storage for this purpose.

      - `type: "internal"`

    - `BetaExternalStorageMemberParam object`

      The organization's External Storage that `external_storage_id` names.

      - `type: "external"`

      - `external_storage_id: string`

        The External Storage ID, which starts with `estrg_`. Through Claude Platform on AWS, storage whose `provider_config.type` is `aws` has its bucket ARN as its ID instead: `arn:<partition>:s3:::<bucket_name>`, where `<partition>` is the partition of the bucket's region.

    - `BetaNoStorageParam object`

      The organization's zero data retention applies. For `safeguards_storage` only.

      - `type: "none"`

  - `transcripts_storage: optional BetaStorageMemberParam`

    Where copies of the Workspace's transcripts and its cases (Anthropic's safety findings about those transcripts) go. `external` sends them, once the attach takes effect, to the External Storage that `external_storage_id` names. `internal` means no External Storage, so no copies are made. When omitted, `internal`. Cannot be null.

### Beta Inference Data Privacy Update Param

- `BetaInferenceDataPrivacyUpdateParam object`

  Changes to where the Workspace's retained inference data and transcript
  copies go, and to whether Anthropic's human review applies. An omitted member
  is unchanged; a member cannot be null.

  - `human_review: optional BetaAnthropicHumanReviewParam`

    Whether Anthropic's human review applies to the Workspace from now on. `disabled` needs Anthropic's approval. When omitted, unchanged. Cannot be null.

    - `type: "disabled" or "enabled"`

      - `"disabled"`

      - `"enabled"`

  - `safeguards_storage: optional BetaStorageMemberParam`

    Where the data Anthropic's safeguards systems retain for the Workspace goes once the change takes effect. `external` sends it to the External Storage that `external_storage_id` names. `internal` means no External Storage: it goes to Anthropic's storage or, on a cloud provider's platform, to that provider's storage. Organizations with zero data retention must use the Console to change to `internal`. For these organizations, `none` turns retention off and detaches this field's External Storage, while changing to `external` turns retention on. If an existing Workspace can't change to `external`, create a new one with that storage. When omitted, unchanged. Cannot be null.

    - `BetaInternalStorageParam object`

      No External Storage for this purpose.

      - `type: "internal"`

    - `BetaExternalStorageMemberParam object`

      The organization's External Storage that `external_storage_id` names.

      - `type: "external"`

      - `external_storage_id: string`

        The External Storage ID, which starts with `estrg_`. Through Claude Platform on AWS, storage whose `provider_config.type` is `aws` has its bucket ARN as its ID instead: `arn:<partition>:s3:::<bucket_name>`, where `<partition>` is the partition of the bucket's region.

    - `BetaNoStorageParam object`

      The organization's zero data retention applies. For `safeguards_storage` only.

      - `type: "none"`

  - `transcripts_storage: optional BetaStorageMemberParam`

    Where copies of the Workspace's transcripts and its cases (Anthropic's safety findings about those transcripts) go once the change takes effect. `external` sends them to the External Storage that `external_storage_id` names. `internal` means no External Storage, so no more copies are made. When omitted, unchanged. Cannot be null.

### Beta Internal Storage

- `BetaInternalStorage object`

  No External Storage for this purpose.

  - `type: "internal"`

    default: internal

### Beta Internal Storage Param

- `BetaInternalStorageParam object`

  No External Storage for this purpose.

  - `type: "internal"`

### Beta No Billing Workspace Role

- `BetaNoBillingWorkspaceRole = "workspace_admin" or "workspace_developer" or "workspace_restricted_developer" or "workspace_user"`

  - `"workspace_admin"`

  - `"workspace_developer"`

  - `"workspace_restricted_developer"`

  - `"workspace_user"`

### Beta No Storage

- `BetaNoStorage object`

  The organization's zero data retention applies. For `safeguards_storage` only.

  - `type: "none"`

    default: none

### Beta No Storage Param

- `BetaNoStorageParam object`

  The organization's zero data retention applies. For `safeguards_storage` only.

  - `type: "none"`

### Beta Storage Member

- `BetaStorageMember = BetaInternalStorage or BetaExternalStorageMember or BetaNoStorage`

  - `BetaInternalStorage object`

    No External Storage for this purpose.

    - `type: "internal"`

      default: internal

  - `BetaExternalStorageMember object`

    The organization's External Storage that `external_storage_id` names.

    - `type: "external"`

      default: external

    - `external_storage_id: string`

      The External Storage ID, which starts with `estrg_`. Through Claude Platform on AWS, storage whose `provider_config.type` is `aws` has its bucket ARN as its ID instead: `arn:<partition>:s3:::<bucket_name>`, where `<partition>` is the partition of the bucket's region.

  - `BetaNoStorage object`

    The organization's zero data retention applies. For `safeguards_storage` only.

    - `type: "none"`

      default: none

### Beta Storage Member Param

- `BetaStorageMemberParam = BetaInternalStorageParam or BetaExternalStorageMemberParam or BetaNoStorageParam`

  - `BetaInternalStorageParam object`

    No External Storage for this purpose.

    - `type: "internal"`

  - `BetaExternalStorageMemberParam object`

    The organization's External Storage that `external_storage_id` names.

    - `type: "external"`

    - `external_storage_id: string`

      The External Storage ID, which starts with `estrg_`. Through Claude Platform on AWS, storage whose `provider_config.type` is `aws` has its bucket ARN as its ID instead: `arn:<partition>:s3:::<bucket_name>`, where `<partition>` is the partition of the bucket's region.

  - `BetaNoStorageParam object`

    The organization's zero data retention applies. For `safeguards_storage` only.

    - `type: "none"`

### Beta Transcripts Storage Required Error Details

- `BetaTranscriptsStorageRequiredErrorDetails object`

  - `error_code: "transcripts_storage_required"`

### Beta Workspace

- `BetaWorkspace object`

  - `type: "workspace"`

    Object type.

    For Workspaces, this is always `"workspace"`.

    default: workspace

  - `id: string`

    ID of the Workspace.

  - `archived_at: string or null`

    RFC 3339 datetime string indicating when the Workspace was archived, or `null` if the Workspace is not archived.

    format: date-time

  - `compartment_id: string`

    Identifier for this Workspace's encryption compartment. When you configure an
    AWS KMS customer-managed encryption key (CMEK) that isn't bound to a user
    profile, reference this value in your KMS key-policy condition so the key is
    scoped to this compartment. On GCP and Azure, Anthropic enforces the compartment
    binding automatically; you do not need to reference this value in your key
    configuration. See the CMEK integration guide for the required key
    configuration; unless your organization is on Claude Platform on AWS, it
    includes a separate value used during key validation. On Claude Platform on AWS
    there is no separate validation value: your organization's own key is validated
    against this Workspace's own value when it is attached, so if its key policy
    uses the compartment condition, add this value to it before attaching the key.

  - `created_at: string`

    RFC 3339 datetime string indicating when the Workspace was created.

    format: date-time

  - `data_residency: BetaDataResidency`

    Data residency configuration.

    - `allowed_inference_geos: array of BetaAllowedInferenceGeo or "unrestricted"`

      Permitted inference geo values. 'unrestricted' means all geos are allowed.

      - `Geos = array of BetaAllowedInferenceGeo`

        - `"global"`

        - `"us"`

      - `"unrestricted"`

    - `default_inference_geo: "global" or "us"`

      Default inference geo applied when requests omit the parameter.

      - `"global"`

      - `"us"`

    - `workspace_geo: "us"`

      Geographic region for workspace data storage. Immutable after creation.

  - `display_color: string`

    Hex color code representing the Workspace in the Anthropic Console.

  - `external_key_id: string or null`

    ID of the customer-managed encryption key (CMEK) configuration to use for this
    Workspace. Setting this field requires CMEK to be enabled for your
    organization. When set, data stored for this Workspace is encrypted with the
    referenced key. Create key configurations with the External Keys API. On
    Claude Platform on AWS the value for an AWS KMS key is the key's ARN, and your
    organization's own key must be a single-Region key in the same Region as the
    Workspace. If that key is outside the Workspace's AWS account, it can be attached
    only by updating an active Workspace. On that platform the key is validated
    against this Workspace when it is attached, so a key-policy problem is reported
    as an error on this request. This field is write-once: once a key is attached to
    a Workspace it cannot be detached or replaced. To rotate key material, rotate
    the underlying key on your cloud KMS; the `external_key_id` stays the same.

  - `name: string`

    Name of the Workspace.

  - `tags: map[string]`

    User-defined tags as string key-value pairs. Keys may not begin with `anthropic`.

  - `user_profile_id: string or null`

    ID of the user profile attached to the Workspace, or null if it has none. Every inference request through a Workspace that has a user profile must name that profile.

  - `inference_data_privacy: optional BetaInferenceDataPrivacy`

    Where the Workspace's retained inference data and transcript copies go, and whether Anthropic's human review applies. The API returns this object only if you send `efs-2026-10-01` in the `anthropic-beta` header. The object includes `safeguards_storage` even if your organization doesn't have External Storage enabled. Each of the object's other fields appears only if the corresponding feature is enabled.

    - `human_review: optional BetaAnthropicHumanReview`

      The Workspace's human review setting. Human review is off only while this is `disabled` and Anthropic's approval stands.

      - `type: "disabled" or "enabled"`

        - `"disabled"`

        - `"enabled"`

    - `safeguards_storage: optional BetaStorageMember`

      Where the data Anthropic's safeguards systems retain for the Workspace goes. `external` sends it to the External Storage that `external_storage_id` names. `internal` means no External Storage: it goes to Anthropic's storage or, on a cloud provider's platform, to that provider's storage. `none` means that the organization's zero data retention applies, even if External Storage is still attached. A recent change may not have taken effect yet.

      - `BetaInternalStorage object`

        No External Storage for this purpose.

        - `type: "internal"`

          default: internal

      - `BetaExternalStorageMember object`

        The organization's External Storage that `external_storage_id` names.

        - `type: "external"`

          default: external

        - `external_storage_id: string`

          The External Storage ID, which starts with `estrg_`. Through Claude Platform on AWS, storage whose `provider_config.type` is `aws` has its bucket ARN as its ID instead: `arn:<partition>:s3:::<bucket_name>`, where `<partition>` is the partition of the bucket's region.

      - `BetaNoStorage object`

        The organization's zero data retention applies. For `safeguards_storage` only.

        - `type: "none"`

          default: none

    - `transcripts_storage: optional BetaStorageMember`

      Where copies of the Workspace's transcripts and its cases (Anthropic's safety findings about those transcripts) go. `external` sends them to the External Storage that `external_storage_id` names. `internal` means no External Storage, so no copies are made. A recent change may not have taken effect yet.

### Beta Workspace Changed Concurrently Error Details

- `BetaWorkspaceChangedConcurrentlyErrorDetails object`

  - `error_code: "workspace_changed_concurrently"`

  - `field: BetaWorkspaceChangedConcurrentlyField`

    The request field whose change was refused. Other values may be returned. The value is a name with no data of its own.

### Beta Workspace Changed Concurrently Field

- `BetaWorkspaceChangedConcurrentlyField = "inference_data_privacy.human_review"`

### Beta Workspace Member

- `BetaWorkspaceMember object`

  - `type: "workspace_member"`

    Object type.

    For Workspace Members, this is always `"workspace_member"`.

    default: workspace_member

  - `user_id: string`

    ID of the User.

  - `workspace_id: string`

    ID of the Workspace.

  - `workspace_role: BetaWorkspaceRole`

    Role of the Workspace Member.

    - `"workspace_admin"`

    - `"workspace_billing"`

    - `"workspace_developer"`

    - `"workspace_restricted_developer"`

    - `"workspace_user"`

### Beta Workspace Role

- `BetaWorkspaceRole = "workspace_admin" or "workspace_billing" or "workspace_developer" or 2 more`

  - `"workspace_admin"`

  - `"workspace_billing"`

  - `"workspace_developer"`

  - `"workspace_restricted_developer"`

  - `"workspace_user"`

## Errors

### human_review_on_with_external_storage

HTTP status 400

- `error_code: "human_review_on_with_external_storage"`

  The request would leave the Workspace with `inference_data_privacy.safeguards_storage` set to External Storage and `inference_data_privacy.human_review` enabled. Anthropic doesn't offer human review of data in a customer's own storage. Set `human_review` to `disabled`, or `safeguards_storage` to `internal`.

  - `details: BetaHumanReviewOnWithExternalStorageErrorDetails`

    - `error_code: "human_review_on_with_external_storage"`

### transcripts_storage_required

HTTP status 400

- `error_code: "transcripts_storage_required"`

  The request would leave the Workspace with `inference_data_privacy.human_review` disabled and `inference_data_privacy.transcripts_storage` not set to External Storage. With human review disabled, the organization reviews its own flagged requests, and for this Workspace it can receive them only in that storage.

  - `details: BetaTranscriptsStorageRequiredErrorDetails`

    - `error_code: "transcripts_storage_required"`

### workspace_changed_concurrently

HTTP status 409

- `error_code: "workspace_changed_concurrently"`

  Another request changed the Workspace, so this request left the setting named in `field` as it is. The error's `message` says which of this request's other changes are in place. Read the Workspace and send the request again if you still want the change.

  - `details: BetaWorkspaceChangedConcurrentlyErrorDetails`

    - `error_code: "workspace_changed_concurrently"`

    - `field: BetaWorkspaceChangedConcurrentlyField`

      The request field whose change was refused. Other values may be returned. The value is a name with no data of its own.

## Workspaces › Rate Limits

### List Workspace Rate Limits

**GET** `/v1/organizations/workspaces/{workspace_id}/rate_limits`

List a workspace's rate limits.

By default, returns only the groups and limiter types that have a
workspace-level override. With `include_inherited=true`, returns every
group with organization-level limits the workspace can see, listing for
each the values it inherits from the organization as well as its own
overrides. Each value's `source` says which it is.

When `limit` is omitted, every matching entry is returned in a single
page; when `limit` truncates the result, follow `next_page` to fetch
the remaining entries.

#### Path parameters

- `workspace_id: string`

  The ID of the workspace.

#### Query parameters

- `group_type: optional "batch" or "files" or "model_group" or 3 more`

  Filter by group type.

  - `"batch"`

  - `"files"`

  - `"model_group"`

  - `"skills"`

  - `"token_count"`

  - `"web_search"`

- `include_inherited: optional boolean`

  Also list the limiter values the workspace inherits from the organization, including groups with no workspace-level override.

  default: false

- `limit: optional number`

  Maximum number of items to return per page. Ranges from `1` to `1000`.

  When omitted, every remaining entry is returned in a single page and `next_page` is `null`.

  minimum: 1, maximum: 1000

- `page: optional string`

  Opaque cursor from a previous response's `next_page`.

#### Headers

- `"anthropic-version": optional string`

  The version of the Claude API you want to use.

  Read more about versioning and our version history [here](https://platform.claude.com/docs/en/api/versioning?sdk=http).

#### Returns

- `data: array of BetaWorkspaceRateLimit`

  Rate-limit entries for the workspace: one per group with at least one override, or, with `include_inherited` set to `true`, one per group the workspace can see that has organization-level limits.

  - `type: "workspace_rate_limit"`

    Object type. Always `workspace_rate_limit` for workspace rate-limit entries.

    default: workspace_rate_limit

  - `group: BetaOrganizationRateLimitModelGroup or BetaOrganizationRateLimitBatchGroup or BetaOrganizationRateLimitTokenCountGroup or 3 more`

    The rate-limit group this entry's limits apply to.

    - `BetaOrganizationRateLimitModelGroup object`

      - `type: "model_group"`

        Always `model_group`: a family of models.

        default: model_group

      - `id: string`

        Opaque identifier of the rate-limit group (for example, `rlg_01VPTCmyiu5ZLsWkcxYG2pY8`). It is the same in every organization and never changes, unlike the entry's own identifier, which differs per organization.

      - `display_name: string`

        Human-readable name of the model group (for example, `Claude Sonnet 4.x`). For display only; it may change.

    - `BetaOrganizationRateLimitBatchGroup object`

      - `type: "batch"`

        Always `batch`: the Message Batches API.

        default: batch

      - `id: string`

        Opaque identifier of the rate-limit group (for example, `rlg_01VPTCmyiu5ZLsWkcxYG2pY8`). It is the same in every organization and never changes, unlike the entry's own identifier, which differs per organization.

    - `BetaOrganizationRateLimitTokenCountGroup object`

      - `type: "token_count"`

        Always `token_count`: the Token Count API.

        default: token_count

      - `id: string`

        Opaque identifier of the rate-limit group (for example, `rlg_01VPTCmyiu5ZLsWkcxYG2pY8`). It is the same in every organization and never changes, unlike the entry's own identifier, which differs per organization.

    - `BetaOrganizationRateLimitFilesGroup object`

      - `type: "files"`

        Always `files`: the Files API.

        default: files

      - `id: string`

        Opaque identifier of the rate-limit group (for example, `rlg_01VPTCmyiu5ZLsWkcxYG2pY8`). It is the same in every organization and never changes, unlike the entry's own identifier, which differs per organization.

    - `BetaOrganizationRateLimitSkillsGroup object`

      - `type: "skills"`

        Always `skills`: the Skills API.

        default: skills

      - `id: string`

        Opaque identifier of the rate-limit group (for example, `rlg_01VPTCmyiu5ZLsWkcxYG2pY8`). It is the same in every organization and never changes, unlike the entry's own identifier, which differs per organization.

    - `BetaOrganizationRateLimitWebSearchGroup object`

      - `type: "web_search"`

        Always `web_search`: the Messages API web search tool.

        default: web_search

      - `id: string`

        Opaque identifier of the rate-limit group (for example, `rlg_01VPTCmyiu5ZLsWkcxYG2pY8`). It is the same in every organization and never changes, unlike the entry's own identifier, which differs per organization.

  - `limits: array of BetaWorkspaceRateLimitValue`

    The workspace's limiter values for this group. By default only the limiter types with a workspace-level override are listed. With `include_inherited` set to `true`, the limiter types the workspace inherits from the organization are listed too, each marked by `source`.

    - `type: string`

      The limiter type (for example, `requests_per_minute` or `input_tokens_per_minute_cache_aware`).

    - `org_limit: number or null`

      The organization-level value for the same limiter type, for reference. `null` when the organization has no limit configured for this limiter type.

    - `source: BetaWorkspaceRateLimitWorkspaceSource or BetaWorkspaceRateLimitOrganizationSource`

      Where `value` comes from. `organization` values are listed only when `include_inherited` is `true`, and then `value` equals `org_limit`.

      - `BetaWorkspaceRateLimitWorkspaceSource object`

        - `type: "workspace"`

          Always `workspace`: a workspace-level override is stored.

          default: workspace

      - `BetaWorkspaceRateLimitOrganizationSource object`

        - `type: "organization"`

          Always `organization`: no workspace-level override is stored, so the organization's value applies.

          default: organization

    - `value: number`

      The workspace's value for this limiter type: the workspace-level override when `source.type` is `workspace`, otherwise the organization's value.

  - `models: array of string or null`

    Model names this entry's limits apply to, including aliases. `null` when `group.type` is not `"model_group"`. The list covers the models this workspace has access to, so it can differ between workspaces.

  - `rate_limit_id: string`

    The `id` of the organization's RateLimit entry this entry applies to.

  - `workspace_id: string`

    ID of the Workspace this entry applies to.

- `next_page: string or null`

  Opaque cursor for the next page of results, or `null` when no entries remain beyond this response.

#### Example

```bash
curl https://api.anthropic.com/v1/organizations/workspaces/$WORKSPACE_ID/rate_limits \
    -H 'anthropic-version: 2026-10-21' \
    -H "Authorization: Bearer $ANTHROPIC_API_KEY"
```

##### Response (200)

```json
{
  "data": [
    {
      "group": {
        "id": "id",
        "display_name": "display_name",
        "type": "model_group"
      },
      "limits": [
        {
          "org_limit": 0,
          "source": {
            "type": "workspace"
          },
          "type": "type",
          "value": 0
        }
      ],
      "models": [
        "string"
      ],
      "rate_limit_id": "rate_limit_id",
      "type": "workspace_rate_limit",
      "workspace_id": "workspace_id"
    }
  ],
  "next_page": "next_page"
}
```

#### Example (Claude Platform on AWS)

```bash
curl https://aws-external-anthropic.$AWS_REGION.api.aws/v1/organizations/workspaces/$WORKSPACE_ID/rate_limits \
    -H 'anthropic-version: 2026-10-21' \
    --aws-sigv4 "aws:amz:$AWS_REGION:aws-external-anthropic" \
    --user "$AWS_ACCESS_KEY_ID:$AWS_SECRET_ACCESS_KEY" \
    -H "x-amz-security-token: $AWS_SESSION_TOKEN" \
    -H "anthropic-workspace-id: $ANTHROPIC_AWS_WORKSPACE_ID"
```

#### Example (Google Cloud, Anthropic managed)

```bash
curl https://claude.googleapis.com/v1/projects/$ANTHROPIC_GOOGLE_CLOUD_PROJECT/locations/global/claudeOrganization/invoke/v1/organizations/workspaces/$WORKSPACE_ID/rate_limits \
    -H 'anthropic-version: 2026-10-21' \
    -H "Authorization: Bearer $(gcloud auth application-default print-access-token)"
```

### Set Workspace Rate Limits

**POST** `/v1/organizations/workspaces/{workspace_id}/rate_limits/{rate_limit_id}`

Set or clear rate-limit overrides for one rate-limit group in a workspace.

Only the limiter types named in `limits` change: an integer `value` sets
that type's override and `null` clears it. Types not named keep their
current value. A value above the organization's own limit is stored, but
the organization limit still applies, so the lower of the two is
enforced.

Returns the targeted group's entry with this request applied, in the shape
`GET /v1/organizations/workspaces/{workspace_id}/rate_limits` returns.
Changes take effect within about an hour.

#### Path parameters

- `workspace_id: string`

  The ID of the workspace.

- `rate_limit_id: string`

  The `id` of the organization's rate-limit entry to set overrides for.

#### Headers

- `"anthropic-version": optional string`

  The version of the Claude API you want to use.

  Read more about versioning and our version history [here](https://platform.claude.com/docs/en/api/versioning?sdk=http).

#### Body parameters

- `limits: array of BetaWorkspaceRateLimitUpdateValue`

  Limits to set or clear. Unspecified limit types are unchanged.

  minItems: 1, maxItems: 16

  - `type: BetaWorkspaceRateLimitType`

    Rate limiter type. `input_tokens_per_minute` counts every input token, cache reads included. `input_tokens_per_minute_cache_aware` does not count cache reads, and on current models the organization's input-token limit usually has this type. A workspace limit of either type applies alongside the organization's limit, not in place of it. Because cache reads count toward an `input_tokens_per_minute` limit, it can reject requests that read mostly from the cache while the organization's limit still has room.

    - `"fast_itpmca"`

    - `"fast_otpm"`

    - `"input_tokens_per_minute"`

    - `"input_tokens_per_minute_cache_aware"`

    - `"output_tokens_per_minute"`

    - `"requests_per_minute"`

    - `"tokens_per_day"`

    - `"tokens_per_minute"`

    - `"tool_uses_per_second"`

  - `value: number or null`

    New limit value. Set to null to clear the workspace override and fall back to the organization limit.

    minimum: 0, maximum: 9007199254740991

#### Returns

- `BetaWorkspaceRateLimit object`

  - `type: "workspace_rate_limit"`

    Object type. Always `workspace_rate_limit` for workspace rate-limit entries.

    default: workspace_rate_limit

  - `group: BetaOrganizationRateLimitModelGroup or BetaOrganizationRateLimitBatchGroup or BetaOrganizationRateLimitTokenCountGroup or 3 more`

    The rate-limit group this entry's limits apply to.

    - `BetaOrganizationRateLimitModelGroup object`

      - `type: "model_group"`

        Always `model_group`: a family of models.

        default: model_group

      - `id: string`

        Opaque identifier of the rate-limit group (for example, `rlg_01VPTCmyiu5ZLsWkcxYG2pY8`). It is the same in every organization and never changes, unlike the entry's own identifier, which differs per organization.

      - `display_name: string`

        Human-readable name of the model group (for example, `Claude Sonnet 4.x`). For display only; it may change.

    - `BetaOrganizationRateLimitBatchGroup object`

      - `type: "batch"`

        Always `batch`: the Message Batches API.

        default: batch

      - `id: string`

        Opaque identifier of the rate-limit group (for example, `rlg_01VPTCmyiu5ZLsWkcxYG2pY8`). It is the same in every organization and never changes, unlike the entry's own identifier, which differs per organization.

    - `BetaOrganizationRateLimitTokenCountGroup object`

      - `type: "token_count"`

        Always `token_count`: the Token Count API.

        default: token_count

      - `id: string`

        Opaque identifier of the rate-limit group (for example, `rlg_01VPTCmyiu5ZLsWkcxYG2pY8`). It is the same in every organization and never changes, unlike the entry's own identifier, which differs per organization.

    - `BetaOrganizationRateLimitFilesGroup object`

      - `type: "files"`

        Always `files`: the Files API.

        default: files

      - `id: string`

        Opaque identifier of the rate-limit group (for example, `rlg_01VPTCmyiu5ZLsWkcxYG2pY8`). It is the same in every organization and never changes, unlike the entry's own identifier, which differs per organization.

    - `BetaOrganizationRateLimitSkillsGroup object`

      - `type: "skills"`

        Always `skills`: the Skills API.

        default: skills

      - `id: string`

        Opaque identifier of the rate-limit group (for example, `rlg_01VPTCmyiu5ZLsWkcxYG2pY8`). It is the same in every organization and never changes, unlike the entry's own identifier, which differs per organization.

    - `BetaOrganizationRateLimitWebSearchGroup object`

      - `type: "web_search"`

        Always `web_search`: the Messages API web search tool.

        default: web_search

      - `id: string`

        Opaque identifier of the rate-limit group (for example, `rlg_01VPTCmyiu5ZLsWkcxYG2pY8`). It is the same in every organization and never changes, unlike the entry's own identifier, which differs per organization.

  - `limits: array of BetaWorkspaceRateLimitValue`

    The workspace's limiter values for this group. By default only the limiter types with a workspace-level override are listed. With `include_inherited` set to `true`, the limiter types the workspace inherits from the organization are listed too, each marked by `source`.

    - `type: string`

      The limiter type (for example, `requests_per_minute` or `input_tokens_per_minute_cache_aware`).

    - `org_limit: number or null`

      The organization-level value for the same limiter type, for reference. `null` when the organization has no limit configured for this limiter type.

    - `source: BetaWorkspaceRateLimitWorkspaceSource or BetaWorkspaceRateLimitOrganizationSource`

      Where `value` comes from. `organization` values are listed only when `include_inherited` is `true`, and then `value` equals `org_limit`.

      - `BetaWorkspaceRateLimitWorkspaceSource object`

        - `type: "workspace"`

          Always `workspace`: a workspace-level override is stored.

          default: workspace

      - `BetaWorkspaceRateLimitOrganizationSource object`

        - `type: "organization"`

          Always `organization`: no workspace-level override is stored, so the organization's value applies.

          default: organization

    - `value: number`

      The workspace's value for this limiter type: the workspace-level override when `source.type` is `workspace`, otherwise the organization's value.

  - `models: array of string or null`

    Model names this entry's limits apply to, including aliases. `null` when `group.type` is not `"model_group"`. The list covers the models this workspace has access to, so it can differ between workspaces.

  - `rate_limit_id: string`

    The `id` of the organization's RateLimit entry this entry applies to.

  - `workspace_id: string`

    ID of the Workspace this entry applies to.

#### Errors

Any method can also return the general [HTTP errors](https://platform.claude.com/docs/en/api/errors?sdk=http).

Each code below is the value of `error.details.error_code` in the response body.

- `sandbox_egress_restricted` (HTTP status 403)

  The request came from a Claude sandbox with restricted network access, which is not allowed to make this request. Send it from outside the sandbox, or from a sandbox with unrestricted network access.

#### Example

```bash
curl https://api.anthropic.com/v1/organizations/workspaces/$WORKSPACE_ID/rate_limits/$RATE_LIMIT_ID \
    -H 'Content-Type: application/json' \
    -H 'anthropic-version: 2026-10-21' \
    -H "Authorization: Bearer $ANTHROPIC_API_KEY" \
    -d '{
          "limits": [
            {
              "type": "fast_itpmca",
              "value": 0
            }
          ]
        }'
```

##### Response (200)

```json
{
  "group": {
    "id": "id",
    "display_name": "display_name",
    "type": "model_group"
  },
  "limits": [
    {
      "org_limit": 0,
      "source": {
        "type": "workspace"
      },
      "type": "type",
      "value": 0
    }
  ],
  "models": [
    "string"
  ],
  "rate_limit_id": "rate_limit_id",
  "type": "workspace_rate_limit",
  "workspace_id": "workspace_id"
}
```

#### Example (Claude Platform on AWS)

```bash
curl https://aws-external-anthropic.$AWS_REGION.api.aws/v1/organizations/workspaces/$WORKSPACE_ID/rate_limits/$RATE_LIMIT_ID \
    -H 'Content-Type: application/json' \
    -H 'anthropic-version: 2026-10-21' \
    --aws-sigv4 "aws:amz:$AWS_REGION:aws-external-anthropic" \
    --user "$AWS_ACCESS_KEY_ID:$AWS_SECRET_ACCESS_KEY" \
    -H "x-amz-security-token: $AWS_SESSION_TOKEN" \
    -H "anthropic-workspace-id: $ANTHROPIC_AWS_WORKSPACE_ID" \
    -d '{
          "limits": [
            {
              "type": "fast_itpmca",
              "value": 0
            }
          ]
        }'
```

## Workspaces › Members

### List Workspace Members

**GET** `/v1/organizations/workspaces/{workspace_id}/members`

List Workspace Members

#### Path parameters

- `workspace_id: string`

  ID of the Workspace.

#### Query parameters

- `after_id: optional string`

  ID of the object to use as a cursor for pagination. When provided, returns the page of results immediately after this object.

- `before_id: optional string`

  ID of the object to use as a cursor for pagination. When provided, returns the page of results immediately before this object.

- `limit: optional number`

  Number of items to return per page.

  Defaults to `20`. Ranges from `1` to `1000`.

  default: 20, minimum: 1, maximum: 1000

#### Headers

- `"anthropic-version": optional string`

  The version of the Claude API you want to use.

  Read more about versioning and our version history [here](https://platform.claude.com/docs/en/api/versioning?sdk=http).

#### Returns

- `data: array of BetaWorkspaceMember`

  - `type: "workspace_member"`

    Object type.

    For Workspace Members, this is always `"workspace_member"`.

    default: workspace_member

  - `user_id: string`

    ID of the User.

  - `workspace_id: string`

    ID of the Workspace.

  - `workspace_role: BetaWorkspaceRole`

    Role of the Workspace Member.

    - `"workspace_admin"`

    - `"workspace_billing"`

    - `"workspace_developer"`

    - `"workspace_restricted_developer"`

    - `"workspace_user"`

- `first_id: string or null`

  First ID in the `data` list. Can be used as the `before_id` for the previous page.

- `has_more: boolean`

  Indicates if there are more results in the requested page direction.

- `last_id: string or null`

  Last ID in the `data` list. Can be used as the `after_id` for the next page.

#### Example

```bash
curl https://api.anthropic.com/v1/organizations/workspaces/$WORKSPACE_ID/members \
    -H 'anthropic-version: 2026-10-21' \
    -H "Authorization: Bearer $ANTHROPIC_API_KEY"
```

##### Response (200)

```json
{
  "data": [
    {
      "type": "workspace_member",
      "user_id": "user_01WxYzAbCdEfGhJkMnPqRsTu",
      "workspace_id": "wrkspc_01AbCdEfGhJkLmNpQrStUvWx",
      "workspace_role": "workspace_admin"
    }
  ],
  "first_id": "first_id",
  "has_more": true,
  "last_id": "last_id"
}
```

### Create Workspace Member

**POST** `/v1/organizations/workspaces/{workspace_id}/members`

Create Workspace Member

#### Path parameters

- `workspace_id: string`

  ID of the Workspace.

#### Headers

- `"anthropic-version": optional string`

  The version of the Claude API you want to use.

  Read more about versioning and our version history [here](https://platform.claude.com/docs/en/api/versioning?sdk=http).

#### Body parameters

- `user_id: string`

  ID of the User.

- `workspace_role: BetaNoBillingWorkspaceRole`

  Role of the new Workspace Member. Cannot be `workspace_billing`.

  - `"workspace_admin"`

  - `"workspace_developer"`

  - `"workspace_restricted_developer"`

  - `"workspace_user"`

#### Returns

- `BetaWorkspaceMember object`

  - `type: "workspace_member"`

    Object type.

    For Workspace Members, this is always `"workspace_member"`.

    default: workspace_member

  - `user_id: string`

    ID of the User.

  - `workspace_id: string`

    ID of the Workspace.

  - `workspace_role: BetaWorkspaceRole`

    Role of the Workspace Member.

    - `"workspace_admin"`

    - `"workspace_billing"`

    - `"workspace_developer"`

    - `"workspace_restricted_developer"`

    - `"workspace_user"`

#### Errors

Any method can also return the general [HTTP errors](https://platform.claude.com/docs/en/api/errors?sdk=http).

Each code below is the value of `error.details.error_code` in the response body.

- `workspace_member_limit_exceeded` (HTTP status 400)

  The workspace has reached the member limit that Anthropic set for it.

- `sandbox_egress_restricted` (HTTP status 403)

  The request came from a Claude sandbox with restricted network access, which is not allowed to make this request. Send it from outside the sandbox, or from a sandbox with unrestricted network access.

#### Example

```bash
curl https://api.anthropic.com/v1/organizations/workspaces/$WORKSPACE_ID/members \
    -H 'Content-Type: application/json' \
    -H 'anthropic-version: 2026-10-21' \
    -H "Authorization: Bearer $ANTHROPIC_API_KEY" \
    -d '{
          "user_id": "user_01WxYzAbCdEfGhJkMnPqRsTu",
          "workspace_role": "workspace_admin"
        }'
```

##### Response (200)

```json
{
  "type": "workspace_member",
  "user_id": "user_01WxYzAbCdEfGhJkMnPqRsTu",
  "workspace_id": "wrkspc_01AbCdEfGhJkLmNpQrStUvWx",
  "workspace_role": "workspace_admin"
}
```

### Get Workspace Member

**GET** `/v1/organizations/workspaces/{workspace_id}/members/{user_id}`

Get Workspace Member

#### Path parameters

- `workspace_id: string`

  ID of the Workspace.

- `user_id: string`

  ID of the User.

#### Headers

- `"anthropic-version": optional string`

  The version of the Claude API you want to use.

  Read more about versioning and our version history [here](https://platform.claude.com/docs/en/api/versioning?sdk=http).

#### Returns

- `BetaWorkspaceMember object`

  - `type: "workspace_member"`

    Object type.

    For Workspace Members, this is always `"workspace_member"`.

    default: workspace_member

  - `user_id: string`

    ID of the User.

  - `workspace_id: string`

    ID of the Workspace.

  - `workspace_role: BetaWorkspaceRole`

    Role of the Workspace Member.

    - `"workspace_admin"`

    - `"workspace_billing"`

    - `"workspace_developer"`

    - `"workspace_restricted_developer"`

    - `"workspace_user"`

#### Example

```bash
curl https://api.anthropic.com/v1/organizations/workspaces/$WORKSPACE_ID/members/$USER_ID \
    -H 'anthropic-version: 2026-10-21' \
    -H "Authorization: Bearer $ANTHROPIC_API_KEY"
```

##### Response (200)

```json
{
  "type": "workspace_member",
  "user_id": "user_01WxYzAbCdEfGhJkMnPqRsTu",
  "workspace_id": "wrkspc_01AbCdEfGhJkLmNpQrStUvWx",
  "workspace_role": "workspace_admin"
}
```

### Update Workspace Member

**POST** `/v1/organizations/workspaces/{workspace_id}/members/{user_id}`

Update Workspace Member

#### Path parameters

- `workspace_id: string`

  ID of the Workspace.

- `user_id: string`

  ID of the User.

#### Headers

- `"anthropic-version": optional string`

  The version of the Claude API you want to use.

  Read more about versioning and our version history [here](https://platform.claude.com/docs/en/api/versioning?sdk=http).

#### Body parameters

- `workspace_role: BetaWorkspaceRole`

  New workspace role for the User.

  - `"workspace_admin"`

  - `"workspace_billing"`

  - `"workspace_developer"`

  - `"workspace_restricted_developer"`

  - `"workspace_user"`

#### Returns

- `BetaWorkspaceMember object`

  - `type: "workspace_member"`

    Object type.

    For Workspace Members, this is always `"workspace_member"`.

    default: workspace_member

  - `user_id: string`

    ID of the User.

  - `workspace_id: string`

    ID of the Workspace.

  - `workspace_role: BetaWorkspaceRole`

    Role of the Workspace Member.

    - `"workspace_admin"`

    - `"workspace_billing"`

    - `"workspace_developer"`

    - `"workspace_restricted_developer"`

    - `"workspace_user"`

#### Errors

Any method can also return the general [HTTP errors](https://platform.claude.com/docs/en/api/errors?sdk=http).

Each code below is the value of `error.details.error_code` in the response body.

- `workspace_member_limit_exceeded` (HTTP status 400)

  The workspace has reached the member limit that Anthropic set for it.

- `sandbox_egress_restricted` (HTTP status 403)

  The request came from a Claude sandbox with restricted network access, which is not allowed to make this request. Send it from outside the sandbox, or from a sandbox with unrestricted network access.

#### Example

```bash
curl https://api.anthropic.com/v1/organizations/workspaces/$WORKSPACE_ID/members/$USER_ID \
    -H 'Content-Type: application/json' \
    -H 'anthropic-version: 2026-10-21' \
    -H "Authorization: Bearer $ANTHROPIC_API_KEY" \
    -d '{
          "workspace_role": "workspace_admin"
        }'
```

##### Response (200)

```json
{
  "type": "workspace_member",
  "user_id": "user_01WxYzAbCdEfGhJkMnPqRsTu",
  "workspace_id": "wrkspc_01AbCdEfGhJkLmNpQrStUvWx",
  "workspace_role": "workspace_admin"
}
```

### Delete Workspace Member

**DELETE** `/v1/organizations/workspaces/{workspace_id}/members/{user_id}`

Delete Workspace Member

#### Path parameters

- `workspace_id: string`

  ID of the Workspace.

- `user_id: string`

  ID of the User.

#### Headers

- `"anthropic-version": optional string`

  The version of the Claude API you want to use.

  Read more about versioning and our version history [here](https://platform.claude.com/docs/en/api/versioning?sdk=http).

#### Returns

- `type: "workspace_member_deleted"`

  Deleted object type.

  For Workspace Members, this is always `"workspace_member_deleted"`.

  default: workspace_member_deleted

- `user_id: string`

  ID of the User.

- `workspace_id: string`

  ID of the Workspace.

#### Errors

Any method can also return the general [HTTP errors](https://platform.claude.com/docs/en/api/errors?sdk=http).

Each code below is the value of `error.details.error_code` in the response body.

- `sandbox_egress_restricted` (HTTP status 403)

  The request came from a Claude sandbox with restricted network access, which is not allowed to make this request. Send it from outside the sandbox, or from a sandbox with unrestricted network access.

#### Example

```bash
curl https://api.anthropic.com/v1/organizations/workspaces/$WORKSPACE_ID/members/$USER_ID \
    -X DELETE \
    -H 'anthropic-version: 2026-10-21' \
    -H "Authorization: Bearer $ANTHROPIC_API_KEY"
```

##### Response (200)

```json
{
  "type": "workspace_member_deleted",
  "user_id": "user_01WxYzAbCdEfGhJkMnPqRsTu",
  "workspace_id": "wrkspc_01AbCdEfGhJkLmNpQrStUvWx"
}
```

## Workspaces › Service Accounts

### List Service Account Workspace Members

**GET** `/v1/organizations/workspaces/{workspace_id}/service_accounts`

**Requires an OAuth access token with the `org:admin` scope**, from `ant auth login --scope org:admin` or a workload identity federation rule; Admin API keys are not accepted. See [Manage WIF with the Admin API](https://platform.claude.com/docs/en/manage-claude/wif-admin-api?sdk=http).

List the service accounts that are members of a workspace.

Each entry includes the service account's `workspace_role`. Use `limit`
and the `next_page` cursor to paginate. Archived workspaces return 400;
use `GET /service_accounts/{id}/workspaces` to audit memberships of an
archived workspace. The implicit default-workspace membership is not
included in this list. Memberships of archived service accounts are
omitted from the results.

#### Path parameters

- `workspace_id: string`

  ID of the workspace.

#### Query parameters

- `limit: optional number`

  Number of results per page.

  default: 20, minimum: 1, maximum: 100

- `page: optional string`

  Opaque cursor from a previous response's `next_page`.

#### Headers

- `"anthropic-version": optional string`

  The version of the Claude API you want to use.

  Read more about versioning and our version history [here](https://platform.claude.com/docs/en/api/versioning?sdk=http).

- `"anthropic-beta": optional array of AnthropicBeta`

  Optional header to specify the beta version(s) you want to use.

  - `string`

  - `"computer-use-2024-10-22"`

  - `"computer-use-2025-01-24"`

  - `"output-128k-2025-02-19"`

  - `"mcp-client-2025-04-04"`

  - `"mcp-client-2025-11-20"`

  - `"dev-full-thinking-2025-05-14"`

  - `"interleaved-thinking-2025-05-14"`

  - `"code-execution-2025-05-22"`

  - `"context-1m-2025-08-07"`

  - `"context-management-2025-06-27"`

  - `"model-context-window-exceeded-2025-08-26"`

  - `"fast-mode-2026-02-01"`

  - `"output-300k-2026-03-24"`

  - `"user-profiles-2026-03-24"`

  - `"user-profiles-2026-08-18"`

  - `"user-profiles-2026-09-04"`

  - `"advisor-tool-2026-03-01"`

  - `"managed-agents-2026-04-01"`

  - `"dreaming-2026-04-21"`

  - `"thinking-token-count-2026-05-13"`

  - `"server-side-fallback-2026-06-01"`

  - `"server-side-fallback-2026-07-01"`

  - `"fallback-credit-2026-06-01"`

  - `"fallback-credit-2026-07-01"`

  - `"agent-memory-2026-07-22"`

  - `"mid-conversation-tool-changes-2026-07-01"`

  - `"compact-2026-01-12"`

  - `"computer-use-2025-11-24"`

  - `"mcp-tunnels-2026-06-22"`

  - `"structured-outputs-2025-11-13"`

  - `"task-budgets-2026-03-13"`

  - `"thinking-display-updates-2026-08-18"`

  - `"mid-conversation-output-config-2026-07-01"`

  - `"thinking-binding-controls-2026-08-01"`

  - `"mid-conversation-system-clear-at-2026-08-21"`

  - `"compact-2026-09-04"`

  - `"inline-tools-2026-09-15"`

  - `"mcp-client-2026-09-15"`

  - `"ce-plugins-2026-09-01"`

  - `"spend-limit-reads-2026-09-26"`

  - `"telemetry-destinations-2026-08-11"`

  - `"webhooks-2026-10-07"`

  - `"admin-user-sign-out-2026-10-08"`

  - `"message-threads-2026-08-12"`

  - `"analytics-usage-cost-2026-08-24"`

  - `"experimental-claude-tag-2026-10-21"`

  - `"admin-ip-allowlist-2026-10-22"`

  - `"ce-claude-code-managed-settings-2026-10-06"`

  - `"ce-connectors-2026-09-16"`

  - `"ce-project-tags-2026-10-09"`

  - `"efs-2026-10-01"`

  - `"google-managed-data-controls-2026-09-01"`

  - `"mcp-client-2026-11-21"`

  - `"platform-efs-attestation-2026-11-05"`

  - `"resumption-2026-10-08"`

  - `"thinking-display-titles-2026-12-01"`

  - `"user-profiles-billing-2026-10-01"`

#### Returns

- `data: array of BetaServiceAccountWorkspaceMember`

  - `type: "service_account_workspace_member"`

    default: service_account_workspace_member

  - `created_by_actor_id: string or null`

    Tagged ID (`user_...`/`svac_...`) of the actor who created this membership.

  - `implicit: boolean or null`

    True when this is the implicit default-workspace membership every service account has when no explicit membership exists. Implicit memberships have role `workspace_user` and cannot be removed.

  - `service_account_id: string`

    Tagged service account ID (`svac_...`).

  - `workspace_id: string`

    Tagged workspace ID (`wrkspc_...`).

  - `workspace_role: BetaWorkspaceRole`

    Role of the service account in this workspace. Service accounts cannot hold the `workspace_billing` role.

    - `"workspace_admin"`

    - `"workspace_billing"`

    - `"workspace_developer"`

    - `"workspace_restricted_developer"`

    - `"workspace_user"`

- `next_page: string or null`

  Opaque cursor for the next page, or null if no more results.

#### Example

```bash
curl https://api.anthropic.com/v1/organizations/workspaces/$WORKSPACE_ID/service_accounts \
    -H 'anthropic-version: 2026-10-21' \
    -H "Authorization: Bearer $ANTHROPIC_API_KEY"
```

##### Response (200)

```json
{
  "data": [
    {
      "created_by_actor_id": "created_by_actor_id",
      "implicit": true,
      "service_account_id": "service_account_id",
      "type": "service_account_workspace_member",
      "workspace_id": "workspace_id",
      "workspace_role": "workspace_admin"
    }
  ],
  "next_page": "next_page"
}
```

### Create Service Account Workspace Member

**POST** `/v1/organizations/workspaces/{workspace_id}/service_accounts`

**Requires an OAuth access token with the `org:admin` scope**, from `ant auth login --scope org:admin` or a workload identity federation rule; Admin API keys are not accepted. See [Manage WIF with the Admin API](https://platform.claude.com/docs/en/manage-claude/wif-admin-api?sdk=http).

Add a service account to a workspace with the given `workspace_role`.

The role determines what the service account can do in the workspace and
which workspace-scoped permissions it can be granted when authenticating
through federation. Every service account is already an implicit
`workspace_user` member of the default workspace; adding it explicitly
assigns a chosen role. If the service account is already an explicit
member of the workspace, its `workspace_role` is replaced with the
value supplied here. Archived workspaces return 400. Archived service
accounts cannot be added and are rejected.

#### Path parameters

- `workspace_id: string`

  ID of the workspace.

#### Headers

- `"anthropic-version": optional string`

  The version of the Claude API you want to use.

  Read more about versioning and our version history [here](https://platform.claude.com/docs/en/api/versioning?sdk=http).

- `"anthropic-beta": optional array of AnthropicBeta`

  Optional header to specify the beta version(s) you want to use.

  - `string`

  - `"computer-use-2024-10-22"`

  - `"computer-use-2025-01-24"`

  - `"output-128k-2025-02-19"`

  - `"mcp-client-2025-04-04"`

  - `"mcp-client-2025-11-20"`

  - `"dev-full-thinking-2025-05-14"`

  - `"interleaved-thinking-2025-05-14"`

  - `"code-execution-2025-05-22"`

  - `"context-1m-2025-08-07"`

  - `"context-management-2025-06-27"`

  - `"model-context-window-exceeded-2025-08-26"`

  - `"fast-mode-2026-02-01"`

  - `"output-300k-2026-03-24"`

  - `"user-profiles-2026-03-24"`

  - `"user-profiles-2026-08-18"`

  - `"user-profiles-2026-09-04"`

  - `"advisor-tool-2026-03-01"`

  - `"managed-agents-2026-04-01"`

  - `"dreaming-2026-04-21"`

  - `"thinking-token-count-2026-05-13"`

  - `"server-side-fallback-2026-06-01"`

  - `"server-side-fallback-2026-07-01"`

  - `"fallback-credit-2026-06-01"`

  - `"fallback-credit-2026-07-01"`

  - `"agent-memory-2026-07-22"`

  - `"mid-conversation-tool-changes-2026-07-01"`

  - `"compact-2026-01-12"`

  - `"computer-use-2025-11-24"`

  - `"mcp-tunnels-2026-06-22"`

  - `"structured-outputs-2025-11-13"`

  - `"task-budgets-2026-03-13"`

  - `"thinking-display-updates-2026-08-18"`

  - `"mid-conversation-output-config-2026-07-01"`

  - `"thinking-binding-controls-2026-08-01"`

  - `"mid-conversation-system-clear-at-2026-08-21"`

  - `"compact-2026-09-04"`

  - `"inline-tools-2026-09-15"`

  - `"mcp-client-2026-09-15"`

  - `"ce-plugins-2026-09-01"`

  - `"spend-limit-reads-2026-09-26"`

  - `"telemetry-destinations-2026-08-11"`

  - `"webhooks-2026-10-07"`

  - `"admin-user-sign-out-2026-10-08"`

  - `"message-threads-2026-08-12"`

  - `"analytics-usage-cost-2026-08-24"`

  - `"experimental-claude-tag-2026-10-21"`

  - `"admin-ip-allowlist-2026-10-22"`

  - `"ce-claude-code-managed-settings-2026-10-06"`

  - `"ce-connectors-2026-09-16"`

  - `"ce-project-tags-2026-10-09"`

  - `"efs-2026-10-01"`

  - `"google-managed-data-controls-2026-09-01"`

  - `"mcp-client-2026-11-21"`

  - `"platform-efs-attestation-2026-11-05"`

  - `"resumption-2026-10-08"`

  - `"thinking-display-titles-2026-12-01"`

  - `"user-profiles-billing-2026-10-01"`

#### Body parameters

- `service_account_id: string`

  Tagged service account ID to add.

- `workspace_role: BetaNoBillingWorkspaceRole`

  Role to assign to the service account in this workspace.

  - `"workspace_admin"`

  - `"workspace_developer"`

  - `"workspace_restricted_developer"`

  - `"workspace_user"`

#### Returns

- `BetaServiceAccountWorkspaceMember object`

  - `type: "service_account_workspace_member"`

    default: service_account_workspace_member

  - `created_by_actor_id: string or null`

    Tagged ID (`user_...`/`svac_...`) of the actor who created this membership.

  - `implicit: boolean or null`

    True when this is the implicit default-workspace membership every service account has when no explicit membership exists. Implicit memberships have role `workspace_user` and cannot be removed.

  - `service_account_id: string`

    Tagged service account ID (`svac_...`).

  - `workspace_id: string`

    Tagged workspace ID (`wrkspc_...`).

  - `workspace_role: BetaWorkspaceRole`

    Role of the service account in this workspace. Service accounts cannot hold the `workspace_billing` role.

    - `"workspace_admin"`

    - `"workspace_billing"`

    - `"workspace_developer"`

    - `"workspace_restricted_developer"`

    - `"workspace_user"`

#### Errors

Any method can also return the general [HTTP errors](https://platform.claude.com/docs/en/api/errors?sdk=http).

Each code below is the value of `error.details.error_code` in the response body.

- `sandbox_egress_restricted` (HTTP status 403)

  The request came from a Claude sandbox with restricted network access, which is not allowed to make this request. Send it from outside the sandbox, or from a sandbox with unrestricted network access.

#### Example

```bash
curl https://api.anthropic.com/v1/organizations/workspaces/$WORKSPACE_ID/service_accounts \
    -H 'Content-Type: application/json' \
    -H 'anthropic-version: 2026-10-21' \
    -H "Authorization: Bearer $ANTHROPIC_API_KEY" \
    -d '{
          "service_account_id": "svac_01SDCCSbTxrXDpWc1phhtcfK",
          "workspace_role": "workspace_admin"
        }'
```

##### Response (200)

```json
{
  "created_by_actor_id": "created_by_actor_id",
  "implicit": true,
  "service_account_id": "service_account_id",
  "type": "service_account_workspace_member",
  "workspace_id": "workspace_id",
  "workspace_role": "workspace_admin"
}
```

### Get Service Account Workspace Member

**GET** `/v1/organizations/workspaces/{workspace_id}/service_accounts/{service_account_id}`

**Requires an OAuth access token with the `org:admin` scope**, from `ant auth login --scope org:admin` or a workload identity federation rule; Admin API keys are not accepted. See [Manage WIF with the Admin API](https://platform.claude.com/docs/en/manage-claude/wif-admin-api?sdk=http).

Retrieve a service account's membership in a workspace.

Returns the membership record, including the service account's
`workspace_role` in this workspace. Archived workspaces return 400. For
the default workspace, returns the implicit (`implicit: true`)
membership when no explicit membership exists; an explicitly added
membership is returned with its assigned role. An archived service
account returns 404.

#### Path parameters

- `workspace_id: string`

  ID of the workspace.

- `service_account_id: string`

  ID of the service account.

#### Headers

- `"anthropic-version": optional string`

  The version of the Claude API you want to use.

  Read more about versioning and our version history [here](https://platform.claude.com/docs/en/api/versioning?sdk=http).

- `"anthropic-beta": optional array of AnthropicBeta`

  Optional header to specify the beta version(s) you want to use.

  - `string`

  - `"computer-use-2024-10-22"`

  - `"computer-use-2025-01-24"`

  - `"output-128k-2025-02-19"`

  - `"mcp-client-2025-04-04"`

  - `"mcp-client-2025-11-20"`

  - `"dev-full-thinking-2025-05-14"`

  - `"interleaved-thinking-2025-05-14"`

  - `"code-execution-2025-05-22"`

  - `"context-1m-2025-08-07"`

  - `"context-management-2025-06-27"`

  - `"model-context-window-exceeded-2025-08-26"`

  - `"fast-mode-2026-02-01"`

  - `"output-300k-2026-03-24"`

  - `"user-profiles-2026-03-24"`

  - `"user-profiles-2026-08-18"`

  - `"user-profiles-2026-09-04"`

  - `"advisor-tool-2026-03-01"`

  - `"managed-agents-2026-04-01"`

  - `"dreaming-2026-04-21"`

  - `"thinking-token-count-2026-05-13"`

  - `"server-side-fallback-2026-06-01"`

  - `"server-side-fallback-2026-07-01"`

  - `"fallback-credit-2026-06-01"`

  - `"fallback-credit-2026-07-01"`

  - `"agent-memory-2026-07-22"`

  - `"mid-conversation-tool-changes-2026-07-01"`

  - `"compact-2026-01-12"`

  - `"computer-use-2025-11-24"`

  - `"mcp-tunnels-2026-06-22"`

  - `"structured-outputs-2025-11-13"`

  - `"task-budgets-2026-03-13"`

  - `"thinking-display-updates-2026-08-18"`

  - `"mid-conversation-output-config-2026-07-01"`

  - `"thinking-binding-controls-2026-08-01"`

  - `"mid-conversation-system-clear-at-2026-08-21"`

  - `"compact-2026-09-04"`

  - `"inline-tools-2026-09-15"`

  - `"mcp-client-2026-09-15"`

  - `"ce-plugins-2026-09-01"`

  - `"spend-limit-reads-2026-09-26"`

  - `"telemetry-destinations-2026-08-11"`

  - `"webhooks-2026-10-07"`

  - `"admin-user-sign-out-2026-10-08"`

  - `"message-threads-2026-08-12"`

  - `"analytics-usage-cost-2026-08-24"`

  - `"experimental-claude-tag-2026-10-21"`

  - `"admin-ip-allowlist-2026-10-22"`

  - `"ce-claude-code-managed-settings-2026-10-06"`

  - `"ce-connectors-2026-09-16"`

  - `"ce-project-tags-2026-10-09"`

  - `"efs-2026-10-01"`

  - `"google-managed-data-controls-2026-09-01"`

  - `"mcp-client-2026-11-21"`

  - `"platform-efs-attestation-2026-11-05"`

  - `"resumption-2026-10-08"`

  - `"thinking-display-titles-2026-12-01"`

  - `"user-profiles-billing-2026-10-01"`

#### Returns

- `BetaServiceAccountWorkspaceMember object`

  - `type: "service_account_workspace_member"`

    default: service_account_workspace_member

  - `created_by_actor_id: string or null`

    Tagged ID (`user_...`/`svac_...`) of the actor who created this membership.

  - `implicit: boolean or null`

    True when this is the implicit default-workspace membership every service account has when no explicit membership exists. Implicit memberships have role `workspace_user` and cannot be removed.

  - `service_account_id: string`

    Tagged service account ID (`svac_...`).

  - `workspace_id: string`

    Tagged workspace ID (`wrkspc_...`).

  - `workspace_role: BetaWorkspaceRole`

    Role of the service account in this workspace. Service accounts cannot hold the `workspace_billing` role.

    - `"workspace_admin"`

    - `"workspace_billing"`

    - `"workspace_developer"`

    - `"workspace_restricted_developer"`

    - `"workspace_user"`

#### Example

```bash
curl https://api.anthropic.com/v1/organizations/workspaces/$WORKSPACE_ID/service_accounts/$SERVICE_ACCOUNT_ID \
    -H 'anthropic-version: 2026-10-21' \
    -H "Authorization: Bearer $ANTHROPIC_API_KEY"
```

##### Response (200)

```json
{
  "created_by_actor_id": "created_by_actor_id",
  "implicit": true,
  "service_account_id": "service_account_id",
  "type": "service_account_workspace_member",
  "workspace_id": "workspace_id",
  "workspace_role": "workspace_admin"
}
```

### Update Service Account Workspace Member

**POST** `/v1/organizations/workspaces/{workspace_id}/service_accounts/{service_account_id}`

**Requires an OAuth access token with the `org:admin` scope**, from `ant auth login --scope org:admin` or a workload identity federation rule; Admin API keys are not accepted. See [Manage WIF with the Admin API](https://platform.claude.com/docs/en/manage-claude/wif-admin-api?sdk=http).

Change a service account's role in a workspace.

The new `workspace_role` replaces the current one. Only explicit
memberships can be updated; to set a role on the implicit
default-workspace membership, add the service account explicitly with
`POST /workspaces/{workspace_id}/service_accounts`. Archived workspaces
return 400. Archived service accounts cannot be updated and are
rejected.

#### Path parameters

- `workspace_id: string`

  ID of the workspace.

- `service_account_id: string`

  ID of the service account.

#### Headers

- `"anthropic-version": optional string`

  The version of the Claude API you want to use.

  Read more about versioning and our version history [here](https://platform.claude.com/docs/en/api/versioning?sdk=http).

- `"anthropic-beta": optional array of AnthropicBeta`

  Optional header to specify the beta version(s) you want to use.

  - `string`

  - `"computer-use-2024-10-22"`

  - `"computer-use-2025-01-24"`

  - `"output-128k-2025-02-19"`

  - `"mcp-client-2025-04-04"`

  - `"mcp-client-2025-11-20"`

  - `"dev-full-thinking-2025-05-14"`

  - `"interleaved-thinking-2025-05-14"`

  - `"code-execution-2025-05-22"`

  - `"context-1m-2025-08-07"`

  - `"context-management-2025-06-27"`

  - `"model-context-window-exceeded-2025-08-26"`

  - `"fast-mode-2026-02-01"`

  - `"output-300k-2026-03-24"`

  - `"user-profiles-2026-03-24"`

  - `"user-profiles-2026-08-18"`

  - `"user-profiles-2026-09-04"`

  - `"advisor-tool-2026-03-01"`

  - `"managed-agents-2026-04-01"`

  - `"dreaming-2026-04-21"`

  - `"thinking-token-count-2026-05-13"`

  - `"server-side-fallback-2026-06-01"`

  - `"server-side-fallback-2026-07-01"`

  - `"fallback-credit-2026-06-01"`

  - `"fallback-credit-2026-07-01"`

  - `"agent-memory-2026-07-22"`

  - `"mid-conversation-tool-changes-2026-07-01"`

  - `"compact-2026-01-12"`

  - `"computer-use-2025-11-24"`

  - `"mcp-tunnels-2026-06-22"`

  - `"structured-outputs-2025-11-13"`

  - `"task-budgets-2026-03-13"`

  - `"thinking-display-updates-2026-08-18"`

  - `"mid-conversation-output-config-2026-07-01"`

  - `"thinking-binding-controls-2026-08-01"`

  - `"mid-conversation-system-clear-at-2026-08-21"`

  - `"compact-2026-09-04"`

  - `"inline-tools-2026-09-15"`

  - `"mcp-client-2026-09-15"`

  - `"ce-plugins-2026-09-01"`

  - `"spend-limit-reads-2026-09-26"`

  - `"telemetry-destinations-2026-08-11"`

  - `"webhooks-2026-10-07"`

  - `"admin-user-sign-out-2026-10-08"`

  - `"message-threads-2026-08-12"`

  - `"analytics-usage-cost-2026-08-24"`

  - `"experimental-claude-tag-2026-10-21"`

  - `"admin-ip-allowlist-2026-10-22"`

  - `"ce-claude-code-managed-settings-2026-10-06"`

  - `"ce-connectors-2026-09-16"`

  - `"ce-project-tags-2026-10-09"`

  - `"efs-2026-10-01"`

  - `"google-managed-data-controls-2026-09-01"`

  - `"mcp-client-2026-11-21"`

  - `"platform-efs-attestation-2026-11-05"`

  - `"resumption-2026-10-08"`

  - `"thinking-display-titles-2026-12-01"`

  - `"user-profiles-billing-2026-10-01"`

#### Body parameters

- `workspace_role: BetaNoBillingWorkspaceRole`

  New role for the service account in this workspace.

  - `"workspace_admin"`

  - `"workspace_developer"`

  - `"workspace_restricted_developer"`

  - `"workspace_user"`

#### Returns

- `BetaServiceAccountWorkspaceMember object`

  - `type: "service_account_workspace_member"`

    default: service_account_workspace_member

  - `created_by_actor_id: string or null`

    Tagged ID (`user_...`/`svac_...`) of the actor who created this membership.

  - `implicit: boolean or null`

    True when this is the implicit default-workspace membership every service account has when no explicit membership exists. Implicit memberships have role `workspace_user` and cannot be removed.

  - `service_account_id: string`

    Tagged service account ID (`svac_...`).

  - `workspace_id: string`

    Tagged workspace ID (`wrkspc_...`).

  - `workspace_role: BetaWorkspaceRole`

    Role of the service account in this workspace. Service accounts cannot hold the `workspace_billing` role.

    - `"workspace_admin"`

    - `"workspace_billing"`

    - `"workspace_developer"`

    - `"workspace_restricted_developer"`

    - `"workspace_user"`

#### Errors

Any method can also return the general [HTTP errors](https://platform.claude.com/docs/en/api/errors?sdk=http).

Each code below is the value of `error.details.error_code` in the response body.

- `sandbox_egress_restricted` (HTTP status 403)

  The request came from a Claude sandbox with restricted network access, which is not allowed to make this request. Send it from outside the sandbox, or from a sandbox with unrestricted network access.

#### Example

```bash
curl https://api.anthropic.com/v1/organizations/workspaces/$WORKSPACE_ID/service_accounts/$SERVICE_ACCOUNT_ID \
    -H 'Content-Type: application/json' \
    -H 'anthropic-version: 2026-10-21' \
    -H "Authorization: Bearer $ANTHROPIC_API_KEY" \
    -d '{
          "workspace_role": "workspace_admin"
        }'
```

##### Response (200)

```json
{
  "created_by_actor_id": "created_by_actor_id",
  "implicit": true,
  "service_account_id": "service_account_id",
  "type": "service_account_workspace_member",
  "workspace_id": "workspace_id",
  "workspace_role": "workspace_admin"
}
```

### Delete Service Account Workspace Member

**DELETE** `/v1/organizations/workspaces/{workspace_id}/service_accounts/{service_account_id}`

**Requires an OAuth access token with the `org:admin` scope**, from `ant auth login --scope org:admin` or a workload identity federation rule; Admin API keys are not accepted. See [Manage WIF with the Admin API](https://platform.claude.com/docs/en/manage-claude/wif-admin-api?sdk=http).

Remove a service account from a workspace.

Removal is idempotent (returns 200 even if the membership was already
removed). A DELETE against the implicit default-workspace membership
returns 200 but is a no-op and the membership persists; deleting an
explicit default-workspace row reverts to the implicit `workspace_user`
membership. Archived workspaces return 400.

#### Path parameters

- `workspace_id: string`

  ID of the workspace.

- `service_account_id: string`

  ID of the service account.

#### Headers

- `"anthropic-version": optional string`

  The version of the Claude API you want to use.

  Read more about versioning and our version history [here](https://platform.claude.com/docs/en/api/versioning?sdk=http).

- `"anthropic-beta": optional array of AnthropicBeta`

  Optional header to specify the beta version(s) you want to use.

  - `string`

  - `"computer-use-2024-10-22"`

  - `"computer-use-2025-01-24"`

  - `"output-128k-2025-02-19"`

  - `"mcp-client-2025-04-04"`

  - `"mcp-client-2025-11-20"`

  - `"dev-full-thinking-2025-05-14"`

  - `"interleaved-thinking-2025-05-14"`

  - `"code-execution-2025-05-22"`

  - `"context-1m-2025-08-07"`

  - `"context-management-2025-06-27"`

  - `"model-context-window-exceeded-2025-08-26"`

  - `"fast-mode-2026-02-01"`

  - `"output-300k-2026-03-24"`

  - `"user-profiles-2026-03-24"`

  - `"user-profiles-2026-08-18"`

  - `"user-profiles-2026-09-04"`

  - `"advisor-tool-2026-03-01"`

  - `"managed-agents-2026-04-01"`

  - `"dreaming-2026-04-21"`

  - `"thinking-token-count-2026-05-13"`

  - `"server-side-fallback-2026-06-01"`

  - `"server-side-fallback-2026-07-01"`

  - `"fallback-credit-2026-06-01"`

  - `"fallback-credit-2026-07-01"`

  - `"agent-memory-2026-07-22"`

  - `"mid-conversation-tool-changes-2026-07-01"`

  - `"compact-2026-01-12"`

  - `"computer-use-2025-11-24"`

  - `"mcp-tunnels-2026-06-22"`

  - `"structured-outputs-2025-11-13"`

  - `"task-budgets-2026-03-13"`

  - `"thinking-display-updates-2026-08-18"`

  - `"mid-conversation-output-config-2026-07-01"`

  - `"thinking-binding-controls-2026-08-01"`

  - `"mid-conversation-system-clear-at-2026-08-21"`

  - `"compact-2026-09-04"`

  - `"inline-tools-2026-09-15"`

  - `"mcp-client-2026-09-15"`

  - `"ce-plugins-2026-09-01"`

  - `"spend-limit-reads-2026-09-26"`

  - `"telemetry-destinations-2026-08-11"`

  - `"webhooks-2026-10-07"`

  - `"admin-user-sign-out-2026-10-08"`

  - `"message-threads-2026-08-12"`

  - `"analytics-usage-cost-2026-08-24"`

  - `"experimental-claude-tag-2026-10-21"`

  - `"admin-ip-allowlist-2026-10-22"`

  - `"ce-claude-code-managed-settings-2026-10-06"`

  - `"ce-connectors-2026-09-16"`

  - `"ce-project-tags-2026-10-09"`

  - `"efs-2026-10-01"`

  - `"google-managed-data-controls-2026-09-01"`

  - `"mcp-client-2026-11-21"`

  - `"platform-efs-attestation-2026-11-05"`

  - `"resumption-2026-10-08"`

  - `"thinking-display-titles-2026-12-01"`

  - `"user-profiles-billing-2026-10-01"`

#### Returns

- `type: "service_account_workspace_member_deleted"`

  default: service_account_workspace_member_deleted

- `service_account_id: string`

  Tagged service account ID (`svac_...`) named in the delete request. Removal is idempotent; see the endpoint description for the implicit-membership no-op.

- `workspace_id: string`

  Tagged workspace ID (`wrkspc_...`) named in the delete request.

#### Errors

Any method can also return the general [HTTP errors](https://platform.claude.com/docs/en/api/errors?sdk=http).

Each code below is the value of `error.details.error_code` in the response body.

- `sandbox_egress_restricted` (HTTP status 403)

  The request came from a Claude sandbox with restricted network access, which is not allowed to make this request. Send it from outside the sandbox, or from a sandbox with unrestricted network access.

#### Example

```bash
curl https://api.anthropic.com/v1/organizations/workspaces/$WORKSPACE_ID/service_accounts/$SERVICE_ACCOUNT_ID \
    -X DELETE \
    -H 'anthropic-version: 2026-10-21' \
    -H "Authorization: Bearer $ANTHROPIC_API_KEY"
```

##### Response (200)

```json
{
  "service_account_id": "service_account_id",
  "type": "service_account_workspace_member_deleted",
  "workspace_id": "workspace_id"
}
```