---
title: Workspaces
url: https://platform.claude.com/docs/en/api/beta/organization/telemetry_destinations/workspaces
---

# Workspaces

## List Telemetry Destination Workspaces

**GET** `/v1/organizations/telemetry_destinations/{destination_id}/workspaces`

List the workspaces on a destination's workspace list, newest entry first.

A destination whose `workspaces.type` is `all` doesn't have a list, so its page is empty. The list includes archived workspaces.

See the [OpenTelemetry export guide](https://platform.claude.com/docs/en/manage-claude/opentelemetry/api?sdk=http#choose-workspaces-for-a-destination) to learn more about choosing the workspaces of a destination.

### Path parameters

- `destination_id: string`

  ID of the destination (`tdst_...`).

### Query parameters

- `limit: optional number`

  Number of entries to return per page, between 1 and 1,000. Defaults to 20.

  format: int32

- `page: optional string`

  Opaque cursor from a previous response's `next_page`. Leave it out to get the first page.

### Headers

- `"anthropic-version": optional string`

  The version of the Claude API you want to use.

  Read more about versioning and our version history [here](https://platform.claude.com/docs/en/api/versioning?sdk=http).

- `"anthropic-beta": optional array of AnthropicBeta`

  Optional header to specify the beta version(s) you want to use.

  - `string`

  - `"computer-use-2024-10-22"`

  - `"computer-use-2025-01-24"`

  - `"output-128k-2025-02-19"`

  - `"mcp-client-2025-04-04"`

  - `"mcp-client-2025-11-20"`

  - `"dev-full-thinking-2025-05-14"`

  - `"interleaved-thinking-2025-05-14"`

  - `"code-execution-2025-05-22"`

  - `"context-1m-2025-08-07"`

  - `"context-management-2025-06-27"`

  - `"model-context-window-exceeded-2025-08-26"`

  - `"fast-mode-2026-02-01"`

  - `"output-300k-2026-03-24"`

  - `"user-profiles-2026-03-24"`

  - `"user-profiles-2026-08-18"`

  - `"user-profiles-2026-09-04"`

  - `"advisor-tool-2026-03-01"`

  - `"managed-agents-2026-04-01"`

  - `"dreaming-2026-04-21"`

  - `"thinking-token-count-2026-05-13"`

  - `"server-side-fallback-2026-06-01"`

  - `"server-side-fallback-2026-07-01"`

  - `"fallback-credit-2026-06-01"`

  - `"fallback-credit-2026-07-01"`

  - `"agent-memory-2026-07-22"`

  - `"mid-conversation-tool-changes-2026-07-01"`

  - `"compact-2026-01-12"`

  - `"computer-use-2025-11-24"`

  - `"mcp-tunnels-2026-06-22"`

  - `"structured-outputs-2025-11-13"`

  - `"task-budgets-2026-03-13"`

  - `"thinking-display-updates-2026-08-18"`

  - `"mid-conversation-output-config-2026-07-01"`

  - `"thinking-binding-controls-2026-08-01"`

  - `"mid-conversation-system-clear-at-2026-08-21"`

  - `"compact-2026-09-04"`

  - `"inline-tools-2026-09-15"`

  - `"mcp-client-2026-09-15"`

  - `"ce-plugins-2026-09-01"`

  - `"spend-limit-reads-2026-09-26"`

  - `"telemetry-destinations-2026-08-11"`

  - `"webhooks-2026-10-07"`

  - `"admin-user-sign-out-2026-10-08"`

  - `"message-threads-2026-08-12"`

  - `"analytics-usage-cost-2026-08-24"`

  - `"experimental-claude-tag-2026-10-21"`

  - `"admin-ip-allowlist-2026-10-22"`

  - `"ce-claude-code-managed-settings-2026-10-06"`

  - `"ce-connectors-2026-09-16"`

  - `"ce-project-tags-2026-10-09"`

  - `"efs-2026-10-01"`

  - `"google-managed-data-controls-2026-09-01"`

  - `"mcp-client-2026-11-21"`

  - `"platform-efs-attestation-2026-11-05"`

  - `"resumption-2026-10-08"`

  - `"thinking-display-titles-2026-12-01"`

  - `"user-profiles-billing-2026-10-01"`

### Returns

- `data: array of BetaTelemetryDestinationWorkspace`

  Entries on this page, newest first.

  - `type: "telemetry_destination_workspace"`

  - `created_at: string`

    Time the workspace was added to the list.

    format: date-time

  - `telemetry_destination_id: string`

    ID of the telemetry destination (`tdst_...`).

  - `workspace_id: string`

    ID of the workspace (`wrkspc_...`).

- `next_page: string or null`

  Cursor for the next page. Null on the last page.

### Example

```bash
curl https://api.anthropic.com/v1/organizations/telemetry_destinations/$DESTINATION_ID/workspaces \
    -H 'anthropic-version: 2026-10-21' \
    -H "Authorization: Bearer $ANTHROPIC_API_KEY"
```

#### Response (200)

```json
{
  "data": [
    {
      "created_at": "2019-12-27T18:11:19.117Z",
      "telemetry_destination_id": "telemetry_destination_id",
      "type": "telemetry_destination_workspace",
      "workspace_id": "workspace_id"
    }
  ],
  "next_page": "next_page"
}
```

### Example (Claude Platform on AWS)

```bash
curl https://aws-external-anthropic.$AWS_REGION.api.aws/v1/organizations/telemetry_destinations/$DESTINATION_ID/workspaces \
    -H 'anthropic-version: 2026-10-21' \
    --aws-sigv4 "aws:amz:$AWS_REGION:aws-external-anthropic" \
    --user "$AWS_ACCESS_KEY_ID:$AWS_SECRET_ACCESS_KEY" \
    -H "x-amz-security-token: $AWS_SESSION_TOKEN" \
    -H "anthropic-workspace-id: $ANTHROPIC_AWS_WORKSPACE_ID"
```

### Example (Google Cloud, Anthropic managed)

```bash
curl https://claude.googleapis.com/v1/projects/$ANTHROPIC_GOOGLE_CLOUD_PROJECT/locations/global/claudeOrganization/invoke/v1/organizations/telemetry_destinations/$DESTINATION_ID/workspaces \
    -H 'anthropic-version: 2026-10-21' \
    -H "Authorization: Bearer $(gcloud auth application-default print-access-token)"
```

## Add a Telemetry Destination Workspace

**POST** `/v1/organizations/telemetry_destinations/{destination_id}/workspaces/{workspace_id}`

Add one workspace to a destination's workspace list.

Under `include` the workspace's spans start going to the destination. Under `exclude` they stop. A list holds at most 1,000 workspaces.

Adding a workspace that is already on the list changes nothing and returns the existing entry. An archived workspace that isn't on the list yet can't be added. A destination whose `workspaces.type` is `all` doesn't have a list, so the API returns 400. To change which workspaces such a destination covers, update its `workspaces`.

See the [OpenTelemetry export guide](https://platform.claude.com/docs/en/manage-claude/opentelemetry/api?sdk=http#choose-workspaces-for-a-destination) to learn more about choosing the workspaces of a destination.

### Path parameters

- `destination_id: string`

  ID of the destination (`tdst_...`).

- `workspace_id: string`

  ID of the workspace to add (`wrkspc_...`).

### Headers

- `"anthropic-version": optional string`

  The version of the Claude API you want to use.

  Read more about versioning and our version history [here](https://platform.claude.com/docs/en/api/versioning?sdk=http).

- `"anthropic-beta": optional array of AnthropicBeta`

  Optional header to specify the beta version(s) you want to use.

  - `string`

  - `"computer-use-2024-10-22"`

  - `"computer-use-2025-01-24"`

  - `"output-128k-2025-02-19"`

  - `"mcp-client-2025-04-04"`

  - `"mcp-client-2025-11-20"`

  - `"dev-full-thinking-2025-05-14"`

  - `"interleaved-thinking-2025-05-14"`

  - `"code-execution-2025-05-22"`

  - `"context-1m-2025-08-07"`

  - `"context-management-2025-06-27"`

  - `"model-context-window-exceeded-2025-08-26"`

  - `"fast-mode-2026-02-01"`

  - `"output-300k-2026-03-24"`

  - `"user-profiles-2026-03-24"`

  - `"user-profiles-2026-08-18"`

  - `"user-profiles-2026-09-04"`

  - `"advisor-tool-2026-03-01"`

  - `"managed-agents-2026-04-01"`

  - `"dreaming-2026-04-21"`

  - `"thinking-token-count-2026-05-13"`

  - `"server-side-fallback-2026-06-01"`

  - `"server-side-fallback-2026-07-01"`

  - `"fallback-credit-2026-06-01"`

  - `"fallback-credit-2026-07-01"`

  - `"agent-memory-2026-07-22"`

  - `"mid-conversation-tool-changes-2026-07-01"`

  - `"compact-2026-01-12"`

  - `"computer-use-2025-11-24"`

  - `"mcp-tunnels-2026-06-22"`

  - `"structured-outputs-2025-11-13"`

  - `"task-budgets-2026-03-13"`

  - `"thinking-display-updates-2026-08-18"`

  - `"mid-conversation-output-config-2026-07-01"`

  - `"thinking-binding-controls-2026-08-01"`

  - `"mid-conversation-system-clear-at-2026-08-21"`

  - `"compact-2026-09-04"`

  - `"inline-tools-2026-09-15"`

  - `"mcp-client-2026-09-15"`

  - `"ce-plugins-2026-09-01"`

  - `"spend-limit-reads-2026-09-26"`

  - `"telemetry-destinations-2026-08-11"`

  - `"webhooks-2026-10-07"`

  - `"admin-user-sign-out-2026-10-08"`

  - `"message-threads-2026-08-12"`

  - `"analytics-usage-cost-2026-08-24"`

  - `"experimental-claude-tag-2026-10-21"`

  - `"admin-ip-allowlist-2026-10-22"`

  - `"ce-claude-code-managed-settings-2026-10-06"`

  - `"ce-connectors-2026-09-16"`

  - `"ce-project-tags-2026-10-09"`

  - `"efs-2026-10-01"`

  - `"google-managed-data-controls-2026-09-01"`

  - `"mcp-client-2026-11-21"`

  - `"platform-efs-attestation-2026-11-05"`

  - `"resumption-2026-10-08"`

  - `"thinking-display-titles-2026-12-01"`

  - `"user-profiles-billing-2026-10-01"`

### Returns

- `BetaTelemetryDestinationWorkspace object`

  A workspace on a telemetry destination's workspace list.

  Under `include`, the destination covers the workspace. Under `exclude`, the destination covers every workspace except this one. The entry doesn't have an `id`. Its `telemetry_destination_id` and `workspace_id` together identify it.

  - `type: "telemetry_destination_workspace"`

  - `created_at: string`

    Time the workspace was added to the list.

    format: date-time

  - `telemetry_destination_id: string`

    ID of the telemetry destination (`tdst_...`).

  - `workspace_id: string`

    ID of the workspace (`wrkspc_...`).

### Example

```bash
curl https://api.anthropic.com/v1/organizations/telemetry_destinations/$DESTINATION_ID/workspaces/$WORKSPACE_ID \
    -X POST \
    -H 'Content-Length: 0' \
    -H 'anthropic-version: 2026-10-21' \
    -H "Authorization: Bearer $ANTHROPIC_API_KEY"
```

#### Response (200)

```json
{
  "created_at": "2019-12-27T18:11:19.117Z",
  "telemetry_destination_id": "telemetry_destination_id",
  "type": "telemetry_destination_workspace",
  "workspace_id": "workspace_id"
}
```

### Example (Claude Platform on AWS)

```bash
curl https://aws-external-anthropic.$AWS_REGION.api.aws/v1/organizations/telemetry_destinations/$DESTINATION_ID/workspaces/$WORKSPACE_ID \
    -X POST \
    -H 'anthropic-version: 2026-10-21' \
    --aws-sigv4 "aws:amz:$AWS_REGION:aws-external-anthropic" \
    --user "$AWS_ACCESS_KEY_ID:$AWS_SECRET_ACCESS_KEY" \
    -H "x-amz-security-token: $AWS_SESSION_TOKEN" \
    -H "anthropic-workspace-id: $ANTHROPIC_AWS_WORKSPACE_ID"
```

### Example (Google Cloud, Anthropic managed)

```bash
curl https://claude.googleapis.com/v1/projects/$ANTHROPIC_GOOGLE_CLOUD_PROJECT/locations/global/claudeOrganization/invoke/v1/organizations/telemetry_destinations/$DESTINATION_ID/workspaces/$WORKSPACE_ID \
    -X POST \
    -H 'Content-Length: 0' \
    -H 'anthropic-version: 2026-10-21' \
    -H "Authorization: Bearer $(gcloud auth application-default print-access-token)"
```

## Remove a Telemetry Destination Workspace

**DELETE** `/v1/organizations/telemetry_destinations/{destination_id}/workspaces/{workspace_id}`

Remove one workspace from a destination's workspace list.

Under `include` the workspace's spans stop going to the destination. Under `exclude` they start. An archived workspace can be removed too.

The API returns 404 when the workspace isn't on the list. A destination whose `workspaces.type` is `all` doesn't have a list, so the API returns 400.

See the [OpenTelemetry export guide](https://platform.claude.com/docs/en/manage-claude/opentelemetry/api?sdk=http#choose-workspaces-for-a-destination) to learn more about choosing the workspaces of a destination.

### Path parameters

- `destination_id: string`

  ID of the destination (`tdst_...`).

- `workspace_id: string`

  ID of the workspace to remove (`wrkspc_...`).

### Headers

- `"anthropic-version": optional string`

  The version of the Claude API you want to use.

  Read more about versioning and our version history [here](https://platform.claude.com/docs/en/api/versioning?sdk=http).

- `"anthropic-beta": optional array of AnthropicBeta`

  Optional header to specify the beta version(s) you want to use.

  - `string`

  - `"computer-use-2024-10-22"`

  - `"computer-use-2025-01-24"`

  - `"output-128k-2025-02-19"`

  - `"mcp-client-2025-04-04"`

  - `"mcp-client-2025-11-20"`

  - `"dev-full-thinking-2025-05-14"`

  - `"interleaved-thinking-2025-05-14"`

  - `"code-execution-2025-05-22"`

  - `"context-1m-2025-08-07"`

  - `"context-management-2025-06-27"`

  - `"model-context-window-exceeded-2025-08-26"`

  - `"fast-mode-2026-02-01"`

  - `"output-300k-2026-03-24"`

  - `"user-profiles-2026-03-24"`

  - `"user-profiles-2026-08-18"`

  - `"user-profiles-2026-09-04"`

  - `"advisor-tool-2026-03-01"`

  - `"managed-agents-2026-04-01"`

  - `"dreaming-2026-04-21"`

  - `"thinking-token-count-2026-05-13"`

  - `"server-side-fallback-2026-06-01"`

  - `"server-side-fallback-2026-07-01"`

  - `"fallback-credit-2026-06-01"`

  - `"fallback-credit-2026-07-01"`

  - `"agent-memory-2026-07-22"`

  - `"mid-conversation-tool-changes-2026-07-01"`

  - `"compact-2026-01-12"`

  - `"computer-use-2025-11-24"`

  - `"mcp-tunnels-2026-06-22"`

  - `"structured-outputs-2025-11-13"`

  - `"task-budgets-2026-03-13"`

  - `"thinking-display-updates-2026-08-18"`

  - `"mid-conversation-output-config-2026-07-01"`

  - `"thinking-binding-controls-2026-08-01"`

  - `"mid-conversation-system-clear-at-2026-08-21"`

  - `"compact-2026-09-04"`

  - `"inline-tools-2026-09-15"`

  - `"mcp-client-2026-09-15"`

  - `"ce-plugins-2026-09-01"`

  - `"spend-limit-reads-2026-09-26"`

  - `"telemetry-destinations-2026-08-11"`

  - `"webhooks-2026-10-07"`

  - `"admin-user-sign-out-2026-10-08"`

  - `"message-threads-2026-08-12"`

  - `"analytics-usage-cost-2026-08-24"`

  - `"experimental-claude-tag-2026-10-21"`

  - `"admin-ip-allowlist-2026-10-22"`

  - `"ce-claude-code-managed-settings-2026-10-06"`

  - `"ce-connectors-2026-09-16"`

  - `"ce-project-tags-2026-10-09"`

  - `"efs-2026-10-01"`

  - `"google-managed-data-controls-2026-09-01"`

  - `"mcp-client-2026-11-21"`

  - `"platform-efs-attestation-2026-11-05"`

  - `"resumption-2026-10-08"`

  - `"thinking-display-titles-2026-12-01"`

  - `"user-profiles-billing-2026-10-01"`

### Returns

- `BetaDeletedTelemetryDestinationWorkspace object`

  Confirmation that a workspace was removed from a destination's list.

  - `type: "telemetry_destination_workspace_deleted"`

  - `telemetry_destination_id: string`

    ID of the telemetry destination (`tdst_...`).

  - `workspace_id: string`

    ID of the workspace that was removed (`wrkspc_...`).

### Example

```bash
curl https://api.anthropic.com/v1/organizations/telemetry_destinations/$DESTINATION_ID/workspaces/$WORKSPACE_ID \
    -X DELETE \
    -H 'anthropic-version: 2026-10-21' \
    -H "Authorization: Bearer $ANTHROPIC_API_KEY"
```

#### Response (200)

```json
{
  "telemetry_destination_id": "telemetry_destination_id",
  "type": "telemetry_destination_workspace_deleted",
  "workspace_id": "workspace_id"
}
```

### Example (Claude Platform on AWS)

```bash
curl https://aws-external-anthropic.$AWS_REGION.api.aws/v1/organizations/telemetry_destinations/$DESTINATION_ID/workspaces/$WORKSPACE_ID \
    -X DELETE \
    -H 'anthropic-version: 2026-10-21' \
    --aws-sigv4 "aws:amz:$AWS_REGION:aws-external-anthropic" \
    --user "$AWS_ACCESS_KEY_ID:$AWS_SECRET_ACCESS_KEY" \
    -H "x-amz-security-token: $AWS_SESSION_TOKEN" \
    -H "anthropic-workspace-id: $ANTHROPIC_AWS_WORKSPACE_ID"
```

### Example (Google Cloud, Anthropic managed)

```bash
curl https://claude.googleapis.com/v1/projects/$ANTHROPIC_GOOGLE_CLOUD_PROJECT/locations/global/claudeOrganization/invoke/v1/organizations/telemetry_destinations/$DESTINATION_ID/workspaces/$WORKSPACE_ID \
    -X DELETE \
    -H 'anthropic-version: 2026-10-21' \
    -H "Authorization: Bearer $(gcloud auth application-default print-access-token)"
```

## Domain types

### Beta Deleted Telemetry Destination Workspace

- `BetaDeletedTelemetryDestinationWorkspace object`

  Confirmation that a workspace was removed from a destination's list.

  - `type: "telemetry_destination_workspace_deleted"`

  - `telemetry_destination_id: string`

    ID of the telemetry destination (`tdst_...`).

  - `workspace_id: string`

    ID of the workspace that was removed (`wrkspc_...`).

### Beta Telemetry Destination Workspace

- `BetaTelemetryDestinationWorkspace object`

  A workspace on a telemetry destination's workspace list.

  Under `include`, the destination covers the workspace. Under `exclude`, the destination covers every workspace except this one. The entry doesn't have an `id`. Its `telemetry_destination_id` and `workspace_id` together identify it.

  - `type: "telemetry_destination_workspace"`

  - `created_at: string`

    Time the workspace was added to the list.

    format: date-time

  - `telemetry_destination_id: string`

    ID of the telemetry destination (`tdst_...`).

  - `workspace_id: string`

    ID of the workspace (`wrkspc_...`).
